10x Genomics Cloud

Interact with 10x Genomics Cloud platform

Add to Claude
(opens in new tab)

This extension enables Claude to interact with 10x Genomics Cloud platform, allowing users to launch, monitor, and manage single-cell analysis pipelines directly through conversation. Users can execute Cell Ranger analysis, upload data, track pipeline progress, retrieve results, and perform quality control checks.

View all plugins

Google Drive

Search, read, and upload files instantly

By Google

Add Google Drive in Claude (opens in new tab)

Gmail

Draft replies, summarize threads, & search your inbox

By Google

Add Gmail in Claude (opens in new tab)

Google Calendar

Manage your schedule and coordinate meetings effortlessly

By Google

Add Google Calendar in Claude (opens in new tab)

Microsoft 365

Access SharePoint, OneDrive, Outlook, and Teams directly in Claude

By Anthropic

Add Microsoft 365 in Claude (opens in new tab)

Canva

Auto-connect

Search, create, autofill, and export Canva designs

By Canva

Add Canva in Claude (opens in new tab)

Slack

Auto-connect

Send messages, create canvases, and fetch Slack data

By Slack

Add Slack in Claude (opens in new tab)