1Password Developer Tools

Keep secrets, API keys, and tokens out of committed .env files by importing and mounting them as 1Password Developer Environments.

Add to Claude
(opens in new tab)

What’s included

  • 1passwordRuns on your computer

  • 1password-environmentsManages secrets in 1Password Developer Environments. Use when the user asks to import or mount a .env file, list or create an Environment, view or add Environment secrets, or store an API key, token,…
View all plugins

Supabase

Auto-connect

Manage databases, authentication, and storage

Add Supabase in Claude (opens in new tab)

Cloudflare

Build websites and applications, and manage your Cloudflare account

Add Cloudflare in Claude (opens in new tab)

Superpowers

Core skills library for Claude Code: TDD, debugging, collaboration patterns, and proven techniques

Add Superpowers in Claude (opens in new tab)

Vercel

Auto-connect

Analyze, debug, and manage projects and deployments

Add Vercel in Claude (opens in new tab)

Playwright

Browser automation and end-to-end testing MCP server by Microsoft. Enables Claude to interact with web pages, take screenshots, fill forms, click elements, and perform automated browser testing workflows.

Add Playwright in Claude (opens in new tab)

Netlify

Create, deploy, manage, and secure websites on Netlify.

Add Netlify in Claude (opens in new tab)