1Password

Sign in to sites with your saved logins

Add to Claude
(opens in new tab)

Connect 1Password to Claude Duet to hand off tasks that need a login, without sharing your passwords.

• Get past the sign-in page: When a task reaches a site that needs a login, Claude Duet can request one from 1Password and keep going.

• Approve each request: See which site Claude Duet wants to sign in to, choose the login it can use, or deny the request in 1Password.

• Keep your passwords private: 1Password fills your login directly into the page, so Claude Duet can't see your password.

• Use logins you've already saved: Add, update, or edit a password in 1Password once, with no additional copy to maintain in Claude Duet.

Now in early access with the Claude Duet research preview. Works with logins in your personal or private vault on US 1Password Individual and Family accounts. Some sites aren't supported.

Available only in Claude Duet for now. Works with logins in your Personal or Private vault on 1Password Individual and Family accounts (1Password.com). Join the Claude Duet waitlist to get access: https://claude.com/product/claude-duet

View all plugins

Wispr Flow

Auto-connect

Your meetings, notes, and tasks from Wispr Flow — now native context for Claude.

Add Wispr Flow in Claude (opens in new tab)

Notion

Auto-connect

Connect your Notion workspace to search, update, and power workflows across tools

Add Notion in Claude (opens in new tab)

Atlassian

Auto-connect

Search, read and update Jira, Confluence, Bitbucket, Loom and other Atlassian apps with your existing Atlassian permissions.

Add Atlassian in Claude (opens in new tab)

HubSpot

Auto-connect

CRM context for every answer, insight, and action

Add HubSpot in Claude (opens in new tab)

Linear

Auto-connect

Manage issues, projects & team workflows in Linear

Add Linear in Claude (opens in new tab)

Granola

Auto-connect

The AI notepad for meetings, now in Claude. Ask about your notes, transcripts and meeting context.

Add Granola in Claude (opens in new tab)