카페24 매출·전환율 개선 스킬 - Automations.app
Anthropic verified카페24 쇼핑몰의 매출과 전환율을 개선하는 한국어 스킬 10개. 상품 옵션·재고, 주문서·배송, 네이버페이, 쿠폰, 팝업·신청 폼, 이메일, 해외몰과 전환 측정을 점검합니다. 팝틴은 필요한 경우에만 선택 사항으로 안내합니다.
- Made by Automations.app
Other plugins
Frontend Design
Anthropic verifiedFrontend design skill for UI/UX implementation
Superpowers
Anthropic verifiedCore skills library for Claude Code: TDD, debugging, collaboration patterns, and proven techniques
Code Review
Anthropic verifiedAutomated code review for pull requests using multiple specialized agents with confidence-based scoring
Context7
Anthropic verifiedUpstash Context7 MCP server for up-to-date documentation lookup. Connects to Context7's hosted remote MCP server (https://mcp.context7.com/mcp) — no local Node.js or npx required — to pull version-specific documentation and code examples directly from source repositories into your LLM context. Authenticate with Context7 when prompted.
Code Simplifier
Anthropic verifiedAgent that simplifies and refines code for clarity, consistency, and maintainability while preserving functionality
Playwright
Anthropic verifiedBrowser automation and end-to-end testing MCP server by Microsoft. Enables Claude to interact with web pages, take screenshots, fill forms, click elements, and perform automated browser testing workflows.