3D CAD Converter

3D CAD Converter on your Windows PC from your AI agent: converting STEP, IGES, STL, OBJ, FBX, glTF, 3MF and other 3D/CAD files. Runs locally on your files.

Add to Claude
(opens in new tab)

What’s included

  • Cad ConverterRuns on your computer

  • contenta-cadConvert 3D CAD and mesh files with the 3D CAD Converter CLI (cadconvert). Use when the user asks to convert STEP, IGES or BREP to STL, OBJ, 3MF, glTF/GLB, FBX, PLY or other formats, convert between me…
View all plugins

Adobe

Design, combine, and edit with Adobe pro tools

Add Adobe in Claude (opens in new tab)

Small Business

Pre-built small business workflows to help you run and grow your business. Supports a majority of the tools you already use. You approve every step that touches money or customers. Install and then ask Claude to help you get onboarded.

Add Small Business in Claude (opens in new tab)

Miro

Access and create new content on Miro boards

Add Miro in Claude (opens in new tab)

Google Drive

Search, read, and upload files instantly

Add Google Drive in Claude (opens in new tab)

Microsoft 365

Access SharePoint, OneDrive, Outlook, and Teams directly in Claude

Add Microsoft 365 in Claude (opens in new tab)

Canva

Auto-connect

Search, create, autofill, and export Canva designs

Add Canva in Claude (opens in new tab)