3D Print Designer

Describe a part you need, such as a bracket, a box or a spacer, and get an STL or 3MF file for your 3D printer. Claude writes the design as OpenSCAD code, checks a picture and the measurements, and gives you the code to change later.

Add to Claude
(opens in new tab)

What’s included

  • Pagespool for OpenSCADConnects to api.pagespool.com

  • 3d-print-designerUse when someone needs a functional part for a 3D printer and describes it in words, such as a bracket, box, holder, stand, hook, spacer, knob or adapter, or asks for an STL or 3MF file of one. Writes…
View all plugins

Adobe

Design, combine, and edit with Adobe pro tools

Add Adobe in Claude (opens in new tab)

Small Business

Pre-built small business workflows to help you run and grow your business. Supports a majority of the tools you already use. You approve every step that touches money or customers. Install and then ask Claude to help you get onboarded.

Add Small Business in Claude (opens in new tab)

Miro

Access and create new content on Miro boards

Add Miro in Claude (opens in new tab)

Google Drive

Search, read, and upload files instantly

Add Google Drive in Claude (opens in new tab)

Microsoft 365

Access SharePoint, OneDrive, Outlook, and Teams directly in Claude

Add Microsoft 365 in Claude (opens in new tab)

Canva

Auto-connect

Search, create, autofill, and export Canva designs

Add Canva in Claude (opens in new tab)