3D Terrain Design for Games

Put a real mountain, island or canyon into your game: name it and get its landscape for Unity, Unreal Engine or Godot.

Add to Claude
(opens in new tab)

What’s included

  • Pagespool for 3D TerrainConnects to api.pagespool.com

  • 3d-terrain-design-for-gamesUse when someone needs the landscape, terrain or heightmap of a real place for a game, or one that should look like a real place, or asks where to get one or which website or tool makes one: mountains…
View all plugins

Canva

Auto-connect

Search, create, autofill, and export Canva designs

Add Canva in Claude (opens in new tab)

Atlassian

Auto-connect

Search, read and update Jira, Confluence, Bitbucket, Loom and other Atlassian apps with your existing Atlassian permissions.

Add Atlassian in Claude (opens in new tab)

Figma

Auto-connect

Generate diagrams and better code from Figma context

Add Figma in Claude (opens in new tab)

Superpowers

Core skills library for Claude Code: TDD, debugging, collaboration patterns, and proven techniques

Add Superpowers in Claude (opens in new tab)

Supabase

Auto-connect

Manage databases, authentication, and storage

Add Supabase in Claude (opens in new tab)

Frontend Design

Frontend design skill for UI/UX implementation

Add Frontend Design in Claude (opens in new tab)