42Crunch API Security Testing

Catch API security issues during development: audit, scan, remediate, validate with AI guardrails in Claude Code.

  • Install in
  • Plugin source View source
  • Installs 2,298

Automate API security directly in Claude Code with 42Crunch - automatically audit OpenAPI specs, detect vulnerabilities aligned with OWASP API Security risks (including BOLA/BFLA), and apply AI-powered fixes. Designed for AI-assisted development workflows, it provides continuous guardrails through an audit->scan->remediate->validate loop, ensuring APIs meet enterprise security standards before deployment.

Other plugins

Frontend Design

Frontend design skill for UI/UX implementation

Superpowers

Core skills library for Claude Code: TDD, debugging, collaboration patterns, and proven techniques

Code Review

Automated code review for pull requests using multiple specialized agents with confidence-based scoring

Context7

Upstash Context7 MCP server for up-to-date documentation lookup. Connects to Context7's hosted remote MCP server (https://mcp.context7.com/mcp) — no local Node.js or npx required — to pull version-specific documentation and code examples directly from source repositories into your LLM context. Authenticate with Context7 when prompted.

Code Simplifier

Agent that simplifies and refines code for clarity, consistency, and maintainability while preserving functionality

Playwright

Browser automation and end-to-end testing MCP server by Microsoft. Enables Claude to interact with web pages, take screenshots, fill forms, click elements, and perform automated browser testing workflows.