8am MyCase

Connect your MyCase practice data to Claude — look up and update matters, contacts, tasks, time, and billing without leaving your AI workspace.

Add to Claude
(opens in new tab)

Connect MyCase, 8am's legal practice management software, to Claude. Attorneys and staff can ask in plain language to look up a matter, summarize a case, check tasks and deadlines, review the calendar, find and read case documents, review time entries, invoices and trust balances, read client portal messages, and review leads.

On the Advanced MyCase plan, Claude can also add and update records for you, such as creating tasks, events, notes, time entries and expenses, or sending a message to a client through the MyCase client portal.

You sign in with your own MyCase account, and every request runs as you, under your existing MyCase permissions. Claude can see and change only what your MyCase user can.

Limitations: records can't be deleted and payments can't be recorded or moved through Claude; do those in MyCase. Document text extraction and document content search depend on your firm's MyCase plan.

Try asking:

- What's on my calendar this week, and which of my cases have deadlines coming up?

- Catch me up on the Johnson case: status, recent notes, open tasks, and what's been billed so far.

- Find the signed engagement letter for the Smith matter and pull out the fee terms.

Or on the advanced plan:

- Log 1.5 hours on the Johnson case today for drafting the motion to compel.

- Move the Smith case to Discovery, add the March 3 hearing at 9am to the calendar, and create a task for Sarah to prepare exhibits by Friday.

Tools

  • add_clients_to_case
  • add_clients_to_company
  • add_companies_to_case
  • add_staff_to_case
  • add_staff_to_event
  • add_staff_to_task
  • convert_lead
  • create_call
  • create_case
  • create_case_document
  • create_case_note
  • create_case_stage
  • create_case_status_update
  • create_case_subfolder
  • create_client
  • create_client_note
  • create_company
  • create_company_note
  • create_custom_field
  • create_custom_field_options
  • create_document
  • create_document_version
  • create_event
  • create_expense

Only use plugins from developers you trust. Anthropic does not control which tools developers make available and cannot verify that they will work as intended or that they won’t change.

View all plugins

ClickUp

Auto-connect

Project management & collaboration for teams & agents

By ClickUp

Add ClickUp in Claude (opens in new tab)

monday.com

Auto-connect

monday.com project management & CRM for projects, tasks, portfolios, boards, workflows, milestones, dependencies, forms, dashboards, cross-project portfolio status, and critical paths.

By monday.com

Add monday.com in Claude (opens in new tab)

Microsoft 365

Access SharePoint, OneDrive, Outlook, and Teams directly in Claude

By Anthropic

Add Microsoft 365 in Claude (opens in new tab)

Slack

Auto-connect

Send messages, create canvases, and fetch Slack data

By Slack

Add Slack in Claude (opens in new tab)

Atlassian

Auto-connect

Search, read and update Jira, Confluence, Bitbucket, Loom and other Atlassian apps with your existing Atlassian permissions.

By Atlassian

Add Atlassian in Claude (opens in new tab)

HubSpot

Auto-connect

CRM context for every answer, insight, and action

By HubSpot

Add HubSpot in Claude (opens in new tab)