A1 Lane

Draft, schedule and publish social posts and videos, with a delivery receipt for every destination. Bundles the hosted A1 Lane MCP server with workflow skills and slash commands. Works today with YouTube, X, Pinterest, Threads, Bluesky, Mastodon, Discord and Telegram, plus Instagram professional accounts, Facebook Pages you manage and LinkedIn personal profiles (limited). TikTok is in review. Also connects DEV (unofficial), Slack (limited), Tumblr and Pixelfed (limited) for posting from AI

Other plugins

Frontend Design

Frontend design skill for UI/UX implementation

Superpowers

Core skills library for Claude Code: TDD, debugging, collaboration patterns, and proven techniques

Code Review

Automated code review for pull requests using multiple specialized agents with confidence-based scoring

Context7

Upstash Context7 MCP server for up-to-date documentation lookup. Connects to Context7's hosted remote MCP server (https://mcp.context7.com/mcp) — no local Node.js or npx required — to pull version-specific documentation and code examples directly from source repositories into your LLM context. Authenticate with Context7 when prompted.

Code Simplifier

Agent that simplifies and refines code for clarity, consistency, and maintainability while preserving functionality

Playwright

Browser automation and end-to-end testing MCP server by Microsoft. Enables Claude to interact with web pages, take screenshots, fill forms, click elements, and perform automated browser testing workflows.