Ask Claude about your business, and get answers straight from your Abacum data. Abacum, the AI-native business planning platform, gives Claude governed access to your actuals, budgets, forecasts and scenarios, plus the model logic behind every number. Track performance against budget, see the variance behind what moved, and compare scenarios, all on the same numbers your team plans on. Claude can only reach what your Abacum user can see. Built for FP&A and finance teams and the business leaders they plan with.
Tools
- abacum_describe_data
- abacum_execute_sql
- abacum_get_models
- abacum_get_scenarios
- abacum_get_space_table
- abacum_get_variables
- abacum_get_variance_analysis
- abacum_list_space_tables
- abacum_list_spaces
- abacum_list_tables
- abacum_search
- abacum_describe_dataset
- abacum_get_datasets
- abacum_get_model_logic
- abacum_unload_tables
- abacum_list_skills
- abacum_load_skill
- abacum_find_input_tables
- abacum_describe_input_table
- abacum_read_input_table_rows
- abacum_preview_input_table_edits
- abacum_apply_input_table_edits
- abacum_edit_input_table_values
- abacum_preview_version_edits
Only use plugins from developers you trust. Anthropic does not control which tools developers make available and cannot verify that they will work as intended or that they won’t change.

