Abency

Gestiona todas las marcas de tu agencia desde Claude

Add to Claude
(opens in new tab)

Abency conecta Claude con tu agencia de marketing. Con una sola conexión gestionas todas tus marcas en lenguaje natural: crea y programa publicaciones en redes sociales (Facebook, Instagram, LinkedIn, TikTok y YouTube), haz keyword research y seguimiento SEO, consulta Google Search Console y analiza Google Ads y Meta Ads — sin abrir ningún dashboard. Cada token está limitado a tu organización, con aislamiento estricto entre marcas. Pensado para agencias y community managers que quieren operar más rápido desde Claude.

Tools

  • ads_ad_groups
  • ads_ads
  • ads_campaigns
  • ads_compare
  • ads_overview
  • ads_search_terms
  • ads_timeseries
  • canva_export_design
  • canva_list_designs
  • create_post
  • delete_post
  • get_brand
  • get_connections
  • get_post_status
  • get_work_order
  • gsc_keyword_positions
  • gsc_list_sites
  • gsc_search_analytics
  • gsc_top_queries
  • hours_summary
  • keywords_analyze_competitor
  • keywords_difficulty
  • keywords_for_site
  • keywords_generate_clusters

Only use plugins from developers you trust. Anthropic does not control which tools developers make available and cannot verify that they will work as intended or that they won’t change.

View all plugins

Schedule posts, analyze, and manage social media with AI

By Metricool

Add Metricool Social Media Management in Claude (opens in new tab)

Windsor.ai

Instagram, Meta Ads, Google Ads, Google Analytics, Google Search Console, Google Business Profile, YouTube, TikTok, LinkedIn & 350+ sources. Report on them and manage ads and posts.

By Windsor.ai

Add Windsor.ai in Claude (opens in new tab)

Windsor.ai for Social Media

Analyze and post organic social content across Instagram, Facebook, TikTok, YouTube, LinkedIn, Threads and Google Business Profile. Reply to comments and reviews, update videos and listings.

By Windsor.ai

Add Windsor.ai for Social Media in Claude (opens in new tab)

Analyze & manage ad campaigns & social. PPC, SEO, ecommerce & social media analytics. Google Ads, Meta Ads, Facebook Ads, TikTok Ads, LinkedIn Ads, Instagram, Google Analytics, Search Console & more

By Supermetrics

Add Supermetrics Marketing Analytics in Claude (opens in new tab)

Buffer

Plan, schedule and analyze your social media posts

By Buffer

Add Buffer in Claude (opens in new tab)

Klaviyo

Report, strategize & create with real-time Klaviyo data

By Klaviyo

Add Klaviyo in Claude (opens in new tab)