Ableton Knowledge

Ask Claude about Ableton products

Add to Claude
(opens in new tab)
  • Developer tierVerified plugins come from developers whose identity Anthropic has verified. Learn more. Verified
  • Made by Ableton

Ask Claude questions about Ableton Live, Push, Move, Note, Cloud, Link and Max for Live. Claude will search through product manuals, official release notes, knowledge base articles, and video tutorial transcripts to find relevant answers.

**Experimental** — This is a prototype and not an official Ableton product. Results may be incomplete, outdated, or incorrect. Always verify important information against official documentation.

**Privacy** — All searches run locally on your machine. This tool does not make any network requests or API calls beyond what Claude makes itself.

**We want your feedback!** Share your thoughts: https://forms.gle/HtjJy7jGyuBGCtmk8

**What's new in v0.8.1**

• Search official release notes for any product.

• More accurate knowledge base results with clearer article titles.

• Better answers

• Better video tutorial search.

Tools

  • search_live_manual
  • search_push_manual
  • search_move_manual
  • search_note_manual
  • search_release_notes
  • search_knowledge_base
  • search_videos
  • search_transcripts
  • get_ableton_knowledge_info

Only use plugins from developers you trust. Anthropic does not control which tools developers make available and cannot verify that they will work as intended or that they won’t change.

View all plugins

Google Drive

Search, read, and upload files instantly

By Google

Add Google Drive in Claude (opens in new tab)

Gmail

Draft replies, summarize threads, & search your inbox

By Google

Add Gmail in Claude (opens in new tab)

Google Calendar

Manage your schedule and coordinate meetings effortlessly

By Google

Add Google Calendar in Claude (opens in new tab)

Microsoft 365

Access SharePoint, OneDrive, Outlook, and Teams directly in Claude

By Anthropic

Add Microsoft 365 in Claude (opens in new tab)

Canva

Auto-connect

Search, create, autofill, and export Canva designs

By Canva

Add Canva in Claude (opens in new tab)

Slack

Auto-connect

Send messages, create canvases, and fetch Slack data

By Slack

Add Slack in Claude (opens in new tab)