Abo Fles

Picks the right Claude model and effort for every subagent, so cheap jobs stop running on expensive settings. Haiku reads, Sonnet checks, Opus builds, and each task ends with a receipt in real tokens and dollars. Includes specialist reviewers, a question judge, a git guard and a work memo.

Add to Claude
(opens in new tab)

What’s included

  • aboflesAbo Fles (ابو فليس) — picks the model (haiku / sonnet / opus / fable) and effort (low..max) for every subagent in coding, design and marketing work (software, UI/UX, graphic, video, motion, 3D, social…

  • /agentsAgent gate — show or set how many agents a task may start: auto (sized by tier), N (this task), off, or ask again
  • /billShow what this session's subagents cost — the unit index per model and side, and the real tokens and dollars — and what Abo Fles saved versus running them all on one model
  • /closeClose check before an archive: write Now and memory, run the evidence inventory (memo.py close-check), let the close agent judge the Close: rules and the chat's decisions, record its lines, show the s…
  • /guideWhat to do next — one prioritised line from the ledger, the memo and the context size (open FAIL, unasked question, owner decisions and open items, escalation, old saved items, background agents, memo…
  • /historyOne line per agent of this session — time, side, status, confidence, model·effort, tokens, $ and saved — plus the totals line (the pane's Agents card as text)
  • /initAdd an Abo Fles override block to this project's CLAUDE.md, with tier suggestions based on what the code does

  • abofles-analystAbo Fles Analyse agent (side Analyse): finds bugs, risks and gaps, compares options. Returns ranked findings with a fix each.
  • abofles-approverAbo Fles Approve agent (side Approve, Fable workflow): the final check before the receipt — plan vs diff vs the Verify and reviewer replies. Read-only; returns PASS or FAIL with evidence.
  • abofles-cleancoderAbo Fles Clean Code reviewer (side Verify, tag Clean): naming, duplication, dead code, function size, module boundaries — no behaviour changes. Returns PASS or FAIL with evidence.
  • abofles-closeAbo Fles Close agent (topic Close Check): judges a session's close-check inventory before an archive — each `Close:` rule, and every decision or standing rule said in chat against the memo and the aut…
  • abofles-complianceAbo Fles Compliance reviewer (side Verify, tag Compliance): PII exposure, consent, retention and deletion, audit trail, regulatory text. Returns PASS or FAIL with evidence.
  • abofles-dataAbo Fles Data reviewer (side Verify, tag Data): pipelines, metrics, joins, double counting, backfills, freshness and data contracts. Returns PASS or FAIL with evidence.

  • PermissionDenied
  • PostCompactRuns after a conversation is compacted
  • PostToolUseRuns after a tool call
  • PostToolUseFailureRuns after a tool call fails
  • PreCompactRuns before a conversation is compacted
  • PreToolUseRuns before a tool call
View all plugins

Superpowers

Core skills library for Claude Code: TDD, debugging, collaboration patterns, and proven techniques

Add Superpowers in Claude (opens in new tab)

Figma

Auto-connect

Generate diagrams and better code from Figma context

Add Figma in Claude (opens in new tab)

Supabase

Auto-connect

Manage databases, authentication, and storage

Add Supabase in Claude (opens in new tab)

Design

Accelerate design workflows — critique, design system management, UX writing, accessibility audits, research synthesis, and dev handoff. From exploration to pixel-perfect specs.

Add Design in Claude (opens in new tab)

Playwright

Browser automation and end-to-end testing MCP server by Microsoft. Enables Claude to interact with web pages, take screenshots, fill forms, click elements, and perform automated browser testing workflows.

Add Playwright in Claude (opens in new tab)

Cloudflare

Build websites and applications, and manage your Cloudflare account

Add Cloudflare in Claude (opens in new tab)