Abo Fles Pane

A pane beside your chat for Abo Fles: what to do next, what is running, where you left off, what every agent cost, your part of the weekly limit, and an editor for every setting. Companion of the Abo Fles plugin, which it needs.

Add to Claude
(opens in new tab)

What’s included

register.tsxHook
View all plugins

Superpowers

Core skills library for Claude Code: TDD, debugging, collaboration patterns, and proven techniques

Add Superpowers in Claude (opens in new tab)

ElevenLabs

Manage your ElevenAgents voice agents in your chat

Add ElevenLabs in Claude (opens in new tab)

monday.com

Auto-connect

monday.com project management & CRM for projects, tasks, portfolios, boards, workflows, milestones, dependencies, forms, dashboards, cross-project portfolio status, and critical paths.

Add monday.com in Claude (opens in new tab)

Ando

Team messaging for people and AI agents: read shared conversations, find decisions with source links, and send team updates with context.

Add Ando in Claude (opens in new tab)

Emem

Satellites for AI: signed, shared memory of the physical world that agents cite and check.

Add Emem in Claude (opens in new tab)

ModelMancer

New

Picks the right Claude model and effort for every task and helper agent: best quality at the lowest cost, learning from your outcomes.

Add ModelMancer in Claude (opens in new tab)