Accessfy Accessibility Checker – WCAG 2.2

Site · accessfy.ai — Check web pages, HTML and Word/PDF documents for WCAG 2.2 accessibility problems with Accessfy, see the score by POUR principle and standard, fix findings in your code, simulate a screen reader and get reports.

Add to Claude
(opens in new tab)

What’s included

  • AccessfyRuns on your computer

  • accessfy-auditCheck web pages, HTML, Word/PDF documents and PDF forms for WCAG 2.2 accessibility problems with the Accessfy tools, get proof for a finding, simulate a screen reader, save reports, and fix the proble…

  • /auditCheck a web page or an HTML file for WCAG 2.2 problems with Accessfy (scanned at AAA; score, gate level, POUR principles, standards, findings)
  • /docCheck a Word (.docx) or PDF document for accessibility problems with Accessfy and repair Word files
  • /fixFix an Accessfy finding in the file open in your editor, using the element evidence from the page
  • /reportSave an Accessfy accessibility report for a page or HTML file as HTML, PDF, Excel, SARIF, Markdown or JSON
  • /srShow how a screen reader moves through a page with Accessfy (announcements, Tab order, keyboard traps, unnamed fields)

  • accessfy-auditorRuns a full accessibility check-and-fix loop with Accessfy on a page and its source code - check the page, read the evidence, fix the code, check again. Use when the user wants the accessibility probl…

  • PostToolUseRuns after a tool call
View all plugins

Figma

Auto-connect

Generate diagrams and better code from Figma context

Add Figma in Claude (opens in new tab)

Adobe

Design, combine, and edit with Adobe pro tools

Add Adobe in Claude (opens in new tab)

Design

Accelerate design workflows — critique, design system management, UX writing, accessibility audits, research synthesis, and dev handoff. From exploration to pixel-perfect specs.

Add Design in Claude (opens in new tab)

Playwright

Browser automation and end-to-end testing MCP server by Microsoft. Enables Claude to interact with web pages, take screenshots, fill forms, click elements, and perform automated browser testing workflows.

Add Playwright in Claude (opens in new tab)

Lovable

Auto-connect

Build, iterate, inspect, and deploy Lovable apps

Add Lovable in Claude (opens in new tab)

Google Drive

Search, read, and upload files instantly

Add Google Drive in Claude (opens in new tab)