AccuWeather®

Hyper-local forecasts & alerts

Add to Claude
(opens in new tab)

AccuWeather® provides hyper-local weather forecasts with real-time alerts and detailed updates. Access Minute-by-Minute® precipitation forecasts, hourly and daily forecasts, and severe weather notifications.

Use features including MinuteCast®, RealFeel®, RealFeel Shade™ Temperature, and live radar to monitor current and upcoming conditions wherever you are. Search any location worldwide and explore historical weather data and climate normals.

Widget Features: Current Conditions, MinuteCast™, Today/Tonight, Hourly Forecast (12 hrs), Daily Forecast (10 days), Historical Weather, Interactive Radar Map, and Government Alerts.

Tools

  • widgets-current-claude
  • widgets-daily-claude
  • widgets-gov-alert-map-claude
  • widgets-historical-claude
  • widgets-hourly-claude
  • widgets-map-claude
  • widgets-minutecast-claude
  • widgets-search-claude
  • widgets-todayTonightForecast-claude

Only use plugins from developers you trust. Anthropic does not control which tools developers make available and cannot verify that they will work as intended or that they won’t change.

View all plugins

SlickTrip

Search flights, hotels and seats, then get alerted the moment a price drops.

By SlickTrip

Add SlickTrip in Claude (opens in new tab)

eDreams

Find flights and hotels

By eDreams ODIGEO

Add eDreams in Claude (opens in new tab)

Mapbox

Location infrastructure for AI. Build maps, dashboards, and apps with live location data.

By Mapbox

Add Mapbox in Claude (opens in new tab)

Don't book before checking here: same hotels often 20% cheaper, every airline in the world, real trip costs. Then we book it for you.

By LetsFG

Add LetsFG | Book the best flights or hotels in Claude (opens in new tab)

Tineo

Connect Tineo to Claude to review trips, flights, hotels and activities, and add or update itinerary details. Organize and share plans with friends in Tineo.

By Tineo LLC

Add Tineo in Claude (opens in new tab)

Yelp

Discover and connect with local services, restaurants, and nearby businesses

By Yelp Inc.

Add Yelp in Claude (opens in new tab)