ActiveCampaign

Marketing automation, CRM, and email marketing powered by ActiveCampaign. Manage contacts, campaigns, automations, deals, and get AI-powered marketing insights — all from Claude.

Add to Claude
(opens in new tab)

What’s included

  • automation-builderDesign, troubleshoot, and optimize marketing automations. Use when the user wants to build workflows, set up triggers, create drip sequences, or debug why an automation isn't working.
  • campaign-strategistPlan, generate, edit, and troubleshoot email campaigns. Use when the user wants to create or draft a campaign, rewrite an existing one, copy a past send, plan email content, choose audiences, or impro…
  • contact-operationsManage contacts, lists, tags, segments, and custom fields. Use when the user wants to organize contacts, perform bulk operations, clean up data, or understand segmentation strategy.
  • deals-crmManage the sales CRM in ActiveCampaign — deals, pipelines, stages, deal notes, owner assignment, and custom objects. Use when the user wants to create or update deals, build or reorganize a pipeline,…
  • deliverability-advisorDiagnose and fix email deliverability issues. Use when the user mentions emails going to spam, high bounce rates, domain authentication (SPF/DKIM/DMARC), or sender reputation problems.
  • reporting-analystAnalyze campaign performance, automation results, email metrics, and engagement trends. Use when the user asks about how campaigns performed, wants reports, or asks about marketing analytics.

  • /audience-healthAnalyze contact list health, engagement levels, and data quality with cleanup recommendations.
  • /automation-auditReview active automations and surface ones worth attention — entered/completed counts, likely drop-off, stale workflows, and recommendations.
  • /campaign-reportGenerate a performance report for recent email campaigns with metrics, trends, and recommendations.
  • /deal-pipeline-reviewReview deal pipeline structure and surface deals by stage, top deals by value, and likely stuck deals.
  • /weekly-digestGenerate a weekly marketing digest summarizing activity across campaigns, automations, contacts, and deals.

  • data-operationsPerforms bulk contact operations — mass tagging, list migration, field cleanup, data import. Always previews changes and warns about automation triggers before executing.
  • marketing-plannerCreates multi-step marketing plans (30/60/90 day, quarterly calendars, launch plans) grounded in real ActiveCampaign account data. Read-only — produces plans, doesn't execute.
View all plugins

Small Business

Pre-built small business workflows to help you run and grow your business. Supports a majority of the tools you already use. You approve every step that touches money or customers. Install and then ask Claude to help you get onboarded.

Add Small Business in Claude (opens in new tab)

Gmail

Draft replies, summarize threads, & search your inbox

Add Gmail in Claude (opens in new tab)

Microsoft 365

Access SharePoint, OneDrive, Outlook, and Teams directly in Claude

Add Microsoft 365 in Claude (opens in new tab)

Slack

Auto-connect

Send messages, create canvases, and fetch Slack data

Add Slack in Claude (opens in new tab)

Supabase

Auto-connect

Manage databases, authentication, and storage

Add Supabase in Claude (opens in new tab)

Shopify

Build, manage, and analyze your Shopify store

Add Shopify in Claude (opens in new tab)