ActiveCampaign

Create and send campaigns, build automations, automate reporting, and analyze performance

Add to Claude
(opens in new tab)

Create, edit, and send email campaigns, build automations, and manage your sales pipeline. Connect ActiveCampaign, the AI marketing platform for growing businesses, to organize contacts, add tags, and put your customer data to work. Review past campaigns and customer activity to plan your next move, then build and revise the work directly in your account.

With 390+ tools covering campaigns, automations, contacts, deals, and reporting, you can run campaign reports, audit automations, check audience health, and review your pipeline — all grounded in your account data.

Tools

  • get_profile
  • is_phone_only_contacts_enabled
  • list_contacts
  • get_contact
  • create_or_update_contact
  • update_contact
  • bulk_import_contacts
  • get_top_contacts
  • get_contact_score_values
  • list_contact_activities
  • bulk_import_status_list
  • list_tags
  • get_tag
  • get_contact_tags
  • create_contact_tag
  • add_tag_to_contact
  • list_lists
  • get_list
  • get_contact_list_memberships
  • create_list
  • update_list
  • add_contact_to_list
  • list_contact_custom_fields
  • get_contact_custom_field

Only use plugins from developers you trust. Anthropic does not control which tools developers make available and cannot verify that they will work as intended or that they won’t change.

View all plugins

Shopify

Build, manage, and analyze your Shopify store

By Shopify

Add Shopify in Claude (opens in new tab)

HubSpot

Auto-connect

CRM context for every answer, insight, and action

By HubSpot

Add HubSpot in Claude (opens in new tab)

Schedule posts, analyze, and manage social media with AI

By Metricool

Add Metricool Social Media Management in Claude (opens in new tab)

monday.com

Auto-connect

monday.com project management & CRM for projects, tasks, portfolios, boards, workflows, milestones, dependencies, forms, dashboards, cross-project portfolio status, and critical paths.

By monday.com

Add monday.com in Claude (opens in new tab)

Windsor.ai

Instagram, Meta Ads, Google Ads, Google Analytics, Google Search Console, Google Business Profile, YouTube, TikTok, LinkedIn & 350+ sources. Report on them and manage ads and posts.

By Windsor.ai

Add Windsor.ai in Claude (opens in new tab)

Small Business

Pre-built small business workflows to help you run and grow your business. Supports a majority of the tools you already use. You approve every step that touches money or customers. Install and then ask Claude to help you get onboarded.

Skills · anthropics/knowledge-work-plugins

Add Small Business in Claude (opens in new tab)