Actively

1:1 account agents for GTM teams

Add to Claude
(opens in new tab)

Win more deals with Actively inside Claude by directly accessing your always-on per account agents that help you drive the next best action. Actively AI's per-account agents are synthesizing across all of your internal context (ex. CRM data, call transcripts, emails) and external signals to drive actionable intelligence. Designed for SDRs, AEs, AMs, and revenue leaders who need deep, contextual account knowledge, from meeting prep and deal strategy to territory prioritization, directly inside Claude.

Tools

  • generate_smart_fields
  • get_agent_decisions
  • get_agent_decisions_sections
  • get_agent_memory
  • get_agent_memory_sections
  • get_bulk_agent_decisions
  • get_bulk_agent_memory
  • get_recent_account_activity
  • get_smart_field_schemas
  • get_workflow_instructions
  • list_workflows
  • lookup_accounts
  • search_agent_memory

Only use plugins from developers you trust. Anthropic does not control which tools developers make available and cannot verify that they will work as intended or that they won’t change.

View all plugins

HubSpot

Auto-connect

CRM context for every answer, insight, and action

By HubSpot

Add HubSpot in Claude (opens in new tab)

Apollo.io

Auto-connect

Find leads by hiring and funding signals, enrich contacts, and manage outreach sequences

By Apollo.io

Add Apollo.io in Claude (opens in new tab)

Shopify

Build, manage, and analyze your Shopify store

By Shopify

Add Shopify in Claude (opens in new tab)

monday.com

Auto-connect

monday.com project management & CRM for projects, tasks, portfolios, boards, workflows, milestones, dependencies, forms, dashboards, cross-project portfolio status, and critical paths.

By monday.com

Add monday.com in Claude (opens in new tab)

Retiring January 2027. Send QuickBooks invoices, estimates, payment links; get reports, bills, customers, leads, payroll, benchmarks and loans. Move to Intuit QuickBooks to keep working in Claude.

By Intuit QuickBooks

Add [Retiring] Intuit QuickBooks in Claude (opens in new tab)

Salesforce - Beta

Sell, serve, and operate at scale with Salesforce.

By Salesforce

Add Salesforce - Beta in Claude (opens in new tab)