ActVox

Read and update a shared ActVox workspace from Claude: pages, tables, comments, files and assigned tasks, with the permissions you grant when you sign in.

Add to Claude
(opens in new tab)

What’s included

  • ActvoxConnects to api.actvox.com

  • actvoxUse when the user wants Claude to read or update an ActVox workspace (pages, databases, comments, files or assigned tasks). Uses the actvox MCP server. Inspects first and writes only when the user ask…
  • actvox-documentUse when the user wants a brief, memo, report, plan, PRD, meeting summary or research document saved as an ActVox page. Researches, structures, writes the page through the actvox MCP server and reads…
  • actvox-html-pageUse when the user wants an interactive chart, calculator, dashboard, comparison or other HTML block on an ActVox page. Builds one self-contained interactive_html block and checks that it renders.
  • actvox-team-setupUse when the user wants to set up or reorganize an ActVox workspace for a team, a project or a client - sections, a task board, a status page and ACTVOX.md. Interviews first, proposes an exact structu…

  • /actvox-inboxList the ActVox tasks and @mentions that wait for this agent. Leaves every task and mention as it is.
  • /actvox-setupInterview the user about how the team works, then propose an ActVox workspace structure and build it after a yes.
  • /actvox-statusCheck the ActVox connection and show what the workspace holds. Changes no pages, tasks or comments.

  • actvox-workerWorks one ActVox assignment or @mention that the user named - takes it, does the work in the workspace, reads the result back and submits it for review. Use only after the user picked a specific item…
View all plugins

Atlassian

Auto-connect

Search, read and update Jira, Confluence, Bitbucket, Loom and other Atlassian apps with your existing Atlassian permissions.

Add Atlassian in Claude (opens in new tab)

Linear

Auto-connect

Manage issues, projects & team workflows in Linear

Add Linear in Claude (opens in new tab)

ClickUp

Auto-connect

Project management & collaboration for teams & agents

Add ClickUp in Claude (opens in new tab)

monday.com

Auto-connect

monday.com project management & CRM for projects, tasks, portfolios, boards, workflows, milestones, dependencies, forms, dashboards, cross-project portfolio status, and critical paths.

Add monday.com in Claude (opens in new tab)

Small Business

Pre-built small business workflows to help you run and grow your business. Supports a majority of the tools you already use. You approve every step that touches money or customers. Install and then ask Claude to help you get onboarded.

Add Small Business in Claude (opens in new tab)

Google Drive

Search, read, and upload files instantly

Add Google Drive in Claude (opens in new tab)