Ad Library by Markifact

Search the Meta Ad Library and other ad libraries in Claude. Markifact's Ad Library MCP finds competitors' ads on Facebook, Instagram, Google, TikTok and LinkedIn, pulls their copy, creatives and dates, and compares their messaging and offers. No ad account connection needed.

Add to Claude
(opens in new tab)
  • Developer tierVerified plugins come from developers whose identity Anthropic has verified. Learn more. Verified
  • Made by Markifact
  • Categories Marketing, Websites

What’s included

  • MarkifactConnects to api.markifact.com

  • ad-librarySearch public ad libraries through Markifact. Use for competitor ad research in the Meta Ad Library (Facebook and Instagram), Google Ads Transparency Center, TikTok Ad Library and LinkedIn Ad Library,…
  • getting-startedLearn how to use the Markifact plugin to discover and run marketing operations, select connections and accounts, and work with files. Use for onboarding or guidance on the plugin's workflow.
View all plugins

Shopify

Build, manage, and analyze your Shopify store

Add Shopify in Claude (opens in new tab)

HubSpot

Auto-connect

CRM context for every answer, insight, and action

Add HubSpot in Claude (opens in new tab)

Firecrawl

Search and extract web data

Add Firecrawl in Claude (opens in new tab)

Schedule posts, analyze, and manage social media with AI

Add Metricool Social Media Management in Claude (opens in new tab)

Windsor.ai

Instagram, Meta Ads, Google Ads, Google Analytics, Google Search Console, Google Business Profile, YouTube, TikTok, LinkedIn & 350+ sources. Report on them and manage ads and posts.

Add Windsor.ai in Claude (opens in new tab)

Playwright

Browser automation and end-to-end testing MCP server by Microsoft. Enables Claude to interact with web pages, take screenshots, fill forms, click elements, and perform automated browser testing workflows.

Add Playwright in Claude (opens in new tab)