Adaption

Manage datasets and fine-tuning on Adaption: import, adapt, augment, translate and generate data, then launch and monitor training runs.

Add to Claude
(opens in new tab)

Adaption connects Claude to your Adaption account so you can prepare training data and fine-tune models from a conversation.

Datasets

- Import datasets from Hugging Face, Kaggle, or Google Sheets

- Adapt them with Adaption's processing pipeline and review quality evaluations

- Augment with synthetic domain or general rows

- Translate and localize rows for other languages and countries

- Combine compatible datasets and get export links

Fine-tuning

- Browse available base models

- Get recommended hyperparameters for a dataset

- Launch AutoScientist training runs and monitor their progress

Invent

- Generate synthetic datasets from a natural language description, with no seed data

Every tool that spends credits (adaptation, augmentation, translation, localization, generation, training) supports an estimate mode, so Claude can show the cost before anything launches. You sign in with your Adaption account through OAuth and choose which organization Claude can access; no API key is needed.

Example prompts:

- "List my Adaption datasets"

- "Import this Hugging Face dataset and adapt it for fine-tuning"

- "Start fine-tuning on my adapted dataset and pick a suitable base model"

- "Generate 1,000 customer service examples with Invent"

Tools

  • augment_dataset
  • combine_datasets
  • create_autoscientist_run
  • generate_dataset
  • get_autoscientist_run
  • get_dataset
  • get_dataset_evaluation
  • get_dataset_export_links
  • get_dataset_status
  • import_dataset
  • list_autoscientist_runs
  • list_datasets
  • list_invent_domains
  • list_training_models
  • localize_dataset
  • recommend_autoscientist_hyperparameters
  • run_dataset_adaptation
  • translate_dataset

Only use plugins from developers you trust. Anthropic does not control which tools developers make available and cannot verify that they will work as intended or that they won’t change.

View all plugins

Supabase

Auto-connect

Manage databases, authentication, and storage

By Supabase

Add Supabase in Claude (opens in new tab)

Cloudflare

Build websites and applications, and manage your Cloudflare account

By Cloudflare

Add Cloudflare in Claude (opens in new tab)

Google Cloud BigQuery

BigQuery: Advanced analytical insights for agents

By Google

Add Google Cloud BigQuery in Claude (opens in new tab)

Notion

Auto-connect

Connect your Notion workspace to search, update, and power workflows across tools

By Notion

Add Notion in Claude (opens in new tab)

Atlassian

Auto-connect

Search, read and update Jira, Confluence, Bitbucket, Loom and other Atlassian apps with your existing Atlassian permissions.

By Atlassian

Add Atlassian in Claude (opens in new tab)

Vercel

Auto-connect

Analyze, debug, and manage projects and deployments

By Vercel

Add Vercel in Claude (opens in new tab)