Addepar MCP

Bring Addepar portfolio intelligence into Claude

Add to Claude
(opens in new tab)

Addepar’s MCP connector brings portfolio data and intelligence into Claude, enabling investment professionals to ask questions in plain language and receive answers grounded in their firm’s Addepar data.

Analyze a household’s holdings, market value, asset allocation, and performance. Understand alternatives exposure across capital calls, distributions, NAVs, and unfunded commitments. Review transactions, identify trends across clients, or gather the data needed to prepare for a quarterly review.

Unlike tools that analyze accounts in isolation, Addepar understands the ownership structures and relationships connecting a client’s complete portfolio. This allows Claude to provide a consolidated household view across accounts and entities, including public and private investments. Permission aware access helps limit the information retrieved to what each user is authorized to see.

Simply authenticate with your Addepar account. No API keys or manual configuration required.

Tools

  • get_all_entities
  • get_current_user
  • get_exposure
  • get_ownership_graph
  • get_performance_attribution
  • get_portfolio_attribute_metadata
  • get_portfolio_data
  • get_private_fund_cash_movements
  • get_transaction_attribute_metadata
  • get_transactions
  • get_upcoming_private_fund_capital_activity
  • search_addepar_product_docs
  • search_entities
  • search_portfolio_query_attributes
  • search_transaction_query_attributes

Only use plugins from developers you trust. Anthropic does not control which tools developers make available and cannot verify that they will work as intended or that they won’t change.

View all plugins

Stripe

Payment processing and financial infrastructure tools

By Stripe

Add Stripe in Claude (opens in new tab)

Retiring January 2027. Send QuickBooks invoices, estimates, payment links; get reports, bills, customers, leads, payroll, benchmarks and loans. Move to Intuit QuickBooks to keep working in Claude.

By Intuit QuickBooks

Add [Retiring] Intuit QuickBooks in Claude (opens in new tab)

Bigdata.com

Financial news, SEC filings, earnings call transcripts, fundamentals, sentiment, market data and stock research for AI, with every answer cited. The sources that move markets.

By RavenPack

Add Bigdata.com in Claude (opens in new tab)

PitchBook Premium

PitchBook data, embedded in the way you work.

By PitchBook

Add PitchBook Premium in Claude (opens in new tab)

Financial Datasets

Access stock market data

By Financial Datasets, Inc.

Add Financial Datasets in Claude (opens in new tab)

Quartr

Financial data and AI infrastructure for company research.

By Quartr

Add Quartr in Claude (opens in new tab)