Addgene

Search Addgene's catalog of plasmids and viral preps

Add to Claude
(opens in new tab)

Connect your Addgene account to search Addgene's catalog for plasmids and viral preps.

Addgene is a nonprofit repository for plasmids, viral vectors, and other materials developed by the global research community.

Tools

  • get_genbank_url
  • get_plasmid
  • get_viral_prep
  • list_plasmids
  • list_viral_preps

Only use plugins from developers you trust. Anthropic does not control which tools developers make available and cannot verify that they will work as intended or that they won’t change.

View all plugins

PubMed

Search biomedical literature from PubMed

By Anthropic

Add PubMed in Claude (opens in new tab)

athletedata

Connect Garmin, WHOOP, Oura, Apple Health and 40+ apps so Claude can analyse your training, sleep and HRV and send workouts straight to your watch.

By HealthspanOS AG

Add athletedata in Claude (opens in new tab)

OpenAlex

Search 250M+ research papers, citations and authors

By OurResearch

Add OpenAlex in Claude (opens in new tab)

Hevy

Hevy is a mobile app for tracking gym workouts. Analyse your workouts, build programs and save them to Hevy.

By Hevy Studios S.L.

Add Hevy in Claude (opens in new tab)

Arca FDA, Trials & PubMed

Free biomedical research and regulatory intelligence: FDA guidance, warning letters, drug labels, device approvals & scientific literature, with original-source citations. No account needed.

By Arca

Add Arca FDA, Trials & PubMed in Claude (opens in new tab)

IHME GBD

Explore IHME Global Burden of Disease data: causes of death, disease burden, and risk factors worldwide.

By Institute for Health Metrics and Evaluation

Add IHME GBD in Claude (opens in new tab)