AdisInsight

AdisInsight MCP server by Springer Nature for drug development pipeline, clinical trials, and deals intelligence

Add to Claude
(opens in new tab)

What’s included

View all plugins

Vercel

Auto-connect

Analyze, debug, and manage projects and deployments

Add Vercel in Claude (opens in new tab)

Superpowers

Core skills library for Claude Code: TDD, debugging, collaboration patterns, and proven techniques

Add Superpowers in Claude (opens in new tab)

Supabase

Auto-connect

Manage databases, authentication, and storage

Add Supabase in Claude (opens in new tab)

ElevenLabs

Manage your ElevenAgents voice agents in your chat

Add ElevenLabs in Claude (opens in new tab)

PubMed

Search biomedical literature from PubMed

Add PubMed in Claude (opens in new tab)

Context7

Up-to-date docs for LLMs and AI code editors

Add Context7 in Claude (opens in new tab)