AdisInsight

Pharmaceutical drug & clinical trial intelligence

Add to Claude
(opens in new tab)

AdisInsight gives Claude real-time access to the world's most comprehensive pharmaceutical drug and clinical trial intelligence database, powered by Springer Nature. Search and explore drug pipelines by developer, therapeutic area, development phase, mechanism of action, and 40+ parameters. Find clinical trials by compound, sponsor, indication, phase, and status. Analyze competitive landscapes by company portfolios. Generate interactive charts visualizing pipeline distributions and trial landscapes. Access detailed drug profiles including development history, adverse events, and regulatory milestones.

Tools

  • search_drugs
  • get_drug
  • search_trials
  • get_trial
  • search_drug_companies
  • search_trial_companies
  • generate_chart

Only use plugins from developers you trust. Anthropic does not control which tools developers make available and cannot verify that they will work as intended or that they won’t change.

View all plugins

Vercel

Auto-connect

Analyze, debug, and manage projects and deployments

Add Vercel in Claude (opens in new tab)

PubMed

Search biomedical literature from PubMed

Add PubMed in Claude (opens in new tab)

Context7

Up-to-date docs for LLMs and AI code editors

Add Context7 in Claude (opens in new tab)

Stripe

Payment processing and financial infrastructure tools

Add Stripe in Claude (opens in new tab)

Clinical Trials

Access ClinicalTrials.gov data

Add Clinical Trials in Claude (opens in new tab)

ChEMBL

Access the ChEMBL Database

Add ChEMBL in Claude (opens in new tab)