ADITUS Evo

ADITUS Evo translates the complexity of modern events into clear insights and makes data-driven decisions easier than ever.

Add to Claude
(opens in new tab)

ADITUS Evo is an intelligent MCP connector that transforms complex event data into actionable insights. By seamlessly connecting AI assistants with the ADITUS Evo platform, it enables natural-language access to event operations, attendee analytics, ticketing, access control, and real-time business intelligence. Designed for speed, precision, and scalability, the connector empowers users to explore data, automate workflows, and make informed decisions through simple conversational interactions—turning complexity into clarity.

Tools

  • delete_access_classifications_by_id
  • delete_access_timeslots_by_id
  • delete_article_access_classifications_by_id
  • delete_article_groups_bulk
  • delete_article_groups_by_id
  • delete_articles_bulk
  • delete_articles_by_id
  • delete_articles_by_id_2
  • delete_booths_by_id
  • delete_booths_by_id_users
  • delete_events_bulk
  • delete_events_by_id
  • delete_exhibitor_recommendation_matching_configurations_by_id
  • delete_exhibitor_recommendations_by_id
  • delete_exhibitors_bulk
  • delete_exhibitors_by_id
  • delete_selections_bulk
  • delete_selections_by_id
  • delete_ticket_badge_layouts_bulk
  • get_access_classifications_by_id_article_assignments
  • get_access_classifications_by_id_timeslots
  • get_article_groups
  • get_article_groups_by_id
  • get_article_groups_by_id_article_layout

Only use plugins from developers you trust. Anthropic does not control which tools developers make available and cannot verify that they will work as intended or that they won’t change.

View all plugins

Google Calendar

Manage your schedule and coordinate meetings effortlessly

By Google

Add Google Calendar in Claude (opens in new tab)

Microsoft 365

Access SharePoint, OneDrive, Outlook, and Teams directly in Claude

By Anthropic

Add Microsoft 365 in Claude (opens in new tab)

Wispr Flow

Auto-connect

Your meetings, notes, and tasks from Wispr Flow — now native context for Claude.

By Wispr Flow

Add Wispr Flow in Claude (opens in new tab)

Ticket Tailor

Event platform for managing tickets, orders & more

By Ticket Tailor

Add Ticket Tailor in Claude (opens in new tab)

Calendly

Manage scheduling and access meeting recaps

By Calendly

Add Calendly in Claude (opens in new tab)

Superhuman Mail

Auto-connect

The best email & calendar assistant for Gmail & Outlook

By Superhuman Mail

Add Superhuman Mail in Claude (opens in new tab)