ADLC

Agentforce Agent Development Life Cycle — author, discover, scaffold, deploy, test, and optimize .agent files

  • Install in
  • Installs 554

Agentforce Agent Development Life Cycle — author, discover, scaffold, deploy, test, and optimize .agent files

View all plugins

Google Drive

Search, read, and upload files instantly

Add Google Drive in Claude (opens in new tab)

Gmail

Draft replies, summarize threads, & search your inbox

Add Gmail in Claude (opens in new tab)

Google Calendar

Manage your schedule and coordinate meetings effortlessly

Add Google Calendar in Claude (opens in new tab)

Microsoft 365

Access SharePoint, OneDrive, Outlook, and Teams directly in Claude

Add Microsoft 365 in Claude (opens in new tab)

Canva

Auto-connect

Search, create, autofill, and export Canva designs

Add Canva in Claude (opens in new tab)

Slack

Auto-connect

Send messages, create canvases, and fetch Slack data

Add Slack in Claude (opens in new tab)