Adobe Customer Journey Analytics

Run reports using your metrics, dimensions, and segments

Add to Claude
(opens in new tab)

Access your Adobe Customer Journey Analytics data directly in Claude. Query metrics, dimensions, and segments programmatically to integrate cross-channel journey data from Adobe Customer Journey Analytics into your AI agents, workflows, and applications — and build analysis pipelines that match your own methodology. Pull metric data, create and manage segments and calculated metrics, and get instant answers directly in the conversation.

Tools

  • describe_Cja
  • describe_Dimension
  • describe_Metric
  • describe_Project
  • describe_Audience
  • describe_Segment
  • describe_Calculated_Metric
  • find_DataViews
  • find_Dimensions
  • find_Metrics
  • find_Segments
  • find_CalculatedMetrics
  • find_Audiences
  • find_DateRanges
  • find_Projects
  • run_Report
  • search_Dimension_Items
  • list_Component_Usage
  • list_FrequentlyUsedWith
  • list_SimilarTo
  • upsert_Segment
  • upsert_CalculatedMetric
  • upsert_Audience
  • upsert_Project

Only use plugins from developers you trust. Anthropic does not control which tools developers make available and cannot verify that they will work as intended or that they won’t change.

View all plugins

Schedule posts, analyze, and manage social media with AI

By Metricool

Add Metricool Social Media Management in Claude (opens in new tab)

Windsor.ai

Instagram, Meta Ads, Google Ads, Google Analytics, Google Search Console, Google Business Profile, YouTube, TikTok, LinkedIn & 350+ sources. Report on them and manage ads and posts.

By Windsor.ai

Add Windsor.ai in Claude (opens in new tab)

Windsor.ai for Social Media

Analyze and post organic social content across Instagram, Facebook, TikTok, YouTube, LinkedIn, Threads and Google Business Profile. Reply to comments and reviews, update videos and listings.

By Windsor.ai

Add Windsor.ai for Social Media in Claude (opens in new tab)

Analyze & manage ad campaigns & social. PPC, SEO, ecommerce & social media analytics. Google Ads, Meta Ads, Facebook Ads, TikTok Ads, LinkedIn Ads, Instagram, Google Analytics, Search Console & more

By Supermetrics

Add Supermetrics Marketing Analytics in Claude (opens in new tab)

Buffer

Plan, schedule and analyze your social media posts

By Buffer

Add Buffer in Claude (opens in new tab)

Klaviyo

Report, strategize & create with real-time Klaviyo data

By Klaviyo

Add Klaviyo in Claude (opens in new tab)