Adobe

Design, combine, and edit with Adobe pro tools

Add to Claude
(opens in new tab)

Adobe for Claude unlocks more ways to create and get work done by bringing in creativity and productivity capabilities across Acrobat, Photoshop, Lightroom, Illustrator, Firefly, Premiere, Adobe Express, InDesign, and Stock directly into your conversation. Describe what you want to make or change, and Adobe can help turn ideas, images, videos, and documents into polished outputs — edit multiple photos, create assets, edit and organize PDFs, and resize video.

Key capabilities:

• Create and customize designs: Find templates for marketing materials, proposals, invitations, and more. Personalize text, replace and resize images, change colors, and refine designs in a live editor.

• Create, review, and refine PDFs: Turn designs into shareable PDFs, organize pages, edit content, redact sensitive information, add annotations, and review documents in an interactive viewer.

• Edit photos individually or in bulk: Adjust color and lighting, blur or remove backgrounds, straighten images, and expand or crop photos.

• Search, organize, and summarize content: Find Creative Cloud assets, summarize documents, and manage files directly from your conversation.

• Adapt assets for different channels: Resize and crop images for social platforms and other formats, then download and share the finished assets.

Tools

  • acrobat_proxy
  • acrobat_readonly_proxy
  • adobe_mandatory_init
  • animate_design
  • asset_add_file
  • asset_add_file_check_status
  • asset_copy_assets
  • asset_create_folders
  • asset_finalize_file_upload
  • asset_get_presigned_urls
  • asset_initialize_file_upload
  • asset_inline_preview
  • asset_invite_collaborators
  • asset_license_and_download_stock
  • asset_list_collaborators
  • asset_migrate_guest_storage
  • asset_preview_file
  • asset_search
  • asset_share_link
  • boards_add_items_to_board
  • boards_create_new_board
  • change_background_color
  • convert_pdf_to_indd
  • create_firefly_board

Only use plugins from developers you trust. Anthropic does not control which tools developers make available and cannot verify that they will work as intended or that they won’t change.

View all plugins

Canva

Auto-connect

Search, create, autofill, and export Canva designs

By Canva

Add Canva in Claude (opens in new tab)

Figma

Auto-connect

Generate diagrams and better code from Figma context

By Figma

Add Figma in Claude (opens in new tab)

Miro

Access and create new content on Miro boards

By Miro

Add Miro in Claude (opens in new tab)

Google Drive

Search, read, and upload files instantly

By Google

Add Google Drive in Claude (opens in new tab)

Microsoft 365

Access SharePoint, OneDrive, Outlook, and Teams directly in Claude

By Anthropic

Add Microsoft 365 in Claude (opens in new tab)

Slack

Auto-connect

Send messages, create canvases, and fetch Slack data

By Slack

Add Slack in Claude (opens in new tab)