Adobe Experience Manager

Manage your Adobe Experience Manager content

Add to Claude
(opens in new tab)

Create, edit, search, and publish pages and content fragments, and search for assets and generate renditions of assets in Adobe Experience Manager — simply by describing what you need instead of navigating the user interface, or write plain language code to update a page or campaign, schedule content for search, resize or convert an image, find and apply Smart Crop, create a channel-specific rendition for social and marketing channels, or find assets for the experience you are authoring. All changes respect your AEM permissions. Work faster, reduce repetitive tasks, and stay focused on what matters — your content.

Tools

  • list-aem-environments
  • lookup-api-spec
  • read-api
  • write-api
  • delete-api

Only use plugins from developers you trust. Anthropic does not control which tools developers make available and cannot verify that they will work as intended or that they won’t change.

View all plugins

Canva

Auto-connect

Search, create, autofill, and export Canva designs

By Canva

Add Canva in Claude (opens in new tab)

Figma

Auto-connect

Generate diagrams and better code from Figma context

By Figma

Add Figma in Claude (opens in new tab)

Shopify

Build, manage, and analyze your Shopify store

By Shopify

Add Shopify in Claude (opens in new tab)

vidIQ

Research and create for YouTube, Instagram & TikTok

By vidIQ

Add vidIQ in Claude (opens in new tab)

HubSpot

Auto-connect

CRM context for every answer, insight, and action

By HubSpot

Add HubSpot in Claude (opens in new tab)

Firecrawl

Search and extract web data

By Firecrawl

Add Firecrawl in Claude (opens in new tab)