Adobe for creativity

Brings together Adobe Creative Cloud tools for images, vectors, design, and video.

Brings together Adobe Creative Cloud tools for images, vectors, design, and video. Edit multiple assets at once, adapt for different platforms, and complete multi-step creative workflows for polished results.

You can use Adobe for Creativity to:

  • Polished headshots. Try asking: "Use portrait refinement to edit these headshots."
  • On-brand content. Try asking: "Make an Instagram story for my boutique sale from the design library​."
  • Resize videos. Try asking: "Resize this video for YouTube shorts."
  • Create social variations. Try Asking: “Create social variations of this post for Instagram, LinkedIn, and TikTok.”
  • Batch edit your photos. Try Asking: “Batch edit these photos — make them warm, consistent, and cinematic.”
  • Quick Cut your videos. Try Asking: “Create a 30-second highlight reel from this video.”

Other plugins

Frontend Design

Craft production-grade frontends with distinctive design. Generates polished code that avoids generic AI aesthetics.

Claude learns brainstorming, subagent development with code review, debugging, TDD, and skill authoring through Superpowers.

Code Review

AI code review with specialized agents and confidence-based filtering for pull requests

Upstash Context7 MCP server for live docs lookup. Pull version-specific docs and code examples from source repos into LLM context.

Code Simplifier

Code clarity agent: simplifies and refines recently modified code while preserving functionality and consistency.

Browser automation and end-to-end testing MCP server by Microsoft. Enables Claude to interact with web pages, take screenshots, fill forms, and automate testing workflows.

Adobe for creativity | Claude by Anthropic