Adobe Journey Optimizer

Understand and troubleshoot your Journeys and Campaigns

Add to Claude
(opens in new tab)

Inspect, summarize, and troubleshoot Adobe Journey Optimizer journeys, campaigns, offers, and channel configurations directly from Claude. Turn AJO's retrieve APIs into plain-language answers so you can check journey and campaign statuses, surface stopped or orphaned drafts, spot channel configuration issues and review your orchestration portfolio without parsing JSON or jumping across product screens.

The AJO MCP server is in beta.

Tools

  • ajo_list_sandboxes
  • ajo_list_campaigns
  • ajo_get_campaign
  • ajo_list_journeys
  • ajo_get_journey
  • ajo_list_channel_configurations
  • ajo_get_loyalty_challenges

Only use plugins from developers you trust. Anthropic does not control which tools developers make available and cannot verify that they will work as intended or that they won’t change.

View all plugins

Schedule posts, analyze, and manage social media with AI

Add Metricool Social Media Management in Claude (opens in new tab)

Windsor.ai

Instagram, Meta Ads, Google Ads, Google Analytics, Google Search Console, Google Business Profile, YouTube, TikTok, LinkedIn & 350+ sources. Report on them and manage ads and posts.

Add Windsor.ai in Claude (opens in new tab)

Windsor.ai for Social Media

Analyze and post organic social content across Instagram, Facebook, TikTok, YouTube, LinkedIn, Threads and Google Business Profile. Reply to comments and reviews, update videos and listings.

Add Windsor.ai for Social Media in Claude (opens in new tab)

Marketing

Create content, plan campaigns, and analyze performance across marketing channels. Maintain brand voice consistency, track competitors, and report on what's working.

Add Marketing in Claude (opens in new tab)

Analyze & manage ad campaigns & social. PPC, SEO, ecommerce & social media analytics. Google Ads, Meta Ads, Facebook Ads, TikTok Ads, LinkedIn Ads, Instagram, Google Analytics, Search Console & more

Add Supermetrics Marketing Analytics in Claude (opens in new tab)

Buffer

Plan, schedule and analyze your social media posts

Add Buffer in Claude (opens in new tab)