Adobe CX Enterprise Coworker

Drive CX Workflows

Add to Claude
(opens in new tab)

With Adobe CX Enterprise Coworker, marketers and business practitioners, can use natural language to access insights, analyze customer experiences, and complete marketing tasks across Adobe CX Enterprise. Coworker helps marketers expedite and automate workflows, accelerate decision-making, and turn ideas into action without requiring deep product expertise. Built with enterprise governance and context, it delivers trusted assistance at scale.

Language Support: AI Assistant is currently supported in English only. Non-English inputs may produce inconsistent or erroneous results.

Personal Data: If you include personal data in your prompts, only add what's necessary and only if you have the right to use it.

Tools

  • ask_aep_agent
  • core_set_sandbox
  • core_set_dataview
  • core_set_sub_org
  • core_switch_org
  • core_list_sandboxes
  • core_list_dataviews
  • core_list_orgs
  • core_list_sub_orgs

Only use plugins from developers you trust. Anthropic does not control which tools developers make available and cannot verify that they will work as intended or that they won’t change.

View all plugins

Schedule posts, analyze, and manage social media with AI

Add Metricool Social Media Management in Claude (opens in new tab)

Windsor.ai

Instagram, Meta Ads, Google Ads, Google Analytics, Google Search Console, Google Business Profile, YouTube, TikTok, LinkedIn & 350+ sources. Report on them and manage ads and posts.

Add Windsor.ai in Claude (opens in new tab)

Windsor.ai for Social Media

Analyze and post organic social content across Instagram, Facebook, TikTok, YouTube, LinkedIn, Threads and Google Business Profile. Reply to comments and reviews, update videos and listings.

Add Windsor.ai for Social Media in Claude (opens in new tab)

Marketing

Create content, plan campaigns, and analyze performance across marketing channels. Maintain brand voice consistency, track competitors, and report on what's working.

Add Marketing in Claude (opens in new tab)

Analyze & manage ad campaigns & social. PPC, SEO, ecommerce & social media analytics. Google Ads, Meta Ads, Facebook Ads, TikTok Ads, LinkedIn Ads, Instagram, Google Analytics, Search Console & more

Add Supermetrics Marketing Analytics in Claude (opens in new tab)

Buffer

Plan, schedule and analyze your social media posts

Add Buffer in Claude (opens in new tab)