Adobe Workfront

Manage planning, projects, tasks, and approvals

Add to Claude
(opens in new tab)

Search, summarize, create, and update projects, tasks, workspaces, planning records and approvals directly from Claude. Make Adobe Workfront a native part of your AI workflow — an AI-powered work management agent that helps you stay on top of deadlines, surface risks, and move work forward faster.

Tools

  • approvals_find_document_version_by_name
  • approvals_get_document_by_version_id
  • approvals_get_documents_by_project
  • approvals_resolve_document_scope
  • approvals_get_approval_info
  • approvals_create_or_update_approval_workflow
  • approvals_create_approval_from_template
  • approvals_delete_approval_stage
  • approvals_send_reminder_to_participants
  • approvals_send_reminder_to_undecided
  • approvals_list_templates
  • approvals_search_template_by_name
  • approvals_create_template
  • approvals_update_template
  • approvals_get_current_user
  • approvals_find_user_by_name
  • approvals_find_team_by_name
  • approvals_find_project_by_name
  • approvals_get_projects_by_owner
  • approvals_get_adobe_region
  • planning_get_workspace
  • planning_get_workspace_list
  • planning_create_workspace
  • planning_create_workspace_from_template

Only use plugins from developers you trust. Anthropic does not control which tools developers make available and cannot verify that they will work as intended or that they won’t change.

View all plugins

Atlassian

Auto-connect

Search, read and update Jira, Confluence, Bitbucket, Loom and other Atlassian apps with your existing Atlassian permissions.

By Atlassian

Add Atlassian in Claude (opens in new tab)

Linear

Auto-connect

Manage issues, projects & team workflows in Linear

By Linear (Linear Orbit, Inc.)

Add Linear in Claude (opens in new tab)

ClickUp

Auto-connect

Project management & collaboration for teams & agents

By ClickUp

Add ClickUp in Claude (opens in new tab)

monday.com

Auto-connect

monday.com project management & CRM for projects, tasks, portfolios, boards, workflows, milestones, dependencies, forms, dashboards, cross-project portfolio status, and critical paths.

By monday.com

Add monday.com in Claude (opens in new tab)

Google Drive

Search, read, and upload files instantly

By Google

Add Google Drive in Claude (opens in new tab)

Microsoft 365

Access SharePoint, OneDrive, Outlook, and Teams directly in Claude

By Anthropic

Add Microsoft 365 in Claude (opens in new tab)