Ads by Markifact

Google Ads, Meta Ads, TikTok Ads, LinkedIn Ads, Microsoft Ads and 50+ platforms in Claude. One ads MCP in place of a separate Google Ads MCP, Meta Ads MCP and TikTok Ads MCP: Markifact builds campaigns and ads, manages budgets, bids, keywords and audiences, and runs PPC and paid social reports and audits across all of them. Every change waits for your approval.

Add to Claude
(opens in new tab)
  • Developer tierVerified plugins come from developers whose identity Anthropic has verified. Learn more. Verified
  • Made by Markifact
  • Categories Marketing, APIs

What’s included

  • MarkifactConnects to api.markifact.com

  • adsRun paid ads across platforms through Markifact. Use for reports and audits that cover one or several ad platforms, such as Google Ads, Meta Ads, TikTok Ads, LinkedIn Ads and Microsoft Ads, and for cr…
  • getting-startedLearn how to use the Markifact plugin to discover and run marketing operations, select connections and accounts, and work with files. Use for onboarding or guidance on the plugin's workflow.
View all plugins

Schedule posts, analyze, and manage social media with AI

Add Metricool Social Media Management in Claude (opens in new tab)

Windsor.ai

Instagram, Meta Ads, Google Ads, Google Analytics, Google Search Console, Google Business Profile, YouTube, TikTok, LinkedIn & 350+ sources. Report on them and manage ads and posts.

Add Windsor.ai in Claude (opens in new tab)

Small Business

Pre-built small business workflows to help you run and grow your business. Supports a majority of the tools you already use. You approve every step that touches money or customers. Install and then ask Claude to help you get onboarded.

Add Small Business in Claude (opens in new tab)

Windsor.ai for Social Media

Analyze and post organic social content across Instagram, Facebook, TikTok, YouTube, LinkedIn, Threads and Google Business Profile. Reply to comments and reviews, update videos and listings.

Add Windsor.ai for Social Media in Claude (opens in new tab)

Analyze Instagram, Meta Ads (Facebook Ads), Google Ads, Google Analytics 4, YouTube, Search Console, TikTok, Google Business Profile and Facebook Pages in Claude, Cowork and Claude Code through Windsor.ai, along with LinkedIn, Shopify, Google Merchant Center, Amazon, Threads, Microsoft Ads, GoHighLevel, HubSpot, Salesforce, Stripe and the rest of Windsor.ai's 350+ sources, and make changes on many of them. Report on campaigns, keywords, search terms, quality score, impression share, ROAS and

Add Windsor.ai Ads and Marketing Data in Claude (opens in new tab)

Adspirer

Cross-platform ad management for Google Ads, Meta Ads, TikTok Ads, and LinkedIn Ads. 91 tools for keyword research, campaign creation, performance analysis, and budget optimization.

Add Adspirer in Claude (opens in new tab)