Ads Creation & Copy - Automations.app

Create paid ads and write ad copy from a website URL, offer, or brand kit with 12 ad creation skills. Draft Meta Ads for Facebook and Instagram, Google Ads responsive search ads, TikTok Ads, LinkedIn Ads, and YouTube Ads. Write headlines, hooks, and CTAs; design static and carousel ad concepts; and script UGC video ads. Draft retargeting copy, plan creative A/B tests, and audit landing-page message match and conversion tracking. Optional Poptin lead capture. No ad account required.

Other plugins

Frontend Design

Frontend design skill for UI/UX implementation

Superpowers

Core skills library for Claude Code: TDD, debugging, collaboration patterns, and proven techniques

Code Review

Automated code review for pull requests using multiple specialized agents with confidence-based scoring

Context7

Upstash Context7 MCP server for up-to-date documentation lookup. Connects to Context7's hosted remote MCP server (https://mcp.context7.com/mcp) — no local Node.js or npx required — to pull version-specific documentation and code examples directly from source repositories into your LLM context. Authenticate with Context7 when prompted.

Code Simplifier

Agent that simplifies and refines code for clarity, consistency, and maintainability while preserving functionality

Playwright

Browser automation and end-to-end testing MCP server by Microsoft. Enables Claude to interact with web pages, take screenshots, fill forms, click elements, and perform automated browser testing workflows.