Ads Reporting & Optimization - Automations.app

18 read-only skills for cross-channel ads reporting, KPI normalization, pacing, creative and conversion diagnosis, attribution, and optimization recommendations.

Add to Claude
(opens in new tab)
  • Developer tierVerified plugins come from developers whose identity Anthropic has verified. Learn more. Verified
  • Made by Automations.app
  • Categories Marketing, Finances

What’s included

  • ads-attributionRecord attribution window and model per platform and separate clicks, views, modeled results, conversions by interaction date and conversions by conversion date. Use when attribution and reconciliatio…
  • ads-budget-allocationUse mature, comparable economics and business conversion value. Use when budget allocation recommendations is the primary task.
  • ads-change-approvalDraft only. Use when action approval and monitoring is the primary task.
  • ads-conversion-event-qaMap the business milestone to the exact platform and first-party event; distinguish initiation, successful completion, test traffic and unique conversion. Use when conversion event qa is the primary t…
  • ads-creative-reviewCompare variants with comparable audiences, objectives, bidding, placements, dates and traffic. Use when creative performance is the primary task.
  • ads-cross-channel-scorecardUse deduplicated comparable spend plus source-labeled outcomes. Use when build a cross-channel scorecard is the primary task.
View all plugins

Schedule posts, analyze, and manage social media with AI

Add Metricool Social Media Management in Claude (opens in new tab)

Windsor.ai

Instagram, Meta Ads, Google Ads, Google Analytics, Google Search Console, Google Business Profile, YouTube, TikTok, LinkedIn & 350+ sources. Report on them and manage ads and posts.

Add Windsor.ai in Claude (opens in new tab)

Small Business

Pre-built small business workflows to help you run and grow your business. Supports a majority of the tools you already use. You approve every step that touches money or customers. Install and then ask Claude to help you get onboarded.

Add Small Business in Claude (opens in new tab)

Windsor.ai for Social Media

Analyze and post organic social content across Instagram, Facebook, TikTok, YouTube, LinkedIn, Threads and Google Business Profile. Reply to comments and reviews, update videos and listings.

Add Windsor.ai for Social Media in Claude (opens in new tab)

Stripe

Payment processing and financial infrastructure tools

Add Stripe in Claude (opens in new tab)

Analyze Instagram, Meta Ads (Facebook Ads), Google Ads, Google Analytics 4, YouTube, Search Console, TikTok, Google Business Profile and Facebook Pages in Claude, Cowork and Claude Code through Windsor.ai, along with LinkedIn, Shopify, Google Merchant Center, Amazon, Threads, Microsoft Ads, GoHighLevel, HubSpot, Salesforce, Stripe and the rest of Windsor.ai's 350+ sources, and make changes on many of them. Report on campaigns, keywords, search terms, quality score, impression share, ROAS and

Add Windsor.ai Ads and Marketing Data in Claude (opens in new tab)