Adspirer

Cross-platform ad management for Google Ads, Meta Ads, TikTok Ads, and LinkedIn Ads. 91 tools for keyword research, campaign creation, performance analysis, and budget optimization.

  • Install in
  • Plugin source View source
  • Installs 2,950

Manage advertising campaigns across Google Ads, Meta Ads, TikTok Ads, and LinkedIn Ads through natural language. Adspirer Ads Agent provides 91 tools spanning keyword research, campaign creation, performance analysis, and budget optimization — all accessible conversationally. Google Ads coverage includes search campaigns, Performance Max, asset management, and ad extensions. LinkedIn Ads tools handle sponsored content, lead generation forms, and audience targeting. Meta Ads supports image and carousel campaigns with audience management, and TikTok Ads covers in-feed campaigns and asset validation.

The plugin connects to your advertising accounts via OAuth 2.1 authentication through your Adspirer account. A built-in best practices skill guides campaign creation with platform-specific workflows, budget minimums, and safety confirmations — ensuring you always confirm before spending real money.

How to use: Run /campaign-performance google_ads last 30 days to pull performance metrics with strategic recommendations across any connected platform. Use /keyword-research emergency plumbing business in Chicago to get keyword suggestions with search volume, CPC ranges, and budget guidance. Ask conversationally to create campaigns, such as "Create a Google Performance Max campaign for luxury watches targeting New York with a $50/day budget" or "Set up a LinkedIn sponsored content campaign targeting CFOs in the finance industry."

Other plugins

Frontend Design

Frontend design skill for UI/UX implementation

Superpowers

Core skills library for Claude Code: TDD, debugging, collaboration patterns, and proven techniques

Code Review

Automated code review for pull requests using multiple specialized agents with confidence-based scoring

Context7

Upstash Context7 MCP server for up-to-date documentation lookup. Connects to Context7's hosted remote MCP server (https://mcp.context7.com/mcp) — no local Node.js or npx required — to pull version-specific documentation and code examples directly from source repositories into your LLM context. Authenticate with Context7 when prompted.

Code Simplifier

Agent that simplifies and refines code for clarity, consistency, and maintainability while preserving functionality

Playwright

Browser automation and end-to-end testing MCP server by Microsoft. Enables Claude to interact with web pages, take screenshots, fill forms, click elements, and perform automated browser testing workflows.