Adspirer Ads & Performance Marketing Agent

PPC, paid social and retail media agent: ad management, optimization and reporting across Google Ads, Meta, TikTok Ads, LinkedIn, Amazon, Bing, Walmart and ChatGPT Ads, plus GA4 and Search Console.

Add to Claude
(opens in new tab)

Adspirer is your performance marketing and paid media agent — it plans, launches, manages and optimizes campaigns across every major ad platform, and reports on all of them in one place.

Ad management and campaign optimization. Create campaigns through conversation, not dashboards. Turn an objective like “more demos under a $50 cost-per-lead” into well-structured campaigns. Adspirer handles keyword research and match types, harvests converting search terms, prunes the negative keywords, ASINs and placements draining budget, manages bids and budget pacing, shifts money toward what converts, builds lookalike and custom audiences, refreshes ad copy and creative, and catches creative fatigue early.

PPC, paid search, paid social and retail media in one agent. Search and shopping on Google Ads and Bing Ads; paid social on Facebook Ads Manager, Instagram and TikTok; B2B lead gen on LinkedIn; Amazon PPC and Walmart Connect retail media; plus ChatGPT Ads.

Reporting, analytics and attribution. Blended ROAS, CPA, CPC, CTR, conversion rate, impression share, ACoS and TACoS side by side across channels. Google Analytics (GA4), Search Console and Tag Manager read alongside your ad platforms. Conversion-funnel diagnosis and conversion-tracking audits across GA4, Tag Manager and the Meta Pixel.

Wasted-spend audits. Surface keywords, ad sets, ASINs and placements spending without converting, and flag sudden cost or conversion-rate shifts.

Competitor ads research. Pull any brand’s live ads from the public ad libraries and see which ad creative and angles are running.

Built for agencies and in-house teams. Multi-account and multi-marketplace management, client reporting across your whole book, and switching between brands in conversation.

You set the strategy and approve the moves — new campaigns start paused, so nothing goes live without you.

Tools

  • amazon_ads
  • audit_conversion_tracking
  • chatgpt_ads
  • get_campaign_performance
  • get_connections_status
  • get_meta_campaign_performance
  • get_tool_schema
  • get_usage_status
  • google_ads
  • google_analytics
  • klaviyo
  • linkedin_ads
  • meta_ads
  • monitoring_and_reporting
  • search_tools
  • start_here
  • switch_primary_account
  • tiktok_ads

Only use plugins from developers you trust. Anthropic does not control which tools developers make available and cannot verify that they will work as intended or that they won’t change.

View all plugins

Schedule posts, analyze, and manage social media with AI

Add Metricool Social Media Management in Claude (opens in new tab)

Windsor.ai

Instagram, Meta Ads, Google Ads, Google Analytics, Google Search Console, Google Business Profile, YouTube, TikTok, LinkedIn & 350+ sources. Report on them and manage ads and posts.

Add Windsor.ai in Claude (opens in new tab)

Windsor.ai for Social Media

Analyze and post organic social content across Instagram, Facebook, TikTok, YouTube, LinkedIn, Threads and Google Business Profile. Reply to comments and reviews, update videos and listings.

Add Windsor.ai for Social Media in Claude (opens in new tab)

Marketing

Create content, plan campaigns, and analyze performance across marketing channels. Maintain brand voice consistency, track competitors, and report on what's working.

Add Marketing in Claude (opens in new tab)

Analyze & manage ad campaigns & social. PPC, SEO, ecommerce & social media analytics. Google Ads, Meta Ads, Facebook Ads, TikTok Ads, LinkedIn Ads, Instagram, Google Analytics, Search Console & more

Add Supermetrics Marketing Analytics in Claude (opens in new tab)

Buffer

Plan, schedule and analyze your social media posts

Add Buffer in Claude (opens in new tab)