Adspirer Advertising Agent

Run Google Ads, Meta (Facebook and Instagram) Ads, TikTok Ads, LinkedIn Ads, Microsoft Advertising (Bing), Amazon Ads, Walmart Connect and ChatGPT Ads from Claude through Adspirer's hosted MCP server. Research keywords with live CPC and search volume, launch and optimize PPC, paid social and retail media campaigns, track ROAS, ACoS, CPA, CTR and cost per lead, find wasted spend, audit conversion tracking, and write on-brand ad copy. It can also read Google Analytics 4, Search Console and Tag

Other plugins

Frontend Design

Frontend design skill for UI/UX implementation

Superpowers

Core skills library for Claude Code: TDD, debugging, collaboration patterns, and proven techniques

Code Review

Automated code review for pull requests using multiple specialized agents with confidence-based scoring

Context7

Upstash Context7 MCP server for up-to-date documentation lookup. Connects to Context7's hosted remote MCP server (https://mcp.context7.com/mcp) — no local Node.js or npx required — to pull version-specific documentation and code examples directly from source repositories into your LLM context. Authenticate with Context7 when prompted.

Code Simplifier

Agent that simplifies and refines code for clarity, consistency, and maintainability while preserving functionality

Playwright

Browser automation and end-to-end testing MCP server by Microsoft. Enables Claude to interact with web pages, take screenshots, fill forms, click elements, and perform automated browser testing workflows.