Adspirer Marketing Analytics

Read-only marketing and advertising analytics from Claude through Adspirer's hosted Analytics MCP server. Report spend, clicks, conversions, CPA and ROAS across Google, Meta, TikTok, LinkedIn, Amazon, Microsoft, ChatGPT and Walmart Ads with a blended cross-channel view, plus Google Analytics 4, Search Console and Tag Manager. Diagnose funnels and attribution, audit conversion tracking, find wasted spend, and research competitor ads. It never changes your accounts.

Add to Claude
(opens in new tab)
  • Developer tierVerified plugins come from developers whose identity Anthropic has verified. Learn more. Verified
  • Made by Adspirer
  • Categories Marketing, APIs, Websites

What’s included

  • Adspirer AnalyticsConnects to mcp.adspirer.com

  • adspirer-analytics-attributionDiagnose attribution and the conversion funnel across channels — where conversions are credited, where the funnel drops and why ads may not convert. Use when the user asks why ads are not converting,…
  • adspirer-analytics-competitor-researchFind wasted ad spend and research the ads competitors are running from public ad libraries. Use when the user asks where budget is wasted, which keywords, placements or audiences spend without convert…
  • adspirer-analytics-conversion-trackingAudit and grade conversion tracking across Google, Meta, LinkedIn and other channels plus GA4, Tag Manager and the Meta Pixel. Use when the user asks whether tracking is set up correctly, why conversi…
  • adspirer-analytics-cross-channelBuild blended cross-platform ad reports — spend, clicks, conversions, CPA, ROAS and trends by channel across Google, Meta, TikTok, LinkedIn, Amazon, Microsoft, ChatGPT and Walmart Ads. Use when the us…
  • adspirer-analytics-platform-reportsReport one ad platform in depth — Google, Meta, TikTok, LinkedIn, Amazon, Microsoft (Bing), ChatGPT or Walmart Ads — at campaign, ad group, ad, keyword, search-term, audience or product level. Use whe…
  • adspirer-analytics-product-helpAnswer questions about Adspirer Marketing Analytics itself — supported platforms, pricing, plans, usage quota, connections and troubleshooting — from current documentation. Use when the user asks abou…

  • /performance-reviewRead-only cross-channel scorecard for your connected ad platforms with spend, conversions, CPA and ROAS, a blended total, and the change against the previous period.
  • /setupConnect your ad platforms, Google Analytics 4, Search Console and Tag Manager to Adspirer Marketing Analytics, choose what to report on, and get a first read-only look.
  • /statusShow which ad accounts, GA4 properties, Search Console sites and Tag Manager containers are connected to Adspirer Marketing Analytics, and how much of your plan's usage is left.
  • /tracking-auditRead-only audit that grades conversion tracking across your ad platforms, GA4, Tag Manager and the Meta Pixel, and lists the gaps to fix.
  • /wasted-spendRead-only review of ad spend that is not converting, such as search terms, keywords, placements and audiences, across your connected ad platforms, with a fix proposed for each.

  • adspirer-analytics-agentCoordinate read-only marketing-analytics reporting, attribution and funnel diagnosis across ad platforms and web analytics with the Analytics skills. Use for multi-step read-only analysis, such as a c…
View all plugins

Shopify

Build, manage, and analyze your Shopify store

Add Shopify in Claude (opens in new tab)

HubSpot

Auto-connect

CRM context for every answer, insight, and action

Add HubSpot in Claude (opens in new tab)

Firecrawl

Search and extract web data

Add Firecrawl in Claude (opens in new tab)

Schedule posts, analyze, and manage social media with AI

Add Metricool Social Media Management in Claude (opens in new tab)

Playwright

Browser automation and end-to-end testing MCP server by Microsoft. Enables Claude to interact with web pages, take screenshots, fill forms, click elements, and perform automated browser testing workflows.

Add Playwright in Claude (opens in new tab)

Windsor.ai

Instagram, Meta Ads, Google Ads, Google Analytics, Google Search Console, Google Business Profile, YouTube, TikTok, LinkedIn & 350+ sources. Report on them and manage ads and posts.

Add Windsor.ai in Claude (opens in new tab)