Adspirer Retail Ads

Run Amazon Ads and Walmart Connect retail media from Claude through Adspirer's hosted Retail Ads MCP server. Report on ACoS, ROAS, spend and attributed sales, find products and search terms wasting spend, research shopper keywords, and create and optimize Sponsored Products campaigns, keywords, bids and budgets. New campaigns are created paused, and every spend change needs your approval.

Other plugins

Frontend Design

Frontend design skill for UI/UX implementation

Superpowers

Core skills library for Claude Code: TDD, debugging, collaboration patterns, and proven techniques

Code Review

Automated code review for pull requests using multiple specialized agents with confidence-based scoring

Context7

Upstash Context7 MCP server for up-to-date documentation lookup. Connects to Context7's hosted remote MCP server (https://mcp.context7.com/mcp) — no local Node.js or npx required — to pull version-specific documentation and code examples directly from source repositories into your LLM context. Authenticate with Context7 when prompted.

Code Simplifier

Agent that simplifies and refines code for clarity, consistency, and maintainability while preserving functionality

Playwright

Browser automation and end-to-end testing MCP server by Microsoft. Enables Claude to interact with web pages, take screenshots, fill forms, click elements, and perform automated browser testing workflows.