Adspirer Retail Media Ads

Retail media agent for Amazon Ads and Walmart Connect — Sponsored Products, Sponsored Brands and Sponsored Display. Plans, launches, and optimizes your retail advertising campaigns with your approval

Add to Claude
(opens in new tab)

Adspirer Retail Media Ads is your retail media agent for Amazon Advertising and Walmart Connect — an AI performance marketer for retail advertising that works like a member of your team. It plans, launches, and optimizes Amazon Ads and Walmart Connect campaigns with your approval on every spend-affecting change, with full campaign read and write access.

Create campaigns through conversation, not dashboards. Turn an objective like "grow units sold while holding ACoS under 20%" into well-structured Sponsored Products, Sponsored Brands and Sponsored Display campaigns — then keep optimizing with your sign-off. Adspirer handles keyword research and match types, harvests converting search terms from the search term report, prunes the negative keywords and ASINs draining budget, builds product and category targeting, manages bids, placement multipliers and dayparting, paces spend across the day, shifts budget toward what's converting, writes and refreshes ad copy and headlines, and flags anything that needs a human call.

Walmart Connect campaigns run the same way — Sponsored Products across Walmart Marketplace, with item-level targeting, keyword and bid management, and the same budget pacing and wasted-spend controls.

Deep analytics across ACoS, TACoS, ROAS, CPC, CTR, conversion rate, impression share and spend, with wasted-spend audits and search-term reporting so you know where every dollar went, and placement-level reporting showing where you're winning and losing impression share.

Built for agencies and brands alike: multi-account and multi-marketplace management, client reporting across your whole book, and switching between brands and accounts in conversation.

You set the strategy and approve the moves — new campaigns start paused, so nothing goes live without you.

Tools

  • activate_ad_accounts
  • amazon_ads_read
  • amazon_ads_write
  • get_connections_status
  • get_tool_schema
  • get_usage_status
  • walmart_ads_read
  • walmart_ads_write

Only use plugins from developers you trust. Anthropic does not control which tools developers make available and cannot verify that they will work as intended or that they won’t change.

View all plugins

Notion

Auto-connect

Connect your Notion workspace to search, update, and power workflows across tools

Add Notion in Claude (opens in new tab)

HubSpot

Auto-connect

CRM context for every answer, insight, and action

Add HubSpot in Claude (opens in new tab)

Small Business

Pre-built small business workflows to help you run and grow your business. Supports a majority of the tools you already use. You approve every step that touches money or customers. Install and then ask Claude to help you get onboarded.

Add Small Business in Claude (opens in new tab)

Wispr Flow

Auto-connect

Your meetings, notes, and tasks from Wispr Flow — now native context for Claude.

Add Wispr Flow in Claude (opens in new tab)

Atlassian

Auto-connect

Search, read and update Jira, Confluence, Bitbucket, Loom and other Atlassian apps with your existing Atlassian permissions.

Add Atlassian in Claude (opens in new tab)

Supabase

Auto-connect

Manage databases, authentication, and storage

Add Supabase in Claude (opens in new tab)