Adspirer Search Ads

Run Google Ads and Microsoft Advertising (Bing Ads) search campaigns from Claude through Adspirer's hosted Search Ads MCP server. Research Google keywords with live CPC and search volume, review search terms and add negative keywords, find wasted spend, check impression share and Quality Score, and manage bids, budgets and responsive search ad copy across Search, Shopping and Performance Max. It can also read Google Analytics 4, Search Console and Tag Manager when you connect them, and audit

Add to Claude
(opens in new tab)
  • Developer tierVerified plugins come from developers whose identity Anthropic has verified. Learn more. Verified
  • Made by Adspirer
  • Categories Marketing, APIs, Websites

What’s included

  • adspirer-search-agentCoordinate Google and Microsoft paid-search tasks, preserve brand context, and route to focused Adspirer skills with approval before changes.
  • adspirer-search-campaignsPlan and create user-approved paused Google Ads or Microsoft Advertising campaigns from research.
  • adspirer-search-competitorsResearch public competitor ads and messaging for user-supplied domains through Adspirer Search Ads.
  • adspirer-search-creativeWrite and refresh Google and Microsoft search-ad copy, using brand evidence, supported formats, and approval-controlled updates.
  • adspirer-search-docsAnswer questions about Adspirer itself — pricing, plans, quota and tool-call limits, what Adspirer can do, connecting an ad account, supported platforms and AI clients, security, and troubleshooting.
  • adspirer-search-google-adsCreate and manage Google Ads campaigns through Adspirer — Search, Performance Max, Demand Gen, YouTube, and Display. Use for Google Ads keywords, search terms, quality score, bid strategies, sitelinks…

  • /performance-reviewRead-only scorecard for your Google Ads and Microsoft Advertising campaigns, compared with the previous period, with the top problems and next actions.
  • /setupConnect Google Ads and Microsoft Advertising to Adspirer, choose the accounts to work on, and get a first look at what is running.
  • /statusShow which Google Ads and Microsoft Advertising accounts are connected and active on Adspirer Search Ads, and how much of your plan's usage is left.
  • /wasted-spendFind Google Ads and Microsoft Advertising spend that is not converting, such as search terms, keywords and campaigns, and propose fixes that are applied only after you approve.

  • adspirer-search-advertising-agentResearch paid-search opportunities and competitor ads, plan Google and Microsoft campaigns, and analyze connected search advertising with explicit approval for changes. Use for multi-step search adver…
View all plugins

Shopify

Build, manage, and analyze your Shopify store

Add Shopify in Claude (opens in new tab)

HubSpot

Auto-connect

CRM context for every answer, insight, and action

Add HubSpot in Claude (opens in new tab)

Firecrawl

Search and extract web data

Add Firecrawl in Claude (opens in new tab)

Schedule posts, analyze, and manage social media with AI

Add Metricool Social Media Management in Claude (opens in new tab)

Playwright

Browser automation and end-to-end testing MCP server by Microsoft. Enables Claude to interact with web pages, take screenshots, fill forms, click elements, and perform automated browser testing workflows.

Add Playwright in Claude (opens in new tab)

Windsor.ai

Instagram, Meta Ads, Google Ads, Google Analytics, Google Search Console, Google Business Profile, YouTube, TikTok, LinkedIn & 350+ sources. Report on them and manage ads and posts.

Add Windsor.ai in Claude (opens in new tab)