Adspirer Social Ads

Run Meta Ads (Facebook and Instagram) and TikTok Ads from Claude through Adspirer's hosted Social Ads MCP server. Report on spend, ROAS, CPA and CTR, catch creative fatigue, analyze audiences and placements, find wasted spend, research competitor ads, read lead-form submissions, and build image, video, carousel and Advantage+ catalog campaigns on Meta and video campaigns on TikTok. New campaigns are created paused, and every spend change needs your approval.

Add to Claude
(opens in new tab)
  • Developer tierVerified plugins come from developers whose identity Anthropic has verified. Learn more. Verified
  • Made by Adspirer
  • Categories Marketing, APIs, Finances

What’s included

  • adspirer-paid-socialPlan and coordinate Meta and TikTok advertising through Adspirer. Use for paid-social strategy, campaign planning, or tasks spanning reporting, creative, and optimization.
  • adspirer-social-ad-creativeWrite and refresh Meta and TikTok ad creative through Adspirer. Use for ad copy, creative concepts, fatigue analysis, and proposed tests based on brand and performance evidence.
  • adspirer-social-ads-optimizationFind wasted Meta and TikTok spend and improve budget pacing through Adspirer. Use for paid-social optimization recommendations and user-approved changes.
  • adspirer-social-ads-performanceAnalyze Meta and TikTok campaign performance through Adspirer. Use for read-only spend, CPA, ROAS, CTR, pacing, and period comparisons with attribution and tracking checks.
  • adspirer-social-ads-toolsDiscover and call Meta and TikTok advertising tools through the Adspirer Social Ads connection. Use before tool calls to check schemas, choose read or write operations, and handle errors.
  • adspirer-social-campaign-launchPlan and create Meta and TikTok campaigns through Adspirer. Use for new paid-social campaign builds with approved budgets, targeting, creative, paused creation, and readback.

  • /performance-reviewRead-only scorecard for your Meta (Facebook and Instagram) and TikTok campaigns, compared with the previous period, with the top problems and next actions.
  • /setupConnect Meta Ads (Facebook and Instagram) and TikTok Ads to Adspirer, choose the accounts to work on, and get a first look at what is running.
  • /statusShow which Meta and TikTok ad accounts are connected and active on Adspirer Social Ads, and how much of your plan's usage is left.
  • /wasted-spendFind Meta and TikTok ad spend that is not converting, such as campaigns, ad sets, placements and tired creatives, and propose fixes that are applied only after you approve.

  • adspirer-social-advertising-agentCoordinate Meta and TikTok campaign analysis, creative research, planning, and approved paused builds using the Adspirer Social Ads skills. Use for multi-step paid-social work, such as a full account…
View all plugins

Small Business

Pre-built small business workflows to help you run and grow your business. Supports a majority of the tools you already use. You approve every step that touches money or customers. Install and then ask Claude to help you get onboarded.

Add Small Business in Claude (opens in new tab)

Schedule posts, analyze, and manage social media with AI

Add Metricool Social Media Management in Claude (opens in new tab)

Windsor.ai

Instagram, Meta Ads, Google Ads, Google Analytics, Google Search Console, Google Business Profile, YouTube, TikTok, LinkedIn & 350+ sources. Report on them and manage ads and posts.

Add Windsor.ai in Claude (opens in new tab)

Windsor.ai for Social Media

Analyze and post organic social content across Instagram, Facebook, TikTok, YouTube, LinkedIn, Threads and Google Business Profile. Reply to comments and reviews, update videos and listings.

Add Windsor.ai for Social Media in Claude (opens in new tab)

Stripe

Payment processing and financial infrastructure tools

Add Stripe in Claude (opens in new tab)

Analyze Instagram, Meta Ads (Facebook Ads), Google Ads, Google Analytics 4, YouTube, Search Console, TikTok, Google Business Profile and Facebook Pages in Claude, Cowork and Claude Code through Windsor.ai, along with LinkedIn, Shopify, Google Merchant Center, Amazon, Threads, Microsoft Ads, GoHighLevel, HubSpot, Salesforce, Stripe and the rest of Windsor.ai's 350+ sources, and make changes on many of them. Report on campaigns, keywords, search terms, quality score, impression share, ROAS and

Add Windsor.ai Ads and Marketing Data in Claude (opens in new tab)