Adspirer Social Ads

Paid social agent for Meta Ads (Facebook & Instagram) and TikTok Ads — researches competitor ads, plans, launches (paused) and autonomously runs your social advertising campaigns.

Add to Claude
(opens in new tab)

Adspirer Social Ads is your paid social and social media advertising agent — an AI performance marketer for Meta Ads (Facebook and Instagram) and TikTok Ads that works like a member of your team. It plans, launches (paused) and autonomously runs social advertising campaigns, with full campaign read and write access.

Create campaigns through conversation, not dashboards. Turn an objective like "more purchases under a $30 CPA" into well-structured campaigns, ad sets and ads — then keep working after launch. Adspirer builds and refines audience targeting with lookalike and custom audiences and retargeting, tests ad creative and catches creative fatigue before it costs you, writes and refreshes ad copy and primary text, manages bids and bid strategies, paces spend so budgets land where you want them, shifts money toward what's converting, and flags anything that needs a human call.

Competitor ads research is built in. Pull any brand's live Meta and TikTok ads from the public ad libraries, see what creative and angles are running, and brief new concepts against them.

Deep analytics and funnel diagnostics. Cross-platform reporting on ROAS, CPA, CPM, CPC, CTR, frequency and spend; conversion-funnel analysis from impression to purchase; and conversion-tracking audits across the Meta Pixel, Conversions API and TikTok Pixel so you know the numbers are real before you act on them.

Built for agencies as well as in-house teams. Manage multiple brands and client ad accounts from one place, switch between accounts in conversation, and run PPC and paid media reporting across your whole book.

You set the strategy and approve the moves — new campaigns start paused, so nothing goes live without you.

Tools

  • activate_ad_accounts
  • competitor_ads_research
  • get_connections_status
  • get_meta_campaign_performance
  • get_tool_schema
  • get_usage_status
  • meta_ads_read
  • meta_ads_write
  • tiktok_ads_read
  • tiktok_ads_write

Only use plugins from developers you trust. Anthropic does not control which tools developers make available and cannot verify that they will work as intended or that they won’t change.

View all plugins

Notion

Auto-connect

Connect your Notion workspace to search, update, and power workflows across tools

Add Notion in Claude (opens in new tab)

HubSpot

Auto-connect

CRM context for every answer, insight, and action

Add HubSpot in Claude (opens in new tab)

Small Business

Pre-built small business workflows to help you run and grow your business. Supports a majority of the tools you already use. You approve every step that touches money or customers. Install and then ask Claude to help you get onboarded.

Add Small Business in Claude (opens in new tab)

Wispr Flow

Auto-connect

Your meetings, notes, and tasks from Wispr Flow — now native context for Claude.

Add Wispr Flow in Claude (opens in new tab)

Atlassian

Auto-connect

Search, read and update Jira, Confluence, Bitbucket, Loom and other Atlassian apps with your existing Atlassian permissions.

Add Atlassian in Claude (opens in new tab)

Supabase

Auto-connect

Manage databases, authentication, and storage

Add Supabase in Claude (opens in new tab)