AdvisorWorld Reference Data

Compare sourced U.S. state tax reference data

Add to Claude
(opens in new tab)

Look up and compare sourced U.S. state income, estate, and inheritance tax reference data with field-level citations and verification receipts. Estimate state income tax when required inputs are substantiated, compare jurisdictions, and inspect dataset versions and coverage. Missing, uncited, unverified, pending-final, and not-applicable values remain distinct and are never silently treated as zero. All seven tools are read-only, require no account or API key, and provide reference information—not tax or legal advice.

Tools

  • compare_estate_tax
  • compare_states
  • compute_state_tax
  • dataset_info
  • estate_dataset_info
  • get_estate_tax_profile
  • get_state_tax_profile

Only use plugins from developers you trust. Anthropic does not control which tools developers make available and cannot verify that they will work as intended or that they won’t change.

View all plugins

Vercel

Auto-connect

Analyze, debug, and manage projects and deployments

By Vercel

Add Vercel in Claude (opens in new tab)

Context7

Up-to-date docs for LLMs and AI code editors

By Context7

Add Context7 in Claude (opens in new tab)

Stripe

Payment processing and financial infrastructure tools

By Stripe

Add Stripe in Claude (opens in new tab)

Microsoft Learn

Search trusted Microsoft docs to power your development

By Microsoft

Add Microsoft Learn in Claude (opens in new tab)

Exa

Auto-connect

Web Search + Code Docs Search

By Exa

Add Exa in Claude (opens in new tab)

Clinical Trials

Access ClinicalTrials.gov data

By Anthropic

Add Clinical Trials in Claude (opens in new tab)