AdWhispr Ads

Research any brand's live Facebook and TikTok ads, find your real competitors, and launch campaigns on Google, TikTok, and Meta from chat.

Add to Claude
(opens in new tab)

AdWhispr gives Claude competitor ad intelligence and campaign execution.

Research: ingest any brand's entire public ad library from Meta and TikTok. Find verified competitors actually running ads in your niche right now, search ads semantically by concept ("social proof", "founder story"), pull a brand's TikTok ads with the proven winners first, and get real Google Keyword Planner data for any topic.

Briefs: generate a full competitive brief on any brand longevity curve, top hooks, longest-running winners, format mix, and a positioning verdict, with a downloadable PDF.

Execution: connect your own Meta, Google, or TikTok ad account once via OAuth, then launch complete campaigns from chat, Google Search, Performance Max, TikTok video, and Meta single-image or carousel ads from your own creative library. Every campaign is created paused with a preview-and-confirm step, so nothing spends until you explicitly resume it. Read performance, adjust budgets, and pause or resume campaigns conversationally.

Free tier included, no API keys to manage. Try: "Who has the best ads in my niche?" or "Launch a Google Search campaign for my store at $20/day."

Tools

  • add_brand
  • add_product
  • clear_my_brand
  • clone_tiktok_ad
  • compare_brands
  • connect_ad_account
  • find_competitors
  • generate_brief
  • get_account_performance
  • get_brand_ads
  • get_brand_stats
  • get_my_brand
  • launch_campaign
  • launch_cloned_ad
  • launch_meta_ad
  • launch_pmax_campaign
  • launch_search_campaign
  • launch_tiktok_campaign
  • list_ad_accounts
  • list_campaigns
  • list_my_creatives
  • list_my_products
  • pause_campaign
  • remove_product

Only use plugins from developers you trust. Anthropic does not control which tools developers make available and cannot verify that they will work as intended or that they won’t change.

View all plugins

Canva

Auto-connect

Search, create, autofill, and export Canva designs

By Canva

Add Canva in Claude (opens in new tab)

Figma

Auto-connect

Generate diagrams and better code from Figma context

By Figma

Add Figma in Claude (opens in new tab)

vidIQ

Research and create for YouTube, Instagram & TikTok

By vidIQ

Add vidIQ in Claude (opens in new tab)

Schedule posts, analyze, and manage social media with AI

By Metricool

Add Metricool Social Media Management in Claude (opens in new tab)

Adobe

Design, combine, and edit with Adobe pro tools

By Adobe Inc.

Add Adobe in Claude (opens in new tab)

Windsor.ai

Instagram, Meta Ads, Google Ads, Google Analytics, Google Search Console, Google Business Profile, YouTube, TikTok, LinkedIn & 350+ sources. Report on them and manage ads and posts.

By Windsor.ai

Add Windsor.ai in Claude (opens in new tab)