AdWhispr Ads & Marketing Agent

Launch, manage and optimize your own ad accounts from chat, and research any brand's ads. Use when the user wants to see how their campaigns are doing, find wasted spend, pause or resume a campaign, change a budget or targeting, launch a new campaign, or asks who their competitors are and what ads are working. Connects the user's own Meta (Facebook and Instagram), Google, TikTok, X, ChatGPT Ads and LinkedIn accounts: real spend, clicks and conversions, keyword-level diagnostics on Google Search

Add to Claude
(opens in new tab)

What’s included

  • ads-managerManage and optimize the user's own ad accounts from chat: read what is spending and converting, find the leak, and make the one change that matters, with a preview before anything applies. Use when th…
  • agency-multi-accountRun several clients' ad accounts from one chat: see every connected account, review each client's performance in turn, and apply approved changes account by account without mixing them up. Use when th…
  • brand-vs-brandPut two brands' ad strategies side by side: ad volume, longevity, format mix, and the angles each leans on. Use when the user names two competitors, asks how two brands compare, or wants to size thems…
  • budget-reallocationMove ad budget from losers to winners with evidence and explicit approval. Use when the user asks where to shift budget, wants to scale what works, cut what does not, or change a campaign's daily budg…
  • campaign-reviewReview, manage and optimize the user's own ad campaigns: real performance numbers, then the budget, pause, resume and targeting changes that follow. Use when the user asks how their campaigns are doin…
  • chatgpt-adsLaunch and manage ChatGPT ads (OpenAI Ads) from chat: chat-card ads with context-hint targeting inside ChatGPT. Use when the user wants to advertise on ChatGPT, run OpenAI ads, or asks whether ads ins…
View all plugins

Small Business

Pre-built small business workflows to help you run and grow your business. Supports a majority of the tools you already use. You approve every step that touches money or customers. Install and then ask Claude to help you get onboarded.

Add Small Business in Claude (opens in new tab)

Schedule posts, analyze, and manage social media with AI

Add Metricool Social Media Management in Claude (opens in new tab)

Windsor.ai

Instagram, Meta Ads, Google Ads, Google Analytics, Google Search Console, Google Business Profile, YouTube, TikTok, LinkedIn & 350+ sources. Report on them and manage ads and posts.

Add Windsor.ai in Claude (opens in new tab)

Windsor.ai for Social Media

Analyze and post organic social content across Instagram, Facebook, TikTok, YouTube, LinkedIn, Threads and Google Business Profile. Reply to comments and reviews, update videos and listings.

Add Windsor.ai for Social Media in Claude (opens in new tab)

Stripe

Payment processing and financial infrastructure tools

Add Stripe in Claude (opens in new tab)

Analyze Instagram, Meta Ads (Facebook Ads), Google Ads, Google Analytics 4, YouTube, Search Console, TikTok, Google Business Profile and Facebook Pages in Claude, Cowork and Claude Code through Windsor.ai, along with LinkedIn, Shopify, Google Merchant Center, Amazon, Threads, Microsoft Ads, GoHighLevel, HubSpot, Salesforce, Stripe and the rest of Windsor.ai's 350+ sources, and make changes on many of them. Report on campaigns, keywords, search terms, quality score, impression share, ROAS and

Add Windsor.ai Ads and Marketing Data in Claude (opens in new tab)