AEO & AI Overview Optimizer - Automations.app

16 evidence-based AEO and Google AI Overview Agent Skills for diagnosing visibility, answer-first content, original proof, attribution, inclusion and preview controls, Search Console AI reporting, query groups, analytics and editorial experiments. Written guidance only; no built-in network client or telemetry.

Add to Claude
(opens in new tab)

What’s included

  • aio-aggregation-reconciliationReconcile mismatched Search Console generative AI chart, page, country, device and date totals with explicit canonical, aggregation, row-limit and date scope.
  • aio-answer-first-rewriteRewrite a limited supplied page section so readers can understand the direct answer, evidence, exceptions and next steps without sacrificing nuance or making AI-only ranking promises.
  • aio-attribution-verificationAudit whether a captured AI Overview or AI Mode statement is actually supported by linked evidence, preserving distinctions between citation, mention, omission and inaccurate attribution.
  • aio-diagnosis-triagePrioritize a specific AEO or Google AI Overview visibility problem as an eligibility, relevance, accuracy, measurement, or business-outcome investigation instead of guessing ranking fixes.
  • aio-inclusion-control-reviewMap a site's intended participation in Google Search generative AI features to property-level inclusion evidence, inheritance, risks and a reversible owner-reviewed decision.
  • aio-insights-query-opportunityPrioritize editorial opportunities using supplied Search Console Insights generative AI query groups, impression-share buckets and business relevance without inventing exact search volumes or internal…
View all plugins

Google Drive

Search, read, and upload files instantly

Add Google Drive in Claude (opens in new tab)

Microsoft 365

Access SharePoint, OneDrive, Outlook, and Teams directly in Claude

Add Microsoft 365 in Claude (opens in new tab)

Slack

Auto-connect

Send messages, create canvases, and fetch Slack data

Add Slack in Claude (opens in new tab)

Notion

Auto-connect

Connect your Notion workspace to search, update, and power workflows across tools

Add Notion in Claude (opens in new tab)

Atlassian

Auto-connect

Search, read and update Jira, Confluence, Bitbucket, Loom and other Atlassian apps with your existing Atlassian permissions.

Add Atlassian in Claude (opens in new tab)

Shopify

Build, manage, and analyze your Shopify store

Add Shopify in Claude (opens in new tab)