AEO Skills: AI Visibility Audit and Reports

AEO audit for your own website. See whether ChatGPT, Claude, Perplexity, Gemini and Google AI Overviews can reach and read your pages, whether they cite your site or name your brand, and what to improve for your readers. Includes a page audit, a robots.txt check for AI crawlers, a citation tracker, and daily and weekly AI visibility reports. For answer engine optimization (AEO), generative engine optimization (GEO) and AI SEO. It reports and advises: it does not write or publish content. No API

Add to Claude
(opens in new tab)
  • Developer tierVerified plugins come from developers whose identity Anthropic has verified. Learn more. Verified
  • Made by Atlan
  • Categories Marketing, APIs, Websites

What’s included

  • aeo-auditAudits one page of your own site: can AI search reach and read it, does it answer its question, and what to improve. Use when the user asks for an AEO, GEO or AI SEO audit, "how do I show up in AI ans…
  • ai-citation-trackerTracks whether ChatGPT, Claude, Perplexity, Gemini and AI Overviews cite your site or name your brand, and who they cite instead. Use when the user asks "are my pages cited in AI search" or "does Chat…
  • ai-crawler-checkChecks which AI crawlers, such as GPTBot, ClaudeBot and PerplexityBot, your robots.txt allows, and gives the lines to change. Use when the user asks if AI can see or crawl their pages, how to allow or…
  • ai-visibility-setupSets up AI visibility tracking: a watchlist of pages and questions, optional Search Console or GA4 data, reminders and a schedule. Use when the user wants to monitor AI search, add search data, schedu…
  • daily-ai-visibility-reportRechecks your watched pages for blocked AI crawlers, noindex tags and weak answers, says what changed and names one thing to improve. Use when the user asks for a daily AEO or AI visibility report, to…
  • weekly-ai-visibility-reportWeekly report on AI citations and brand mentions, competitors cited instead, and whether past fixes worked. Use when the user asks for a weekly AEO report, AI share of voice, to share a report, or "di…

  • PostToolUseRuns after a tool call
  • SessionEndRuns when a session ends
  • SessionStartRuns when a session starts
  • UserPromptExpansion
View all plugins

Shopify

Build, manage, and analyze your Shopify store

Add Shopify in Claude (opens in new tab)

HubSpot

Auto-connect

CRM context for every answer, insight, and action

Add HubSpot in Claude (opens in new tab)

Schedule posts, analyze, and manage social media with AI

Add Metricool Social Media Management in Claude (opens in new tab)

Firecrawl

Search and extract web data

Add Firecrawl in Claude (opens in new tab)

Playwright

Browser automation and end-to-end testing MCP server by Microsoft. Enables Claude to interact with web pages, take screenshots, fill forms, click elements, and perform automated browser testing workflows.

Add Playwright in Claude (opens in new tab)

Windsor.ai

Instagram, Meta Ads, Google Ads, Google Analytics, Google Search Console, Google Business Profile, YouTube, TikTok, LinkedIn & 350+ sources. Report on them and manage ads and posts.

Add Windsor.ai in Claude (opens in new tab)