Affinity

Search, update, and prep deals without switching tabs.

Add to Claude
(opens in new tab)

Bring your Affinity data into Claude to search contacts, companies, and deals; prep for meetings using your actual notes and interaction history; and update records as deals progress. Every email captured, every meeting logged, every relationship scored by your firm is now available directly in the conversation.

Tools

  • create_list_entry
  • create_note
  • create_reminder
  • get_company_info
  • get_company_list_entries
  • get_current_user
  • get_entities_attached_to_note
  • get_entity_field_values
  • get_entity_fields
  • get_list_entries
  • get_list_field_dropdown_options
  • get_list_fields
  • get_list_info
  • get_lists
  • get_meetings
  • get_meetings_for_entity
  • get_notes
  • get_notes_for_entity
  • get_person_info
  • get_person_list_entries
  • get_relationship_strengths
  • get_reminders
  • get_single_list_entry
  • get_transcript_fragments

Only use plugins from developers you trust. Anthropic does not control which tools developers make available and cannot verify that they will work as intended or that they won’t change.

View all plugins

Wispr Flow

Auto-connect

Your meetings, notes, and tasks from Wispr Flow — now native context for Claude.

By Wispr Flow

Add Wispr Flow in Claude (opens in new tab)

Google Calendar

Manage your schedule and coordinate meetings effortlessly

By Google

Add Google Calendar in Claude (opens in new tab)

Microsoft 365

Access SharePoint, OneDrive, Outlook, and Teams directly in Claude

By Anthropic

Add Microsoft 365 in Claude (opens in new tab)

Notion

Auto-connect

Connect your Notion workspace to search, update, and power workflows across tools

By Notion

Add Notion in Claude (opens in new tab)

Shopify

Build, manage, and analyze your Shopify store

By Shopify

Add Shopify in Claude (opens in new tab)

HubSpot

Auto-connect

CRM context for every answer, insight, and action

By HubSpot

Add HubSpot in Claude (opens in new tab)