Affinity

Spend more time on your craft by automating repetitive tasks with Claude and Affinity

Add to Claude
(opens in new tab)

The Affinity MCP server saves you time by automating repetitive tasks, or creating entirely new Affinity tools and workflows, that can be saved and reused when you need them.

Key capabilities:

- Automate repetitive tasks like naming layers or batch image edits

- Build new tools and workflows with custom dialogs directly in Affinity

- Save your favourite workflows as reusable scripts in Affinity's Scripting panel

Setup:

The Affinity MCP server runs locally on your device. It's only active when both Claude desktop and Affinity are running. You'll need to stay up to date with the latest version of the Affinity desktop app.

To enable the Affinity MCP server:

- Open Affinity by Canva

- Go to Settings, where you will find the MCP Server configuration options

The Affinity MCP server handles authentication through the Affinity by Canva desktop app, managed by Canva when you’re logged into the desktop app.

Tools

  • execute_script
  • render_spread
  • render_selection
  • list_sdk_documentation
  • read_sdk_documentation_topic
  • search_sdk_hints
  • list_library_scripts
  • read_library_script
  • save_script_to_library
  • add_sdk_hint
  • report_sdk_issue

Only use plugins from developers you trust. Anthropic does not control which tools developers make available and cannot verify that they will work as intended or that they won’t change.

View all plugins

Google Drive

Search, read, and upload files instantly

By Google

Add Google Drive in Claude (opens in new tab)

Gmail

Draft replies, summarize threads, & search your inbox

By Google

Add Gmail in Claude (opens in new tab)

Google Calendar

Manage your schedule and coordinate meetings effortlessly

By Google

Add Google Calendar in Claude (opens in new tab)

Microsoft 365

Access SharePoint, OneDrive, Outlook, and Teams directly in Claude

By Anthropic

Add Microsoft 365 in Claude (opens in new tab)

Canva

Auto-connect

Search, create, autofill, and export Canva designs

By Canva

Add Canva in Claude (opens in new tab)

Slack

Auto-connect

Send messages, create canvases, and fetch Slack data

By Slack

Add Slack in Claude (opens in new tab)