AfterShip Post-Purchase

Track shipments and returns with AfterShip context

Add to Claude
(opens in new tab)

AfterShip Post-Purchase for Claude makes shipment and returns operations as easy as having a conversation. Connect your AfterShip data and simply chat to search shipments, review delivery status and tracking timelines, spot exceptions, lookup specific orders, or review return and RMA details including refund progress, shipping status, returned items, and outcomes. Then act on what you find: with your confirmation, Claude can correct shipment records, retrack stalled parcels, mark a final delivery status, and move returns through approval, receiving, and resolution — always scoped to your organization and your own AfterShip role.

Tools

  • add_return_allowlist
  • add_return_blocklist
  • add_return_comment
  • approve_return
  • get_field_options
  • get_return
  • get_return_workflow
  • get_shipment
  • list_return_allowlist
  • list_return_blocklist
  • list_return_workflow
  • list_returns
  • list_shipments
  • list_tracking_filter_options
  • mark_shipment_status
  • receive_return_items
  • reject_return
  • remove_return_allowlist
  • remove_return_blocklist
  • resolve_return
  • retrack_shipment
  • update_shipment

Only use plugins from developers you trust. Anthropic does not control which tools developers make available and cannot verify that they will work as intended or that they won’t change.

View all plugins

Shopify

Build, manage, and analyze your Shopify store

By Shopify

Add Shopify in Claude (opens in new tab)

Shippo

Multi-carrier shipping, from a single package to high volume: compare live rates across USPS, UPS, FedEx, DHL, and 40+ carriers, then buy labels, validate addresses, and track packages.

By Shippo

Add Shippo in Claude (opens in new tab)

ShipBob

Your orders, inventory, and shipments from any prompt

By ShipBob

Add ShipBob in Claude (opens in new tab)

Zillow

Search homes, rentals, neighborhoods, and affordability

By Zillow Inc.

Add Zillow in Claude (opens in new tab)

Merch Maker

Turn an idea into merch

By Merch Maker

Add Merch Maker in Claude (opens in new tab)

Squarespace

Find a domain name for your next idea, and run your Squarespace store's orders, products and customers, all from Claude.

By Squarespace

Add Squarespace in Claude (opens in new tab)