Agent SDK Dev

Claude Agent SDK Development Plugin

  • Install in
  • Plugin sourceView source
  • Installs66,631

A comprehensive development kit for building Claude Agent SDK applications in TypeScript and Python. This plugin streamlines the entire lifecycle of Agent SDK development, from initial project scaffolding to verification against best practices.

Key features include an interactive project creation command that guides you through setup, automatically installs the latest SDK version, configures environment files, and creates working examples tailored to your use case. The plugin also includes verification agents that thoroughly check your application for correct SDK usage patterns, type safety, security practices, and documentation completeness.

How to use: Run /new-sdk-app to create a new Agent SDK project with interactive prompts for language choice (TypeScript/Python), project name, agent type, and starting point. After development, ask Claude to "Verify my Agent SDK application" to run comprehensive checks and receive a detailed report with recommendations.

The verification agents check SDK installation, environment setup, correct usage patterns, type safety (TypeScript), import structures, error handling, and documentation — providing an overall status of PASS, PASS WITH WARNINGS, or FAIL along with specific recommendations referencing official SDK documentation.

Other plugins

Frontend Design

Frontend design skill for UI/UX implementation

Superpowers

Core skills library for Claude Code: TDD, debugging, collaboration patterns, and proven techniques

Code Review

Automated code review for pull requests using multiple specialized agents with confidence-based scoring

Context7

Upstash Context7 MCP server for up-to-date documentation lookup. Connects to Context7's hosted remote MCP server (https://mcp.context7.com/mcp) — no local Node.js or npx required — to pull version-specific documentation and code examples directly from source repositories into your LLM context. Authenticate with Context7 when prompted.

Code Simplifier

Agent that simplifies and refines code for clarity, consistency, and maintainability while preserving functionality

Playwright

Browser automation and end-to-end testing MCP server by Microsoft. Enables Claude to interact with web pages, take screenshots, fill forms, click elements, and perform automated browser testing workflows.