Agentforce ADLC

Agentforce Agent Development Life Cycle — author, discover, scaffold, deploy, test, secure, and optimize .agent files

Add to Claude
(opens in new tab)

Agentforce Agent Development Life Cycle — author, discover, scaffold, deploy, test, and optimize .agent files

What’s included

  • agentforce-architecture-analyzeDeclared architecture snapshot for one Agentforce agent: planner, topics, actions, flows, Apex, prompt templates, and NGA plugins. Renders a human-readable architecture document and Mermaid invocation…
  • agentforce-bot-upgradeUse this skill to Upgrade Einstein Bots into Agentforce agents end-to-end in a single pass, orchestrating per-bot Agent Spec generation, planner reconciliation across bots, agentforce-generate authori…
  • agentforce-d360-analyzeData Cloud 360° view of a single Agentforce session. TRIGGER when user asks to trace, inspect, summarize, or describe a specific Agentforce session by session id (Agent Session UUID `019d…` or Messagi…
  • agentforce-generateBuild, modify, audit, repair, optimize, debug, and deploy agents with Agentforce Agent Script. TRIGGER when: user creates, reviews, or changes .agent files or aiAuthoringBundle metadata; asks to fix A…
  • agentforce-observeAnalyze production Agentforce agent behavior using session traces and Data Cloud, and manage Agent Health Monitoring (AHM) alerts. TRIGGER when: user queries STDM session data or Data Cloud trace reco…
  • agentforce-persona-generateUse to design an AI agent persona — identity, voice, tone, behavioral style, guardrails — and encode it into Agent Script (.agent files) or Agentforce Builder field values. Runs four sequenced phases…
  • agentforce-testWrite, run, and analyze structured test suites for Agentforce agents — functional AND security. TRIGGER when: user writes or modifies test spec YAML (AiEvaluationDefinition); runs sf agent test create…

  • adlc-authorWrites Agentforce Agent Script (.agent) files from requirements
  • adlc-engineerPlatform engineer — scaffolds Flow/Apex metadata and deploys agent bundles
  • adlc-orchestratorPlan-mode orchestrator for the Agent Development Life Cycle
  • adlc-qaTests Agentforce agents and optimizes based on session trace analysis

  • PostToolUseRuns after a tool call
  • PreToolUseRuns before a tool call
View all plugins

Superpowers

Core skills library for Claude Code: TDD, debugging, collaboration patterns, and proven techniques

Add Superpowers in Claude (opens in new tab)

Supabase

Auto-connect

Manage databases, authentication, and storage

Add Supabase in Claude (opens in new tab)

Vercel

Auto-connect

Analyze, debug, and manage projects and deployments

Add Vercel in Claude (opens in new tab)

Playwright

Browser automation and end-to-end testing MCP server by Microsoft. Enables Claude to interact with web pages, take screenshots, fill forms, click elements, and perform automated browser testing workflows.

Add Playwright in Claude (opens in new tab)

Cloudflare

Build websites and applications, and manage your Cloudflare account

Add Cloudflare in Claude (opens in new tab)

Datadog

Auto-connect

Debug and resolve issues using Datadog telemetry

Add Datadog in Claude (opens in new tab)