AgentMail

Give your agent its own email address, separate from your mailbox. Create inboxes, send and receive email, automate email workflows, and create accounts with AgentID.

Add to Claude
(opens in new tab)

What’s included

  • agent-email-patternsArchitecture patterns for AI agents that communicate over email -- why agents need dedicated inboxes rather than human email accounts, infrastructure/provider tradeoffs, one-inbox-per-agent, two-way c…
  • agentidCreate accounts for an agent at third-party services with AgentID, using an AgentMail inbox as the agent's identity, and see where each inbox already has an account. Use for ANY request like "create a…
  • agentmailBuild with the AgentMail TypeScript or Python SDK for inbox, message, thread, draft, attachment, domain, allow/block list, pod, webhook, and WebSocket workflows, including programmatic agent sign-up,…
  • agentmail-cliOperate AgentMail from a shell with the official CLI. Use when the user wants commands for listing or creating inboxes, reading or searching mail, sending or replying, managing drafts, or scripting JS…
  • agentmail-mcpConfigure or troubleshoot the hosted AgentMail MCP server for Codex, Claude Code, Cursor, Claude.ai, ChatGPT, or another Streamable HTTP MCP client. Use for installation, OAuth, API-key headers, conne…
  • agentmail-toolkitAdd AgentMail tools to agent frameworks with the TypeScript or Python AgentMail Toolkit. Use for Vercel AI SDK, LangChain, OpenAI Agents SDK, LiveKit Agents, or MCP adapters; do not use for direct mai…
View all plugins

Gmail

Draft replies, summarize threads, & search your inbox

Add Gmail in Claude (opens in new tab)

Microsoft 365

Access SharePoint, OneDrive, Outlook, and Teams directly in Claude

Add Microsoft 365 in Claude (opens in new tab)

Slack

Auto-connect

Send messages, create canvases, and fetch Slack data

Add Slack in Claude (opens in new tab)

Superpowers

Core skills library for Claude Code: TDD, debugging, collaboration patterns, and proven techniques

Add Superpowers in Claude (opens in new tab)

ElevenLabs

Manage your ElevenAgents voice agents in your chat

Add ElevenLabs in Claude (opens in new tab)

ClickUp

Auto-connect

Project management & collaboration for teams & agents

Add ClickUp in Claude (opens in new tab)