AgentMail

Email inboxes for AI agents

Add to Claude
(opens in new tab)

AgentMail gives AI agents their own email inboxes. Through this connector, an agent (or you, in Claude) can spin up a dedicated inbox on the fly, then send, receive, reply to, and forward email, with full thread context, drafts, and attachments, entirely through tool calls.

Unlike traditional email APIs built for one-way notifications, AgentMail is built for two-way conversations: an agent can read an incoming thread, understand it, and respond in context, just like a person would. This makes email a first-class communication and identity channel for agents, letting them sign up for services, coordinate with people, and talk to other agents.

Key capabilities exposed over MCP:

• Inboxes: create, list, get, update, and delete agent inboxes

• Messages: send, reply, forward, list, and update

• Threads: list, read, label, and delete full conversation threads

• Search: full-text search across threads and messages

• Drafts: create, list, read, update, send (with scheduling), and delete

• Attachments: retrieve attachments by ID, with text extraction for PDF/DOCX

Connect in seconds via OAuth using your AgentMail console identity. No API key required in Claude. Sign up free at console.agentmail.to.

Tools

  • auth_me
  • create_draft
  • create_inbox
  • delete_draft
  • delete_inbox
  • delete_thread
  • forward_message
  • get_attachment
  • get_draft
  • get_inbox
  • get_thread
  • list_drafts
  • list_inboxes
  • list_messages
  • list_threads
  • reply_to_message
  • search_messages
  • search_threads
  • send_draft
  • send_message
  • update_draft
  • update_inbox
  • update_message
  • update_thread

Only use plugins from developers you trust. Anthropic does not control which tools developers make available and cannot verify that they will work as intended or that they won’t change.

View all plugins

Microsoft 365

Access SharePoint, OneDrive, Outlook, and Teams directly in Claude

By Anthropic

Add Microsoft 365 in Claude (opens in new tab)

Slack

Auto-connect

Send messages, create canvases, and fetch Slack data

By Slack

Add Slack in Claude (opens in new tab)

ClickUp

Auto-connect

Project management & collaboration for teams & agents

By ClickUp

Add ClickUp in Claude (opens in new tab)

Small Business

Pre-built small business workflows to help you run and grow your business. Supports a majority of the tools you already use. You approve every step that touches money or customers. Install and then ask Claude to help you get onboarded.

Skills · anthropics/knowledge-work-plugins

Add Small Business in Claude (opens in new tab)

Google Drive

Search, read, and upload files instantly

By Google

Add Google Drive in Claude (opens in new tab)

Gmail

Draft replies, summarize threads, & search your inbox

By Google

Add Gmail in Claude (opens in new tab)