AgentPhone

Phone numbers for AI Agents

Add to Claude
(opens in new tab)

AgentPhone gives AI agents their own phone line. Through this connector, an agent (or you, in Claude) can buy a dedicated US or Canada number on the fly, then send, receive, and reply to messages, and place voice calls, all through tool calls with full conversation context.

Unlike traditional telephony APIs built for one-way alerts and OTP codes, AgentPhone is built for two-way conversation: an agent can read an incoming text thread or handle a live call, understand it, and respond in context, just like a person would. This makes voice and messaging a first-class communication and identity channel for agents, letting them reach customers, coordinate with people, and run calls end to end.

Key capabilities exposed over MCP:

• Phone numbers: buy, list, attach, and manage US and Canada numbers

• Messaging: send and receive with threads, replies, media, and group chats

• Calls: place calls with a built-in AI that holds the conversation, or drive them with your own webhook, plus full transcripts

• Agents: create agents with their own number, voice, greeting, and behavior

• Contacts and usage: manage an address book and track message, call, and number usage

Connect in seconds via OAuth using your AgentPhone account. No API key required in Claude. Sign up free at agentphone.ai.

Tools

  • account_overview
  • attach_number
  • buy_number
  • create_agent
  • delete_agent
  • delete_webhook
  • detach_number
  • get_agent
  • get_call
  • get_conversation
  • get_messages
  • get_usage
  • get_webhook
  • list_agents
  • list_calls
  • list_contacts
  • list_conversations
  • list_numbers
  • list_voices
  • list_webhook_deliveries
  • make_call
  • make_conversation_call
  • manage_contact
  • send_message

Only use plugins from developers you trust. Anthropic does not control which tools developers make available and cannot verify that they will work as intended or that they won’t change.

View all plugins

Atlassian

Auto-connect

Search, read and update Jira, Confluence, Bitbucket, Loom and other Atlassian apps with your existing Atlassian permissions.

By Atlassian

Add Atlassian in Claude (opens in new tab)

HubSpot

Auto-connect

CRM context for every answer, insight, and action

By HubSpot

Add HubSpot in Claude (opens in new tab)

Linear

Auto-connect

Manage issues, projects & team workflows in Linear

By Linear (Linear Orbit, Inc.)

Add Linear in Claude (opens in new tab)

ClickUp

Auto-connect

Project management & collaboration for teams & agents

By ClickUp

Add ClickUp in Claude (opens in new tab)

Wispr Flow

Auto-connect

Your meetings, notes, and tasks from Wispr Flow — now native context for Claude.

By Wispr Flow

Add Wispr Flow in Claude (opens in new tab)

Gmail

Draft replies, summarize threads, & search your inbox

By Google

Add Gmail in Claude (opens in new tab)