Agility CMS

Find, write, publish and model content in Agility CMS, build pages, and wire up front ends, using the official Agility CMS MCP server and your own Agility account permissions.

Add to Claude
(opens in new tab)

What’s included

  • brand-voiceWrite or review copy so it matches an organization's brand voice and guidelines - website copy, articles, headlines, calls to action, meta descriptions, emails and social posts. Use when the user asks…
  • build-frontendBuild or fix a website front end that reads content from Agility CMS - fetching content and pages, rendering components, linked lists, images and rich text, caching and revalidation on publish, previe…
  • build-pagesExplore and change the page structure of an Agility CMS site. Use when the user wants to see the page tree or sitemap, read a page, create a page or folder, add components (modules) to a page, change…
  • content-modelingExplain, design or change the structure of an Agility CMS instance - content models, component models, page models, fields and containers. Use when a developer or architect asks how content is structu…
  • edit-contentFind, create, update or translate content items in Agility CMS (blog posts, articles, products, authors, any list content). Use when the user wants to draft new content, change existing content, fill…
  • get-startedUse when the user is new to Agility CMS in this chat, asks to get started or set up, or right after the Agility CMS plugin is connected. Confirms the connected account, helps the user pick an instance…
View all plugins

Playwright

Browser automation and end-to-end testing MCP server by Microsoft. Enables Claude to interact with web pages, take screenshots, fill forms, click elements, and perform automated browser testing workflows.

Add Playwright in Claude (opens in new tab)

Atlassian

Auto-connect

Search, read and update Jira, Confluence, Bitbucket, Loom and other Atlassian apps with your existing Atlassian permissions.

Add Atlassian in Claude (opens in new tab)

Superpowers

Core skills library for Claude Code: TDD, debugging, collaboration patterns, and proven techniques

Add Superpowers in Claude (opens in new tab)

Supabase

Auto-connect

Manage databases, authentication, and storage

Add Supabase in Claude (opens in new tab)

Linear

Auto-connect

Manage issues, projects & team workflows in Linear

Add Linear in Claude (opens in new tab)

Cloudflare

Build websites and applications, and manage your Cloudflare account

Add Cloudflare in Claude (opens in new tab)