Agility CMS

AI pipelines for developers and marketers. Model content, author pages, publish updates, and manage media across multiple Agility CMS instances through natural language.

Add to Claude
(opens in new tab)

Agility CMS is a headless content management system built for teams that want marketers in control and developers unblocked. This MCP server gives AI assistants authenticated access to your Agility instances so you can model content, author pages, publish updates, and manage media through natural language instead of clicking through admin screens.

27 tools cover the full authoring and publishing workflow. Discover instances, locales, containers, and sitemaps. Inspect or change content models, component models, and page templates. Retrieve, create, update, publish, or delete content items across multiple locales. Compose pages from zones and modules. Upload, browse, and remove media. Move items and pages through approval.

Works across multiple Agility instances under one account, so agencies and enterprises with several brands can switch contexts in a single conversation. Authentication is OAuth 2.0 against your existing Agility account, and the MCP server inherits the permissions you already have. Read-only users stay read-only. The server can't escalate access beyond what your account already grants.

Destructive actions are gated. Publish and unpublish ask for explicit confirmation.

Deletes require typing DELETE. On clients that support MCP elicitation, those prompts render in your own UI so the AI assistant can't satisfy them on its own.

Use it to scaffold content models from a spec, compose landing pages from a brief, audit cross-locale content, generate TypeScript types from your schema, migrate spreadsheets into product catalogs, or build a Next.js site with its content models in a single conversation.

Tools

  • delete_content_item
  • delete_media
  • delete_page
  • get_available_instances
  • get_component_model_details
  • get_component_models
  • get_containers
  • get_content_item
  • get_content_items
  • get_content_model_details
  • get_content_models
  • get_current_user
  • get_locales
  • get_page
  • get_page_models
  • get_sitemap
  • get_sitemaps
  • initialize_media_upload
  • list_media
  • manage_content_workflow
  • manage_page_workflow
  • reorder_page_modules
  • save_component_model
  • save_container

Only use plugins from developers you trust. Anthropic does not control which tools developers make available and cannot verify that they will work as intended or that they won’t change.

View all plugins

Canva

Auto-connect

Search, create, autofill, and export Canva designs

By Canva

Add Canva in Claude (opens in new tab)

Figma

Auto-connect

Generate diagrams and better code from Figma context

By Figma

Add Figma in Claude (opens in new tab)

Shopify

Build, manage, and analyze your Shopify store

By Shopify

Add Shopify in Claude (opens in new tab)

Frontend Design

Frontend design skill for UI/UX implementation

Skills · anthropics/claude-plugins-official

Add Frontend Design in Claude (opens in new tab)

vidIQ

Research and create for YouTube, Instagram & TikTok

By vidIQ

Add vidIQ in Claude (opens in new tab)

HubSpot

Auto-connect

CRM context for every answer, insight, and action

By HubSpot

Add HubSpot in Claude (opens in new tab)