agri-mcp.tcit.cl

Manage farm operations in AGRI: labor tasks, harvest, irrigation, inventory, purchasing and cost reports.

Add to Claude
(opens in new tab)

AGRI is a cloud farm-management platform used by agricultural operations across Latin America to centralize costs, labor tasks (faenas), harvest, irrigation, warehouse and payroll in one place.

This connector lets Claude work directly inside your AGRI environment. Ask it to review and create labor and machinery tasks, confirm daily crew work, register harvest tags and irrigation records, check stock and adjust inventory, issue goods receipts and consumption slips, raise and authorize purchase orders and invoices, and maintain catalogs (employees, products, providers, paddocks, warehouses, cost centers, task types). It also runs AGRI's operational reports — salary, product consumption, phytosanitary, cash flow, paddock performance and cost per kilo — so you can ask questions like "what did this paddock cost per kilo this season?" and get an answer from live data instead of an export.

Requires an AGRI account. Actions run with the permissions of the connected user and are scoped to that user's tenant; read tools are marked read-only and delete tools are marked destructive so Claude asks before making irreversible changes.

Tools

  • agri_adjust_inventory
  • agri_authorize_purchase_order
  • agri_confirm_tasks
  • agri_create_application_orders
  • agri_create_budgets
  • agri_create_cost_centers
  • agri_create_employees
  • agri_create_goods_issues
  • agri_create_goods_receipts
  • agri_create_harvest_tags
  • agri_create_invoices
  • agri_create_machine_tasks
  • agri_create_paddocks
  • agri_create_products
  • agri_create_providers
  • agri_create_purchase_orders
  • agri_create_task_types
  • agri_create_tasks
  • agri_create_warehouses
  • agri_create_watering_control
  • agri_delete_application_orders
  • agri_delete_goods_issues
  • agri_delete_goods_receipts
  • agri_delete_harvest_tags

Only use plugins from developers you trust. Anthropic does not control which tools developers make available and cannot verify that they will work as intended or that they won’t change.

View all plugins

Notion

Auto-connect

Connect your Notion workspace to search, update, and power workflows across tools

Add Notion in Claude (opens in new tab)

Small Business

Pre-built small business workflows to help you run and grow your business. Supports a majority of the tools you already use. You approve every step that touches money or customers. Install and then ask Claude to help you get onboarded.

Add Small Business in Claude (opens in new tab)

Wispr Flow

Auto-connect

Your meetings, notes, and tasks from Wispr Flow — now native context for Claude.

Add Wispr Flow in Claude (opens in new tab)

Atlassian

Auto-connect

Search, read and update Jira, Confluence, Bitbucket, Loom and other Atlassian apps with your existing Atlassian permissions.

Add Atlassian in Claude (opens in new tab)

Supabase

Auto-connect

Manage databases, authentication, and storage

Add Supabase in Claude (opens in new tab)

HubSpot

Auto-connect

CRM context for every answer, insight, and action

Add HubSpot in Claude (opens in new tab)