Ahrefs

SEO & AI search analytics

Add to Claude
(opens in new tab)

Research keywords, analyze backlinks, track rankings, and monitor brand visibility across traditional search and AI platforms. Discover keyword opportunities, compare competitor performance, audit link profiles, and measure share of voice in LLM responses. Claude combines multiple Ahrefs analyses in a single conversation — asking clarifying questions, cross-referencing data points, and turning complex SEO metrics into actionable insights.

Tools

  • batch-analysis
  • brand-radar-ai-responses
  • brand-radar-cited-domains
  • brand-radar-cited-pages
  • brand-radar-impressions-history
  • brand-radar-impressions-overview
  • brand-radar-mentions-history
  • brand-radar-mentions-overview
  • brand-radar-sov-history
  • brand-radar-sov-overview
  • doc
  • keywords-explorer-matching-terms
  • keywords-explorer-overview
  • keywords-explorer-related-terms
  • keywords-explorer-search-suggestions
  • keywords-explorer-volume-by-country
  • keywords-explorer-volume-history
  • management-keyword-list-keywords
  • management-locations
  • management-project-competitors
  • management-project-keywords
  • management-projects
  • public-crawler-ip-ranges
  • public-crawler-ips

Only use plugins from developers you trust. Anthropic does not control which tools developers make available and cannot verify that they will work as intended or that they won’t change.

View all plugins

Shopify

Build, manage, and analyze your Shopify store

By Shopify

Add Shopify in Claude (opens in new tab)

HubSpot

Auto-connect

CRM context for every answer, insight, and action

By HubSpot

Add HubSpot in Claude (opens in new tab)

Firecrawl

Search and extract web data

By Firecrawl

Add Firecrawl in Claude (opens in new tab)

Schedule posts, analyze, and manage social media with AI

By Metricool

Add Metricool Social Media Management in Claude (opens in new tab)

Windsor.ai

Instagram, Meta Ads, Google Ads, Google Analytics, Google Search Console, Google Business Profile, YouTube, TikTok, LinkedIn & 350+ sources. Report on them and manage ads and posts.

By Windsor.ai

Add Windsor.ai in Claude (opens in new tab)

Netlify

Create, deploy, manage, and secure websites on Netlify.

By Netlify

Add Netlify in Claude (opens in new tab)