Ahrefs Skills - Automations.app

Twelve read-only Agent Skills for Ahrefs SEO research, Site Explorer, Keywords Explorer, Site Audit, Rank Tracker, backlink analysis, content gaps, and reporting.

Add to Claude
(opens in new tab)

What’s included

  • ahrefs-api-readinessPlan read-only Ahrefs API use with permissions, endpoint entitlements, usage units and licensing.
  • ahrefs-backlink-auditAudit Ahrefs backlinks and referring domains for relevance, recent changes, and source quality.
  • ahrefs-broken-link-reclamationUse Ahrefs broken backlink data to propose a small list of URL restorations or equivalent redirects.
  • ahrefs-content-gapPrioritize Ahrefs Content Gap opportunities by competitor relevance, SERP evidence, and business fit.
  • ahrefs-internal-linksReview Ahrefs Site Audit Link Opportunities using relevance and canonical destination checks.
  • ahrefs-keyword-researchFind Ahrefs keyword clusters by intent, country, volume, Traffic Potential, and SERP fit.
View all plugins

Shopify

Build, manage, and analyze your Shopify store

Add Shopify in Claude (opens in new tab)

Vercel

Auto-connect

Analyze, debug, and manage projects and deployments

Add Vercel in Claude (opens in new tab)

HubSpot

Auto-connect

CRM context for every answer, insight, and action

Add HubSpot in Claude (opens in new tab)

Firecrawl

Search and extract web data

Add Firecrawl in Claude (opens in new tab)

Schedule posts, analyze, and manage social media with AI

Add Metricool Social Media Management in Claude (opens in new tab)

Context7

Up-to-date docs for LLMs and AI code editors

Add Context7 in Claude (opens in new tab)