AI Adoption

AI Adoption, two skills for working with your Claude history. token-doctor diagnoses where your Claude Code + Cowork spend goes (length distribution, marathon share, sub-agent fan-out, model mix, cache rebuilds, per-project health), writes a doctor-style terminal report, and optionally fans out parallel Haiku subagents over your top sessions for habit-level recommendations. task-profile mines those same sessions into a structured task profile: what you do with AI, how often, how successfully

Other plugins

Frontend Design

Frontend design skill for UI/UX implementation

Superpowers

Core skills library for Claude Code: TDD, debugging, collaboration patterns, and proven techniques

Code Review

Automated code review for pull requests using multiple specialized agents with confidence-based scoring

Context7

Upstash Context7 MCP server for up-to-date documentation lookup. Connects to Context7's hosted remote MCP server (https://mcp.context7.com/mcp) — no local Node.js or npx required — to pull version-specific documentation and code examples directly from source repositories into your LLM context. Authenticate with Context7 when prompted.

Code Simplifier

Agent that simplifies and refines code for clarity, consistency, and maintainability while preserving functionality

Playwright

Browser automation and end-to-end testing MCP server by Microsoft. Enables Claude to interact with web pages, take screenshots, fill forms, click elements, and perform automated browser testing workflows.