AI Agents for GoHighLevel

See what your GoHighLevel chat, phone and studio AI agents do, write clear instructions for them, set hours, follow-ups and actions, check their real answers, and switch one on only after your yes. You get all MakeBox tools for GoHighLevel, not only AI agents: more than 700 actions for contacts, conversations, calendars, deals, workflows, invoices, emails, social posts and more. One MakeBox plan covers all the tools and all MakeBox plugins for GoHighLevel.

Add to Claude
(opens in new tab)

What’s included

  • Makebox GhlConnects to mcp.makebox.ai

  • create-ai-agentCreate a new AI agent in GoHighLevel (Conversation AI bot for SMS, web chat, WhatsApp, Instagram, Facebook or email, Voice AI phone agent, or an Agent Studio agent), always switched off or in suggesti…
  • more-gohighlevel-toolsRead or change any other part of GoHighLevel than AI agents, and show everything MakeBox can do there. Use when no other installed skill fits, always before the first tool call, also for a short compl…
  • review-agent-answersCheck how a GoHighLevel AI agent really answers customers, find wrong, invented or unhelpful answers and their cause, or test an agent with sample questions before launch. Use when someone asks is the…
  • set-agent-actionsGive a GoHighLevel AI agent an action, such as booking appointments, handing over to a person, transferring a call, starting a workflow, sending a text or automatic follow-ups, or change one it has. U…
  • set-agent-hoursSet when a GoHighLevel AI agent may answer or follow up, such as working hours, days off, the message outside hours, pauses after a person writes, and the time zone. Use when someone says the bot shou…
  • show-ai-agentsList the GoHighLevel AI agents (Conversation AI chat and SMS bots, Voice AI phone agents, Agent Studio agents) and explain in plain words what each one does and whether it answers customers now. Use w…
  • switch-agent-modeSwitch a GoHighLevel AI agent on or off, or to suggestion mode, after a check that it is ready to talk to customers. Use when someone says turn on, activate, launch, go live, publish, pause, stop or t…
  • write-agent-instructionsWrite, improve or change the instructions (prompt) of an AI chat bot, SMS bot, phone agent or AI receptionist for a business. Use when someone asks to write a prompt or instructions for a bot, make a…
View all plugins

HubSpot

Auto-connect

CRM context for every answer, insight, and action

Add HubSpot in Claude (opens in new tab)

monday.com

Auto-connect

monday.com project management & CRM for projects, tasks, portfolios, boards, workflows, milestones, dependencies, forms, dashboards, cross-project portfolio status, and critical paths.

Add monday.com in Claude (opens in new tab)

Small Business

Pre-built small business workflows to help you run and grow your business. Supports a majority of the tools you already use. You approve every step that touches money or customers. Install and then ask Claude to help you get onboarded.

Add Small Business in Claude (opens in new tab)

ClickUp

Auto-connect

Project management & collaboration for teams & agents

Add ClickUp in Claude (opens in new tab)

Gmail

Draft replies, summarize threads, & search your inbox

Add Gmail in Claude (opens in new tab)

Microsoft 365

Access SharePoint, OneDrive, Outlook, and Teams directly in Claude

Add Microsoft 365 in Claude (opens in new tab)