AI CRM by MakeBox

Work with an authorized CRM location through MakeBox MCP.

Add to Claude
(opens in new tab)

What’s included

  • Makebox CrmConnects to mcp.makebox.ai

  • ai-crm-overviewWork with the authorized AI CRM by MakeBox location; identify the current account, find CRM tools, and follow the user's permissions.
  • ai-crm-setupGuide a user through connecting an existing compatible CRM location to MakeBox MCP or finding a separately sold MakeBox CRM plan.
  • ai-crm-teamExplain how an owner adds a colleague, allocates a paid seat, and assigns module permissions in the MakeBox MCP workspace.
  • makebox-crm-ai-agentsExplain the availability of AI agents and knowledge-base operations in the AI CRM by MakeBox Claude directory profile.
  • makebox-crm-apiChoose a tool available in the current MakeBox CRM connection and explain unsupported operations.
  • makebox-crm-calendar-salesReview MakeBox CRM calendars, appointments, sales opportunities and pipelines in an authorized location.

  • ai-crm-operatorAssist with contacts, conversations, scheduling, opportunities and supported workflows in an authorized MakeBox CRM location.
View all plugins

HubSpot

Auto-connect

CRM context for every answer, insight, and action

Add HubSpot in Claude (opens in new tab)

Small Business

Pre-built small business workflows to help you run and grow your business. Supports a majority of the tools you already use. You approve every step that touches money or customers. Install and then ask Claude to help you get onboarded.

Add Small Business in Claude (opens in new tab)

Microsoft 365

Access SharePoint, OneDrive, Outlook, and Teams directly in Claude

Add Microsoft 365 in Claude (opens in new tab)

ClickUp

Auto-connect

Project management & collaboration for teams & agents

Add ClickUp in Claude (opens in new tab)

monday.com

Auto-connect

monday.com project management & CRM for projects, tasks, portfolios, boards, workflows, milestones, dependencies, forms, dashboards, cross-project portfolio status, and critical paths.

Add monday.com in Claude (opens in new tab)

Wispr Flow

Auto-connect

Your meetings, notes, and tasks from Wispr Flow — now native context for Claude.

Add Wispr Flow in Claude (opens in new tab)