AI-Firstify

AI-first project auditor and re-engineer based on the 9 design principles and 7 design patterns from the TechWolf AI-First Bootcamp

  • Install in
  • Plugin source View source
  • Installs 1,604

AI-first project auditor and re-engineer based on the 9 design principles and 7 design patterns from the TechWolf AI-First Bootcamp

Other plugins

Frontend Design

Frontend design skill for UI/UX implementation

Superpowers

Core skills library for Claude Code: TDD, debugging, collaboration patterns, and proven techniques

Code Review

Automated code review for pull requests using multiple specialized agents with confidence-based scoring

Context7

Upstash Context7 MCP server for up-to-date documentation lookup. Connects to Context7's hosted remote MCP server (https://mcp.context7.com/mcp) — no local Node.js or npx required — to pull version-specific documentation and code examples directly from source repositories into your LLM context. Authenticate with Context7 when prompted.

Code Simplifier

Agent that simplifies and refines code for clarity, consistency, and maintainability while preserving functionality

Playwright

Browser automation and end-to-end testing MCP server by Microsoft. Enables Claude to interact with web pages, take screenshots, fill forms, click elements, and perform automated browser testing workflows.