AI Governance Legal

Triages proposed AI use cases against your registry, runs impact assessments across the regimes in scope, reviews vendor AI terms for training-on-data and liability gaps, and keeps your AI policy current with practice.

Add to Claude
(opens in new tab)

What’s included

  • ai-inventoryEU AI Act per-system inventory — track each AI system's role (provider, deployer, importer, distributor, authorized representative, product manufacturer) and risk tier (prohibited, high-risk, limited,…
  • aia-generationRun an AI impact assessment — structured intake, risk analysis, regulatory classification per regime in scope, policy consistency diff, and recommendation with conditions. Uses the house-style structu…
  • cold-start-interviewRun the cold-start interview — learns your AI governance practice and writes `~/.claude/plugins/config/claude-for-legal/ai-governance-legal/CLAUDE.md` from your AI policy, a reference impact assessmen…
  • customizeGuided customization of your AI governance practice profile — change one thing without re-running the whole cold-start interview. Adjust risk posture, escalation contacts, use-case registry entries, v…
  • matter-workspaceManage matter workspaces — new, list, switch, close, or detach (practice-level). File-management logic for keeping one client or engagement's context separate from every other. Use when working across…
  • policy-monitorKeep the AI policy current with practice — weekly sweep of saved AIAs, triage results, and vendor reviews to find policy drift, or direct query for a proposed new AI practice. Use when user says "poli…
View all plugins

Superpowers

Core skills library for Claude Code: TDD, debugging, collaboration patterns, and proven techniques

Add Superpowers in Claude (opens in new tab)

ElevenLabs

Manage your ElevenAgents voice agents in your chat

Add ElevenLabs in Claude (opens in new tab)

Vercel

Auto-connect

Analyze, debug, and manage projects and deployments

Add Vercel in Claude (opens in new tab)

Context7

Up-to-date docs for LLMs and AI code editors

Add Context7 in Claude (opens in new tab)

monday.com

Auto-connect

monday.com project management & CRM for projects, tasks, portfolios, boards, workflows, milestones, dependencies, forms, dashboards, cross-project portfolio status, and critical paths.

Add monday.com in Claude (opens in new tab)

Small Business

Pre-built small business workflows to help you run and grow your business. Supports a majority of the tools you already use. You approve every step that touches money or customers. Install and then ask Claude to help you get onboarded.

Add Small Business in Claude (opens in new tab)