AI Lawyer

Legal research, contract analysis, agreement drafting, and workspace management. Read, create, update and permanently delete authorized documents, conversations and cases; draft, revise and export agreements.

Add to Claude
(opens in new tab)

What’s included

  • AI LawyerConnects to mcp.ailawyer.pro

  • case-organizationOrganize work in AI Lawyer into cases. Create a case for a matter, move chats and documents into it, set standing instructions, and report what a case holds. Use when the user asks to create, rename o…
  • contract-reviewReview a contract or other legal document kept in AI Lawyer and report what it says, what is unusual and what is missing. Use when the user asks to review, check, summarize or explain a contract, leas…
  • document-draftingDraft, revise and export an agreement with AI Lawyer. Use when the user asks to draft or write an agreement, contract, NDA, lease or similar document, to change a clause in a drafted agreement, to sav…
  • get-startedSet up and try AI Lawyer after connecting it. Use when the user has just connected AI Lawyer, asks what it can do, asks how to start, or a tool answers that the account has no active plan.
  • legal-researchResearch a legal question with AI Lawyer and report the answer with its sources and its limits. Use when the user asks what the law says, how a rule usually works, what the options are in a legal situ…
View all plugins

Atlassian

Auto-connect

Search, read and update Jira, Confluence, Bitbucket, Loom and other Atlassian apps with your existing Atlassian permissions.

Add Atlassian in Claude (opens in new tab)

Linear

Auto-connect

Manage issues, projects & team workflows in Linear

Add Linear in Claude (opens in new tab)

ClickUp

Auto-connect

Project management & collaboration for teams & agents

Add ClickUp in Claude (opens in new tab)

monday.com

Auto-connect

monday.com project management & CRM for projects, tasks, portfolios, boards, workflows, milestones, dependencies, forms, dashboards, cross-project portfolio status, and critical paths.

Add monday.com in Claude (opens in new tab)

Small Business

Pre-built small business workflows to help you run and grow your business. Supports a majority of the tools you already use. You approve every step that touches money or customers. Install and then ask Claude to help you get onboarded.

Add Small Business in Claude (opens in new tab)

Google Drive

Search, read, and upload files instantly

Add Google Drive in Claude (opens in new tab)