FDE App

FDE App, a Forward Deployed Engineer in your own Claude or Codex: map how a company really runs, rank what slows it down, and plan, value, and roll out improvements.

Add to Claude
(opens in new tab)

What’s included

  • Fde AppConnects to fde.digitaloperationsinstitute.com

  • consultFDE App, a Forward Deployed Engineer for a company: answers questions about the company from its saved library with the document cited, advises on decisions, and maps, plans, and scopes changes in one…
  • helpFDE App help: what FDE App can do, how to do something with it, and what to do next for this company, from what the library holds and the follow-ups due. Use when the user asks for help, what FDE App…
  • mapMap how a company really runs with FDE App: company profile, tools and data architecture, roles, workflows and step-by-step SOPs, interview plans, and intake of transcripts, documents, and exports. Us…
  • planPlan what to change with FDE App: rank pains around the one constraint, draft a Roadmap, turn approved candidates into Projects, sort each step (remove, code, decision model, LLM, agent, or person), d…
  • scopeSpecify and roll out a change with FDE App: Technical Scopes a builder can follow, eval plans for anything with AI in it, release gates, rollout and training plans, and checks after go-live. Use to wr…
  • startStart FDE App, a Forward Deployed Engineer for a company: set up the company, take the first evidence (a few sentences, a call transcript, SOPs, or an export), and show a first useful result. Use for…
View all plugins

Vercel

Auto-connect

Analyze, debug, and manage projects and deployments

Add Vercel in Claude (opens in new tab)

Small Business

Pre-built small business workflows to help you run and grow your business. Supports a majority of the tools you already use. You approve every step that touches money or customers. Install and then ask Claude to help you get onboarded.

Add Small Business in Claude (opens in new tab)

Google Drive

Search, read, and upload files instantly

Add Google Drive in Claude (opens in new tab)

Microsoft 365

Access SharePoint, OneDrive, Outlook, and Teams directly in Claude

Add Microsoft 365 in Claude (opens in new tab)

Slack

Auto-connect

Send messages, create canvases, and fetch Slack data

Add Slack in Claude (opens in new tab)

Notion

Auto-connect

Connect your Notion workspace to search, update, and power workflows across tools

Add Notion in Claude (opens in new tab)