Endor Labs Agent Kit

Endor Labs workflow agents and setup for Claude Code.

  • Install in
  • Plugin source View source
  • Installs 4,627

Endor Labs AI Plugins brings application security scanning directly into your development workflow. It automates the installation, authentication, and configuration of endorctl, the Endor Labs CLI, so you can scan, prioritize, and fix security risks across your software supply chain without leaving your coding environment. The plugin supports macOS (Intel/ARM), Linux, and Windows, and handles authentication via browser-based OAuth or API key credentials.

The plugin's setup skill walks through the full onboarding flow — checking for an existing endorctl installation, downloading it automatically if missing, collecting your Endor Labs namespace, authenticating, and running security scans. It fetches current scan options from Endor Labs documentation to ensure you always have the latest flags and capabilities available. Special handling is included for multi-tenant environments and non-interactive sessions.

How to use: After installing the plugin, try prompts like "set up endorctl" to install and configure the CLI, "install and authenticate with Endor Labs" to get started with your credentials, "switch to namespace my-company.my-project" to change your active namespace, or "scan this project for vulnerabilities" to run a security scan on your codebase.

Other plugins

Frontend Design

Frontend design skill for UI/UX implementation

Superpowers

Core skills library for Claude Code: TDD, debugging, collaboration patterns, and proven techniques

Code Review

Automated code review for pull requests using multiple specialized agents with confidence-based scoring

Context7

Upstash Context7 MCP server for up-to-date documentation lookup. Connects to Context7's hosted remote MCP server (https://mcp.context7.com/mcp) — no local Node.js or npx required — to pull version-specific documentation and code examples directly from source repositories into your LLM context. Authenticate with Context7 when prompted.

Code Simplifier

Agent that simplifies and refines code for clarity, consistency, and maintainability while preserving functionality

Playwright

Browser automation and end-to-end testing MCP server by Microsoft. Enables Claude to interact with web pages, take screenshots, fill forms, click elements, and perform automated browser testing workflows.