AI Producer by OpusClip

Create an editable talking-head video in chat. Upload footage, direct cuts, captions, reframing, and motion graphics, then open the AI Producer preview to refine or export.

Other plugins

Frontend Design

Frontend design skill for UI/UX implementation

Superpowers

Core skills library for Claude Code: TDD, debugging, collaboration patterns, and proven techniques

Code Review

Automated code review for pull requests using multiple specialized agents with confidence-based scoring

Context7

Upstash Context7 MCP server for up-to-date documentation lookup. Connects to Context7's hosted remote MCP server (https://mcp.context7.com/mcp) — no local Node.js or npx required — to pull version-specific documentation and code examples directly from source repositories into your LLM context. Authenticate with Context7 when prompted.

Code Simplifier

Agent that simplifies and refines code for clarity, consistency, and maintainability while preserving functionality

Playwright

Browser automation and end-to-end testing MCP server by Microsoft. Enables Claude to interact with web pages, take screenshots, fill forms, click elements, and perform automated browser testing workflows.