AI Producer by OpusClip

Edit videos with AI

Add to Claude
(opens in new tab)

Create an editable talking-head video in chat. Upload footage, direct cuts, captions, reframing, and motion graphics, then open the AI Producer preview to refine or export.

Tools

  • build_captions
  • cancel_task
  • commit_workspace
  • enhance_voice
  • find_broll
  • finish_project
  • frame_speaker
  • get_chat_history
  • get_editing_preset
  • get_export_url
  • get_motion_asset
  • get_pricing
  • get_project
  • get_project_asset
  • get_task
  • get_transcript
  • get_view_url
  • get_workspace_file
  • list_motion_assets
  • list_project_assets
  • list_projects
  • list_versions
  • list_workspace
  • materialize_motion_asset

Only use plugins from developers you trust. Anthropic does not control which tools developers make available and cannot verify that they will work as intended or that they won’t change.

View all plugins

HubSpot

Auto-connect

CRM context for every answer, insight, and action

Add HubSpot in Claude (opens in new tab)

Wispr Flow

Auto-connect

Your meetings, notes, and tasks from Wispr Flow — now native context for Claude.

Add Wispr Flow in Claude (opens in new tab)

Notion

Auto-connect

Connect your Notion workspace to search, update, and power workflows across tools

Add Notion in Claude (opens in new tab)

Atlassian

Auto-connect

Search, read and update Jira, Confluence, Bitbucket, Loom and other Atlassian apps with your existing Atlassian permissions.

Add Atlassian in Claude (opens in new tab)

Linear

Auto-connect

Manage issues, projects & team workflows in Linear

Add Linear in Claude (opens in new tab)

Granola

Auto-connect

The AI notepad for meetings, now in Claude. Ask about your notes, transcripts and meeting context.

Add Granola in Claude (opens in new tab)