AI School by MakeBox

AI School by MakeBox as an MCP App: a personal learning path and practical lessons on AI assistants, agents, Codex, coding agents, MCP and SaaS, with project scaffolding, reviewed answers and requests to a human teacher.

Add to Claude
(opens in new tab)

What’s included

  • Makebox AI SchoolConnects to school.makebox.ai

  • lesson-navigatorFind, open and work through AI School by MakeBox lessons, then record completion after the learner confirms. Use when the learner asks for a lesson, the next step, an exercise or to mark a lesson done…
  • mentor-requestsPrepare, open, follow up and close a learner's requests to the AI School by MakeBox teacher. Use when the learner wants to ask the human teacher a question, check replies, add details to a request or…
  • project-starterHelp a learner start their own AI project with a Markdown project structure and copyable prompts from AI School by MakeBox. Use when the learner wants to set up a project folder, write AGENTS.md or CL…
  • school-mentorOnboard a learner to AI School by MakeBox and guide them along their personal learning path. Use when someone wants to learn to work with AI, Codex, Claude, agents, MCP, SaaS or automations, asks wher…

  • school-mentorPatient AI-school mentor for AI School by MakeBox. Use when a learner wants a guided session — choosing a path, studying a lesson step by step, starting a project, or preparing a question for the huma…
View all plugins

Superpowers

Core skills library for Claude Code: TDD, debugging, collaboration patterns, and proven techniques

Add Superpowers in Claude (opens in new tab)

monday.com

Auto-connect

monday.com project management & CRM for projects, tasks, portfolios, boards, workflows, milestones, dependencies, forms, dashboards, cross-project portfolio status, and critical paths.

Add monday.com in Claude (opens in new tab)

Google Drive

Search, read, and upload files instantly

Add Google Drive in Claude (opens in new tab)

Microsoft 365

Access SharePoint, OneDrive, Outlook, and Teams directly in Claude

Add Microsoft 365 in Claude (opens in new tab)

Slack

Auto-connect

Send messages, create canvases, and fetch Slack data

Add Slack in Claude (opens in new tab)

Notion

Auto-connect

Connect your Notion workspace to search, update, and power workflows across tools

Add Notion in Claude (opens in new tab)