AI Search & SERP - Automations.app

12 independent skills for AI search answer and SERP observations, query panels, citations, brand visibility, locale, volatility, competitor evidence, attribution and structured reporting.

Add to Claude
(opens in new tab)

What’s included

  • ai-answer-evidence-reviewAudit a captured AI answer for claim-to-visible-source alignment, citation status and uncertainty, without treating generated text as verified fact.
  • ai-brand-citation-visibilityMeasure distinct brand mentions and citations in a declared AI-answer observation set with transparent denominators, aliases, deduplication and missing data.
  • ai-search-localized-observationPlan controlled repeated search or AI-answer observations across geography, language, device and personalization settings while respecting access limitations.
  • ai-search-query-panelDesign a versioned, reproducible query panel for tracking AI answer presence, citations and traditional SERP observations across search intents.
  • ai-search-referral-attributionEvaluate AI-answer visibility separately from observable referrals, organic visits and conversions, with clear attribution windows, denominator and missing-source caveats.
  • ai-search-surface-inventoryClassify AI search and answer surfaces, distinguishing generated answers, ordinary snippets, cited sources, linked references and conversational follow-ups.
View all plugins

Shopify

Build, manage, and analyze your Shopify store

Add Shopify in Claude (opens in new tab)

Vercel

Auto-connect

Analyze, debug, and manage projects and deployments

Add Vercel in Claude (opens in new tab)

HubSpot

Auto-connect

CRM context for every answer, insight, and action

Add HubSpot in Claude (opens in new tab)

Firecrawl

Search and extract web data

Add Firecrawl in Claude (opens in new tab)

Schedule posts, analyze, and manage social media with AI

Add Metricool Social Media Management in Claude (opens in new tab)

Context7

Up-to-date docs for LLMs and AI code editors

Add Context7 in Claude (opens in new tab)