AI Search Visibility by Markifact

Measure and improve AI search visibility in Claude. Markifact's AI Search Visibility MCP checks how ChatGPT, Gemini, Perplexity, Claude and Google AI Mode answer about your brand, tracks AI citations and AI crawlers with Microsoft Clarity, and reports AI Overviews and AI Mode clicks from Search Console.

Other plugins

Frontend Design

Frontend design skill for UI/UX implementation

Superpowers

Core skills library for Claude Code: TDD, debugging, collaboration patterns, and proven techniques

Code Review

Automated code review for pull requests using multiple specialized agents with confidence-based scoring

Context7

Upstash Context7 MCP server for up-to-date documentation lookup. Connects to Context7's hosted remote MCP server (https://mcp.context7.com/mcp) — no local Node.js or npx required — to pull version-specific documentation and code examples directly from source repositories into your LLM context. Authenticate with Context7 when prompted.

Code Simplifier

Agent that simplifies and refines code for clarity, consistency, and maintainability while preserving functionality

Playwright

Browser automation and end-to-end testing MCP server by Microsoft. Enables Claude to interact with web pages, take screenshots, fill forms, click elements, and perform automated browser testing workflows.