AI Social Hub by MakeBox

Connect an authorized CRM location for social planning, contacts, conversations, calendars and deals. Sign in to MakeBox and connect your location; MCP access is a separate subscription.

Add to Claude
(opens in new tab)

What’s included

  • AI Social HubConnects to social.makebox.ai

  • social-workflowHelp an authorized AI Social Hub & CRM user manage social content, customer conversations, bookings and sales where the connector exposes those tools.
View all plugins

HubSpot

Auto-connect

CRM context for every answer, insight, and action

Add HubSpot in Claude (opens in new tab)

Small Business

Pre-built small business workflows to help you run and grow your business. Supports a majority of the tools you already use. You approve every step that touches money or customers. Install and then ask Claude to help you get onboarded.

Add Small Business in Claude (opens in new tab)

Microsoft 365

Access SharePoint, OneDrive, Outlook, and Teams directly in Claude

Add Microsoft 365 in Claude (opens in new tab)

Shopify

Build, manage, and analyze your Shopify store

Add Shopify in Claude (opens in new tab)

ClickUp

Auto-connect

Project management & collaboration for teams & agents

Add ClickUp in Claude (opens in new tab)

monday.com

Auto-connect

monday.com project management & CRM for projects, tasks, portfolios, boards, workflows, milestones, dependencies, forms, dashboards, cross-project portfolio status, and critical paths.

Add monday.com in Claude (opens in new tab)