AI Video Enhancer Studio

AI Video Enhancer Studio on your Windows PC from your AI agent: upscaling, stabilizing, denoising and frame-rate conversion of videos on an NVIDIA RTX GPU. Runs locally on your files.

Other plugins

Frontend Design

Frontend design skill for UI/UX implementation

Superpowers

Core skills library for Claude Code: TDD, debugging, collaboration patterns, and proven techniques

Code Review

Automated code review for pull requests using multiple specialized agents with confidence-based scoring

Context7

Upstash Context7 MCP server for up-to-date documentation lookup. Connects to Context7's hosted remote MCP server (https://mcp.context7.com/mcp) — no local Node.js or npx required — to pull version-specific documentation and code examples directly from source repositories into your LLM context. Authenticate with Context7 when prompted.

Code Simplifier

Agent that simplifies and refines code for clarity, consistency, and maintainability while preserving functionality

Playwright

Browser automation and end-to-end testing MCP server by Microsoft. Enables Claude to interact with web pages, take screenshots, fill forms, click elements, and perform automated browser testing workflows.