AI Visibility - Automations.app

14 evidence-based skills for sampled AI answer visibility, prompt panels, brand mentions, citations, recommendations, competitive gaps, factual accuracy, variation and reporting across AI assistants. Instruction-only; no built-in network client, telemetry, or live integration.

Add to Claude
(opens in new tab)

What’s included

  • ai-visibility-answer-positionClassify documented recommendation placement without claiming a universal AI ranking.
  • ai-visibility-baselineDefine a defensible cross-assistant brand visibility baseline from sampled prompts and captured responses.
  • ai-visibility-citation-mapAnalyze visible citations and linked source domains, separating attribution, mention and actual support.
  • ai-visibility-competitor-gapCompare named competitors on the same prompt panel and identify evidenced gaps without inventing market share.
  • ai-visibility-entity-mentionsClassify entity mentions and distinguish shortlist inclusion from incidental matches.
  • ai-visibility-executive-reportPrepare an evidence-linked briefing separating presence, citation, factual accuracy and next actions.
View all plugins

Superpowers

Core skills library for Claude Code: TDD, debugging, collaboration patterns, and proven techniques

Add Superpowers in Claude (opens in new tab)

ElevenLabs

Manage your ElevenAgents voice agents in your chat

Add ElevenLabs in Claude (opens in new tab)

Vercel

Auto-connect

Analyze, debug, and manage projects and deployments

Add Vercel in Claude (opens in new tab)

Schedule posts, analyze, and manage social media with AI

Add Metricool Social Media Management in Claude (opens in new tab)

Context7

Up-to-date docs for LLMs and AI code editors

Add Context7 in Claude (opens in new tab)

monday.com

Auto-connect

monday.com project management & CRM for projects, tasks, portfolios, boards, workflows, milestones, dependencies, forms, dashboards, cross-project portfolio status, and critical paths.

Add monday.com in Claude (opens in new tab)