Access to Aiera's financial data APIs, including live events, filings, company publications, and much more.
Tools
- get_available_indexes
- get_index_constituents
- get_sectors_and_subsectors
- find_events
- get_event
- get_upcoming_events
- find_equities
- get_equity_summaries
- find_filings
- get_filing
- get_available_watchlists
- get_watchlist_constituents
- find_company_docs
- get_company_doc
- get_company_doc_categories
- get_company_doc_keywords
- find_third_bridge_events
- get_third_bridge_event
Only use plugins from developers you trust. Anthropic does not control which tools developers make available and cannot verify that they will work as intended or that they won’t change.

