Airbnb Search & Listings

Search Airbnb listings with advanced filtering and get detailed property information

Add to Claude
(opens in new tab)

A comprehensive Desktop Extension for searching Airbnb listings with various filters including location, dates, guest count, price range, and more. Get detailed information about specific properties including amenities, policies, location details, and highlights. Respects robots.txt by default with option to override for testing purposes.

Tools

  • airbnb_search
  • airbnb_listing_details

Only use plugins from developers you trust. Anthropic does not control which tools developers make available and cannot verify that they will work as intended or that they won’t change.

View all plugins

Google Drive

Search, read, and upload files instantly

Add Google Drive in Claude (opens in new tab)

Gmail

Draft replies, summarize threads, & search your inbox

Add Gmail in Claude (opens in new tab)

Google Calendar

Manage your schedule and coordinate meetings effortlessly

Add Google Calendar in Claude (opens in new tab)

Microsoft 365

Access SharePoint, OneDrive, Outlook, and Teams directly in Claude

Add Microsoft 365 in Claude (opens in new tab)

Canva

Auto-connect

Search, create, autofill, and export Canva designs

Add Canva in Claude (opens in new tab)

Slack

Auto-connect

Send messages, create canvases, and fetch Slack data

Add Slack in Claude (opens in new tab)