Airfield Directory

Airfield Reports, fees and aviation data for GA Pilots

Add to Claude
(opens in new tab)

Your AI co-pilot for flight planning. Search 40,000+ airfields worldwide by ICAO code, name, or city. Get live METAR/TAF weather with runway-specific crosswind analysis and hazard decoding. Compare landing fees and fuel prices from Aerops. Read community pilot reports with insider tips on transport, facilities, and local quirks. Perform geo searches. View live airfield webcams. Plan routes across regions with smart filtering by IFR capability, fuel type, runway length, and community ratings. Free, public, no account needed.

Tools

  • taxonomy_list
  • airfield_search
  • airfield_list_by_h3
  • airfield_get
  • airfield_weather_get
  • airfield_webcam_image

Only use plugins from developers you trust. Anthropic does not control which tools developers make available and cannot verify that they will work as intended or that they won’t change.

View all plugins

Google Drive

Search, read, and upload files instantly

By Google

Add Google Drive in Claude (opens in new tab)

Gmail

Draft replies, summarize threads, & search your inbox

By Google

Add Gmail in Claude (opens in new tab)

Google Calendar

Manage your schedule and coordinate meetings effortlessly

By Google

Add Google Calendar in Claude (opens in new tab)

Microsoft 365

Access SharePoint, OneDrive, Outlook, and Teams directly in Claude

By Anthropic

Add Microsoft 365 in Claude (opens in new tab)

Canva

Auto-connect

Search, create, autofill, and export Canva designs

By Canva

Add Canva in Claude (opens in new tab)

Slack

Auto-connect

Send messages, create canvases, and fetch Slack data

By Slack

Add Slack in Claude (opens in new tab)