Airmail

Manage emails, calendars, contacts, and more from Claude using Airmail's MCP server.

Add to Claude
(opens in new tab)

Airmail MCP connects Claude to the Airmail email client for macOS. Read, search, compose, and organize emails. Manage calendars and reminders. Search contacts. The bridge connects locally to Airmail on your Mac. Data retrieved by AI tools is processed by your chosen AI provider.

Tools

  • manage_capabilities
  • start_convo
  • get_account_settings
  • update_account_settings
  • get_vacation_settings
  • set_vacation_settings
  • mark_messages
  • archive_messages
  • trash_messages
  • move_messages
  • copy_messages
  • snooze_messages
  • add_to_list
  • delete_messages
  • empty_folder
  • refresh_inbox
  • enable_disable_account
  • share_icloud
  • list_aliases
  • create_alias
  • update_alias
  • delete_alias
  • list_calendars
  • list_events

Only use plugins from developers you trust. Anthropic does not control which tools developers make available and cannot verify that they will work as intended or that they won’t change.

View all plugins

Google Drive

Search, read, and upload files instantly

Add Google Drive in Claude (opens in new tab)

Gmail

Draft replies, summarize threads, & search your inbox

Add Gmail in Claude (opens in new tab)

Google Calendar

Manage your schedule and coordinate meetings effortlessly

Add Google Calendar in Claude (opens in new tab)

Microsoft 365

Access SharePoint, OneDrive, Outlook, and Teams directly in Claude

Add Microsoft 365 in Claude (opens in new tab)

Canva

Auto-connect

Search, create, autofill, and export Canva designs

Add Canva in Claude (opens in new tab)

Slack

Auto-connect

Send messages, create canvases, and fetch Slack data

Add Slack in Claude (opens in new tab)