AirOps

Craft content that wins AI search

Add to Claude
(opens in new tab)

Access your workspaces, Brand Kits, and AEO analytics

Tools

  • list_workspaces
  • list_brand_kits
  • get_brand_kit
  • list_brand_kit_competitors
  • list_personas
  • list_topics
  • list_aeo_prompts
  • get_prompt_answers
  • query_analytics
  • list_pages
  • get_page_details
  • get_page_prompts

Only use plugins from developers you trust. Anthropic does not control which tools developers make available and cannot verify that they will work as intended or that they won’t change.

View all plugins

Schedule posts, analyze, and manage social media with AI

By Metricool

Add Metricool Social Media Management in Claude (opens in new tab)

Windsor.ai

Instagram, Meta Ads, Google Ads, Google Analytics, Google Search Console, Google Business Profile, YouTube, TikTok, LinkedIn & 350+ sources. Report on them and manage ads and posts.

By Windsor.ai

Add Windsor.ai in Claude (opens in new tab)

Windsor.ai for Social Media

Analyze and post organic social content across Instagram, Facebook, TikTok, YouTube, LinkedIn, Threads and Google Business Profile. Reply to comments and reviews, update videos and listings.

By Windsor.ai

Add Windsor.ai for Social Media in Claude (opens in new tab)

Analyze & manage ad campaigns & social. PPC, SEO, ecommerce & social media analytics. Google Ads, Meta Ads, Facebook Ads, TikTok Ads, LinkedIn Ads, Instagram, Google Analytics, Search Console & more

By Supermetrics

Add Supermetrics Marketing Analytics in Claude (opens in new tab)

Buffer

Plan, schedule and analyze your social media posts

By Buffer

Add Buffer in Claude (opens in new tab)

Klaviyo

Report, strategize & create with real-time Klaviyo data

By Klaviyo

Add Klaviyo in Claude (opens in new tab)