Airtable

Airtable is the database and operations layer for your agents — whether running product, marketing, sales, ops, HR, or a custom business app. It combines structured data with multiplayer visual surfaces (grid, kanban, calendar, gallery, timeline) humans and agents share — plus sync integrations to Jira, Salesforce, Zendesk, Google Drive, and Databricks. Makes Claude fluent in Airtable: bases and schema, records, and collaboration UI. Bundles the official Airtable MCP server.

  • Install in
  • Plugin source View source
  • Installs 1,355

Airtable is the database and operations layer for your agents — whether running product, marketing, sales, ops, HR, or a custom business app. It combines structured data with multiplayer visual surfaces (grid, kanban, calendar, gallery, timeline) humans and agents share — plus sync integrations to Jira, Salesforce, Zendesk, Google Drive, Databricks, and the rest of your stack, all backed by enterprise governance. This plugin makes Claude fluent in Airtable: creating bases and schema, working with records, and sharing UI for collaboration. Bundles the official Airtable MCP server.

Other plugins

Frontend Design

Frontend design skill for UI/UX implementation

Superpowers

Core skills library for Claude Code: TDD, debugging, collaboration patterns, and proven techniques

Code Review

Automated code review for pull requests using multiple specialized agents with confidence-based scoring

Context7

Upstash Context7 MCP server for up-to-date documentation lookup. Connects to Context7's hosted remote MCP server (https://mcp.context7.com/mcp) — no local Node.js or npx required — to pull version-specific documentation and code examples directly from source repositories into your LLM context. Authenticate with Context7 when prompted.

Code Simplifier

Agent that simplifies and refines code for clarity, consistency, and maintainability while preserving functionality

Playwright

Browser automation and end-to-end testing MCP server by Microsoft. Enables Claude to interact with web pages, take screenshots, fill forms, click elements, and perform automated browser testing workflows.