Airtable

Bring your structured data to Claude

Add to Claude
(opens in new tab)

Bring operational data and context into the flow of your Claude conversations. You can ask questions, create and update records, and analyze your data—all through conversation. Use the data in Airtable as input to the work you're doing in Claude, like building a landing page using content you've organized in Airtable. Make quick updates to Airtable without leaving the chat. Airtable for Claude is ideal anytime you need quick access to structured internal data to inform your conversation.

Tools

  • create_field
  • create_records_for_table
  • create_table
  • get_table_schema
  • list_bases
  • list_records_for_table
  • list_tables_for_base
  • ping
  • search_bases
  • update_field
  • update_records_for_table
  • update_table

Only use plugins from developers you trust. Anthropic does not control which tools developers make available and cannot verify that they will work as intended or that they won’t change.

View all plugins

Notion

Auto-connect

Connect your Notion workspace to search, update, and power workflows across tools

By Notion

Add Notion in Claude (opens in new tab)

Supabase

Auto-connect

Manage databases, authentication, and storage

By Supabase

Add Supabase in Claude (opens in new tab)

Cloudflare

Build websites and applications, and manage your Cloudflare account

By Cloudflare

Add Cloudflare in Claude (opens in new tab)

Lovable

Auto-connect

Build, iterate, inspect, and deploy Lovable apps

By Lovable

Add Lovable in Claude (opens in new tab)

Google Cloud BigQuery

BigQuery: Advanced analytical insights for agents

By Google

Add Google Cloud BigQuery in Claude (opens in new tab)

athletedata

Connect Garmin, WHOOP, Oura, Apple Health and 40+ apps so Claude can analyse your training, sleep and HRV and send workouts straight to your watch.

By HealthspanOS AG

Add athletedata in Claude (opens in new tab)