Airwallex

Airwallex CLI plugin for Claude — skills for payments, billing, invoicing, beneficiary creation, card provisioning, a...

  • Install in
  • Made by Airwallex
  • Plugin source View source
  • Installs 98

Airwallex CLI plugin for Claude — skills for payments, billing, invoicing, beneficiary creation, card provisioning, and cashflow management.

Other plugins

Frontend Design

Frontend design skill for UI/UX implementation

Superpowers

Core skills library for Claude Code: TDD, debugging, collaboration patterns, and proven techniques

Code Review

Automated code review for pull requests using multiple specialized agents with confidence-based scoring

Context7

Upstash Context7 MCP server for up-to-date documentation lookup. Connects to Context7's hosted remote MCP server (https://mcp.context7.com/mcp) — no local Node.js or npx required — to pull version-specific documentation and code examples directly from source repositories into your LLM context. Authenticate with Context7 when prompted.

Code Simplifier

Agent that simplifies and refines code for clarity, consistency, and maintainability while preserving functionality

Playwright

Browser automation and end-to-end testing MCP server by Microsoft. Enables Claude to interact with web pages, take screenshots, fill forms, click elements, and perform automated browser testing workflows.