Airwallex AgentOS

Bring Airwallex's global financial infrastructure to Claude. Orchestrate actions across your account in plain language, e.g., set up invoices from a PO, onboard suppliers from invoices, and check current cash position across currencies. AgentOS bundles pre-built finance Skills with MCP servers. A public CLI connects your agent to Airwallex's capabilities.

  • Install in
  • Plugin source View source
  • Installs 243

Bring Airwallex's global financial infrastructure to Claude. Orchestrate actions across your account in plain language, e.g., set up invoices from a PO, onboard suppliers from invoices, and check current cash position across currencies. AgentOS bundles pre-built finance Skills with MCP servers. A public CLI connects your agent to Airwallex's capabilities.

Other plugins

Frontend Design

Frontend design skill for UI/UX implementation

Superpowers

Core skills library for Claude Code: TDD, debugging, collaboration patterns, and proven techniques

Code Review

Automated code review for pull requests using multiple specialized agents with confidence-based scoring

Context7

Upstash Context7 MCP server for up-to-date documentation lookup. Connects to Context7's hosted remote MCP server (https://mcp.context7.com/mcp) — no local Node.js or npx required — to pull version-specific documentation and code examples directly from source repositories into your LLM context. Authenticate with Context7 when prompted.

Code Simplifier

Agent that simplifies and refines code for clarity, consistency, and maintainability while preserving functionality

Playwright

Browser automation and end-to-end testing MCP server by Microsoft. Enables Claude to interact with web pages, take screenshots, fill forms, click elements, and perform automated browser testing workflows.