Airwallex

Manage global finances

Add to Claude
(opens in new tab)

Bring Airwallex's global financial capabilities to Claude. Orchestrate actions across your account in plain language, including the ability to set up invoices from a PO, onboard suppliers from invoices, check current cash position across currencies, and more.

Seamlessly build and debug your integration by connecting Airwallex's documentation to Claude, allowing Claude to implement integration best practices.

Tools

  • activate_card
  • add_billing_invoice_line_items
  • create_beneficiary
  • create_billing_coupon
  • create_billing_customer
  • create_billing_invoice
  • create_billing_meter
  • create_billing_price
  • create_billing_product
  • create_billing_subscription
  • create_card
  • create_cardholder
  • create_payment_link
  • delete_billing_invoice_line_items
  • finalize_billing_invoice
  • get_account_balances
  • get_account_details
  • get_beneficiary_schema
  • get_fx_rate
  • list_balance_history
  • list_beneficiaries
  • list_billing_coupons
  • list_billing_customers
  • list_billing_invoice_line_items

Only use plugins from developers you trust. Anthropic does not control which tools developers make available and cannot verify that they will work as intended or that they won’t change.

View all plugins

Atlassian

Auto-connect

Search, read and update Jira, Confluence, Bitbucket, Loom and other Atlassian apps with your existing Atlassian permissions.

By Atlassian

Add Atlassian in Claude (opens in new tab)

Supabase

Auto-connect

Manage databases, authentication, and storage

By Supabase

Add Supabase in Claude (opens in new tab)

Shopify

Build, manage, and analyze your Shopify store

By Shopify

Add Shopify in Claude (opens in new tab)

Vercel

Auto-connect

Analyze, debug, and manage projects and deployments

By Vercel

Add Vercel in Claude (opens in new tab)

HubSpot

Auto-connect

CRM context for every answer, insight, and action

By HubSpot

Add HubSpot in Claude (opens in new tab)

Linear

Auto-connect

Manage issues, projects & team workflows in Linear

By Linear (Linear Orbit, Inc.)

Add Linear in Claude (opens in new tab)