Airwallex Developer

Integrate with the Airwallex Platform using Claude

Add to Claude
(opens in new tab)

The Airwallex Developer Model Context Protocol (MCP) server helps developers to easily integrate with Airwallex capabilities by bringing Airwallex documentation, API references, and sandbox testing tools directly to Claude. Enjoy developer lifecycle support from knowledge search, to troubleshooting, to simulations and go-live testing. Use your sandbox credentials to get started!

Tools

  • create_transfer
  • list_transfers
  • simulate_transfer_result
  • list_beneficiaries
  • get_fx_quote
  • list_global_accounts
  • get_balances
  • simulate_create_deposit
  • create_payment_link
  • list_payment_links
  • search_public_docs
  • read_integration_best_practices

Only use plugins from developers you trust. Anthropic does not control which tools developers make available and cannot verify that they will work as intended or that they won’t change.

View all plugins

Vercel

Auto-connect

Analyze, debug, and manage projects and deployments

By Vercel

Add Vercel in Claude (opens in new tab)

Context7

Up-to-date docs for LLMs and AI code editors

By Context7

Add Context7 in Claude (opens in new tab)

Stripe

Payment processing and financial infrastructure tools

By Stripe

Add Stripe in Claude (opens in new tab)

Atlassian

Auto-connect

Search, read and update Jira, Confluence, Bitbucket, Loom and other Atlassian apps with your existing Atlassian permissions.

By Atlassian

Add Atlassian in Claude (opens in new tab)

Superpowers

Core skills library for Claude Code: TDD, debugging, collaboration patterns, and proven techniques

Skills and hooks · obra/superpowers

Add Superpowers in Claude (opens in new tab)

Supabase

Auto-connect

Manage databases, authentication, and storage

By Supabase

Add Supabase in Claude (opens in new tab)