Aiven

Easily deploy managed PostgreSQL (pg), Kafka, OpenSearch, Clickhouse and other databases, streaming and apps. Free tier available, up and running in minutes.

Add to Claude
(opens in new tab)

Easily deploy managed PostgreSQL, Kafka, OpenSearch, Clickhouse, and other databases, streaming, and apps through Aiven. Free tier available, up and running in minutes.

What’s included

  • AivenConnects to mcp.aiven.live

  • aiven-getting-startedGet an agent from zero to a working Aiven service, with or without an Aiven account, without stopping to wait for a human. Use when the user asks for a database or data service: PostgreSQL ("I need a…
  • aiven-postgresqlFully managed, open-source PostgreSQL on Aiven, in AWS, Google Cloud, Azure, DigitalOcean, OVHcloud, UpCloud or Oracle Cloud, or in the customer's own cloud account (BYOC). Use for any task that needs…
View all plugins

Supabase

Auto-connect

Manage databases, authentication, and storage

Add Supabase in Claude (opens in new tab)

Cloudflare

Build websites and applications, and manage your Cloudflare account

Add Cloudflare in Claude (opens in new tab)

Vercel

Auto-connect

Analyze, debug, and manage projects and deployments

Add Vercel in Claude (opens in new tab)

Datadog

Auto-connect

Debug and resolve issues using Datadog telemetry

Add Datadog in Claude (opens in new tab)

Netlify

Create, deploy, manage, and secure websites on Netlify.

Add Netlify in Claude (opens in new tab)

Notion

Auto-connect

Connect your Notion workspace to search, update, and power workflows across tools

Add Notion in Claude (opens in new tab)