Aiwyn Tax (formerly Column Tax)

Estimate your federal & state taxes with Aiwyn's tax engine

Add to Claude
(opens in new tab)

Estimate your federal & state taxes using Aiwyn's tax engine that's filed over 1 million returns. Give Claude your tax documents (e.g. W-2s) and get a 1040 PDF back.

Tools

  • check_tax
  • calculate_tax
  • tax_years
  • tax_jurisdictions
  • tax_namespace_schema
  • tax_namespaces
  • tax_simple_return
  • generate_tax_pdf_tool
  • generate_uuid_v5

Only use plugins from developers you trust. Anthropic does not control which tools developers make available and cannot verify that they will work as intended or that they won’t change.

View all plugins

Small Business

Pre-built small business workflows to help you run and grow your business. Supports a majority of the tools you already use. You approve every step that touches money or customers. Install and then ask Claude to help you get onboarded.

Skills · anthropics/knowledge-work-plugins

Add Small Business in Claude (opens in new tab)

Stripe

Payment processing and financial infrastructure tools

By Stripe

Add Stripe in Claude (opens in new tab)

Retiring January 2027. Send QuickBooks invoices, estimates, payment links; get reports, bills, customers, leads, payroll, benchmarks and loans. Move to Intuit QuickBooks to keep working in Claude.

By Intuit QuickBooks

Add [Retiring] Intuit QuickBooks in Claude (opens in new tab)

Interactive Brokers (IBKR)

Trade, invest, analyze, and manage global markets

By Interactive Brokers

Add Interactive Brokers (IBKR) in Claude (opens in new tab)

Era Context

Manage your personal finances using Claude

By Tinwell Labs Inc, DBA Era

Add Era Context in Claude (opens in new tab)

PocketSmith Complete Access

Search and categorise transactions, track your budgets and analyse spending trends, forecast your net worth and monitor your cashflow! Work with your live PocketSmith data in plain language.

By PocketSmith Ltd

Add PocketSmith Complete Access in Claude (opens in new tab)