Akil — New York City

Connect for free to explore NYC public records, with source references, context, and coverage limits.

Add to Claude
(opens in new tab)

Bring New York City public records into Claude. Explore properties and permits, public schools, city contracts and spending, organizations, and neighborhood context. Akil helps connect records using addresses, tax-lot IDs, districts, and source-specific identifiers.

Connecting to Akil is free. No credit card or paid Akil plan is required. Sign in with Google or an email code; Akil creates your free account during sign-in if you are new. Claude may have its own plan or workspace requirements.

Akil provides read-only access to public records. Check source references, reporting periods, coverage, and result limits before drawing conclusions. No results does not prove that no records exist. Coverage is focused on New York City; Akil does not make official agency determinations.

Tools

  • akil_311_complaints
  • akil_acris_transactions
  • akil_agency_rules
  • akil_agency_staffing
  • akil_alcohol_proximity_summary
  • akil_audit_history
  • akil_borough_president_funding
  • akil_boundary_activity_summary
  • akil_boundary_facts
  • akil_boundary_shape
  • akil_bp_ulurp_recommendations
  • akil_brownfield_sites
  • akil_budget_changes
  • akil_budget_comparison
  • akil_budget_measures
  • akil_budget_proposal
  • akil_building_permits
  • akil_building_violation_record
  • akil_building_violations
  • akil_business_licenses
  • akil_business_location_context
  • akil_campaign_bundlers
  • akil_campaign_finance
  • akil_capital_projects

Only use plugins from developers you trust. Anthropic does not control which tools developers make available and cannot verify that they will work as intended or that they won’t change.

View all plugins

Google Cloud BigQuery

BigQuery: Advanced analytical insights for agents

By Google

Add Google Cloud BigQuery in Claude (opens in new tab)

Notion

Auto-connect

Connect your Notion workspace to search, update, and power workflows across tools

By Notion

Add Notion in Claude (opens in new tab)

Supabase

Auto-connect

Manage databases, authentication, and storage

By Supabase

Add Supabase in Claude (opens in new tab)

Airtable

Bring your structured data to Claude

By Airtable

Add Airtable in Claude (opens in new tab)

Cloudflare

Build websites and applications, and manage your Cloudflare account

By Cloudflare

Add Cloudflare in Claude (opens in new tab)

Lovable

Auto-connect

Build, iterate, inspect, and deploy Lovable apps

By Lovable

Add Lovable in Claude (opens in new tab)