Aleph

Ask, analyze, act on FP&A data

Add to Claude
(opens in new tab)

Aleph connects Claude to your live finance data. Plug directly into a governed source of truth for clean, structured cross-system data from 200+ integrations: your ERP, CRM, HRIS, spreadsheets, data warehouse, and more. Ask questions in plain language, build reports, run analysis, and power automations across tools, with every output traceable back to the source. Works in Claude and Claude for Excel.

Tools

  • apply_template
  • clear_spreadsheet_range
  • compare_spreadsheet_versions
  • compare_table_versions
  • copy_or_move_block
  • delete_allowed_mcp_connector
  • delete_automation
  • delete_block
  • delete_calculated_item
  • delete_check
  • delete_custom_skill
  • delete_dashboard
  • delete_dashboard_custom_data_connect
  • delete_dashboard_page
  • delete_dashboard_section
  • delete_dashboard_theme
  • delete_dimension
  • delete_dimension_value
  • delete_exchange_rate
  • delete_folder
  • delete_mapping
  • delete_mapping_rules
  • delete_mcp_connector
  • delete_spreadsheet

Only use plugins from developers you trust. Anthropic does not control which tools developers make available and cannot verify that they will work as intended or that they won’t change.

View all plugins

Stripe

Payment processing and financial infrastructure tools

By Stripe

Add Stripe in Claude (opens in new tab)

Retiring January 2027. Send QuickBooks invoices, estimates, payment links; get reports, bills, customers, leads, payroll, benchmarks and loans. Move to Intuit QuickBooks to keep working in Claude.

By Intuit QuickBooks

Add [Retiring] Intuit QuickBooks in Claude (opens in new tab)

Xero

Access your Xero financials from any conversation

By Xero Limited

Add Xero in Claude (opens in new tab)

NetSuite

Connect Claude to NetSuite data for analysis & insights

By Oracle NetSuite

Add NetSuite in Claude (opens in new tab)

freee

freeeの各種プロダクトへのデータ下書作成、自動登録、登録済みデータの分析 / Draft, register, and analyze data across freee products

By freee K.K.

Add freee in Claude (opens in new tab)

Ramp

Auto-connect

Analyze spend and handle expenses, bills and approvals in Ramp

By Ramp

Add Ramp in Claude (opens in new tab)