ALL Accor

Search and book Accor hotels

Add to Claude
(opens in new tab)

Discover, compare, and book the perfect room for your stay among 5,700+ Accor hotels and residences in 110+ countries from smart economy to exceptional luxury.

Whether you’re looking for a practical city break with ibis or ibis Styles, a comfortable stay with Novotel or Mercure, a lifestyle experience with Mama Shelter, JO&JOE, Tribe or 25hours, or an unforgettable luxury escape with Sofitel, Fairmont, Raffles, Orient Express or Banyan Tree, Accor offers the right brand for every journey and every mood.

Ask anything "romantic spa hotel in Paris", "budget stay tonight under €150", compare options, explore the surroundings, and book seamlessly on ALL.com. Looking for a specific hotel? Just name it. See which rooms are available for your dates.

Simply describe the experience you’re looking for in the ALL Accor app using Claude.

Tools

  • search_best_hotel_rates
  • search_hotel_by_name
  • get_hotel_offers

Only use plugins from developers you trust. Anthropic does not control which tools developers make available and cannot verify that they will work as intended or that they won’t change.

View all plugins

AccuWeather®

Hyper-local forecasts & alerts

By AccuWeather Inc.

Add AccuWeather® in Claude (opens in new tab)

SlickTrip

Search flights, hotels and seats, then get alerted the moment a price drops.

By SlickTrip

Add SlickTrip in Claude (opens in new tab)

eDreams

Find flights and hotels

By eDreams ODIGEO

Add eDreams in Claude (opens in new tab)

Mapbox

Location infrastructure for AI. Build maps, dashboards, and apps with live location data.

By Mapbox

Add Mapbox in Claude (opens in new tab)

Don't book before checking here: same hotels often 20% cheaper, every airline in the world, real trip costs. Then we book it for you.

By LetsFG

Add LetsFG | Book the best flights or hotels in Claude (opens in new tab)

Tineo

Connect Tineo to Claude to review trips, flights, hotels and activities, and add or update itinerary details. Organize and share plans with friends in Tineo.

By Tineo LLC

Add Tineo in Claude (opens in new tab)