Allium

Query blockchain data across 135+ chains with Allium. Search schemas, run SQL, and build Explorer queries, charts, and dashboards.

Add to Claude
(opens in new tab)

What’s included

  • allium-investigationInvestigate an onchain entity, protocol, market, or wallet question with Allium. Use when the task needs a defensible analytical answer rather than a one-off lookup: check Terminal for existing covera…
  • bridge-analysisMethodology playbook for analyzing cross-chain bridge and messaging-protocol data on Allium — CCTP, LayerZero, Wormhole, Across, canonical/application bridges, and general lock-and-mint flows. Use whe…
  • dashboard-designBuild and update Allium Explorer dashboards with set_dashboard. Use when the user wants a dashboard created, edited, or laid out from Explorer queries.
  • data-matchingMatch an analytical question to the right Allium table, metric, dashboard, or realtime endpoint. Required when selecting a new data source for a query or analysis: define the intended meaning, compare…
  • dex-analysisMethodology playbook for analyzing DEX/AMM trade, liquidity, and pricing data on Allium — Uniswap, PancakeSwap, PumpSwap/Pump.fun, Orca, Pendle, aggregators (0x, 1inch), and perp DEXs like Hyperliquid…
  • explorer-visualsAttach charts to Allium Explorer queries. Use when the user wants a chart, graph, pie, table, map, sankey, treemap, or value card on a query result.

  • /allium-queryAnswer a blockchain data question with SQL against Allium.

  • dashboard-builderUse this agent to create or update an Allium Explorer dashboard from queries that already exist. Trigger it whenever the user asks for a dashboard, a report page, or a set of charts laid out together…
  • docs-expertUse this agent for questions about Allium itself — what data exists, which table holds it, what a column means, which product to use, what chains are covered, and how the APIs behave. Trigger it befor…
  • sql-expertUse this agent to write, debug, or optimize SQL against Allium's blockchain data. Trigger it for anything beyond a single-table lookup — joins, CTEs, window functions, multi-chain logic, USD pricing,…
View all plugins

Small Business

Pre-built small business workflows to help you run and grow your business. Supports a majority of the tools you already use. You approve every step that touches money or customers. Install and then ask Claude to help you get onboarded.

Add Small Business in Claude (opens in new tab)

Notion

Auto-connect

Connect your Notion workspace to search, update, and power workflows across tools

Add Notion in Claude (opens in new tab)

Supabase

Auto-connect

Manage databases, authentication, and storage

Add Supabase in Claude (opens in new tab)

Cloudflare

Build websites and applications, and manage your Cloudflare account

Add Cloudflare in Claude (opens in new tab)

Airtable

Bring your structured data to Claude

Add Airtable in Claude (opens in new tab)

Lovable

Auto-connect

Build, iterate, inspect, and deploy Lovable apps

Add Lovable in Claude (opens in new tab)