Allium

Query and analyze blockchain data with Allium

Add to Claude
(opens in new tab)

Query and analyze blockchain data in Claude with Allium. Find the right table in Allium's schemas and docs, run SQL across 135+ chains, or pull ready-made metrics for stablecoins, DEXes, lending, and RWAs. Save results as Explorer queries, add charts, build dashboards, schedule refreshes, and share public links. Real-time APIs cover token prices, wallet balances, holdings P&L, and Hyperliquid markets. Ask things like “Compare DEX volume across chains this month,” “Show this wallet’s holdings and P&L,” or “Chart ETH’s price over the last 90 days,” and go from question to analysis in one conversation.

Tools

  • browse_docs
  • create_explorer_query
  • create_explorer_visual
  • delete_dashboard
  • delete_explorer_query
  • delete_explorer_visual
  • delete_query_schedules
  • get_catalog_metric
  • get_explorer_query
  • get_explorer_visual
  • get_query_run_results
  • get_skill
  • get_terminal_results
  • list_catalog_metrics
  • list_compute_profiles
  • list_explorer_queries
  • list_query_schedules
  • list_skills
  • read_dashboard
  • run_explorer_query
  • run_sql_query
  • search_dashboards
  • search_docs
  • search_schemas

Only use plugins from developers you trust. Anthropic does not control which tools developers make available and cannot verify that they will work as intended or that they won’t change.

View all plugins

Supabase

Auto-connect

Manage databases, authentication, and storage

By Supabase

Add Supabase in Claude (opens in new tab)

Cloudflare

Build websites and applications, and manage your Cloudflare account

By Cloudflare

Add Cloudflare in Claude (opens in new tab)

Notion

Auto-connect

Connect your Notion workspace to search, update, and power workflows across tools

By Notion

Add Notion in Claude (opens in new tab)

Atlassian

Auto-connect

Search, read and update Jira, Confluence, Bitbucket, Loom and other Atlassian apps with your existing Atlassian permissions.

By Atlassian

Add Atlassian in Claude (opens in new tab)

Superpowers

Core skills library for Claude Code: TDD, debugging, collaboration patterns, and proven techniques

Skills and hooks · obra/superpowers

Add Superpowers in Claude (opens in new tab)

Vercel

Auto-connect

Analyze, debug, and manage projects and deployments

By Vercel

Add Vercel in Claude (opens in new tab)