Allo

Send SMS, pull transcripts, and manage CRM contacts

Add to Claude
(opens in new tab)

Send and receive SMS, pull call transcripts and recordings, and manage your CRM contacts and deals — all directly from Claude. Make Allo a native part of your AI workflow — an AI-powered sales communication connector that keeps your conversations and CRM in sync without switching tabs.

Tools

  • allo_add_agent_knowledge_website
  • allo_add_call_tags
  • allo_add_thread_comment
  • allo_add_to_dialing_queue
  • allo_batch_get_conversation_items
  • allo_create_contact_note
  • allo_create_conversation_note
  • allo_create_summary_template
  • allo_create_thread
  • allo_crm_search
  • allo_delete_agent_knowledge
  • allo_delete_contact_note
  • allo_delete_conversation_note
  • allo_delete_summary_template
  • allo_find_thread
  • allo_get_agent
  • allo_get_calendar
  • allo_get_call_flow
  • allo_get_conversation_item
  • allo_get_conversation_note
  • allo_get_dialing_queue
  • allo_get_me
  • allo_get_summary_template
  • allo_get_team_analytics

Only use plugins from developers you trust. Anthropic does not control which tools developers make available and cannot verify that they will work as intended or that they won’t change.

View all plugins

Gmail

Draft replies, summarize threads, & search your inbox

By Google

Add Gmail in Claude (opens in new tab)

Microsoft 365

Access SharePoint, OneDrive, Outlook, and Teams directly in Claude

By Anthropic

Add Microsoft 365 in Claude (opens in new tab)

Slack

Auto-connect

Send messages, create canvases, and fetch Slack data

By Slack

Add Slack in Claude (opens in new tab)

ClickUp

Auto-connect

Project management & collaboration for teams & agents

By ClickUp

Add ClickUp in Claude (opens in new tab)

Zoho Mail

Zoho Mail MCP Server lets AI assistants access and manage emails using natural language.

By Zoho Corporation

Add Zoho Mail in Claude (opens in new tab)

Scriptivox

Transcribe meetings, interviews, podcasts and videos into accurate text with speaker labels, then turn them into minutes, show notes or subtitles.

By Scriptivox

Add Scriptivox in Claude (opens in new tab)