AlloyDB
Anthropic verifiedCreate, connect, and interact with an AlloyDB for PostgreSQL database and data.
- Install in
- Installs 903
Create, connect, and interact with an AlloyDB for PostgreSQL database and data.
Other plugins
Frontend Design
Anthropic verifiedFrontend design skill for UI/UX implementation
Superpowers
Anthropic verifiedCore skills library for Claude Code: TDD, debugging, collaboration patterns, and proven techniques
Code Review
Anthropic verifiedAutomated code review for pull requests using multiple specialized agents with confidence-based scoring
Context7
Anthropic verifiedUpstash Context7 MCP server for up-to-date documentation lookup. Connects to Context7's hosted remote MCP server (https://mcp.context7.com/mcp) — no local Node.js or npx required — to pull version-specific documentation and code examples directly from source repositories into your LLM context. Authenticate with Context7 when prompted.
Code Simplifier
Anthropic verifiedAgent that simplifies and refines code for clarity, consistency, and maintainability while preserving functionality
Playwright
Anthropic verifiedBrowser automation and end-to-end testing MCP server by Microsoft. Enables Claude to interact with web pages, take screenshots, fill forms, click elements, and perform automated browser testing workflows.