AlloyDB Omni
Anthropic verifiedCreate, connect, and interact with an AlloyDB Omni database and data.
- Install in
- Installs 244
Create, connect, and interact with an AlloyDB Omni database and data.
Other plugins
Frontend Design
Anthropic verifiedFrontend design skill for UI/UX implementation
Superpowers
Anthropic verifiedCore skills library for Claude Code: TDD, debugging, collaboration patterns, and proven techniques
Code Review
Anthropic verifiedAutomated code review for pull requests using multiple specialized agents with confidence-based scoring
Context7
Anthropic verifiedUpstash Context7 MCP server for up-to-date documentation lookup. Connects to Context7's hosted remote MCP server (https://mcp.context7.com/mcp) — no local Node.js or npx required — to pull version-specific documentation and code examples directly from source repositories into your LLM context. Authenticate with Context7 when prompted.
Code Simplifier
Anthropic verifiedAgent that simplifies and refines code for clarity, consistency, and maintainability while preserving functionality
Playwright
Anthropic verifiedBrowser automation and end-to-end testing MCP server by Microsoft. Enables Claude to interact with web pages, take screenshots, fill forms, click elements, and perform automated browser testing workflows.