AllTrails

Find your next hike

Add to Claude
(opens in new tab)

Find your next outdoor adventure with AllTrails, directly in Claude. AllTrails is the world's most popular and trusted outdoor exploration platform, with more than 500,000 curated trails — complete with reviews, photos, and ratings from a community of over 90+ million trail-goers. From local walks to bucket-list adventures, AllTrails helps you discover new places and connect with the outdoors.

Tools

  • find_trails_near_location
  • get_trail_weather_overview
  • find_trails_within_bounds
  • search_trails_by_name
  • get_trail_details

Only use plugins from developers you trust. Anthropic does not control which tools developers make available and cannot verify that they will work as intended or that they won’t change.

View all plugins

Strava

Analyze, summarize, and explore your Strava data

By Strava, Inc.

Add Strava in Claude (opens in new tab)

athletedata

Connect Garmin, WHOOP, Oura, Apple Health and 40+ apps so Claude can analyse your training, sleep and HRV and send workouts straight to your watch.

By HealthspanOS AG

Add athletedata in Claude (opens in new tab)

Hevy

Hevy is a mobile app for tracking gym workouts. Analyse your workouts, build programs and save them to Hevy.

By Hevy Studios S.L.

Add Hevy in Claude (opens in new tab)

Flexpa

All your health records, from your doctor's office to your health insurance, in one place

By Flexpa

Add Flexpa in Claude (opens in new tab)

Data from The Demographic and Health Surveys Program

By ICF

Add Demographic and Health Surveys in Claude (opens in new tab)

Zocdoc

Find in-network doctors, see ratings from real patients, and book instantly

By Zocdoc

Add Zocdoc in Claude (opens in new tab)