Alma

Your nutrition data, inside every Claude conversation.

Add to Claude
(opens in new tab)

Alma is an AI nutrition coach that tracks what you eat, monitors 25+ micronutrients per meal, and scores your diet quality in real time using Harvard's Alternate Healthy Eating Index. Connect Alma to Claude and your full nutrition context comes with you: meals logged, nutrient gaps, Alma Score trends, and coaching history. Ask Claude questions about your actual diet, get personalized guidance, and close nutritional gaps faster. Built for anyone serious about eating better, from everyday health optimizers to GLP-1 patients and performance athletes.

Tools

  • get_user_profile
  • get_meal_data
  • get_alma_score_data
  • get_goals
  • get_weight_history

Only use plugins from developers you trust. Anthropic does not control which tools developers make available and cannot verify that they will work as intended or that they won’t change.

View all plugins

Strava

Analyze, summarize, and explore your Strava data

Add Strava in Claude (opens in new tab)

Function Health

Lab test insights, health answers, nutrition plans

Add Function Health in Claude (opens in new tab)

HealthEx

Connect your health records for personalized insights

Add HealthEx in Claude (opens in new tab)

Health Data Avatar (HDA)

Your complete health history structured for Claude

Add Health Data Avatar (HDA) in Claude (opens in new tab)

Beckett

Save what you work on with Claude as projects, checklists, reminders, and more. Plan your week, organize notes, save recipes, build meal plans and grocery lists, or track your workouts. Open everything in beckett on your phone or computer and keep working on it with Claude.

Add Beckett in Claude (opens in new tab)

Elfcare

Explore your Elfcare test results

Add Elfcare in Claude (opens in new tab)