Alpha Vantage MCP Server

Stock market data: stocks, options, fundamentals, earnings, SEC filings, indices, news, exchange rates, commodities, and other trading signals to power your quantitative finance workflow

Add to Claude
(opens in new tab)

Real-time and historical stock prices, quotes, and price history for any ticker, spanning stocks, ETFs, mutual funds, options, forex, commodities, and global indices. Licensed by major global exchanges for institutional-grade accuracy.

Access 200+ global market indices, ETF profiles and sector allocations, and top gainers/losers/most active tickers. Pull company fundamentals, financial statements, P/E ratio, EPS, market cap, and dividend yield.

Ingest earnings call transcripts, track earnings and IPO calendars, monitor insider transactions and institutional holdings, and review stock splits and dividends. Score news sentiment by ticker, and analyze options chains, put-call ratios, and volume/open-interest ratios for market positioning and sentiment analysis.

Query 50+ technical indicators (RSI, MACD, moving averages, Bollinger Bands, VWAP, and more), plus advanced rolling and fixed-window analytics for volatility, correlation, and performance metrics, ideal for backtesting and building trading strategies.

Check forex and currency exchange rates, global commodity prices (gold, silver, oil, natural gas, agricultural goods), and economic indicators like GDP, CPI, inflation, unemployment, treasury yields, and the federal funds rate.

Built for portfolio analysis, valuation modeling, quantitative research, and agentic workflows, from quick ticker lookups to multi-step financial analysis.

Tools

  • AD
  • ADD_TWO_NUMBERS
  • ADOSC
  • ADX
  • ADXR
  • ALL_COMMODITIES
  • ALUMINUM
  • ANALYTICS_FIXED_WINDOW
  • ANALYTICS_SLIDING_WINDOW
  • APO
  • AROON
  • AROONOSC
  • ATR
  • BALANCE_SHEET
  • BBANDS
  • BOP
  • BRENT
  • CASH_FLOW
  • CCI
  • CMO
  • COFFEE
  • COMPANY_OVERVIEW
  • COPPER
  • CORN

Only use plugins from developers you trust. Anthropic does not control which tools developers make available and cannot verify that they will work as intended or that they won’t change.

View all plugins

Stripe

Payment processing and financial infrastructure tools

By Stripe

Add Stripe in Claude (opens in new tab)

Retiring January 2027. Send QuickBooks invoices, estimates, payment links; get reports, bills, customers, leads, payroll, benchmarks and loans. Move to Intuit QuickBooks to keep working in Claude.

By Intuit QuickBooks

Add [Retiring] Intuit QuickBooks in Claude (opens in new tab)

Xero

Access your Xero financials from any conversation

By Xero Limited

Add Xero in Claude (opens in new tab)

Hostinger Connector

Manage your Hostinger services via Claude — deploy websites, launch eCommerce stores, configure domains and DNS, control VPS servers, run email marketing campaigns, and manage your subscriptions.

By Hostinger

Add Hostinger Connector in Claude (opens in new tab)

Interactive Brokers (IBKR)

Trade, invest, analyze, and manage global markets

By Interactive Brokers

Add Interactive Brokers (IBKR) in Claude (opens in new tab)

NetSuite

Connect Claude to NetSuite data for analysis & insights

By Oracle NetSuite

Add NetSuite in Claude (opens in new tab)