alphaXiv

Fast search and full-text access over arXiv pre-prints

Add to Claude
(opens in new tab)

Fast retrieval (both keyword and embedding search) tools across the millions of papers in the arXiv corpus. Give your agent context on the latest research papers.

Tools

  • answer_pdf_queries
  • get_paper_content
  • read_files_from_github
  • embedding_similarity_search
  • full_text_papers_search
  • agentic_paper_retrieval

Only use plugins from developers you trust. Anthropic does not control which tools developers make available and cannot verify that they will work as intended or that they won’t change.

View all plugins

Consensus

Explore scientific research

By Consensus

Add Consensus in Claude (opens in new tab)

PubMed

Search biomedical literature from PubMed

By Anthropic

Add PubMed in Claude (opens in new tab)

Firecrawl

Search and extract web data

By Firecrawl

Add Firecrawl in Claude (opens in new tab)

SciSpace

Search 280M+ research papers for literature reviews, then build evidence tables with AI columns for methods, results, limitations and datasets

By SciSpace

Add SciSpace in Claude (opens in new tab)

Scite

Evidence-based answers grounded in research

By Scite

Add Scite in Claude (opens in new tab)

Wiley Scholar Gateway

Enhance responses with scholarly research and citations

By John Wiley & Sons Inc.

Add Wiley Scholar Gateway in Claude (opens in new tab)