Alpic

Manage your MCP Servers and MCP Apps hosted on Alpic

Add to Claude
(opens in new tab)

Manage your projects, debug deployments, and check analytics for any MCP server and MCP App you host with Alpic.ai

Tools

  • deployment-logs
  • get-analytics
  • list-projects
  • list-teams
  • show-analytics

Only use plugins from developers you trust. Anthropic does not control which tools developers make available and cannot verify that they will work as intended or that they won’t change.

View all plugins

Supabase

Auto-connect

Manage databases, authentication, and storage

By Supabase

Add Supabase in Claude (opens in new tab)

Vercel

Auto-connect

Analyze, debug, and manage projects and deployments

By Vercel

Add Vercel in Claude (opens in new tab)

Datadog

Auto-connect

Debug and resolve issues using Datadog telemetry

By Datadog

Add Datadog in Claude (opens in new tab)

Netlify

Create, deploy, manage, and secure websites on Netlify.

By Netlify

Add Netlify in Claude (opens in new tab)

Cloudflare

Build websites and applications, and manage your Cloudflare account

By Cloudflare

Add Cloudflare in Claude (opens in new tab)

Sentry

Search, query, and debug errors intelligently

By Sentry.io

Add Sentry in Claude (opens in new tab)