Alteryx

Find Alteryx assets, answer business questions with Alteryx Auto Insights, and build and run workflows for governed, repeatable business analysis.

Add to Claude
(opens in new tab)

What’s included

  • AlteryxConnects to us1.alteryxcloud.com
  • Alteryx LocalRuns on your computer

  • alteryx-asset-discoveryFind and verify existing Alteryx assets and datasets before designing or building a solution. Use when a request depends on knowing what already exists — locating workflows, macros, or data related to…
  • alteryx-designerInspect, build, edit, run, repair, and validate Alteryx workflows, macros, and analytic apps, including `.yxmd`, `.yxmc`, and `.yxwz` artifacts. Use for data preparation, reconciliation, compliance re…
  • alteryx-insightsAnswer business data questions using the Alteryx One Insights toolset, powered by Alteryx Auto Insights. Use for analyzing totals, trends, changes between periods, goal variance, correlations, and out…
View all plugins

Notion

Auto-connect

Connect your Notion workspace to search, update, and power workflows across tools

Add Notion in Claude (opens in new tab)

Supabase

Auto-connect

Manage databases, authentication, and storage

Add Supabase in Claude (opens in new tab)

Small Business

Pre-built small business workflows to help you run and grow your business. Supports a majority of the tools you already use. You approve every step that touches money or customers. Install and then ask Claude to help you get onboarded.

Add Small Business in Claude (opens in new tab)

Lovable

Auto-connect

Build, iterate, inspect, and deploy Lovable apps

Add Lovable in Claude (opens in new tab)

Google Drive

Search, read, and upload files instantly

Add Google Drive in Claude (opens in new tab)

Microsoft 365

Access SharePoint, OneDrive, Outlook, and Teams directly in Claude

Add Microsoft 365 in Claude (opens in new tab)