Altimate Code

Delegates dbt and warehouse work to altimate-code, a specialized CLI agent with 100+ purpose-built data tools (SQL analysis, column-level lineage, dbt build/test/run, warehouse profiling, FinOps, connectivity to Snowflake, BigQuery, Redshift, Databricks, Postgres, MySQL, DuckDB).

  • Install in
  • Plugin source View source
  • Installs 33

Delegates dbt and warehouse work to altimate-code, a specialized CLI agent with 100+ purpose-built data tools (SQL analysis, column-level lineage, dbt build/test/run, warehouse profiling, FinOps, connectivity to Snowflake, BigQuery, Redshift, Databricks, Postgres, MySQL, DuckDB).

Other plugins

Frontend Design

Frontend design skill for UI/UX implementation

Superpowers

Core skills library for Claude Code: TDD, debugging, collaboration patterns, and proven techniques

Code Review

Automated code review for pull requests using multiple specialized agents with confidence-based scoring

Context7

Upstash Context7 MCP server for up-to-date documentation lookup. Connects to Context7's hosted remote MCP server (https://mcp.context7.com/mcp) — no local Node.js or npx required — to pull version-specific documentation and code examples directly from source repositories into your LLM context. Authenticate with Context7 when prompted.

Code Simplifier

Agent that simplifies and refines code for clarity, consistency, and maintainability while preserving functionality

Playwright

Browser automation and end-to-end testing MCP server by Microsoft. Enables Claude to interact with web pages, take screenshots, fill forms, click elements, and perform automated browser testing workflows.