Amadeus Travel Builder

Build applications including travel-related capabilities on live Amadeus data with Amadeus Travel Builder APIs. Expose flight search, tour and activity recommendations, real-time pricing and booking links, airport and city lookup, and other travel capabilities with no API docs to read first.

Add to Claude
(opens in new tab)
  • Developer tierVerified plugins come from developers whose identity Anthropic has verified. Learn more. Verified
  • Made by Amadeus
  • Categories Travel, APIs

What’s included

  • activity-searchWrite application code that calls the Amadeus Travel Builder APIs for tours and activities - top activities at a destination, smart product recommendations filtered by traveler type, interests, price…
  • airline-code-lookupWrite application code that calls the Amadeus Travel Builder APIs to resolve IATA or ICAO airline codes to airline business and common names, one at a time or in batches. Use when building an app that…
  • airport-city-searchWrite application code for a unified airport and city typeahead on the Amadeus Travel Builder APIs - keyword search across airports and cities by name or IATA code, ranked by traveler traffic, plus by…
  • city-searchWrite application code that calls the Amadeus Travel Builder APIs to match a typed city keyword (optionally scoped to a country) to cities with their coordinates, their IATA city code when they have o…
  • flight-searchWrite application code that calls the Amadeus Travel Builder APIs to search flights, returning priced offers from multiple airlines in a single call - one-way, return, and complex multi-city / open-ja…
  • nearest-airportsWrite application code that calls the Amadeus Travel Builder APIs to turn a geographic coordinate (latitude/longitude) into airports within a configurable radius (up to 500 km), ranked by relevance, d…
View all plugins

Small Business

Pre-built small business workflows to help you run and grow your business. Supports a majority of the tools you already use. You approve every step that touches money or customers. Install and then ask Claude to help you get onboarded.

Add Small Business in Claude (opens in new tab)

Booking.com

Find hotels, homes and more

Add Booking.com in Claude (opens in new tab)

Vercel

Build and deploy web apps and agents

Add Vercel in Claude (opens in new tab)

Expedia

Plan travel: search flights and hotels with real-time prices and maps

Add Expedia in Claude (opens in new tab)

Kiwi.com

Search flights in Claude

Add Kiwi.com in Claude (opens in new tab)

Sales

Prep calls, summarize and follow up, research accounts, review deals and pipeline, and write the forecast, using the CRM, email, calendar and chat tools your team already uses, or uploaded files. Updates records, drafts or sends email, posts to chat and books meetings when you ask.

Add Sales in Claude (opens in new tab)