Amass Connector

Life sciences intelligence, unified — publications, trials, drugs, genes, regulatory approvals, and patents in one cross-linked connector

Add to Claude
(opens in new tab)

**The biomedical intelligence layer for AI**

Search and reason across 60M+ cross-linked life science records — including peer-reviewed publications, conferences, clinical trials, drugs, genes, regulatory approvals, and patents — from a single connector.

Instead of searching individual databases, Amass gives Claude access to a unified biomedical knowledge layer where entities are linked across sources, enabling richer retrieval, evidence synthesis, and scientific reasoning with full source attribution.

## What you can do

Use Amass to power workflows such as:

- Scientific literature reviews

- Drug and target discovery

- Clinical trial landscape analysis

- Regulatory intelligence (FDA & EMA)

- Drug approval and label comparison

- Patent landscape and freedom-to-operate research

- Gene, target and biomarker exploration

- Due diligence and competitive intelligence

- AI agents that require grounded biomedical evidence

## Included *Cores

**BioMedCore**

BioMedCore (43M+ records: peer-reviewed publications from PubMed/PMC and conference abstracts from society meetings)

**TrialCore**

1.2M+ clinical trials from ClinicalTrials.gov and international registries (ChiCTR, CTRI, EU-CTR, JPRN, IRCT, and more), linked to drugs, diseases, publications and regulatory outcomes.

**DrugCore**

22K+ harmonized drugs and molecules — including 5,200+ approved — with modality, mechanism of action, targets, development stage, synonyms, structures and ChEMBL relationships.

**RegulatoryCore**

7K+ FDA and EMA approvals, backed by 466K+ parsed document sections — labels, SmPCs, EPARs, review documents and regulatory history.

**GeneCore**

42K+ human genes enriched with target intelligence, druggability, clinical evidence, tractability, DepMap essentiality, safety liabilities and cross-links to drugs, trials and publications.

**PatentCore** *(Preview)*

16M+ life science patents with full-text search, CPC/IPC classifications, patent families, assignees, inventors and chemical compounds.

Tools

  • get_amass_biomedcore_record
  • get_amass_drugcore_record
  • get_amass_genecore_record
  • get_amass_patentcore_record
  • get_amass_regulatorycore_document_section
  • get_amass_regulatorycore_record
  • get_amass_trialcore_record
  • search_amass_biomedcore_records
  • search_amass_drugcore_records
  • search_amass_genecore_records
  • search_amass_patentcore_records
  • search_amass_regulatorycore_records
  • search_amass_trialcore_records
  • send_feedback

Only use plugins from developers you trust. Anthropic does not control which tools developers make available and cannot verify that they will work as intended or that they won’t change.

View all plugins

PubMed

Search biomedical literature from PubMed

By Anthropic

Add PubMed in Claude (opens in new tab)

Vercel

Auto-connect

Analyze, debug, and manage projects and deployments

By Vercel

Add Vercel in Claude (opens in new tab)

Firecrawl

Search and extract web data

By Firecrawl

Add Firecrawl in Claude (opens in new tab)

Context7

Up-to-date docs for LLMs and AI code editors

By Context7

Add Context7 in Claude (opens in new tab)

Stripe

Payment processing and financial infrastructure tools

By Stripe

Add Stripe in Claude (opens in new tab)

Consensus

Explore scientific research

By Consensus

Add Consensus in Claude (opens in new tab)