Amazon Ads by Markifact

Create, manage and report on Amazon Ads in Claude. Markifact's Amazon Ads MCP builds Sponsored Products, Brands and Display campaigns, manages budgets, bids, keywords and targets, and runs ACoS and search term reports. Every change waits for your approval.

Other plugins

Frontend Design

Frontend design skill for UI/UX implementation

Superpowers

Core skills library for Claude Code: TDD, debugging, collaboration patterns, and proven techniques

Code Review

Automated code review for pull requests using multiple specialized agents with confidence-based scoring

Context7

Upstash Context7 MCP server for up-to-date documentation lookup. Connects to Context7's hosted remote MCP server (https://mcp.context7.com/mcp) — no local Node.js or npx required — to pull version-specific documentation and code examples directly from source repositories into your LLM context. Authenticate with Context7 when prompted.

Code Simplifier

Agent that simplifies and refines code for clarity, consistency, and maintainability while preserving functionality

Playwright

Browser automation and end-to-end testing MCP server by Microsoft. Enables Claude to interact with web pages, take screenshots, fill forms, click elements, and perform automated browser testing workflows.