Amazon Ads Optimizer – Automations.app

12 Amazon Ads skills for Sponsored Products, Sponsored Brands, display, keyword and ASIN targeting, bids, budgets, ACoS, ROAS, and reporting.

Add to Claude
(opens in new tab)

What’s included

  • amazon-ads-account-auditReview an Amazon Ads account export to identify measurable opportunities across campaign types, budgets, targeting and retail readiness.
  • amazon-ads-acos-roasCalculate and explain Amazon Ads ACoS, ROAS and contribution-based targets using mature attributed sales.
  • amazon-ads-amc-measurementDesign privacy-safe Amazon Marketing Cloud measurement briefs from authorized aggregate outputs and known datasets.
  • amazon-ads-attribution-qaReconcile Amazon Ads reported sales and purchases across ad products, totals and attribution definitions.
  • amazon-ads-budget-pacingDiagnose Amazon Ads campaign pacing and propose budget allocation changes within the approved total.
  • amazon-ads-display-reviewReview Amazon display campaigns by goal, audience and attribution; suggest non-mutating optimization tests.
View all plugins

Shopify

Build, manage, and analyze your Shopify store

Add Shopify in Claude (opens in new tab)

Schedule posts, analyze, and manage social media with AI

Add Metricool Social Media Management in Claude (opens in new tab)

Windsor.ai

Instagram, Meta Ads, Google Ads, Google Analytics, Google Search Console, Google Business Profile, YouTube, TikTok, LinkedIn & 350+ sources. Report on them and manage ads and posts.

Add Windsor.ai in Claude (opens in new tab)

Small Business

Pre-built small business workflows to help you run and grow your business. Supports a majority of the tools you already use. You approve every step that touches money or customers. Install and then ask Claude to help you get onboarded.

Add Small Business in Claude (opens in new tab)

Windsor.ai for Social Media

Analyze and post organic social content across Instagram, Facebook, TikTok, YouTube, LinkedIn, Threads and Google Business Profile. Reply to comments and reviews, update videos and listings.

Add Windsor.ai for Social Media in Claude (opens in new tab)

Stripe

Payment processing and financial infrastructure tools

Add Stripe in Claude (opens in new tab)