Amazon Location Service

Guide developers through adding maps, places search, geocoding, routing, and other geospatial features with Amazon Location Service, including authentication setup, SDK integration, and best practices.

  • Install in
  • Plugin sourceView source
  • Installs3,328

Guides developers through integrating geospatial features into applications using Amazon Location Service. The plugin provides expert assistance across six capability areas: interactive maps with MapLibre GL JS, places search and geocoding, route calculation and optimization, geofences and device tracking, address verification, and API key management. It includes reference documentation for authentication setup, SDK integration patterns, and common pitfall avoidance.

The plugin connects to the AWS MCP server for live API access and bundles detailed implementation guides covering dynamic map rendering (with style customization, markers, and popups), text and nearby search with autocomplete, multi-stop route calculation with turn-by-turn navigation, and address input workflows. It emphasizes best practices like using resourceless operations to reduce deployment complexity and the bundled JavaScript client for simplified web integration.

How to use: Ask Claude to help you add location features to your project. Example prompts:

  • "Add an interactive map to my web app using Amazon Location Service"
  • "Implement a places search autocomplete with Amazon Location Service"
  • "Calculate a driving route between two addresses and display it on a map"
  • "Set up geocoding to convert addresses to coordinates in my app"
  • "Add address verification to my checkout form using Amazon Location Service"

Other plugins

Frontend Design

Frontend design skill for UI/UX implementation

Superpowers

Core skills library for Claude Code: TDD, debugging, collaboration patterns, and proven techniques

Code Review

Automated code review for pull requests using multiple specialized agents with confidence-based scoring

Context7

Upstash Context7 MCP server for up-to-date documentation lookup. Connects to Context7's hosted remote MCP server (https://mcp.context7.com/mcp) — no local Node.js or npx required — to pull version-specific documentation and code examples directly from source repositories into your LLM context. Authenticate with Context7 when prompted.

Code Simplifier

Agent that simplifies and refines code for clarity, consistency, and maintainability while preserving functionality

Playwright

Browser automation and end-to-end testing MCP server by Microsoft. Enables Claude to interact with web pages, take screenshots, fill forms, click elements, and perform automated browser testing workflows.