Amazon Selling Partner

Connect your Amazon Seller Central account to Claude. Ask about sales, inventory, and listing performance and get recommendations grounded in your own data, not generic advice. Review and approve every action, without switching back to Seller Central. Currently in beta.

Add to Claude
(opens in new tab)

What’s included

  • fba-inbound-managementGuides a seller end-to-end through sending inventory to Amazon's fulfillment network: creating an inbound plan, packing, placement, transportation, delivery windows, and shipment confirmation — plus s…
  • finance-month-end-closerCloses and reconciles a seller's completed Amazon month: it retrieves the monthly activity, the settlements overlapping the month, the balances carried across month boundaries, and the payout statuses…
  • invite-secondary-usersHelps the account owner, an administrator, or a permissions manager of a Seller Central account invite their secondary users to use the Selling Partner plugin. Runs right after the Amazon Selling Part…
  • listing-buyabilityDiagnoses why a seller's listing isn't buyable and relays the specific reason plus the next step. Checks the three things that make a listing buyable — a complete product, a valid purchasable offer, a…
  • listing-compliancePre-flight compliance gate before any listing write. Identifies which Amazon listing and regulatory requirements (FDA, EPA, CPSC, FCC, FTC, disclosures, GTIN, category gating) apply, asks the seller o…
  • listing-issuesFixes listing problems that surface as reported issues on a listing — missing or invalid attributes, and suppressions tied to an issue. Reads the listing's issues (severity + enforcement), prioritizes…

  • /sp-fix-listingFind your suppressed/inactive listings and fix them (with your approval)
  • /sp-sales-dropDiagnose why your Amazon sales dropped and get safe next steps
  • /sp-stockout-checkCheck your FBA inventory for stockout risk and get restock/price options (with your approval)
View all plugins

Small Business

Pre-built small business workflows to help you run and grow your business. Supports a majority of the tools you already use. You approve every step that touches money or customers. Install and then ask Claude to help you get onboarded.

Add Small Business in Claude (opens in new tab)

Notion

Auto-connect

Connect your Notion workspace to search, update, and power workflows across tools

Add Notion in Claude (opens in new tab)

Atlassian

Auto-connect

Search, read and update Jira, Confluence, Bitbucket, Loom and other Atlassian apps with your existing Atlassian permissions.

Add Atlassian in Claude (opens in new tab)

HubSpot

Auto-connect

CRM context for every answer, insight, and action

Add HubSpot in Claude (opens in new tab)

Linear

Auto-connect

Manage issues, projects & team workflows in Linear

Add Linear in Claude (opens in new tab)

ClickUp

Auto-connect

Project management & collaboration for teams & agents

Add ClickUp in Claude (opens in new tab)