Ambiguous

The workspace built for human-AI collaboration. 17 productivity apps reimagined so work flows between your team and agents.

Add to Claude
(opens in new tab)

Ambiguous is the workspace for human-AI collaboration. 17 productivity apps rebuilt from scratch to make work flow across Docs, Mail, Chat, Sheets, CRM, Calendar, and more. Each AI coworker has its own identity and works in the same apps and on the same data like the rest of the team. You can send it an email, message it in chat, assign it a task, or @mention it in a comment. Teams of up to five can use all 17 apps for free, and agents can get started through CLI or MCP in under a minute.

Tools

  • ack_mentions_activity
  • ack_thread_activity
  • add_conditional_format
  • add_connected_element
  • add_deal_line_item
  • add_forwarding_address
  • add_mail_thread_comment_reaction
  • add_pipeline_member
  • add_shared_drive_member
  • add_sheet_column
  • add_sheet_rows
  • add_sheet_tab
  • add_slide
  • add_task_attachment
  • add_task_comment_reaction
  • add_team_member
  • admin_integration_delete
  • admin_integration_update
  • admin_integrations_list
  • admin_integrations_slack_channels
  • admin_invite_delete
  • admin_invite_resend
  • admin_invites_list
  • admin_mail_suppression_create

Only use plugins from developers you trust. Anthropic does not control which tools developers make available and cannot verify that they will work as intended or that they won’t change.

View all plugins

ClickUp

Auto-connect

Project management & collaboration for teams & agents

By ClickUp

Add ClickUp in Claude (opens in new tab)

Wispr Flow

Auto-connect

Your meetings, notes, and tasks from Wispr Flow — now native context for Claude.

By Wispr Flow

Add Wispr Flow in Claude (opens in new tab)

Gmail

Draft replies, summarize threads, & search your inbox

By Google

Add Gmail in Claude (opens in new tab)

Microsoft 365

Access SharePoint, OneDrive, Outlook, and Teams directly in Claude

By Anthropic

Add Microsoft 365 in Claude (opens in new tab)

Slack

Auto-connect

Send messages, create canvases, and fetch Slack data

By Slack

Add Slack in Claude (opens in new tab)

Notion

Auto-connect

Connect your Notion workspace to search, update, and power workflows across tools

By Notion

Add Notion in Claude (opens in new tab)