AMD Skills

AMD's verified Agent Skills in one plugin: route image/audio through local AI on Ryzen AI, serve LLMs on AMD Instinct GPUs with vLLM, optimize inference throughput with Hyperloom, and analyze GPU kernel and PyTorch trace performance.

  • Install in
  • Plugin source View source
  • Installs 446

AMD’s verified Agent Skills in one plugin: route image/audio through local AI on Ryzen AI, serve LLMs on AMD Instinct GPUs with vLLM, optimize inference throughput with Hyperloom, and analyze GPU kernel and PyTorch trace performance.

Other plugins

Frontend Design

Frontend design skill for UI/UX implementation

Superpowers

Core skills library for Claude Code: TDD, debugging, collaboration patterns, and proven techniques

Code Review

Automated code review for pull requests using multiple specialized agents with confidence-based scoring

Context7

Upstash Context7 MCP server for up-to-date documentation lookup. Connects to Context7's hosted remote MCP server (https://mcp.context7.com/mcp) — no local Node.js or npx required — to pull version-specific documentation and code examples directly from source repositories into your LLM context. Authenticate with Context7 when prompted.

Code Simplifier

Agent that simplifies and refines code for clarity, consistency, and maintainability while preserving functionality

Playwright

Browser automation and end-to-end testing MCP server by Microsoft. Enables Claude to interact with web pages, take screenshots, fill forms, click elements, and perform automated browser testing workflows.