Ample Computer
Website and app hosting that Claude runs for you: deploy websites, web apps and APIs, publish them online with a live URL, and add databases, file storage and servers.
Add to Claude (opens in new tab)Ample Computer is website and app hosting that Claude runs for you. Tell Claude what you want to build, or share your code, and Claude deploys it and publishes it online with a live web link. You don't need to set up servers, Docker or a cloud dashboard.
Ample Computer sets up apps written in Node.js, Python, Go, Ruby, PHP, Java, .NET, Elixir and Rust on its own, as well as static websites. For any other language, Claude can create a server, install what the app needs and run it there.
What Claude can do with Ample Computer:
• Websites and web apps: deploy and host websites, web apps and APIs, and update them each time you make a change
• Web links: give each app a name you will remember, with a link like yourapp.ample.run
• Databases: create Postgres, MySQL, Redis or MongoDB databases and connect them to your app for you
• File storage: create storage buckets for images, uploads and other files, and share files with a public link
• Email: send email from your app's own address, such as hello@yourapp.ample.run (paid plans)
• Scheduled jobs: run a task on a timer, such as a report every night or a cleanup every hour
• Servers: create a server, run commands on it and keep bots and background workers running
• Logs: read build and app logs. When a deploy fails, Ample Computer tells Claude what went wrong, who needs to fix it and how
• Your apps: list, check, rename and delete them
Sign in with Google or with a code sent to your email. New accounts start on the free plan, and you don't need a credit card.
Tools
- ample_app_delete
- ample_app_get
- ample_app_list
- ample_app_rename
- ample_bucket_create
- ample_bucket_credentials
- ample_bucket_delete
- ample_bucket_get
- ample_bucket_list
- ample_bucket_publish
- ample_bucket_put
- ample_database_create
- ample_database_delete
- ample_database_get
- ample_database_list
- ample_deploy
- ample_email_disable
- ample_email_enable
- ample_email_get
- ample_email_preview
- ample_email_send
- ample_email_status
- ample_email_template
- ample_execution_get
Only use plugins from developers you trust. Anthropic does not control which tools developers make available and cannot verify that they will work as intended or that they won’t change.


