Amplitude

Use Amplitude like an expert - instrument analytics, discover product opportunities, analyze charts, create dashboards, manage experiments, and understand users and accounts

  • Install in
  • Plugin source View source
  • Installs 2,318

Use Amplitude as an expert analyst — instrument Amplitude, discover product opportunities, analyze charts, create dashboards, manage experiments, and understand users and accounts.

Other plugins

Frontend Design

Frontend design skill for UI/UX implementation

Superpowers

Core skills library for Claude Code: TDD, debugging, collaboration patterns, and proven techniques

Code Review

Automated code review for pull requests using multiple specialized agents with confidence-based scoring

Context7

Upstash Context7 MCP server for up-to-date documentation lookup. Connects to Context7's hosted remote MCP server (https://mcp.context7.com/mcp) — no local Node.js or npx required — to pull version-specific documentation and code examples directly from source repositories into your LLM context. Authenticate with Context7 when prompted.

Code Simplifier

Agent that simplifies and refines code for clarity, consistency, and maintainability while preserving functionality

Playwright

Browser automation and end-to-end testing MCP server by Microsoft. Enables Claude to interact with web pages, take screenshots, fill forms, click elements, and perform automated browser testing workflows.