Amplitude

Search, access, and get insights on your Amplitude data

Add to Claude
(opens in new tab)

Connect your AI workflows to Amplitude's powerful behavior analytics and experimentation platform. The Amplitude MCP server enables seamless integration between AI assistants and your product data, allowing you to search, analyze, and query charts, dashboards, experiments, feature flags, and metrics directly from your AI interface.

Tools

  • get_amp_session_replay_info
  • get_amp_taxonomy
  • get_amp_user_data
  • get_amplitude_agent_analytics_info
  • get_amplitude_charts
  • get_amplitude_context
  • get_data_warehouse_destinations
  • get_from_url
  • get_session_replay_timeline
  • manage_amp_entities
  • manage_amp_events
  • manage_amp_properties
  • query_amplitude_data
  • render_amplitude_chart
  • run_amp
  • search_amp_data_taxonomy
  • search_amp_entities
  • use_amp_ai_visibility
  • use_amp_dashboards
  • use_amp_experiments
  • use_amp_flags
  • use_amp_notebooks
  • use_amp_skill
  • use_amplitude_ai_feedback

Only use plugins from developers you trust. Anthropic does not control which tools developers make available and cannot verify that they will work as intended or that they won’t change.

View all plugins

PostHog

Auto-connect

Query, analyze, and manage your PostHog insights

By PostHog

Add PostHog in Claude (opens in new tab)

Mixpanel

Auto-connect

Analyze, query, and manage your Mixpanel data

By Mixpanel

Add Mixpanel in Claude (opens in new tab)

Pendo

Auto-connect

Connect to Pendo for product and user insights

By Pendo

Add Pendo in Claude (opens in new tab)

Fullstory

Product analytics with receipts. Build segments, compute metrics, and analyze conversions from your Fullstory behavioral data. Then pull the real sessions to back it up.

By Fullstory

Add Fullstory in Claude (opens in new tab)

Enterpret

Get answers from unified feedback of your customers.

By Enterpret Inc

Add Enterpret in Claude (opens in new tab)

Craft.io

Manage your end-to-end product lifecycle - backlog, PRDs, customer feedback, roadmaps, and strategic OKRs - with Claude connected directly to your Craft.io data.

By Craft.io

Add Craft.io in Claude (opens in new tab)