Ampolletta

Claude's usage limits always in view, in plain words · I limiti di Claude sempre in vista, in parole semplici

Add to Claude
(opens in new tab)
  • Developer tierVerified plugins come from developers whose identity Anthropic has verified. Learn more. Verified
  • Made by GLP Labs
  • Categories Claude settings

What’s included

register.tsxHook
View all plugins

Desktop Commander

MCP server for terminal commands, process management, and file operations across text, code, PDF, DOCX, Excel, images, and structured data.

Add Desktop Commander in Claude (opens in new tab)

Plugin Management

Create, customize, and manage plugins tailored to your organization's tools and workflows. Configure MCP servers, adjust plugin behavior, and adapt templates to match how your team works.

Add Plugin Management in Claude (opens in new tab)

Hookify

Easily create hooks to prevent unwanted behaviors by analyzing conversation patterns

Add Hookify in Claude (opens in new tab)

Lawve AI

Discover expert-written skills for legal work

Add Lawve AI in Claude (opens in new tab)

Provision direct cloud access (Vertex AI, Bedrock, Azure AI Foundry, or LLM gateway) for the Claude Office add-in. Generates the customized add-in manifest, walks through Azure admin consent, and writes per-user config via Microsoft Graph extension attributes.

Add Claude for Microsoft 365 Install in Claude (opens in new tab)

pg-aiguide

Search pg and Tiger docs, learn database skills

Add pg-aiguide in Claude (opens in new tab)