Analytics Agent

Ask a question about your data in plain English. Get the number, how it's calculated, and what it's based on. It looks for the rule your team already uses: in your dashboards, models and SQL files, and in past queries if you agree. Works with Snowflake, Databricks and other warehouses and databases your AI tool can query, and with CSV and SQLite files. It only sends SELECT statements.

Add to Claude
(opens in new tab)

What’s included

askGet a number from data and show how it was calculated, as a card. Use when a question needs a number from a warehouse, database, CSV or SQLite file: totals, rates, trends, 'how do we calculate this?'.…Skill
View all plugins

Notion

Auto-connect

Connect your Notion workspace to search, update, and power workflows across tools

Add Notion in Claude (opens in new tab)

Small Business

Pre-built small business workflows to help you run and grow your business. Supports a majority of the tools you already use. You approve every step that touches money or customers. Install and then ask Claude to help you get onboarded.

Add Small Business in Claude (opens in new tab)

Google Drive

Search, read, and upload files instantly

Add Google Drive in Claude (opens in new tab)

Microsoft 365

Access SharePoint, OneDrive, Outlook, and Teams directly in Claude

Add Microsoft 365 in Claude (opens in new tab)

Slack

Auto-connect

Send messages, create canvases, and fetch Slack data

Add Slack in Claude (opens in new tab)

Atlassian

Auto-connect

Search, read and update Jira, Confluence, Bitbucket, Loom and other Atlassian apps with your existing Atlassian permissions.

Add Atlassian in Claude (opens in new tab)