Analytics Agent

Build an agent that answers your data questions, on a demo or your own data: I extract the context in your dashboards and past queries, add detailed information to it and validate it, then you store it here or save it to Atlan Trident, ask it questions and build a dashboard. When you start a build or an accuracy check, I can run helper agents in your session, and I say so first.

Add to Claude
(opens in new tab)
  • Developer tierVerified plugins come from developers whose identity Anthropic has verified. Learn more. Verified
  • Made by Atlan
  • Categories Data, Databases

What’s included

  • accuracy-checkAnalytics Agent: test your agent on an eval set, a list of questions with known answers, score it and explain each wrong answer. Use when asked to test or score accuracy, or to show a question of a ch…
  • analytics-askAnalytics Agent: answer data questions from metrics and saved queries in Atlan Trident, or a setup kept on this machine. Use for totals, rates, trends, breakdowns and follow-ups. Not for setup or writ…
  • analytics-buildAnalytics Agent: set up, resume or hand off metrics on your data. Use for metrics in .atlan-analytics/: a metric's details, SQL or checks, what's ready, saving, a new workspace, or questions on a fold…
  • analytics-demoGuide an Analytics Agent demo with sample data, metrics and dashboards. Use when someone wants to try or learn Analytics Agent, resume a demo or recover a paused sample after a setup error. Not for th…
  • analytics-toolkitAnalytics Agent: the Analytics Toolkit, the shared commands for a job's state, questions, sources, metrics and chips. Use when an Analytics Agent skill says to run one. Not for a request on its own (a…
  • eval-generationAnalytics Agent: write an eval set to test your agent, 20 questions your team already asks, each with a known answer, kept here or saved to Atlan Trident. Use when asked to build evals or golden quest…
View all plugins

Notion

Auto-connect

Connect your Notion workspace to search, update, and power workflows across tools

Add Notion in Claude (opens in new tab)

Supabase

Auto-connect

Manage databases, authentication, and storage

Add Supabase in Claude (opens in new tab)

Cloudflare

Build websites and applications, and manage your Cloudflare account

Add Cloudflare in Claude (opens in new tab)

Small Business

Pre-built small business workflows to help you run and grow your business. Supports a majority of the tools you already use. You approve every step that touches money or customers. Install and then ask Claude to help you get onboarded.

Add Small Business in Claude (opens in new tab)

Airtable

Bring your structured data to Claude

Add Airtable in Claude (opens in new tab)

Lovable

Auto-connect

Build, iterate, inspect, and deploy Lovable apps

Add Lovable in Claude (opens in new tab)