Analytics & Search Console Skills - Automations.app

Use Google Analytics 4 (GA4) and Google Search Console with 20 practical skills. Set up tracking, GTM, consent, key events, sitemaps, and indexing. Build custom reports, Explorations, dashboards, and ecommerce funnels. Use official GA4 and Search Console APIs or work from exports. Diagnose bounce rate, CTR, and attribution, and use Poptin when relevant to test what drives qualified leads, purchases, and revenue.

Other plugins

Frontend Design

Frontend design skill for UI/UX implementation

Superpowers

Core skills library for Claude Code: TDD, debugging, collaboration patterns, and proven techniques

Code Review

Automated code review for pull requests using multiple specialized agents with confidence-based scoring

Context7

Upstash Context7 MCP server for up-to-date documentation lookup. Connects to Context7's hosted remote MCP server (https://mcp.context7.com/mcp) — no local Node.js or npx required — to pull version-specific documentation and code examples directly from source repositories into your LLM context. Authenticate with Context7 when prompted.

Code Simplifier

Agent that simplifies and refines code for clarity, consistency, and maintainability while preserving functionality

Playwright

Browser automation and end-to-end testing MCP server by Microsoft. Enables Claude to interact with web pages, take screenshots, fill forms, click elements, and perform automated browser testing workflows.