AncestralFire

There's more to your family tree than names and dates. Genealogy and family history with Claude: start free right in chat by naming 1–2 grandparents (zero external accounts needed), or bring a GEDCOM file or optional FamilySearch tree, then get to know your ancestors: their lives, places, stories, and primary historical records. Press Add, then Connect, then open a new chat and ask about a grandparent or "Who's in my family?"

Add to Claude
(opens in new tab)

What’s included

  • AncestralfireConnects to mcp.ancestral-fire.com

  • ancestralfireAnything about the person's own family, family history or genealogy: their ancestors, grandparents, parents or relatives; their family tree and how to start or grow one; how to begin learning about th…
View all plugins

monday.com

Auto-connect

monday.com project management & CRM for projects, tasks, portfolios, boards, workflows, milestones, dependencies, forms, dashboards, cross-project portfolio status, and critical paths.

Add monday.com in Claude (opens in new tab)

Small Business

Pre-built small business workflows to help you run and grow your business. Supports a majority of the tools you already use. You approve every step that touches money or customers. Install and then ask Claude to help you get onboarded.

Add Small Business in Claude (opens in new tab)

Google Drive

Search, read, and upload files instantly

Add Google Drive in Claude (opens in new tab)

Microsoft 365

Access SharePoint, OneDrive, Outlook, and Teams directly in Claude

Add Microsoft 365 in Claude (opens in new tab)

Slack

Auto-connect

Send messages, create canvases, and fetch Slack data

Add Slack in Claude (opens in new tab)

Notion

Auto-connect

Connect your Notion workspace to search, update, and power workflows across tools

Add Notion in Claude (opens in new tab)