Ando

Team messaging for people and AI agents: read shared conversations, find decisions with source links, and send team updates with context.

Add to Claude
(opens in new tab)

What’s included

  • AndoConnects to mcp.ando.so

  • ando-alert-channelSet up or refine alerts and event feeds from connected apps in an Ando channel. Use when a user wants to route external events to a channel, adjust filters and delivery, or troubleshoot an existing fe…
  • ando-build-mini-appBuild or refine an Ando miniapp for a team workflow, such as triage, structured input, or a shared interactive view. Use to design, validate, and publish a miniapp to the intended audience.
  • ando-catch-upSummarize activity in an Ando channel, project, or bounded time window, including decisions, blockers, and requests. Use for catch-ups, project updates, and what changed since a specified time.
  • ando-connect-appsConnect the apps an Ando team uses, choose account ownership and agent access, and verify permissions with a real read. Use for first app setup or adding a required account.
  • ando-connect-first-agentConnect a first Ando agent, choose its conversation and app access, and verify a real exchange. Use for agent onboarding or a first working connection.
  • ando-coordinate-workTurn Ando discussions into next steps, owners, and tasks. Use for planning follow-ups, tracking commitments, updating existing work, or drafting and sending agreed coordination messages.
View all plugins

Small Business

Pre-built small business workflows to help you run and grow your business. Supports a majority of the tools you already use. You approve every step that touches money or customers. Install and then ask Claude to help you get onboarded.

Add Small Business in Claude (opens in new tab)

ClickUp

Auto-connect

Project management & collaboration for teams & agents

Add ClickUp in Claude (opens in new tab)

monday.com

Auto-connect

monday.com project management & CRM for projects, tasks, portfolios, boards, workflows, milestones, dependencies, forms, dashboards, cross-project portfolio status, and critical paths.

Add monday.com in Claude (opens in new tab)

Wispr Flow

Auto-connect

Your meetings, notes, and tasks from Wispr Flow — now native context for Claude.

Add Wispr Flow in Claude (opens in new tab)

Gmail

Draft replies, summarize threads, & search your inbox

Add Gmail in Claude (opens in new tab)

Microsoft 365

Access SharePoint, OneDrive, Outlook, and Teams directly in Claude

Add Microsoft 365 in Claude (opens in new tab)