Android-MCP

Lightweight MCP Server for Android Operating System

Add to Claude
(opens in new tab)

Android-MCP is a lightweight, open-source tool that bridge between AI agents and Android devices. Running as an MCP server, it lets LLM agents perform real-world tasks such as **app navigation, UI interaction and automated QA testing** without relying on traditional computer-vision pipelines or preprogramed scripts.

**KEY FEATURES**

- **Native Android Integration**: Interact with UI elements via ADB and the Android Accessibility API.

- **Bring Your Own LLM/VLM**: Works with any language model.

- **Rich Toolset for Mobile Automation**: Pre-built tools for gestures, keystrokes, capture, device state, etc.

- **Real-Time Interaction**: Typical latency between actions ranges 2-4s.

**MINIMUM REQUIREMENTS**

- Python 3.13 or higher

- Android Debug Bridge (ADB)

Ensure ADB is installed and your device is connected/authorized.

- UV Package Manager

This MCP server requires UV, a fast Python package manager.

Installation:

`curl -LsSf https://astral.sh/uv/install.sh | sh`

For detailed installation instructions, [see the UV documentation](https://github.com/astral-sh/uv)

Tools

  • Click
  • Snapshot
  • LongClick
  • Swipe
  • Type
  • Drag
  • Press
  • Notification
  • Wait

Only use plugins from developers you trust. Anthropic does not control which tools developers make available and cannot verify that they will work as intended or that they won’t change.

View all plugins

Google Drive

Search, read, and upload files instantly

By Google

Add Google Drive in Claude (opens in new tab)

Gmail

Draft replies, summarize threads, & search your inbox

By Google

Add Gmail in Claude (opens in new tab)

Google Calendar

Manage your schedule and coordinate meetings effortlessly

By Google

Add Google Calendar in Claude (opens in new tab)

Microsoft 365

Access SharePoint, OneDrive, Outlook, and Teams directly in Claude

By Anthropic

Add Microsoft 365 in Claude (opens in new tab)

Canva

Auto-connect

Search, create, autofill, and export Canva designs

By Canva

Add Canva in Claude (opens in new tab)

Slack

Auto-connect

Send messages, create canvases, and fetch Slack data

By Slack

Add Slack in Claude (opens in new tab)