AngelList

Turn your fund into something you can talk to.

Add to Claude
(opens in new tab)

Fund managers spend too much time on lookups that should be instant: capital call status, LP holdings, valuations, documents. AngelList MCP puts your entire fund at the other end of a prompt. Authenticate once to query capital accounts, distributions, and documents across every vehicle, backed by financials that refresh daily instead of once a quarter. It's the system of record your fund already runs on, now queryable from wherever you work.

Every answer comes with a path back to its source — ask for the underlying document to verify on your terms. Investment decisions get made on current numbers, LP questions get answered on the spot, and the workflows that used to take an email chain are handled in a single prompt. AngelList runs more of a fund's operations than any other platform — formation, banking, capital calls, distributions, taxes, reporting. AngelList MCP makes all of it queryable from wherever you work.

Tools

  • download_document
  • get_capital_account
  • get_capital_call
  • get_close
  • get_company
  • get_deployment
  • get_distribution
  • get_document
  • get_financial_statement
  • get_firm
  • get_me
  • get_rolling_fund
  • get_subscription
  • get_vehicle
  • list_assets
  • list_capital_accounts
  • list_capital_calls
  • list_closes
  • list_companies
  • list_deployments
  • list_distributions
  • list_financial_statements
  • list_firms
  • list_partners

Only use plugins from developers you trust. Anthropic does not control which tools developers make available and cannot verify that they will work as intended or that they won’t change.

View all plugins

Google Drive

Search, read, and upload files instantly

By Google

Add Google Drive in Claude (opens in new tab)

Microsoft 365

Access SharePoint, OneDrive, Outlook, and Teams directly in Claude

By Anthropic

Add Microsoft 365 in Claude (opens in new tab)

Slack

Auto-connect

Send messages, create canvases, and fetch Slack data

By Slack

Add Slack in Claude (opens in new tab)

Notion

Auto-connect

Connect your Notion workspace to search, update, and power workflows across tools

By Notion

Add Notion in Claude (opens in new tab)

Atlassian

Auto-connect

Search, read and update Jira, Confluence, Bitbucket, Loom and other Atlassian apps with your existing Atlassian permissions.

By Atlassian

Add Atlassian in Claude (opens in new tab)

Linear

Auto-connect

Manage issues, projects & team workflows in Linear

By Linear (Linear Orbit, Inc.)

Add Linear in Claude (opens in new tab)