ANJU Singapore Property Search

Search, compare and check Singapore homes for sale and for rent on ANJU (anjuspace.com) from a conversation: HDB flats, condos, executive condos and landed houses. Teaches Claude to set ANJU's search filters from your request (plain-words search only when the filters can't express it), show how ANJU read it, and use ANJU's tools to compare homes, check HDB price history, what's nearby and commute times.

Add to Claude
(opens in new tab)
  • Developer tierVerified plugins come from developers whose identity Anthropic has verified. Learn more. Verified
  • Made by Shark Bunny Studio Pte. Ltd.
  • Categories Travel, Websites

What’s included

  • AnjuConnects to anjuspace.com

  • anju-property-searchSearches ANJU (anjuspace.com) for Singapore homes to buy or rent (HDB flats, condos, executive condos, landed houses) and helps the user decide between them. Sets ANJU's search filters from the user's…
View all plugins

Shopify

Build, manage, and analyze your Shopify store

Add Shopify in Claude (opens in new tab)

HubSpot

Auto-connect

CRM context for every answer, insight, and action

Add HubSpot in Claude (opens in new tab)

Firecrawl

Search and extract web data

Add Firecrawl in Claude (opens in new tab)

Playwright

Browser automation and end-to-end testing MCP server by Microsoft. Enables Claude to interact with web pages, take screenshots, fill forms, click elements, and perform automated browser testing workflows.

Add Playwright in Claude (opens in new tab)

Netlify

Create, deploy, manage, and secure websites on Netlify.

Add Netlify in Claude (opens in new tab)

Lovable

Auto-connect

Build, iterate, inspect, and deploy Lovable apps

Add Lovable in Claude (opens in new tab)