Ankra

Build, ship and operate Kubernetes with Ankra. Connects the hosted Ankra MCP server and adds agent skills for clusters, stacks and Helm addons, GitOps, CI/CD, secrets, observability, security and troubleshooting, plus slash commands to stand up a cluster, ship a service and triage a failure. Some tools pass work to Ankra AI, a model service run by Ankra AB through OpenRouter and Groq; the README says which.

Add to Claude
(opens in new tab)

What’s included

  • AnkraConnects to platform.ankra.app

  • ankra-ai-agentsRun and govern Ankra's AI agents - choosing the model provider and catalogue (Ankra, Anthropic, OpenRouter, or an OpenAI-compatible endpoint such as LiteLLM or vLLM), a member's own Anthropic or OpenR…
  • ankra-ai-gatewayConfigure Ankra's AI Gateway across Slack, Microsoft Teams, GitHub, GitLab, and Bitbucket - per-connection Ask/Agent safety modes, the AI code review on every pull request (per-repository rules, relat…
  • ankra-alerts-webhooksRoute Ankra's platform notifications to Slack, Microsoft Teams, Discord, PagerDuty or a custom webhook - creating destinations (webhook URLs or bot channels), routing rules that filter by kind, severi…
  • ankra-app-integrationsConnect an application to services and secrets that already exist in an Ankra organisation - an LLM gateway such as LiteLLM or vLLM, a container registry such as Harbor, a database, an object store, o…
  • ankra-applicationsTake source code from a Git repository to a running deployment on one or many Ankra clusters - registering an application, the generated Dockerfile, chart and `.ankra/pipeline.yaml` (Ankra Pipelines,…
  • ankra-backupsProtect every stateful stack into a backup vault and restore from it - `ankra backup vaults` (the S3-compatible buckets cluster backups and migration data move through), protecting a stack or an appli…

  • /ankra-connect-appConnect an application to an existing platform service and its secrets (LiteLLM, Harbor, a database, an internal API)
  • /ankra-hardenRun a security pass over an Ankra organisation: tokens, access grants, secrets, and image findings
  • /ankra-new-clusterStand up a new Ankra cluster: provider, region, instance family, GitOps, ingress, DNS and TLS
  • /ankra-profileCapture a working cluster stack as a reusable, parameterised stack profile for the fleet
  • /ankra-promotePromote a verified change from dev or staging to production across one or many clusters
  • /ankra-ship-serviceShip the code in this repository to a live, verified deployment on Ankra Pipelines and wire day 2
  • /ankra-triageInvestigate a failing workload, deployment, or Ankra operation and propose the fix
View all plugins

Supabase

Auto-connect

Manage databases, authentication, and storage

Add Supabase in Claude (opens in new tab)

Vercel

Auto-connect

Analyze, debug, and manage projects and deployments

Add Vercel in Claude (opens in new tab)

Cloudflare

Build websites and applications, and manage your Cloudflare account

Add Cloudflare in Claude (opens in new tab)

Netlify

Create, deploy, manage, and secure websites on Netlify.

Add Netlify in Claude (opens in new tab)

Datadog

Auto-connect

Debug and resolve issues using Datadog telemetry

Add Datadog in Claude (opens in new tab)

Superpowers

Core skills library for Claude Code: TDD, debugging, collaboration patterns, and proven techniques

Add Superpowers in Claude (opens in new tab)