Anrok

Read and update Anrok tax data

Add to Claude
(opens in new tab)

Connect Anrok to read transactions, filings, nexus status, customers, exemption certificates, and product mappings. Then take action: create a transaction, add a customer, upload a certificate, or map a new product to the right tax category.

Tools

  • archive_certificate
  • create_certificate
  • create_certificate_request
  • create_customer
  • create_or_update_transaction
  • create_product
  • estimate_transaction_tax
  • get_certificate
  • get_currency_conversion_rates
  • get_customer
  • get_filing_summary
  • get_nexus_status
  • get_product
  • get_transaction
  • get_transaction_summary
  • list_certificates
  • list_customers
  • list_filing_remittances
  • list_filing_transaction_ids
  • list_filings
  • list_jurisdictions
  • list_product_id_mappings
  • list_product_tax_categories
  • list_products

Only use plugins from developers you trust. Anthropic does not control which tools developers make available and cannot verify that they will work as intended or that they won’t change.

View all plugins

Intuit QuickBooks

Categorize bank transactions, reconcile accounts, send invoices, and run reports with QuickBooks in Claude.

By Intuit QuickBooks

Add Intuit QuickBooks in Claude (opens in new tab)

Intuit Accountant Suite

Beta

Categorize, reconcile, close and report on QuickBooks client books, built for accounting and bookkeeping firms.

By Intuit QuickBooks

Add Intuit Accountant Suite in Claude (opens in new tab)

Pennylane

Ask Claude about your Pennylane data: invoices, bank transactions, ledger, financial statements and VAT, read-only.

By Pennylane

Add Pennylane in Claude (opens in new tab)

AnythingMCP

Connect Claude to SAP, weclapp, DATEV, Odoo, Etsy, Shopware, Billbee, Sendcloud, Deutsche Bahn, Telegram, Bundesbank & 180+ business APIs — or turn any REST, SOAP, GraphQL or SQL API into MCP tools.

By helpcode.ai

Add AnythingMCP in Claude (opens in new tab)

Gemini

Connect AI assistants to live crypto markets, prediction markets, your trading accounts, all through our secure read-only plugin

By Gemini Space Station, LLC

Add Gemini in Claude (opens in new tab)

etoro

etoro. Where Our Collective Intelligence Meets Your Claude

By etoro

Add etoro in Claude (opens in new tab)