Anry

Connects Claude to your website and your ads, so it can say where you're losing customers, what each leak costs and what to change, from what actually happened. Also what AI assistants answer about you and how you're found on Google, with the playbooks Anry's own analysts reason from. It reads sessions recorded on your own site by the tag you install, which you disclose to your visitors; form inputs are masked inside the browser and a browser sending Global Privacy Control is not recorded at

Add to Claude
(opens in new tab)
  • Developer tierVerified plugins come from developers whose identity Anthropic has verified. Learn more. Verified
  • Made by Flowganise Pty Ltd

What’s included

  • AnryConnects to mcp.anry.io

  • anry-bootstrapUse for any question about a site's revenue, conversions, paid ads performance, setup, or what visitors did; how it is found on Google; or what ChatGPT, Perplexity, Google AI Mode or Claude answer abo…
View all plugins

Shopify

Build, manage, and analyze your Shopify store

Add Shopify in Claude (opens in new tab)

HubSpot

Auto-connect

CRM context for every answer, insight, and action

Add HubSpot in Claude (opens in new tab)

Firecrawl

Search and extract web data

Add Firecrawl in Claude (opens in new tab)

Playwright

Browser automation and end-to-end testing MCP server by Microsoft. Enables Claude to interact with web pages, take screenshots, fill forms, click elements, and perform automated browser testing workflows.

Add Playwright in Claude (opens in new tab)

Small Business

Pre-built small business workflows to help you run and grow your business. Supports a majority of the tools you already use. You approve every step that touches money or customers. Install and then ask Claude to help you get onboarded.

Add Small Business in Claude (opens in new tab)

Netlify

Create, deploy, manage, and secure websites on Netlify.

Add Netlify in Claude (opens in new tab)