Answering Service Care

Check your Answering Service Care messages, set up follow-up To Dos, update who's on call and how they're reached, and see your balance with a secure link to pay in the Client Portal.

  • Made by Answering Service Care
  • Plugin source View source

Other plugins

Frontend Design

Frontend design skill for UI/UX implementation

Superpowers

Core skills library for Claude Code: TDD, debugging, collaboration patterns, and proven techniques

Code Review

Automated code review for pull requests using multiple specialized agents with confidence-based scoring

Context7

Upstash Context7 MCP server for up-to-date documentation lookup. Connects to Context7's hosted remote MCP server (https://mcp.context7.com/mcp) — no local Node.js or npx required — to pull version-specific documentation and code examples directly from source repositories into your LLM context. Authenticate with Context7 when prompted.

Code Simplifier

Agent that simplifies and refines code for clarity, consistency, and maintainability while preserving functionality

Playwright

Browser automation and end-to-end testing MCP server by Microsoft. Enables Claude to interact with web pages, take screenshots, fill forms, click elements, and perform automated browser testing workflows.