Antwork

Plan, draft, schedule and publish across 14 networks from chat: Instagram, TikTok, LinkedIn, YouTube, X, Facebook, Threads, Pinterest, Bluesky, Mastodon, Discord, Telegram, Slack and Google Business Profile. Free plan, OAuth sign-in, no API key. Adds skills for content calendars, repurposing one piece across platforms, campaigns, post ideas, variations on what went viral, brand voice, analytics and audits, plus 5 audit agents.

Add to Claude
(opens in new tab)

What’s included

  • AntworkConnects to api.antwork.io

  • antworkRouter for the Antwork social-media toolkit. Use when the user wants a multi-step Antwork workflow through its MCP connector — a content calendar, repurposing one piece across platforms, a campaign or…
  • antwork-analyticsUse when the user wants to understand how their social content is performing through Antwork — pulling engagement metrics, ranking top posts, spotting per-platform trends, comparing time periods, or t…
  • antwork-auditUse when the user wants a full audit, health check, or scorecard of their social-media presence managed through Antwork — engagement performance, voice consistency, posting cadence, content quality, a…
  • antwork-calendarUse when the user wants to plan and batch-schedule a content calendar through Antwork — filling a week or month with posts across accounts, spacing them at the workspace's preferred times, and avoidin…
  • antwork-campaignUse when the user wants to run a multi-post campaign or launch week through Antwork — a sequence of posts spread over days that build toward a goal (product launch, event, sale, announcement, content…
  • antwork-ideasUse when the user wants content ideas, hooks, or angles for their social posts grounded in what has actually worked for their account — not generic brainstorming. Trigger on phrases like "give me post…

  • antwork-cadenceRead-only analysis agent for the Antwork audit. Owns the Cadence & Timing dimension — posting frequency, gaps and clustering, whether posts hit the preferred posting times, and the scheduling backlog.…
  • antwork-contentRead-only analysis agent for the Antwork audit. Owns the Content Quality dimension — hook strength, CTA presence, hashtag use, char-limit fit, and AI "tells" in the actual copy. Invoked by antwork-aud…
  • antwork-growthRead-only analysis agent for the Antwork audit. Owns the Platform Coverage & Growth dimension — which platforms are connected and healthy, missing high-value channels, campaign usage, and repurposing…
  • antwork-performanceRead-only analysis agent for the Antwork audit. Owns the Performance dimension — engagement totals, trends over time, top/bottom posts, and which platforms convert. Invoked by antwork-audit; not for d…
  • antwork-voice-analystRead-only analysis agent for the Antwork audit. Owns the Voice Consistency dimension — whether each account's posts read as one recognizable author, and whether Antwork-drafted posts match the account…
View all plugins

Small Business

Pre-built small business workflows to help you run and grow your business. Supports a majority of the tools you already use. You approve every step that touches money or customers. Install and then ask Claude to help you get onboarded.

Add Small Business in Claude (opens in new tab)

Gmail

Draft replies, summarize threads, & search your inbox

Add Gmail in Claude (opens in new tab)

Microsoft 365

Access SharePoint, OneDrive, Outlook, and Teams directly in Claude

Add Microsoft 365 in Claude (opens in new tab)

Canva

Auto-connect

Search, create, autofill, and export Canva designs

Add Canva in Claude (opens in new tab)

Slack

Auto-connect

Send messages, create canvases, and fetch Slack data

Add Slack in Claude (opens in new tab)

Figma

Auto-connect

Generate diagrams and better code from Figma context

Add Figma in Claude (opens in new tab)