AnythingMCP

Connect Claude to SAP, weclapp, DATEV, Odoo, Etsy, Shopware, Billbee, Sendcloud, Deutsche Bahn, Telegram, Bundesbank & 180+ business APIs — or turn any REST, SOAP, GraphQL or SQL API into MCP tools.

Add to Claude
(opens in new tab)

AnythingMCP turns the APIs your business already runs on into tools Claude can use — without writing a connector.

180+ ready-made connectors, one click each:

• German & European business software: weclapp, DATEV, easybill, Billbee, Xentral, Personio, Lexware, Shopware, ScopeVisio, Odoo, Bitrix24, deutsche Bahn

• E-commerce & marketplaces: Etsy, WooCommerce, Magento, Amazon Seller Central, eBay, Kaufland, Vinted, Mercado Libre

• Shipping: DHL, DPD, GLS, Sendcloud, Shipcloud

• Payments & finance: Mollie, GoCardless, Adyen, Wise, Stripe, Bundesbank, VIES VAT validation

• CRM & sales: Pipedrive, Zoho, Close, Attio, Apollo, HubSpot

• Messaging & social: Telegram, WhatsApp Business, Discord, Reddit, Pinterest, LINE

• Open data: Deutsche Bahn, Destatis, Handelsregister, OpenPLZ, Companies House, Nominatim, NINA

…and many more.

Or bring your own API. Paste an OpenAPI/Swagger URL, a WSDL, a GraphQL endpoint, a Postman collection or a database connection string and AnythingMCP generates the tools, schemas and auth. Works with REST, SOAP, GraphQL, PostgreSQL, MySQL and SQL Server.

Try asking:

• "What is the 10-year Bund yield today?"

• "Is DE811569869 a valid EU VAT number?"

• "Show my open weclapp quotations older than two weeks."

• "Which Etsy listings sold last week?"

• "Any active civil-protection warnings in Germany right now?"

Your credentials stay yours: every call runs with the API keys or OAuth tokens you configured, inside your own workspace, with a per-tool audit log. During sign-in you choose exactly which MCP servers Claude may reach, and you can change or revoke that any time — no reconnect needed.

Self-hosted (AGPL) or cloud. EU-hosted in Frankfurt, GDPR-ready. Built in Freiburg, Germany.

Tools

  • anythingmcp_describe_tool
  • anythingmcp_get_configuration_url
  • anythingmcp_get_workspace_guide
  • anythingmcp_list_connectors
  • anythingmcp_run_read_tool
  • anythingmcp_run_write_tool
  • anythingmcp_search_tools
  • kg_how_to_obtain

Only use plugins from developers you trust. Anthropic does not control which tools developers make available and cannot verify that they will work as intended or that they won’t change.

View all plugins

Notion

Auto-connect

Connect your Notion workspace to search, update, and power workflows across tools

By Notion

Add Notion in Claude (opens in new tab)

Atlassian

Auto-connect

Search, read and update Jira, Confluence, Bitbucket, Loom and other Atlassian apps with your existing Atlassian permissions.

By Atlassian

Add Atlassian in Claude (opens in new tab)

Supabase

Auto-connect

Manage databases, authentication, and storage

By Supabase

Add Supabase in Claude (opens in new tab)

HubSpot

Auto-connect

CRM context for every answer, insight, and action

By HubSpot

Add HubSpot in Claude (opens in new tab)

Linear

Auto-connect

Manage issues, projects & team workflows in Linear

By Linear (Linear Orbit, Inc.)

Add Linear in Claude (opens in new tab)

Cloudflare

Build websites and applications, and manage your Cloudflare account

By Cloudflare

Add Cloudflare in Claude (opens in new tab)