API Connections - Automations.app

12 independent API connection skills for secure authentication, validation, field discovery, read-only queries, pagination, sync, caching, quotas, normalization, permissions and credential lifecycle.

Add to Claude
(opens in new tab)
  • Developer tierVerified plugins come from developers whose identity Anthropic has verified. Learn more. Verified
  • Made by Automations.app
  • Categories Data, APIs

What’s included

  • api-account-permission-planningDesign workspace-to-account/property authorization, multi-account selection and immediate revocation checks for API reports.
  • api-auth-method-mappingDesign least-privilege authentication for an API connector, including API keys, bearer tokens, OAuth and vendor-specific methods without sharing real secrets.
  • api-cache-and-freshnessDesign scoped API report caching, fresh retrieval, stale-result labeling and invalidation without cross-account leaks.
  • api-connection-validationDesign a bounded read-only API health check that verifies account identity, approved scopes, selected resources and a real data response.
  • api-connector-selectionCompare authorized APIs for a business reporting use case and build a connector decision matrix covering access, resources, freshness, quotas, and data-sharing rights.
  • api-credential-lifecycleDraft a secure API credential lifecycle plan for encrypted storage, expiration, rotation, disconnect and revocation verification.
View all plugins

Small Business

Pre-built small business workflows to help you run and grow your business. Supports a majority of the tools you already use. You approve every step that touches money or customers. Install and then ask Claude to help you get onboarded.

Add Small Business in Claude (opens in new tab)

AWS Data Analytics

Data lake, analytics, search, streaming, ETL, and orchestration workflows with S3 Tables, AWS Glue, Athena, Amazon Redshift, Amazon OpenSearch Service, Amazon MSK, Amazon Managed Service for Apache Flink, Amazon MWAA, Amazon SageMaker Catalog, and Amazon EMR. Covers managed Iceberg tables on S3 Tables, ingestion from JDBC databases (Oracle, SQL Server, PostgreSQL, MySQL, RDS), Amazon Redshift, Snowflake, BigQuery, and DynamoDB, AWS Glue Data Catalog inventory and asset discovery, federated

Add AWS Data Analytics in Claude (opens in new tab)

Oracle AI Data Platform Workbench Spark connectors for Claude Code. 26 connector skills covering Oracle, OCI, SaaS, JDBC, object storage, streaming, REST, Excel, and multi-cloud data sources, including dedicated DB2 and Azure SQL guidance.

Add Oracle AI Data Platform Workbench Spark Connectors in Claude (opens in new tab)

Allium

Query blockchain data across 135+ chains with Allium. Search schemas, run SQL, and build Explorer queries, charts, and dashboards.

Add Allium in Claude (opens in new tab)

ETL Integrator

Generate ETL scripts, REST and GraphQL connectors and webhook handlers with Fibtec's ETL Integrator, from Claude Code. Drives the etlgen command-line client.

Add ETL Integrator in Claude (opens in new tab)

Open Targets

Drug target discovery and prioritisation platform. The Open Targets Platform is a comprehensive tool that supports systematic identification and prioritisation of potential therapeutic drug targets, integrating publicly available datasets to build and score target-disease associations.

Add Open Targets in Claude (opens in new tab)