Apify

Run ready-made Actors from Apify, the largest marketplace of tools for AI, or build and publish your own.

Add to Claude
(opens in new tab)

What’s included

  • apify-actor-developmentDevelop, debug, and deploy Apify Actors - serverless cloud programs for web scraping, automation, and data processing. Use when creating new Actors, modifying existing ones, or troubleshooting Actor c…
  • apify-actorizationConvert existing projects into Apify Actors - serverless cloud programs. Actorize JavaScript/TypeScript (SDK with Actor.init/exit), Python (async context manager), or any language (CLI wrapper). Use w…
  • apify-generate-output-schemaGenerate output schemas (dataset_schema.json, output_schema.json, key_value_store_schema.json) for an Apify Actor by analyzing its source code. Use when creating or updating Actor output schemas.
  • apify-sdk-integrationIntegrate Apify into an existing JavaScript/TypeScript or Python application using the apify-client package. Use when adding web scraping, automation, or data extraction capabilities to an existing ap…
  • apify-ultimate-scraperUniversal AI-powered web scraper for any platform. Scrape data from Instagram, Facebook, TikTok, YouTube, LinkedIn, X/Twitter, Google Maps, Google Search, Google Trends, Reddit, Airbnb, Yelp, and 15+…

  • apifyApify agent for web scraping, automation, and Actor development. Routes user requests to the appropriate skill or MCP tool based on intent.
View all plugins

Playwright

Browser automation and end-to-end testing MCP server by Microsoft. Enables Claude to interact with web pages, take screenshots, fill forms, click elements, and perform automated browser testing workflows.

Add Playwright in Claude (opens in new tab)

Lovable

Auto-connect

Build, iterate, inspect, and deploy Lovable apps

Add Lovable in Claude (opens in new tab)

Google Drive

Search, read, and upload files instantly

Add Google Drive in Claude (opens in new tab)

Microsoft 365

Access SharePoint, OneDrive, Outlook, and Teams directly in Claude

Add Microsoft 365 in Claude (opens in new tab)

Slack

Auto-connect

Send messages, create canvases, and fetch Slack data

Add Slack in Claude (opens in new tab)

Notion

Auto-connect

Connect your Notion workspace to search, update, and power workflows across tools

Add Notion in Claude (opens in new tab)