Apify

Extract data from any website with thousands of tools.

Add to Claude
(opens in new tab)

Apify is the world’s largest marketplace of tools for web scraping, crawling, data extraction, and web automation. You can use these tools (called Actors) to extract structured data from social media, e-commerce, search engines, maps, travel sites, or any other website.

Tools

  • abort-actor-run
  • apify--rag-web-browser
  • apify--screenshot-url
  • apify--web-fetch
  • apify--website-content-crawler
  • fetch-actor-details
  • fetch-actor-details-widget
  • fetch-apify-docs
  • get-actor-run
  • get-actor-run-list
  • get-actor-run-log
  • get-dataset
  • get-dataset-items
  • get-dataset-list
  • get-dataset-schema
  • get-key-value-store
  • get-key-value-store-keys
  • get-key-value-store-list
  • get-key-value-store-record
  • report-problem
  • search-actors
  • search-actors-widget
  • search-apify-docs

Only use plugins from developers you trust. Anthropic does not control which tools developers make available and cannot verify that they will work as intended or that they won’t change.

View all plugins

Wispr Flow

Auto-connect

Your meetings, notes, and tasks from Wispr Flow — now native context for Claude.

By Wispr Flow

Add Wispr Flow in Claude (opens in new tab)

Notion

Auto-connect

Connect your Notion workspace to search, update, and power workflows across tools

By Notion

Add Notion in Claude (opens in new tab)

Atlassian

Auto-connect

Search, read and update Jira, Confluence, Bitbucket, Loom and other Atlassian apps with your existing Atlassian permissions.

By Atlassian

Add Atlassian in Claude (opens in new tab)

HubSpot

Auto-connect

CRM context for every answer, insight, and action

By HubSpot

Add HubSpot in Claude (opens in new tab)

Linear

Auto-connect

Manage issues, projects & team workflows in Linear

By Linear (Linear Orbit, Inc.)

Add Linear in Claude (opens in new tab)

Granola

Auto-connect

The AI notepad for meetings, now in Claude. Ask about your notes, transcripts and meeting context.

By Granola

Add Granola in Claude (opens in new tab)