Apify

Extract data from any website with thousands of scrapers, crawlers, and automations on Apify Store.

Add to Claude
(opens in new tab)

Apify is the world's largest marketplace of tools for web scraping, crawling, data extraction, and web automation. Get structured data from social media, e-commerce, search engines, maps, travel sites, or any other website.

Tools

  • readme

Only use plugins from developers you trust. Anthropic does not control which tools developers make available and cannot verify that they will work as intended or that they won’t change.

View all plugins

Google Drive

Search, read, and upload files instantly

By Google

Add Google Drive in Claude (opens in new tab)

Gmail

Draft replies, summarize threads, & search your inbox

By Google

Add Gmail in Claude (opens in new tab)

Google Calendar

Manage your schedule and coordinate meetings effortlessly

By Google

Add Google Calendar in Claude (opens in new tab)

Microsoft 365

Access SharePoint, OneDrive, Outlook, and Teams directly in Claude

By Anthropic

Add Microsoft 365 in Claude (opens in new tab)

Canva

Auto-connect

Search, create, autofill, and export Canva designs

By Canva

Add Canva in Claude (opens in new tab)

Slack

Auto-connect

Send messages, create canvases, and fetch Slack data

By Slack

Add Slack in Claude (opens in new tab)