Apollo

Prospect, enrich leads, load outreach sequences, and query sales analytics with Apollo.io — one-click MCP server integration for Claude Code and Cowork.

Add to Claude
(opens in new tab)

The Apollo plugin offers 3 pre-built skills that chain multiple Apollo APIs into complete sales workflows — no manual steps, no tab switching. Enrich any contact from a name, email, or LinkedIn URL. Prospect by describing your ICP in plain English and get ranked leads. Find, enrich, and load contacts into a sequence in one shot.

Instant contact enrichment:
"Who is the CEO of Figma?" — Apollo returns a full contact card with email, phone, title, location, and company details in seconds, even for fuzzy lookups where an exact match isn't available.

ICP-driven prospecting:
"Find me 20 CFOs at Series B fintech companies in the US with over 200 employees." — Apollo searches for matching companies, bulk-enriches firmographic data, finds decision-makers, and returns a ranked lead table with ICP fit scores.

One-shot sequence loading:
"Find and enroll decision-makers at my top 10 target accounts into my Q1 outbound sequence." — Apollo finds the contacts, enriches them, deduplicates, and bulk-loads them into your sequence with a full enrollment summary before and after enrollment.

Other plugins

Frontend Design

Frontend design skill for UI/UX implementation

Superpowers

Core skills library for Claude Code: TDD, debugging, collaboration patterns, and proven techniques

Code Review

Automated code review for pull requests using multiple specialized agents with confidence-based scoring

Context7

Upstash Context7 MCP server for up-to-date documentation lookup. Connects to Context7's hosted remote MCP server (https://mcp.context7.com/mcp) — no local Node.js or npx required — to pull version-specific documentation and code examples directly from source repositories into your LLM context. Authenticate with Context7 when prompted.

Code Simplifier

Agent that simplifies and refines code for clarity, consistency, and maintainability while preserving functionality

Playwright

Browser automation and end-to-end testing MCP server by Microsoft. Enables Claude to interact with web pages, take screenshots, fill forms, click elements, and perform automated browser testing workflows.