Apollo.io

Find leads by hiring and funding signals, enrich contacts, and manage outreach sequences

Add to Claude
(opens in new tab)

Apollo is a B2B sales intelligence and sales engagement platform connected to Claude. Search Apollo's database for people by title, seniority, location, and time in role, and for companies by industry, size, technology stack, funding, hiring, and headcount growth. Find companies using a specific technology and the senior people who work there.

Surface hiring, funding, and headcount-growth signals from company data and job postings, then save people as contacts and companies as accounts and organize them in lists. Enrich people with work emails and, where available, phone numbers. Revealing phone numbers uses additional credits. Enrich companies using their website domains to find industry, headcount, revenue, and funding details, one at a time or in batches.

Keep your pipeline moving: create and search deals, log phone calls, and manage tasks. Draft personalized, multi-step email sequences and create them in Apollo for your review. Add contacts to existing sequences with your confirmation, and track sent emails, opens, and replies by sequence.

Tools

  • apollo_enrich_organization
  • apollo_enrich_person
  • apollo_bulk_enrich_people
  • apollo_search_people
  • apollo_search_organizations
  • apollo_search_contacts
  • apollo_get_job_postings
  • apollo_create_contacts
  • apollo_update_contacts
  • apollo_search_sequences
  • apollo_add_contacts_to_sequence
  • apollo_remove_contacts_from_sequence
  • apollo_list_email_accounts

Only use plugins from developers you trust. Anthropic does not control which tools developers make available and cannot verify that they will work as intended or that they won’t change.

View all plugins

HubSpot

Auto-connect

CRM context for every answer, insight, and action

By HubSpot

Add HubSpot in Claude (opens in new tab)

Shopify

Build, manage, and analyze your Shopify store

By Shopify

Add Shopify in Claude (opens in new tab)

monday.com

Auto-connect

monday.com project management & CRM for projects, tasks, portfolios, boards, workflows, milestones, dependencies, forms, dashboards, cross-project portfolio status, and critical paths.

By monday.com

Add monday.com in Claude (opens in new tab)

Retiring January 2027. Send QuickBooks invoices, estimates, payment links; get reports, bills, customers, leads, payroll, benchmarks and loans. Move to Intuit QuickBooks to keep working in Claude.

By Intuit QuickBooks

Add [Retiring] Intuit QuickBooks in Claude (opens in new tab)

Salesforce - Beta

Sell, serve, and operate at scale with Salesforce.

By Salesforce

Add Salesforce - Beta in Claude (opens in new tab)

Pipedrive

Find deals, update records, manage activities and work with your live CRM data using natural language.

By Pipedrive

Add Pipedrive in Claude (opens in new tab)