Apollo Skills

Agent skills for AI coding agents working with Apollo GraphQL tools and technologies

  • Install in
  • Plugin source View source
  • Installs 800

Apollo GraphQL agent skills for Claude Code — Apollo Client, Server, Federation, Connectors, Router, Rover CLI, iOS, Kotlin, and the Apollo MCP server. Covers schema design, query optimization, and GraphQL best practices.

Other plugins

Frontend Design

Frontend design skill for UI/UX implementation

Superpowers

Core skills library for Claude Code: TDD, debugging, collaboration patterns, and proven techniques

Code Review

Automated code review for pull requests using multiple specialized agents with confidence-based scoring

Context7

Upstash Context7 MCP server for up-to-date documentation lookup. Connects to Context7's hosted remote MCP server (https://mcp.context7.com/mcp) — no local Node.js or npx required — to pull version-specific documentation and code examples directly from source repositories into your LLM context. Authenticate with Context7 when prompted.

Code Simplifier

Agent that simplifies and refines code for clarity, consistency, and maintainability while preserving functionality

Playwright

Browser automation and end-to-end testing MCP server by Microsoft. Enables Claude to interact with web pages, take screenshots, fill forms, click elements, and perform automated browser testing workflows.