AppFolio Realm-X

Operate your portfolio directly from Claude

Add to Claude
(opens in new tab)

Use Claude to get real work done in AppFolio. Go deep with data analysis and create reports and presentations, build and trigger complex workflows to run in AppFolio, and drive actions across leasing, maintenance, accounting, and communications. Your AppFolio user permissions securely govern all activity. Through this connector Claude gets more than just API access – it can talk agent-to-agent with Realm-X and handle multi-step processes from prompt to completion. Extend your AppFolio experience to Claude and get work done wherever you work best.

Tools

  • chat

Only use plugins from developers you trust. Anthropic does not control which tools developers make available and cannot verify that they will work as intended or that they won’t change.

View all plugins

Small Business

Pre-built small business workflows to help you run and grow your business. Supports a majority of the tools you already use. You approve every step that touches money or customers. Install and then ask Claude to help you get onboarded.

Add Small Business in Claude (opens in new tab)

ClickUp

Auto-connect

Project management & collaboration for teams & agents

Add ClickUp in Claude (opens in new tab)

Gmail

Draft replies, summarize threads, & search your inbox

Add Gmail in Claude (opens in new tab)

Microsoft 365

Access SharePoint, OneDrive, Outlook, and Teams directly in Claude

Add Microsoft 365 in Claude (opens in new tab)

Slack

Auto-connect

Send messages, create canvases, and fetch Slack data

Add Slack in Claude (opens in new tab)

Atlassian

Auto-connect

Search, read and update Jira, Confluence, Bitbucket, Loom and other Atlassian apps with your existing Atlassian permissions.

Add Atlassian in Claude (opens in new tab)