AppFollow AI Toolkit

Find and track apps, understand what users complain about, and find keyword opportunities — analyst workflows over the AppFollow MCP, using your own OAuth-authenticated session.

Add to Claude
(opens in new tab)
  • Developer tierVerified plugins come from developers whose identity Anthropic has verified. Learn more. Verified
  • Categories Product, APIs, Websites

What’s included

  • AppfollowConnects to mcp.appfollow.io

  • aso-auditRead-only ASO audit of one app on the App Store or Google Play, per market — eight scored checks (listing fill, top terms in the text, terms close to page one, keyword gaps against search rivals, sear…
  • competitorsFind an app's real competitors in one region on one or both platforms, add the chosen ones to tracking, and build a competitive audit — share of search across live store results, newly discovered comp…
  • feedback-analysisAnalyze app or collection feedback over a window — KPIs with prev-window deltas, rating/volume/ sentiment trends, anomaly callouts, and ranked top bugs + feature requests — then emit a structured find…
  • keyword-trackingTrack an app's keywords over time. A first full review sets a baseline of where the tracked keywords rank; later check-ins (two keyword-list reads each) compare against the skill's own tracking log an…
  • searchFind an app on the App Store / Google Play and start tracking it in AppFollow, then hand structured app references to the feedback-analysis and keyword-tracking skills. Read-only search + dedupe works…
  • using-appfollowAlways-loaded discipline for every AppFollow toolkit skill. Read this before calling any AppFollow MCP tool. Enforces the preview→approval→confirm write ritual, the shared MCP error-code vocabulary, a…

  • /aso-analysisRenamed to /keyword-tracking. This alias will be removed in a later release.
  • /aso-auditRun a read-only ASO audit of one app — eight scored checks per market, up to three dated priorities, and the credit cost stated before the first paid call.
  • /competitorsFind an app's real competitors in one region, add the chosen ones to tracking, and build a competitive audit — share of search, newly discovered rivals, category position, and 30-day rating velocity.
  • /feedback-analysisBuild an AppFollow feedback report (KPIs, trends, anomalies, top bugs & requests) for an app, a collection, or a chosen subset of a collection's apps over a window.
  • /keyword-trackingTrack an app's keywords over time — a full review sets the baseline, weekly check-ins tell you what moved, and you can add or remove tracked keywords — for an app, a collection, or a chosen subset of…
  • /searchFind an app on the App Store / Google Play via the AppFollow MCP and start tracking it, then hand structured app refs to the report skills.
View all plugins

Shopify

Build, manage, and analyze your Shopify store

Add Shopify in Claude (opens in new tab)

HubSpot

Auto-connect

CRM context for every answer, insight, and action

Add HubSpot in Claude (opens in new tab)

Firecrawl

Search and extract web data

Add Firecrawl in Claude (opens in new tab)

Small Business

Pre-built small business workflows to help you run and grow your business. Supports a majority of the tools you already use. You approve every step that touches money or customers. Install and then ask Claude to help you get onboarded.

Add Small Business in Claude (opens in new tab)

Playwright

Browser automation and end-to-end testing MCP server by Microsoft. Enables Claude to interact with web pages, take screenshots, fill forms, click elements, and perform automated browser testing workflows.

Add Playwright in Claude (opens in new tab)

Netlify

Create, deploy, manage, and secure websites on Netlify.

Add Netlify in Claude (opens in new tab)