Appointment Booking for GoHighLevel

See your GoHighLevel week, find free times, and book, move or cancel appointments after you approve. Also confirms tomorrow's visits, lists no-shows and blocks time off in your calendars. You get all MakeBox tools for GoHighLevel, not only appointments: more than 700 actions for contacts, conversations, deals, workflows, invoices, emails, social posts, AI agents and more. One MakeBox plan covers all the tools and all MakeBox plugins for GoHighLevel.

Add to Claude
(opens in new tab)

What’s included

  • Makebox GhlConnects to mcp.makebox.ai

  • block-time-offBlock hours or days in a GoHighLevel calendar so nobody can book them, change a block or remove it, after approval. Use when someone says block, close or take off time, I am away, on vacation, holiday…
  • book-appointmentBook an appointment in a GoHighLevel calendar for an existing or a new customer, after approval. Use when someone says book, schedule, put in the calendar, make an appointment, sign up or add a visit…
  • confirm-visitsCheck which coming GoHighLevel appointments are confirmed, read what customers answered, and send a short confirmation text to the rest after approval. Use when someone asks who confirmed, wants to co…
  • find-free-timesFind free appointment times in a GoHighLevel calendar and turn them into an offer for a customer. Use when someone asks when am I free, for open slots, availability or the next opening, wants a few ti…
  • handle-no-showsList GoHighLevel customers who missed their appointment, note who came and who did not, and write a message to rebook them. Use when someone asks about no-shows, missed appointments, who did not come…
  • more-gohighlevel-toolsRead or change any other part of GoHighLevel than appointments, and show everything MakeBox can do there. Use when no other installed skill fits, always before the first tool call, also for a short co…
  • move-or-cancel-appointmentMove a GoHighLevel appointment to another time or cancel it, after approval, with a free time checked first. Use when someone says reschedule, move, change, push back, postpone, cancel or call off a v…
  • show-scheduleShow the GoHighLevel calendar for today, tomorrow or this week with each visit, customer, time and status. Use when someone asks what is on my calendar, my schedule, my appointments or bookings, who i…
View all plugins

HubSpot

Auto-connect

CRM context for every answer, insight, and action

Add HubSpot in Claude (opens in new tab)

Small Business

Pre-built small business workflows to help you run and grow your business. Supports a majority of the tools you already use. You approve every step that touches money or customers. Install and then ask Claude to help you get onboarded.

Add Small Business in Claude (opens in new tab)

ClickUp

Auto-connect

Project management & collaboration for teams & agents

Add ClickUp in Claude (opens in new tab)

monday.com

Auto-connect

monday.com project management & CRM for projects, tasks, portfolios, boards, workflows, milestones, dependencies, forms, dashboards, cross-project portfolio status, and critical paths.

Add monday.com in Claude (opens in new tab)

Gmail

Draft replies, summarize threads, & search your inbox

Add Gmail in Claude (opens in new tab)

Microsoft 365

Access SharePoint, OneDrive, Outlook, and Teams directly in Claude

Add Microsoft 365 in Claude (opens in new tab)