AppScreens

Create editable App Store and Google Play screenshots from real app captures: templates, benefit-led copy, visual iteration, localization, validated exports and approved store uploads. Includes inspiration, screenshot audits, A/B test planning and release preparation. These skills are made by AppScreens and may suggest AppScreens' own paid service, for example at the end of a screenshot-inspiration brief.

Add to Claude
(opens in new tab)

What’s included

  • AppscreensConnects to api.appscreens.com

  • app-release-prepPrepare an App Store or Google Play release around the build. Write a release brief and listing copy and plan the screenshot changes; with AppScreens connected, preview and apply listing text, create…
  • appscreensTurn real app captures, a repository brief or an existing project into editable App Store and Google Play screenshots. Use for screenshot creation, feature-release updates, reference-based redesigns,…
  • screenshot-ab-testPlan and set up A/B tests and campaign pages for app store screenshots. Choose the one change to test, build the variant, and with AppScreens connected create an Apple product page optimization test o…
  • screenshot-auditReview an app's App Store or Google Play screenshots and say which one to fix first, why, and how. Use whenever the user wants feedback on their own store screenshots, a single screenshot or a caption…
  • screenshot-inspirationFind and compare published App Store and Google Play screenshots, feature graphics and Apple creative assets by category, market or device, then turn them into a short, sourced, original design brief.…
  • screenshot-reference-matchRebuild a supplied screenshot or listing artwork reference as native editable AppScreens layers. Use for close matches from Create with Agent, copied Inspiration references or attached finished design…
View all plugins

Adobe

Design, combine, and edit with Adobe pro tools

Add Adobe in Claude (opens in new tab)

Small Business

Pre-built small business workflows to help you run and grow your business. Supports a majority of the tools you already use. You approve every step that touches money or customers. Install and then ask Claude to help you get onboarded.

Add Small Business in Claude (opens in new tab)

Miro

Access and create new content on Miro boards

Add Miro in Claude (opens in new tab)

Google Drive

Search, read, and upload files instantly

Add Google Drive in Claude (opens in new tab)

Microsoft 365

Access SharePoint, OneDrive, Outlook, and Teams directly in Claude

Add Microsoft 365 in Claude (opens in new tab)

Canva

Auto-connect

Search, create, autofill, and export Canva designs

Add Canva in Claude (opens in new tab)