AppTweak

Ask questions and analyze apps, keywords, competitors, and markets using AppTweak data.

Add to Claude
(opens in new tab)

What’s included

  • AppTweak MCPConnects to app.apptweak.com

  • apptweak-guidanceExplains the two AppTweak AI plugins — the AppTweak plugin (this plugin; interactive analysis of AppTweak data) and AppTweak API (for developers building on the AppTweak API) — and when each is the ri…
View all plugins

Small Business

Pre-built small business workflows to help you run and grow your business. Supports a majority of the tools you already use. You approve every step that touches money or customers. Install and then ask Claude to help you get onboarded.

Add Small Business in Claude (opens in new tab)

ASOSpy

New

App Store and Google Play market intelligence for Claude: find apps, read installs and revenue estimates, top charts, keyword research, user reviews and ad data through the ASOSpy MCP server, with six research skills.

Add ASOSpy in Claude (opens in new tab)

Microsoft Docs

Access official Microsoft documentation, API references, and code samples for Azure, .NET, Windows, and more.

Add Microsoft Docs in Claude (opens in new tab)

NetSuite AI Companion

Guide AI assistants using NetSuite AI Connector.

Add NetSuite AI Companion in Claude (opens in new tab)

Microsoft Dataverse

Microsoft Dataverse plugin for coding agents, covering record CRUD, bulk data operations, advanced queries, schema and metadata, administration, security, environment management, and solution lifecycle through MCP, CLI, and SDK workflows.

Add Microsoft Dataverse in Claude (opens in new tab)

Provision direct cloud access (Vertex AI, Bedrock, Azure AI Foundry, or LLM gateway) for the Claude Office add-in. Generates the customized add-in manifest, walks through Azure admin consent, and writes per-user config via Microsoft Graph extension attributes.

Add Claude for Microsoft 365 Install in Claude (opens in new tab)