AppTweak API

Explore the AppTweak API documentation and execute API requests from your coding agent.

Add to Claude
(opens in new tab)
  • Developer tierVerified plugins come from developers whose identity Anthropic has verified. Learn more. Verified
  • Made by AppTweak
  • Categories Engineering, APIs

What’s included

  • AppTweak API MCPConnects to app.apptweak.com

  • apptweak-api-guidanceExplains the two AppTweak AI plugins — AppTweak API (this plugin; for developers building on the AppTweak API) and the AppTweak plugin (interactive analysis of AppTweak data) — and when each is the ri…
View all plugins

Atlassian

Auto-connect

Search, read and update Jira, Confluence, Bitbucket, Loom and other Atlassian apps with your existing Atlassian permissions.

Add Atlassian in Claude (opens in new tab)

Superpowers

Core skills library for Claude Code: TDD, debugging, collaboration patterns, and proven techniques

Add Superpowers in Claude (opens in new tab)

Supabase

Auto-connect

Manage databases, authentication, and storage

Add Supabase in Claude (opens in new tab)

Vercel

Auto-connect

Analyze, debug, and manage projects and deployments

Add Vercel in Claude (opens in new tab)

Linear

Auto-connect

Manage issues, projects & team workflows in Linear

Add Linear in Claude (opens in new tab)

Context7

Up-to-date docs for LLMs and AI code editors

Add Context7 in Claude (opens in new tab)