Appwrite

Appwrite tools for Claude Code, including SDK skills, the hosted Appwrite MCP server, and deployment commands.

  • Install in
  • Plugin source View source
  • Installs 725

Appwrite tools for Claude Code, including SDK skills, Appwrite MCP servers, and deployment commands.

Other plugins

Frontend Design

Frontend design skill for UI/UX implementation

Superpowers

Core skills library for Claude Code: TDD, debugging, collaboration patterns, and proven techniques

Code Review

Automated code review for pull requests using multiple specialized agents with confidence-based scoring

Context7

Upstash Context7 MCP server for up-to-date documentation lookup. Connects to Context7's hosted remote MCP server (https://mcp.context7.com/mcp) — no local Node.js or npx required — to pull version-specific documentation and code examples directly from source repositories into your LLM context. Authenticate with Context7 when prompted.

Code Simplifier

Agent that simplifies and refines code for clarity, consistency, and maintainability while preserving functionality

Playwright

Browser automation and end-to-end testing MCP server by Microsoft. Enables Claude to interact with web pages, take screenshots, fill forms, click elements, and perform automated browser testing workflows.