Aqua

AQUA - AI-powered Quality & Unified Application Engineering. A staged workflow that takes a new project from idea, or an existing codebase, to shipped features: adaptation of existing code or stack research, deployment setup and cold start, toolkit and agents, then a feature loop built on GitHub Spec Kit, Ponytail and security skills.

Add to Claude
(opens in new tab)

What’s included

  • aquaAQUA (AI-powered Quality & Unified Application Engineering): the entry point and router for a staged project workflow. Use when the user says "aqua", wants to start a new project from an idea, wants t…
  • aqua-adaptAQUA stage 1 for existing code, in place of Discover, Deploy and Init. Brings a project that already exists into AQUA, so work continues as if AQUA had built it. Surveys the code, runs the project's o…
  • aqua-agentsAQUA stage 5. Creates the project's subagents. Designs a small team of agents, each with one job, the skills it uses and the tools it may touch, and writes them to .claude/agents. Use after aqua-toolk…
  • aqua-deployAQUA stage 2: containerization and deployment setup. Decides whether the app runs in Docker, where and how it will be hosted, and collects access to the hosting accounts so the setup can be done for t…
  • aqua-discoverAQUA stage 1. Defines the project. Captures the goal, the problem being solved and the users, then settles the technology direction: takes the user's stack preferences, or researches options and prese…
  • aqua-featureAQUA stage 6. Builds a feature or a change in an AQUA project. Sizes the work first. A small change takes a lean path under Ponytail. A large feature gets research, at least 3 questions, the full GitH…

  • PreToolUseRuns before a tool call
View all plugins

Supabase

Auto-connect

Manage databases, authentication, and storage

Add Supabase in Claude (opens in new tab)

Superpowers

Core skills library for Claude Code: TDD, debugging, collaboration patterns, and proven techniques

Add Superpowers in Claude (opens in new tab)

Vercel

Auto-connect

Analyze, debug, and manage projects and deployments

Add Vercel in Claude (opens in new tab)

Cloudflare

Build websites and applications, and manage your Cloudflare account

Add Cloudflare in Claude (opens in new tab)

Netlify

Create, deploy, manage, and secure websites on Netlify.

Add Netlify in Claude (opens in new tab)

Atlassian

Auto-connect

Search, read and update Jira, Confluence, Bitbucket, Loom and other Atlassian apps with your existing Atlassian permissions.

Add Atlassian in Claude (opens in new tab)