Arca FDA, Trials & PubMed

Free biomedical research and regulatory intelligence: FDA guidance, warning letters, drug labels, device approvals & scientific literature, with original-source citations. No account needed.

Add to Claude
(opens in new tab)

Arca Life Sciences searches public regulatory, clinical and scientific records with citations to original sources. Free, with no Arca account or API key.

FDA records and FDA database research: openFDA, Drugs@FDA, FDA approvals, drug approvals, warning letters, FDA warning letters, complete response letters (CRL), Form 483, FDA inspections, import refusals and enforcement reports.

Drug information: drug labels, package insert, prescribing information, boxed warning, DailyMed, NDC directory and NDC lookup, drug shortages, Orange Book, Purple Book, patents and exclusivity, biosimilars, generic drugs, product-specific guidance, postmarket requirements and postmarketing requirements. Research medication, medicine, labeling and published evidence on drug interactions.

Drug safety and pharmacovigilance: adverse events, FAERS, VAERS, MAUDE, vaccine adverse events, recalls, drug recalls, device recalls and post-market surveillance.

Medical devices: 510(k), 510k database and 510k search, PMA (premarket approval), predicate devices, substantial equivalence, GUDID, UDI, AI-enabled devices, EU MDR and IVDR.

Clinical research: ClinicalTrials.gov clinical trials, including phase 3 trials and clinical evidence. Literature search: PubMed and Europe PMC biomedical literature, scientific papers, research papers, systematic reviews, meta-analysis, citation counts and open access papers. Public health research includes CDC data.

For life sciences, pharma, biotech, drug development, regulatory affairs, regulatory intelligence, medical affairs, quality assurance and medical research. Filters vary by source; missing metadata is reported.

Read-only search of records Arca mirrors, not complete coverage of every database. No access to private documents, patient data or non-public FDA correspondence. Cannot file reports or submissions. Research material, not medical advice.

Tools

  • fetch_source_record
  • list_datasets
  • search_medical
  • search_papers

Only use plugins from developers you trust. Anthropic does not control which tools developers make available and cannot verify that they will work as intended or that they won’t change.

View all plugins

Google Cloud BigQuery

BigQuery: Advanced analytical insights for agents

By Google

Add Google Cloud BigQuery in Claude (opens in new tab)

Notion

Auto-connect

Connect your Notion workspace to search, update, and power workflows across tools

By Notion

Add Notion in Claude (opens in new tab)

Supabase

Auto-connect

Manage databases, authentication, and storage

By Supabase

Add Supabase in Claude (opens in new tab)

HubSpot

Auto-connect

CRM context for every answer, insight, and action

By HubSpot

Add HubSpot in Claude (opens in new tab)

PubMed

Search biomedical literature from PubMed

By Anthropic

Add PubMed in Claude (opens in new tab)

Schedule posts, analyze, and manage social media with AI

By Metricool

Add Metricool Social Media Management in Claude (opens in new tab)