Archera

Archera enables companies to understand and commit to the cloud on the best terms for their business

Add to Claude
(opens in new tab)

Archera connects Claude to your AWS, Azure, and Google Cloud commitment portfolio, so you can plan, analyze, and act on your cloud commitments in plain language, without opening a dashboard.

Archera is a free platform (and AWS partner) to plan, buy, and manage cloud commitments across all three clouds: Reserved Instances, Savings Plans, and Committed Use Discounts. Its differentiator is Guaranteed Commitments — a standard cloud commitment that Archera stands behind, giving you committed-rate savings with a term as short as 30 days instead of a 1- or 3-year lock-in. If your usage changes, you're covered: Archera rebates what you don't use, or releases you from the commitment entirely. Everything runs in your own cloud account — no account takeover, no bulk-buy, no arbitrage. Visibility, forecasting, planning, automation, and native commitment management are free forever; Archera charges a premium only on Guaranteed Commitments you choose to buy, and only while they're saving you money.

With this connector you can:

Check portfolio health per cloud: savings rate, coverage, utilization, expiring commitments, and prioritized next actions.

Inspect individual commitments — what's active, expiring, or underutilized, their daily utilization, and the resources each one covers.

Explore savings and spend: daily savings, costs, premiums, rebates, and total cloud spend over any range, plus invoices and allocation/showback reports.

Search your live resource inventory and the purchasable SKU catalog, and compare commitment offers for a given SKU and quantity.

Build, compare, edit and apply commitment plans (Recommended, Balanced, High Savings, and Agent-Built), model renewals and exchanges.

Tools

  • apply_commitment_plan
  • apply_exchange_recommendations
  • catalog_sku_attributes
  • catalog_sku_details
  • catalog_sku_offer_comparison
  • commitment_attributes
  • commitment_comparison
  • commitment_details
  • commitment_plan_comparison
  • commitment_plan_covered_resources
  • commitment_plan_covered_resources_attributes
  • commitment_plan_covered_resources_summary
  • commitment_plan_details
  • commitment_plan_line_items
  • commitment_plan_recommended
  • commitment_plan_renewal_commitments
  • commitment_plan_template_details
  • commitment_plans_default
  • commitment_types
  • commitments
  • commitments_metrics
  • commitments_summary
  • copy_commitment_plan
  • cost_explorer

Only use plugins from developers you trust. Anthropic does not control which tools developers make available and cannot verify that they will work as intended or that they won’t change.

View all plugins

Supabase

Auto-connect

Manage databases, authentication, and storage

Add Supabase in Claude (opens in new tab)

Cloudflare

Build websites and applications, and manage your Cloudflare account

Add Cloudflare in Claude (opens in new tab)

Notion

Auto-connect

Connect your Notion workspace to search, update, and power workflows across tools

Add Notion in Claude (opens in new tab)

Atlassian

Auto-connect

Search, read and update Jira, Confluence, Bitbucket, Loom and other Atlassian apps with your existing Atlassian permissions.

Add Atlassian in Claude (opens in new tab)

Superpowers

Core skills library for Claude Code: TDD, debugging, collaboration patterns, and proven techniques

Add Superpowers in Claude (opens in new tab)

Vercel

Auto-connect

Analyze, debug, and manage projects and deployments

Add Vercel in Claude (opens in new tab)