Arcjet

Arcjet is the runtime security platform that ships in your AI code. Detect prompt injection, authorize agent tool calls, redact sensitive data, and block bots and abuse. Real-time security building blocks you call inside your app, before an action happens.

Add to Claude
(opens in new tab)

What’s included

  • ArcjetConnects to api.arcjet.com

  • add-ai-protectionDeprecated: use the `arcjet` skill instead. Adds security protection to AI/LLM endpoints and non-HTTP code paths — prompt injection detection, PII blocking, and token budget rate limiting.
  • add-guard-protectionDeprecated: use the `arcjet` skill instead. Adds Arcjet Guard protection to AI agent tool calls, background jobs, queue workers, and other non-HTTP code paths.
  • add-request-protectionDeprecated: use the `arcjet` skill instead. Adds security protection to a server-side route or endpoint — rate limiting, bot detection, email validation, and abuse prevention.
  • arcjetAdd Arcjet security protection to HTTP routes, AI agent tool calls, MCP servers, background jobs, and queue workers. Covers rate limiting, bot detection, email validation, prompt injection, sensitive…
  • integrate-arcjet-guard-agent-framework-goIntegrate Arcjet Guard into Microsoft Agent Framework for Go (github.com/microsoft/agent-framework-go). Wrap a functool or MCP tool with GuardTool, guard every tool an agent can see and screen inbound…
  • integrate-arcjet-guard-claude-agent-sdk-pyIntegrate Arcjet Guard into the Python Claude Agent SDK — wrap authored @tool with guard_tool, and use guard_hooks for UserPromptSubmit inbound plus PreToolUse on unwrapped built-ins / MCP. Use when a…

  • security-analystArcjet security analyst — monitors traffic, investigates threats, manages remote rules, and provides security recommendations using the Arcjet MCP server (with the Arcjet CLI for live request streamin…
View all plugins

Superpowers

Core skills library for Claude Code: TDD, debugging, collaboration patterns, and proven techniques

Add Superpowers in Claude (opens in new tab)

Supabase

Auto-connect

Manage databases, authentication, and storage

Add Supabase in Claude (opens in new tab)

Vercel

Auto-connect

Analyze, debug, and manage projects and deployments

Add Vercel in Claude (opens in new tab)

Cloudflare

Build websites and applications, and manage your Cloudflare account

Add Cloudflare in Claude (opens in new tab)

Playwright

Browser automation and end-to-end testing MCP server by Microsoft. Enables Claude to interact with web pages, take screenshots, fill forms, click elements, and perform automated browser testing workflows.

Add Playwright in Claude (opens in new tab)

Netlify

Create, deploy, manage, and secure websites on Netlify.

Add Netlify in Claude (opens in new tab)