Areta

Bring your real-life context to Claude

Add to Claude
(opens in new tab)

Bring the context of your real life into Claude. Areta turns conversations captured with your wearable into memories you can return to and build on. Connect Areta to recall what was said, connect ideas across conversations, and turn past discussions into useful drafts and next steps. Reflect on your week, recover commitments, or develop a project from the goals and constraints you have already discussed. Search your own memories and those explicitly shared with you, with supporting transcript excerpts to check the details.

Tools

  • fetch_transcript
  • get_live_context
  • list_memory
  • search_memory
  • read_memory_notes

Only use plugins from developers you trust. Anthropic does not control which tools developers make available and cannot verify that they will work as intended or that they won’t change.

View all plugins

Wispr Flow

Auto-connect

Your meetings, notes, and tasks from Wispr Flow — now native context for Claude.

By Wispr Flow

Add Wispr Flow in Claude (opens in new tab)

Notion

Auto-connect

Connect your Notion workspace to search, update, and power workflows across tools

By Notion

Add Notion in Claude (opens in new tab)

Atlassian

Auto-connect

Search, read and update Jira, Confluence, Bitbucket, Loom and other Atlassian apps with your existing Atlassian permissions.

By Atlassian

Add Atlassian in Claude (opens in new tab)

HubSpot

Auto-connect

CRM context for every answer, insight, and action

By HubSpot

Add HubSpot in Claude (opens in new tab)

Linear

Auto-connect

Manage issues, projects & team workflows in Linear

By Linear (Linear Orbit, Inc.)

Add Linear in Claude (opens in new tab)

Granola

Auto-connect

The AI notepad for meetings, now in Claude. Ask about your notes, transcripts and meeting context.

By Granola

Add Granola in Claude (opens in new tab)