Arfiti

The Arfiti finance system inside Claude: the Arfiti connector, the operating guide to its tools, the procedures Arfiti's own agents follow, financial reports, budgets, cost allocation, migration from another system and country setup.

Add to Claude
(opens in new tab)

What’s included

  • ArfitiConnects to mcp.arfiti.com

  • arfiti-account-choiceChoose the ledger account for one purchase in Arfiti - a card charge the bank agent posts or a line of a supplier bill - from the records, in a fixed order of authority (client rule, vendor default, v…
  • arfiti-bank-statement-linesSettle one bank account's (or card programme's) unreconciled statement lines in Arfiti through the MCP tools - confirm a payment-batch line, post a bank entry or payment through submit anchored to the…
  • arfiti-bill-processingProcess one incoming vendor bill in Arfiti end to end through the MCP tools only - read the document, find or delegate the vendor, choose accounts and tax codes from vendor defaults, history and the o…
  • arfiti-billingRun billing for one legal entity in Arfiti through the MCP tools and get the usage it is missing - run the governed billing operation, read which contracts were billed, skipped or held and why, and fo…
  • arfiti-configurationResolve one accounting-configuration problem in Arfiti through the MCP tools - accounts, posting profiles, transaction-type posting links, fiscal periods, payment terms, tax codes, a confirmed entity…
  • arfiti-erpOperate the Arfiti ERP through its MCP connector — post transactions, manage customers, vendors, employees, banking, payroll, expenses, fixed assets, budgets, projects, tax and period close. Use for a…

  • /aged-payablesPresent the server's AP aging with certification, overdue (1+ days) vendors, amounts coming due, credits and optional days payables outstanding over the real period. Uses format_aging.py.
  • /aged-receivablesPresent the server's AR aging with certification, overdue (1+ days) figures, credits, optional days sales outstanding over the real period, and labelled example follow-up. Uses format_aging.py.
  • /author-country-pluginDesign your own country plugin — a payroll calculator or a VAT declaration — that works with your Arfiti company through the same connector
  • /balance-sheetPresent the server's balance sheet with its reconciliation verdict, earnings bridge, optional comparison and labelled liquidity ratios. Uses format_balance_sheet.py.
  • /cash-flowPresent the server's cash flow statement with its opening-to-closing cash bridge and reconciliation verdict. No formatter; the server's rows and totals are shown as returned.
  • /close-migrationFinalize your ERP migration. Runs final verification, presents a migration summary, and advises on next steps for going live with Arfiti.

  • balance-sheet-analyzerAnalyzes a balance sheet or trial balance document, extracts structured account lines, maps them to the entity's chart of accounts, and runs advisory intelligence to detect what additional data is nee…
  • payroll-specialistResearches a country's payroll taxes and contributions, their brackets and ceilings, the authorities an employer pays, and statutory per-diem and mileage limits from official sources, and returns date…
  • tax-researcherResearches a country's indirect taxes (VAT/GST/sales tax), tax authorities and jurisdictions, filing forms and calendars, and withholding tax on payments from official sources, and returns dated, sour…
View all plugins

Small Business

Pre-built small business workflows to help you run and grow your business. Supports a majority of the tools you already use. You approve every step that touches money or customers. Install and then ask Claude to help you get onboarded.

Add Small Business in Claude (opens in new tab)

Notion

Auto-connect

Connect your Notion workspace to search, update, and power workflows across tools

Add Notion in Claude (opens in new tab)

Stripe

Payment processing and financial infrastructure tools

Add Stripe in Claude (opens in new tab)

Retiring January 2027. Send QuickBooks invoices, estimates, payment links; get reports, bills, customers, leads, payroll, benchmarks and loans. Move to Intuit QuickBooks to keep working in Claude.

Add [Retiring] Intuit QuickBooks in Claude (opens in new tab)

Google Drive

Search, read, and upload files instantly

Add Google Drive in Claude (opens in new tab)

Microsoft 365

Access SharePoint, OneDrive, Outlook, and Teams directly in Claude

Add Microsoft 365 in Claude (opens in new tab)