Arfiti Estonia

Estonia country pack for the Arfiti ERP: the monthly VAT return (KMD2 CSV and XSD-validated XML with the KMD INF annex, pre-close validation gate, EC Sales List), gross-to-net payroll with the TSD declaration, the annual report with XBRL for the e-Business Register, and a guided build of a full year's books.

Other plugins

Frontend Design

Frontend design skill for UI/UX implementation

Superpowers

Core skills library for Claude Code: TDD, debugging, collaboration patterns, and proven techniques

Code Review

Automated code review for pull requests using multiple specialized agents with confidence-based scoring

Context7

Upstash Context7 MCP server for up-to-date documentation lookup. Connects to Context7's hosted remote MCP server (https://mcp.context7.com/mcp) — no local Node.js or npx required — to pull version-specific documentation and code examples directly from source repositories into your LLM context. Authenticate with Context7 when prompted.

Code Simplifier

Agent that simplifies and refines code for clarity, consistency, and maintainability while preserving functionality

Playwright

Browser automation and end-to-end testing MCP server by Microsoft. Enables Claude to interact with web pages, take screenshots, fill forms, click elements, and perform automated browser testing workflows.