Articulate

Build interactive training right from Claude

Add to Claude
(opens in new tab)

Connects Claude to Articulate. Describe the training you're creating: topic, goals, who it's for, and how in-depth it should be. Then open and review the outline created for you in Articulate, and generate the full content for your interactive training. You can also search and browse your existing courses.

Key use cases:

- Create a training outline

- List trainings

Tools

  • generate_course_outline
  • list_courses

Only use plugins from developers you trust. Anthropic does not control which tools developers make available and cannot verify that they will work as intended or that they won’t change.

View all plugins

Coursera

Transform your prompts into active skill-building

By Coursera

Add Coursera in Claude (opens in new tab)

Brisk Teaching

Turn your ideas into interactive student activities, standards-aligned materials, and teaching resources

By Brisk Teaching

Add Brisk Teaching in Claude (opens in new tab)

ClickFunnels

Connect Claude to ClickFunnels to view, create, and update your funnels, contacts, courses, and store data.

By ClickFunnels

Add ClickFunnels in Claude (opens in new tab)

O’Reilly

Discover O'Reilly's expert learning content

By O’Reilly Media

Add O’Reilly in Claude (opens in new tab)

DataCamp

DataCamp catalog and team admin for your AI assistant

By DataCamp

Add DataCamp in Claude (opens in new tab)

Udemy Business

Search and explore skill-building resources

By Udemy, Inc.

Add Udemy Business in Claude (opens in new tab)