Asana

Asana project management integration. Connects Claude Code to Asana's V2 MCP server (https://mcp.asana.com/v2/mcp) to create and manage tasks, search projects, update assignments, and track progress. Requires a one-time setup of your own Asana OAuth app — run /asana-setup after installing.

  • Install in
  • Plugin sourceView source
  • Installs10,796

Connect Claude Code to Asana's work management platform with 30+ powerful tools for project and task management. Create tasks, track project status, manage assignments, search across workspaces, and update goals—all through natural language commands directly in your development environment.

Key capabilities include task creation and management, project tracking and status updates, user and team organization, goal updates, typeahead search, and section management. The integration uses OAuth authentication with your Asana account for secure access to your workspace data.

How to use: After connecting your Asana account, interact naturally with your workspace. Try prompts like "Find all my incomplete tasks due this week", "Create a new task in the Marketing project assigned to me", "List all sections in the Product Launch project", or "Show me the status of the Q2 Planning project".

Other plugins

Frontend Design

Frontend design skill for UI/UX implementation

Superpowers

Core skills library for Claude Code: TDD, debugging, collaboration patterns, and proven techniques

Code Review

Automated code review for pull requests using multiple specialized agents with confidence-based scoring

Context7

Upstash Context7 MCP server for up-to-date documentation lookup. Connects to Context7's hosted remote MCP server (https://mcp.context7.com/mcp) — no local Node.js or npx required — to pull version-specific documentation and code examples directly from source repositories into your LLM context. Authenticate with Context7 when prompted.

Code Simplifier

Agent that simplifies and refines code for clarity, consistency, and maintainability while preserving functionality

Playwright

Browser automation and end-to-end testing MCP server by Microsoft. Enables Claude to interact with web pages, take screenshots, fill forms, click elements, and perform automated browser testing workflows.