Asana

Connect to Asana to coordinate tasks, projects, and goals

Add to Claude
(opens in new tab)

Access Asana’s Work Graph directly from Claude to search, create, update, and track tasks, projects, and goals. Coordinate work across teams while connecting AI insights to real deliverables. Complements your Asana workspace with 30+ tools for seamless work management alongside your team’s existing workflows.

Tools

  • create_project_preview
  • create_task_preview
  • search_tasks_preview
  • get_status_overview
  • get_items_for_portfolio
  • get_portfolio
  • get_portfolios
  • get_project
  • get_projects
  • get_task
  • get_tasks
  • get_user
  • get_workspace_users
  • search_objects
  • update_task

Only use plugins from developers you trust. Anthropic does not control which tools developers make available and cannot verify that they will work as intended or that they won’t change.

View all plugins

Atlassian

Auto-connect

Search, read and update Jira, Confluence, Bitbucket, Loom and other Atlassian apps with your existing Atlassian permissions.

By Atlassian

Add Atlassian in Claude (opens in new tab)

HubSpot

Auto-connect

CRM context for every answer, insight, and action

By HubSpot

Add HubSpot in Claude (opens in new tab)

Linear

Auto-connect

Manage issues, projects & team workflows in Linear

By Linear (Linear Orbit, Inc.)

Add Linear in Claude (opens in new tab)

ClickUp

Auto-connect

Project management & collaboration for teams & agents

By ClickUp

Add ClickUp in Claude (opens in new tab)

monday.com

Auto-connect

monday.com project management & CRM for projects, tasks, portfolios, boards, workflows, milestones, dependencies, forms, dashboards, cross-project portfolio status, and critical paths.

By monday.com

Add monday.com in Claude (opens in new tab)

Wispr Flow

Auto-connect

Your meetings, notes, and tasks from Wispr Flow — now native context for Claude.

By Wispr Flow

Add Wispr Flow in Claude (opens in new tab)