Ashby

Search, analyze, and act on your recruiting data

Add to Claude
(opens in new tab)

Connect Ashby to Claude to get instant access to your ATS data including pipeline, candidate profiles, open roles, and applications. Ask questions, dig into hiring data, and take action by adding notes, moving stages, or sending emails directly from the conversation. Ashby connects Claude to your live recruiting data through secure user-level OAuth. Every request and action respects your existing permissions and your data stays protected.

Tools

  • describe_object_fields
  • filter_records
  • search_records_by_name
  • get_record_details
  • get_candidate
  • get_interview_plan
  • get_interview_details
  • get_job_pipeline
  • get_pending_tasks
  • get_submitted_feedback
  • get_upcoming_interviews
  • search_product_docs
  • add_note_to_candidate
  • change_application_stage
  • consider_candidate_for_job
  • create_candidate

Only use plugins from developers you trust. Anthropic does not control which tools developers make available and cannot verify that they will work as intended or that they won’t change.

View all plugins

Gmail

Draft replies, summarize threads, & search your inbox

By Google

Add Gmail in Claude (opens in new tab)

Microsoft 365

Access SharePoint, OneDrive, Outlook, and Teams directly in Claude

By Anthropic

Add Microsoft 365 in Claude (opens in new tab)

Slack

Auto-connect

Send messages, create canvases, and fetch Slack data

By Slack

Add Slack in Claude (opens in new tab)

Notion

Auto-connect

Connect your Notion workspace to search, update, and power workflows across tools

By Notion

Add Notion in Claude (opens in new tab)

Granola

Auto-connect

The AI notepad for meetings, now in Claude. Ask about your notes, transcripts and meeting context.

By Granola

Add Granola in Claude (opens in new tab)

ClickUp

Auto-connect

Project management & collaboration for teams & agents

By ClickUp

Add ClickUp in Claude (opens in new tab)