Ask Analytics

Search Rystad Energy's analytics library and bring the latest research, insights and data commentary into Claude.

Add to Claude
(opens in new tab)

Ask Analytics connects Claude to Rystad Energy's analytics library: research reports, market insights, data commentary and forecasts across oil and gas, power and renewables, supply chain, energy transition and macro. Ask a question in plain language and Claude finds the most relevant Rystad documents, with dates and references, so answers are grounded in Rystad analysis rather than general web content.

What it does:

Finds relevant documents by query, with optional date filters, and returns their key content and metadata

Reports when the library was last synced, so you know how current the material is

Access: an active Rystad Energy subscription with Ask Analytics entitlement is required. Users sign in with their existing Rystad credentials. The connector is read-only and never modifies data in your Rystad account.

Typical questions: "What has Rystad published on floating offshore wind costs this year?", "Summarize Rystad's view on Brent price drivers for 2027 with sources", "Which recent reports cover LNG supply in Asia?"

Tools

  • get_latest_sync_date
  • get_relevant_documents

Only use plugins from developers you trust. Anthropic does not control which tools developers make available and cannot verify that they will work as intended or that they won’t change.

View all plugins

Google Cloud BigQuery

BigQuery: Advanced analytical insights for agents

By Google

Add Google Cloud BigQuery in Claude (opens in new tab)

Notion

Auto-connect

Connect your Notion workspace to search, update, and power workflows across tools

By Notion

Add Notion in Claude (opens in new tab)

Supabase

Auto-connect

Manage databases, authentication, and storage

By Supabase

Add Supabase in Claude (opens in new tab)

Airtable

Bring your structured data to Claude

By Airtable

Add Airtable in Claude (opens in new tab)

Cloudflare

Build websites and applications, and manage your Cloudflare account

By Cloudflare

Add Cloudflare in Claude (opens in new tab)

Lovable

Auto-connect

Build, iterate, inspect, and deploy Lovable apps

By Lovable

Add Lovable in Claude (opens in new tab)