Ask Vazen

Conversational analytics on your Vazen retail data: shelf, sales and shopper data.

Add to Claude
(opens in new tab)

What’s included

  • VazenConnects to mcp.vazen.com

  • present-retail-dataSets how to present retail figures. Covers money, percentages, shares and counts, chart colours and layout, and naming the source. Use whenever an answer reports sales, space, share or shopper figures…
View all plugins

Notion

Auto-connect

Connect your Notion workspace to search, update, and power workflows across tools

Add Notion in Claude (opens in new tab)

Supabase

Auto-connect

Manage databases, authentication, and storage

Add Supabase in Claude (opens in new tab)

Shopify

Build, manage, and analyze your Shopify store

Add Shopify in Claude (opens in new tab)

HubSpot

Auto-connect

CRM context for every answer, insight, and action

Add HubSpot in Claude (opens in new tab)

Cloudflare

Build websites and applications, and manage your Cloudflare account

Add Cloudflare in Claude (opens in new tab)

Small Business

Pre-built small business workflows to help you run and grow your business. Supports a majority of the tools you already use. You approve every step that touches money or customers. Install and then ask Claude to help you get onboarded.

Add Small Business in Claude (opens in new tab)