ASOSpy

App Store and Google Play market intelligence for Claude: find apps, read installs and revenue estimates, top charts, keyword research, user reviews and ad data through the ASOSpy MCP server, with six research skills.

Other plugins

Frontend Design

Frontend design skill for UI/UX implementation

Superpowers

Core skills library for Claude Code: TDD, debugging, collaboration patterns, and proven techniques

Code Review

Automated code review for pull requests using multiple specialized agents with confidence-based scoring

Context7

Upstash Context7 MCP server for up-to-date documentation lookup. Connects to Context7's hosted remote MCP server (https://mcp.context7.com/mcp) — no local Node.js or npx required — to pull version-specific documentation and code examples directly from source repositories into your LLM context. Authenticate with Context7 when prompted.

Code Simplifier

Agent that simplifies and refines code for clarity, consistency, and maintainability while preserving functionality

Playwright

Browser automation and end-to-end testing MCP server by Microsoft. Enables Claude to interact with web pages, take screenshots, fill forms, click elements, and perform automated browser testing workflows.