Assemble Pro
Anthropic verifiedConstruction takeoff and estimating: measure PDF drawings, price jobs from your library, and build and send estimates in Assemble.
- Made by Assemble Pro
Other plugins
Frontend Design
Anthropic verifiedFrontend design skill for UI/UX implementation
Superpowers
Anthropic verifiedCore skills library for Claude Code: TDD, debugging, collaboration patterns, and proven techniques
Code Review
Anthropic verifiedAutomated code review for pull requests using multiple specialized agents with confidence-based scoring
Context7
Anthropic verifiedUpstash Context7 MCP server for up-to-date documentation lookup. Connects to Context7's hosted remote MCP server (https://mcp.context7.com/mcp) — no local Node.js or npx required — to pull version-specific documentation and code examples directly from source repositories into your LLM context. Authenticate with Context7 when prompted.
Code Simplifier
Anthropic verifiedAgent that simplifies and refines code for clarity, consistency, and maintainability while preserving functionality
Playwright
Anthropic verifiedBrowser automation and end-to-end testing MCP server by Microsoft. Enables Claude to interact with web pages, take screenshots, fill forms, click elements, and perform automated browser testing workflows.