Astravue App

Manage projects, tasks, and team workload in one place

Add to Claude
(opens in new tab)

Access your Astravue workspace directly from Claude to search, create, and

update tasks, projects, and spaces. Track overdue work, review blockers and

dependencies, log time, manage checklists and comments, and get a live view

of team workload without leaving the conversation.

Every request runs with your own Astravue permissions, so Claude sees exactly

what you see — nothing more. Write actions are explicit and scoped to the

work items you name.

Interactive task and project views open inline for review before you act.

Complements your Astravue workspace with tools spanning tasks, subtasks,

dependencies, custom fields, statuses, tags, time tracking, saved filters,

and workspace members — alongside the workflows your team already uses.

Tools

  • astravue_add_dependency
  • astravue_add_project_member
  • astravue_add_tag_to_task
  • astravue_add_task_comment
  • astravue_bulk_create_tags
  • astravue_bulk_create_tasks
  • astravue_bulk_delete_tasks
  • astravue_bulk_update_tasks
  • astravue_create_checklist_item
  • astravue_create_custom_field
  • astravue_create_custom_field_option
  • astravue_create_filter
  • astravue_create_personal_task
  • astravue_create_project
  • astravue_create_space
  • astravue_create_subtask
  • astravue_create_tag
  • astravue_create_task
  • astravue_create_task_status
  • astravue_delete_attachment
  • astravue_delete_checklist_item
  • astravue_delete_custom_field
  • astravue_delete_custom_field_option
  • astravue_delete_filter

Only use plugins from developers you trust. Anthropic does not control which tools developers make available and cannot verify that they will work as intended or that they won’t change.

View all plugins

Atlassian

Auto-connect

Search, read and update Jira, Confluence, Bitbucket, Loom and other Atlassian apps with your existing Atlassian permissions.

By Atlassian

Add Atlassian in Claude (opens in new tab)

HubSpot

Auto-connect

CRM context for every answer, insight, and action

By HubSpot

Add HubSpot in Claude (opens in new tab)

Linear

Auto-connect

Manage issues, projects & team workflows in Linear

By Linear (Linear Orbit, Inc.)

Add Linear in Claude (opens in new tab)

Asana

Auto-connect

Connect to Asana to coordinate tasks, projects, and goals

By Asana

Add Asana in Claude (opens in new tab)

ClickUp

Auto-connect

Project management & collaboration for teams & agents

By ClickUp

Add ClickUp in Claude (opens in new tab)

monday.com

Auto-connect

monday.com project management & CRM for projects, tasks, portfolios, boards, workflows, milestones, dependencies, forms, dashboards, cross-project portfolio status, and critical paths.

By monday.com

Add monday.com in Claude (opens in new tab)