Astronomer Data Agents

Apache Airflow/Astronomer: author DAGs, debug failures, trace lineage, profile tables, migrate 2→3, manage deployments

A comprehensive data engineering toolkit for Apache Airflow and Astronomer. This plugin equips Claude with 22+ specialized skills spanning the full data pipeline lifecycle — from authoring DAGs with best practices, to debugging pipeline failures, tracing data lineage, profiling warehouse tables, and managing local and cloud deployments. It includes an Airflow MCP server providing full REST API integration for DAG management, triggering, task logs, and system health monitoring.

Key capabilities include a structured DAG authoring workflow with validation checkpoints, deep failure diagnosis with root cause analysis, upstream and downstream data lineage tracing (including column-level lineage), table profiling with data quality scoring, and a guided Airflow 2-to-3 migration path powered by automated Ruff linting rules. The plugin also integrates with dbt via Cosmos for analytics engineering workflows, and supports 25+ warehouse backends including Snowflake, BigQuery, and PostgreSQL.

The plugin provides an af CLI tool for terminal-based Airflow interaction, enabling commands like listing DAGs, triggering runs, inspecting task logs, and checking environment health — all without leaving your coding session.

How to use: Skills are invoked automatically based on your prompts, or you can trigger them directly. Try prompts like:

  • "Write a DAG that loads CSV files from S3 into Snowflake on a daily schedule"
  • "Debug why my etl_pipeline DAG failed last night"
  • "Trace where the orders_fact table gets its data from"
  • "Profile the customers table and check data quality"
  • "Migrate my Airflow 2 DAGs to Airflow 3"
  • "Set up a new Astro project and deploy it locally"

Other plugins

Frontend Design

Frontend design skill for UI/UX implementation

Superpowers

Core skills library for Claude Code: TDD, debugging, collaboration patterns, and proven techniques

Code Review

Automated code review for pull requests using multiple specialized agents with confidence-based scoring

Context7

Upstash Context7 MCP server for up-to-date documentation lookup. Connects to Context7's hosted remote MCP server (https://mcp.context7.com/mcp) — no local Node.js or npx required — to pull version-specific documentation and code examples directly from source repositories into your LLM context. Authenticate with Context7 when prompted.

Code Simplifier

Agent that simplifies and refines code for clarity, consistency, and maintainability while preserving functionality

Playwright

Browser automation and end-to-end testing MCP server by Microsoft. Enables Claude to interact with web pages, take screenshots, fill forms, click elements, and perform automated browser testing workflows.