athenahealth (beta)

Your athenahealth records, securely connected to Claude

Add to Claude
(opens in new tab)

Link Claude to your athenahealth medical record using the athenaPatient MCP connector to better understand your health information. Ask Claude to explain a lab result, review what happened at a recent visit, or create charts of lab values or vitals (like blood pressure and heart rate). Claude helps you understand your existing records; it doesn't diagnose conditions or make clinical decisions, and always points you back to your care team for medical advice. You decide what information Claude can access, and you can update or revoke that permission at any time.

Tools

  • get_patient_allergies_and_intolerances
  • get_patient_care_plan
  • get_patient_current_health_conditions
  • get_patient_current_medications
  • get_patient_diagnostic_reports
  • get_patient_encounter_notes
  • get_patient_encounters
  • get_patient_goals
  • get_patient_info
  • get_patient_lab_results
  • get_patient_procedures
  • get_patient_vaccinations
  • get_patient_vitals_observations

Only use plugins from developers you trust. Anthropic does not control which tools developers make available and cannot verify that they will work as intended or that they won’t change.

View all plugins

Strava

Analyze, summarize, and explore your Strava data

Add Strava in Claude (opens in new tab)

athletedata

Connect Garmin, WHOOP, Oura, Apple Health and 40+ apps so Claude can analyse your training, sleep and HRV and send workouts straight to your watch.

Add athletedata in Claude (opens in new tab)

Hevy

Hevy is a mobile app for tracking gym workouts. Analyse your workouts, build programs and save them to Hevy.

Add Hevy in Claude (opens in new tab)

Flexpa

All your health records, from your doctor's office to your health insurance, in one place

Add Flexpa in Claude (opens in new tab)

Data from The Demographic and Health Surveys Program

Add Demographic and Health Surveys in Claude (opens in new tab)

Zocdoc

Find in-network doctors, see ratings from real patients, and book instantly

Add Zocdoc in Claude (opens in new tab)