AthenaHQ

Analyze and improve your brand's AI visibility with metrics, sources, competitor benchmarks, and content workflows in Claude.

Add to Claude
(opens in new tab)

AthenaHQ is a Generative Engine Optimization (GEO) and Answer Engine Optimization (AEO) platform for measuring and improving how brands appear across AI answer engines. Authorized users can analyze visibility and manage their AthenaHQ workspace from Claude.

Key capabilities:

• Analytics: share of voice, mention rate, citation rate, average position, trends, prompts, sources, attributes, and competitor benchmarks

• Workspace management: create and manage prompts, topics, locations, tags, saved views, brand facts, content pillars, and tracked URLs

• Content workflows: create, revise, approve, publish, move, restore, and delete briefs, drafts, and content

• Account context: accessible websites, date ranges, authorized user lookups, and credit usage

Access is limited to the organization and websites available to the authenticated AthenaHQ account. For Claude-authenticated sessions, Claude-sourced answer text and the prompt, source, and finding records derived from those answers are excluded from returned results. Other supported engines remain available. Authentication uses AthenaHQ OAuth or an API key.

Tools

  • add_brand_facts
  • approve_brief
  • create_content
  • create_location
  • create_pillar
  • create_prompts
  • create_saved_view
  • create_topic
  • delete_brand_facts
  • delete_content
  • delete_location
  • delete_pillars
  • delete_prompt
  • delete_topic
  • edit_content
  • get_ai_search_value
  • get_attribute_metrics
  • get_attribute_time_series
  • get_attributes
  • get_brand_facts
  • get_citation_rate_cumulative
  • get_citation_rate_time_series
  • get_competitor_attribute_metrics
  • get_competitors

Only use plugins from developers you trust. Anthropic does not control which tools developers make available and cannot verify that they will work as intended or that they won’t change.

View all plugins

Notion

Auto-connect

Connect your Notion workspace to search, update, and power workflows across tools

By Notion

Add Notion in Claude (opens in new tab)

HubSpot

Auto-connect

CRM context for every answer, insight, and action

By HubSpot

Add HubSpot in Claude (opens in new tab)

Wispr Flow

Auto-connect

Your meetings, notes, and tasks from Wispr Flow — now native context for Claude.

By Wispr Flow

Add Wispr Flow in Claude (opens in new tab)

Google Cloud BigQuery

BigQuery: Advanced analytical insights for agents

By Google

Add Google Cloud BigQuery in Claude (opens in new tab)

Atlassian

Auto-connect

Search, read and update Jira, Confluence, Bitbucket, Loom and other Atlassian apps with your existing Atlassian permissions.

By Atlassian

Add Atlassian in Claude (opens in new tab)

Supabase

Auto-connect

Manage databases, authentication, and storage

By Supabase

Add Supabase in Claude (opens in new tab)