athletedata

Connect Garmin, WHOOP, Oura, Apple Health and 40+ apps so Claude can analyse your training, sleep and HRV and send workouts straight to your watch.

Add to Claude
(opens in new tab)

Your AI fitness coach inside Claude. For runners, cyclists, triathletes, HYROX and strength athletes: athletedata connects Garmin, WHOOP, Oura, COROS, Polar, Suunto, Apple Health, Withings, Hevy, intervals.icu, TrainingPeaks, Wahoo, Zwift, MyFitnessPal and 30+ more apps, and gives Claude one place to read your training and act on it.

Ask about your training in plain language and Claude answers from your own numbers. That covers training load, fitness, fatigue and form and how they are trending, and every workout in detail: laps, heart rate, power and pace, zones, personal records, FTP, VO2max and power or pace curves. It also covers sleep, HRV, resting heart rate and readiness against your own baseline, how your time splits across easy and hard, and whether your marathon, half or Ironman goal is realistic in the time you have.

Claude can also put the plan into your hands. Ask for a session or a full training plan and it builds structured workouts in your own zones and sends them straight to your Garmin, COROS, Suunto or Apple Watch, ready to start with one tap. It can schedule and move workouts in intervals.icu and TrainingPeaks, create strength routines and log workouts in Hevy, log meals, and add training to your Google Calendar.

Tools

  • analyze_dose_response
  • analyze_pattern
  • apple_calendar_get_events
  • apple_health_get_body_composition
  • apple_health_get_hrv
  • apple_health_get_resting_hr
  • apple_health_get_run_stream
  • apple_health_get_sleep
  • apple_health_get_vo2max
  • apple_health_get_workouts
  • athletedata_subscription_status
  • coaching_note_create
  • coaching_note_delete
  • coaching_note_get
  • concept2_get_result
  • concept2_get_results
  • concept2_get_strokes
  • delete_workout_from_watch
  • eight_sleep_get_sleep
  • food_log_delete
  • food_log_entry
  • food_log_get
  • food_log_update
  • garmin_get_activities

Only use plugins from developers you trust. Anthropic does not control which tools developers make available and cannot verify that they will work as intended or that they won’t change.

View all plugins

Google Cloud BigQuery

BigQuery: Advanced analytical insights for agents

By Google

Add Google Cloud BigQuery in Claude (opens in new tab)

Notion

Auto-connect

Connect your Notion workspace to search, update, and power workflows across tools

By Notion

Add Notion in Claude (opens in new tab)

Supabase

Auto-connect

Manage databases, authentication, and storage

By Supabase

Add Supabase in Claude (opens in new tab)

PubMed

Search biomedical literature from PubMed

By Anthropic

Add PubMed in Claude (opens in new tab)

Strava

Analyze, summarize, and explore your Strava data

By Strava, Inc.

Add Strava in Claude (opens in new tab)

Airtable

Bring your structured data to Claude

By Airtable

Add Airtable in Claude (opens in new tab)