Atlan

Atlan data catalog plugin for Claude Code. Search, explore, govern, and manage your data assets through natural language. Powered by the Atlan MCP server with semantic search, lineage traversal, glossary management, data quality rules, and more.

  • Install in
  • Plugin sourceView source
  • Installs1,978

Connect Claude Code to your Atlan data catalog and interact with your entire data estate through natural language. This plugin provides 15 MCP tools (12 enabled by default, 3 via feature flags) for discovering, exploring, governing, and managing data assets — all powered by the Atlan MCP server with secure OAuth 2.1 authentication requiring no API keys.

Core capabilities include semantic search across your data catalog, upstream and downstream lineage traversal, asset metadata updates, glossary management (glossaries, terms, and categories), data mesh operations (domains and data products), and data quality rule creation, scheduling, and management. Three additional tools for structured asset search, DSL-based querying, and SQL execution are available via tenant feature flags.

How to use: After installing, authenticate by running /mcp in Claude Code — this opens a browser-based login flow. Then interact with your catalog using natural language prompts like:

  • "Search for all tables related to customer revenue"
  • "Show me the upstream lineage for the orders_fact table"
  • "Create a glossary term called 'Monthly Active Users' with a definition"
  • "Set the certification status of the payments table to VERIFIED"
  • "Create a data quality rule to check for null values in the email column"
  • "List all data products in the Finance domain"

Other plugins

Frontend Design

Frontend design skill for UI/UX implementation

Superpowers

Core skills library for Claude Code: TDD, debugging, collaboration patterns, and proven techniques

Code Review

Automated code review for pull requests using multiple specialized agents with confidence-based scoring

Context7

Upstash Context7 MCP server for up-to-date documentation lookup. Connects to Context7's hosted remote MCP server (https://mcp.context7.com/mcp) — no local Node.js or npx required — to pull version-specific documentation and code examples directly from source repositories into your LLM context. Authenticate with Context7 when prompted.

Code Simplifier

Agent that simplifies and refines code for clarity, consistency, and maintainability while preserving functionality

Playwright

Browser automation and end-to-end testing MCP server by Microsoft. Enables Claude to interact with web pages, take screenshots, fill forms, click elements, and perform automated browser testing workflows.