Atlar

Query your live treasury data: accounts, balances, transactions, and forecasts—directly from Claude.

Add to Claude
(opens in new tab)

Atlar is the AI-native treasury platform for finance teams, unifying cash management, payments, forecasting, bank reconciliation, and investments across 100+ countries of bank and ERP connections. This connector lets Claude query your live Atlar data, e.g. bank accounts, balances, cash flows, transactions, payments, forecasts, and treasury policies—with the same role-based permissions and audit trail as inside Atlar itself.

Tools

  • analytics_describe_dataset
  • analytics_raw_data
  • analytics_statistics
  • cashflow_forecast
  • forecast
  • get_account_groups
  • get_payment_details
  • get_transaction_details
  • get_treasury_policies
  • query_approval_chains
  • query_categorization_rules
  • query_credit_transfer_batches
  • query_credit_transfer_templates
  • query_entities
  • query_external_accounts
  • query_holding_activities
  • query_holdings
  • query_payment_schedules
  • query_portfolios
  • query_roles
  • query_scenarios
  • query_sweeping_rules
  • query_third_parties
  • search_accounts

Only use plugins from developers you trust. Anthropic does not control which tools developers make available and cannot verify that they will work as intended or that they won’t change.

View all plugins

Stripe

Payment processing and financial infrastructure tools

By Stripe

Add Stripe in Claude (opens in new tab)

Retiring January 2027. Send QuickBooks invoices, estimates, payment links; get reports, bills, customers, leads, payroll, benchmarks and loans. Move to Intuit QuickBooks to keep working in Claude.

By Intuit QuickBooks

Add [Retiring] Intuit QuickBooks in Claude (opens in new tab)

Xero

Access your Xero financials from any conversation

By Xero Limited

Add Xero in Claude (opens in new tab)

NetSuite

Connect Claude to NetSuite data for analysis & insights

By Oracle NetSuite

Add NetSuite in Claude (opens in new tab)

freee

freeeの各種プロダクトへのデータ下書作成、自動登録、登録済みデータの分析 / Draft, register, and analyze data across freee products

By freee K.K.

Add freee in Claude (opens in new tab)

Ramp

Auto-connect

Analyze spend and handle expenses, bills and approvals in Ramp

By Ramp

Add Ramp in Claude (opens in new tab)