atlasFindings

Search, investigate, and act on Atlas data

Add to Claude
(opens in new tab)

Investigate findings, query assets, and act on tickets across your eSentire Atlas environment.

Tools

  • create_ticket
  • find_org_list
  • get_asset
  • get_finding
  • get_organization
  • get_organization_tree
  • get_signal_data
  • get_ticket
  • get_ticket_comments
  • get_ticket_options
  • get_vulnerability
  • list_assets
  • list_findings
  • list_missing_patches
  • list_tickets
  • list_vulnerabilities
  • update_finding
  • update_ticket
  • verify_child_customer

Only use plugins from developers you trust. Anthropic does not control which tools developers make available and cannot verify that they will work as intended or that they won’t change.

View all plugins

Atlassian

Auto-connect

Search, read and update Jira, Confluence, Bitbucket, Loom and other Atlassian apps with your existing Atlassian permissions.

By Atlassian

Add Atlassian in Claude (opens in new tab)

HubSpot

Auto-connect

CRM context for every answer, insight, and action

By HubSpot

Add HubSpot in Claude (opens in new tab)

Linear

Auto-connect

Manage issues, projects & team workflows in Linear

By Linear (Linear Orbit, Inc.)

Add Linear in Claude (opens in new tab)

Asana

Auto-connect

Connect to Asana to coordinate tasks, projects, and goals

By Asana

Add Asana in Claude (opens in new tab)

ClickUp

Auto-connect

Project management & collaboration for teams & agents

By ClickUp

Add ClickUp in Claude (opens in new tab)

monday.com

Auto-connect

monday.com project management & CRM for projects, tasks, portfolios, boards, workflows, milestones, dependencies, forms, dashboards, cross-project portfolio status, and critical paths.

By monday.com

Add monday.com in Claude (opens in new tab)