Atlassian MCP

Connect to Atlassian products including Jira and Confluence. Search and create issues, access documentation, manage sprints, and integrate your development workflow with Atlassian's collaboration tools.

  • Install in
  • Plugin source View source
  • Installs 92,289

Connect Claude Code to your Atlassian Cloud products including Jira, Confluence, and Compass. Search across your organization's knowledge base, create and manage issues, generate status reports, and automate common workflows—all through natural language commands. The integration uses OAuth 2.1 authentication and respects your existing Jira and Confluence permissions.

Key capabilities include searching and summarizing content across Jira, Compass, and Confluence, creating issues and pages via natural language, and automating workflows like converting meeting notes into Jira tickets or turning specification documents into organized backlogs with proper Epic hierarchies.

How to use: After connecting your Atlassian Cloud account, try prompts like "Create Jira tasks from these meeting notes", "Generate a weekly status report for the Engineering project and publish to Confluence", "Search our Confluence for documentation about the authentication system", or "Convert this spec document into a backlog with an Epic and child tickets".

Available skills include /capture-tasks-from-meeting-notes to extract action items and create assigned Jira tickets, /spec-to-backlog to convert Confluence specs into structured Jira backlogs, /generate-status-report to create and publish project updates, /search-company-knowledge to query your internal documentation, and /triage-issue to categorize and prioritize issues.

Other plugins

Frontend Design

Frontend design skill for UI/UX implementation

Superpowers

Core skills library for Claude Code: TDD, debugging, collaboration patterns, and proven techniques

Code Review

Automated code review for pull requests using multiple specialized agents with confidence-based scoring

Context7

Upstash Context7 MCP server for up-to-date documentation lookup. Connects to Context7's hosted remote MCP server (https://mcp.context7.com/mcp) — no local Node.js or npx required — to pull version-specific documentation and code examples directly from source repositories into your LLM context. Authenticate with Context7 when prompted.

Code Simplifier

Agent that simplifies and refines code for clarity, consistency, and maintainability while preserving functionality

Playwright

Browser automation and end-to-end testing MCP server by Microsoft. Enables Claude to interact with web pages, take screenshots, fill forms, click elements, and perform automated browser testing workflows.