Atlassian

Search, read and update Jira, Confluence, Bitbucket, Loom and other Atlassian apps with your existing Atlassian permissions.

Add to Claude
(opens in new tab)

Atlassian's Rovo MCP Server enables secure, permission-aware access to Jira, Confluence, Loom, Bitbucket and more. It supports summarization, creation, and multi-step actions, helping teams tap into structured enterprise knowledge wherever they work—all while preserving data privacy and leveraging Atlassian's open, interoperable Teamwork Graph foundation. Claude sees a core set of Jira, Confluence, Loom, Rovo Search and Teamwork Graph tools directly and can discover additional tools for Bitbucket, Goals, Projects, Teams, Focus and Talent on demand. Every action runs with your existing Atlassian permissions; which read, write and delete operations are available (Jira delete and project-administration tools are off unless your organization admin enables them) is controlled in your admin's Rovo MCP server settings, and every tool call is recorded in your organization's audit log.

Tools

  • atlassianUserInfo
  • getAccessibleAtlassianResources
  • discover
  • executeRead
  • executeWrite
  • executeDestructive
  • getJiraIssue
  • createJiraIssue
  • editJiraIssue
  • transitionJiraIssue
  • addOrEditJiraIssueComment
  • searchJiraIssuesUsingJql
  • getConfluenceContent
  • createConfluenceContent
  • updateConfluenceContent
  • searchConfluence
  • getTeamworkGraphContext
  • getTeamworkGraphObject
  • addTeamworkGraphContext
  • search
  • getLoomVideo

Only use plugins from developers you trust. Anthropic does not control which tools developers make available and cannot verify that they will work as intended or that they won’t change.

View all plugins

Linear

Auto-connect

Manage issues, projects & team workflows in Linear

By Linear (Linear Orbit, Inc.)

Add Linear in Claude (opens in new tab)

ClickUp

Auto-connect

Project management & collaboration for teams & agents

By ClickUp

Add ClickUp in Claude (opens in new tab)

monday.com

Auto-connect

monday.com project management & CRM for projects, tasks, portfolios, boards, workflows, milestones, dependencies, forms, dashboards, cross-project portfolio status, and critical paths.

By monday.com

Add monday.com in Claude (opens in new tab)

Google Drive

Search, read, and upload files instantly

By Google

Add Google Drive in Claude (opens in new tab)

Microsoft 365

Access SharePoint, OneDrive, Outlook, and Teams directly in Claude

By Anthropic

Add Microsoft 365 in Claude (opens in new tab)

Slack

Auto-connect

Send messages, create canvases, and fetch Slack data

By Slack

Add Slack in Claude (opens in new tab)