Atlassian Forge Skills

Forge app builder skill bundle with Forge MCP configuration for Atlassian Forge workflows.

  • Install in
  • Plugin source View source
  • Installs 779

Forge-focused skills and MCP configuration for Atlassian Forge: scaffold and deploy apps (forge create, templates, dev spaces), build Teamwork Graph connectors for Rovo Search/Rovo Chat, pre-deploy review, systematic debugging, plus Forge docs and Atlassian Design System lookups via MCP.

Other plugins

Frontend Design

Frontend design skill for UI/UX implementation

Superpowers

Core skills library for Claude Code: TDD, debugging, collaboration patterns, and proven techniques

Code Review

Automated code review for pull requests using multiple specialized agents with confidence-based scoring

Context7

Upstash Context7 MCP server for up-to-date documentation lookup. Connects to Context7's hosted remote MCP server (https://mcp.context7.com/mcp) — no local Node.js or npx required — to pull version-specific documentation and code examples directly from source repositories into your LLM context. Authenticate with Context7 when prompted.

Code Simplifier

Agent that simplifies and refines code for clarity, consistency, and maintainability while preserving functionality

Playwright

Browser automation and end-to-end testing MCP server by Microsoft. Enables Claude to interact with web pages, take screenshots, fill forms, click elements, and perform automated browser testing workflows.