Atlassian Teamwork Graph CLI

Teamwork Graph CLI is Atlassian's agent-first interface to your entire work context: Jira issues, Confluence pages, Bitbucket PRs, along with your connected third-party data sources. Purpose-built for coding agents like Claude Code (terminal or desktop), and powered by Atlassian's context graph. Try: "draft a Jira issue from this PR and link it to the epic." Using Claude Code in the browser? Install the Atlassian Rovo MCP plugin instead. Run /twg-setup after install to connect Atlassian Teamwork

Teamwork Graph CLI is Atlassian's agent-first interface to your entire work context. It connects Claude Code to Jira issues, Confluence pages, Bitbucket PRs, Jira Service Management, Trello, Loom, Goals, and 15+ Atlassian products — plus third-party sources like Google Drive, Slack, GitHub, and Salesforce. Powered by Atlassian's context graph, it maps people, content, activities, and relationships across your tools in a permission-aware way, so your agent can query and act across your whole organization from the terminal.

Use natural language to work across your Atlassian ecosystem without switching tools. Draft Jira issues from a PR, look up related Confluence docs, summarize your week's work, surface risks and dependencies, or link issues to epics — all from your coding session. The plugin installs a lightweight CLI that handles authentication via OAuth; no binary is bundled in the plugin itself.

How to use: After installing, run /twg-setup to connect and authenticate with your Atlassian account. Then try prompts like:

  • "Draft a Jira issue from this PR and link it to the epic"
  • "What are my open Jira issues?"
  • "Summarize the work I did this week"
  • "Find the Confluence page related to this feature"
  • "Create a Bitbucket PR for my current branch"

Note: If you're using Claude Code in the browser, install the Atlassian Rovo MCP plugin instead.

Other plugins

Frontend Design

Frontend design skill for UI/UX implementation

Superpowers

Core skills library for Claude Code: TDD, debugging, collaboration patterns, and proven techniques

Code Review

Automated code review for pull requests using multiple specialized agents with confidence-based scoring

Context7

Upstash Context7 MCP server for up-to-date documentation lookup. Connects to Context7's hosted remote MCP server (https://mcp.context7.com/mcp) — no local Node.js or npx required — to pull version-specific documentation and code examples directly from source repositories into your LLM context. Authenticate with Context7 when prompted.

Code Simplifier

Agent that simplifies and refines code for clarity, consistency, and maintainability while preserving functionality

Playwright

Browser automation and end-to-end testing MCP server by Microsoft. Enables Claude to interact with web pages, take screenshots, fill forms, click elements, and perform automated browser testing workflows.