Atomic Agents

Build AI agents with the Atomic Agents framework. Includes specialized tools and best practice validation.

  • Install in
  • Installs 17,460

Comprehensive development workflow for building AI agents with the Atomic Agents framework. Includes specialized agents for schema design, architecture planning, code review, and tool development. Features guided workflows, progressive-disclosure skills, and best practice validation.

View all plugins

Google Drive

Search, read, and upload files instantly

Add Google Drive in Claude (opens in new tab)

Gmail

Draft replies, summarize threads, & search your inbox

Add Gmail in Claude (opens in new tab)

Google Calendar

Manage your schedule and coordinate meetings effortlessly

Add Google Calendar in Claude (opens in new tab)

Microsoft 365

Access SharePoint, OneDrive, Outlook, and Teams directly in Claude

Add Microsoft 365 in Claude (opens in new tab)

Canva

Auto-connect

Search, create, autofill, and export Canva designs

Add Canva in Claude (opens in new tab)

Slack

Auto-connect

Send messages, create canvases, and fetch Slack data

Add Slack in Claude (opens in new tab)