Attention

Search, analyze, and act on client conversations

Add to Claude
(opens in new tab)

Search, analyze, and take action on your sales conversations directly from Claude. Attention captures every call and email, extracts key insights, and syncs intelligence to your other apps automatically. With this connector, you can query call transcripts across your team, surface objections and trends, review scorecards, analyze deal health, and create shareable snippets - all through natural language. Turn every customer conversation into structured data, coaching opportunities, and closed deals without leaving Claude.

Tools

  • search_calls
  • get_call_details
  • ask_attention
  • create_snippet
  • get_org_overview
  • get_scorecards
  • list_teams
  • get_team
  • get_team_members
  • list_reps

Only use plugins from developers you trust. Anthropic does not control which tools developers make available and cannot verify that they will work as intended or that they won’t change.

View all plugins

HubSpot

Auto-connect

CRM context for every answer, insight, and action

By HubSpot

Add HubSpot in Claude (opens in new tab)

Apollo.io

Auto-connect

Find leads by hiring and funding signals, enrich contacts, and manage outreach sequences

By Apollo.io

Add Apollo.io in Claude (opens in new tab)

Salesforce - Beta

Sell, serve, and operate at scale with Salesforce.

By Salesforce

Add Salesforce - Beta in Claude (opens in new tab)

Pipedrive

Find deals, update records, manage activities and work with your live CRM data using natural language.

By Pipedrive

Add Pipedrive in Claude (opens in new tab)

Jotform

Create forms, surveys, quizzes & analyze submissions

By Jotform

Add Jotform in Claude (opens in new tab)

Tally

Create beautiful forms

By Tally Forms

Add Tally in Claude (opens in new tab)