Attentive

Attentive, inside the AI tools you already use.

Add to Claude
(opens in new tab)

The Attentive MCP server connects your Attentive account to Claude and other AI assistants. Marketers can build, launch, and analyze messaging programs by describing what they want in plain language. Available channels and features depend on your Attentive account and enabled capabilities.

If you manage more than one account, you can switch between the Attentive accounts you have access to. The MCP server instructs AI assistants to request your confirmation before creating or changing content, scheduling sends, or changing live programs.

Key features:

Campaigns: Create campaigns and message groups, write SMS, RCS, push, and email content, and schedule, pause, or resume sends.

Journeys: Build automated journeys from templates or supported triggers. Add and edit steps and branches, and publish, pause, or archive journeys.

Segments: Create and update audience segments from your account's subscriber and product attributes, and check segment sizes before you send.

Email design: Create and edit email templates, apply brand kit styles and fonts, and use your existing brand assets.

Copy generation: Draft message copy that follows your brand voice settings or guidance you provide, and create tracked short links.

Reporting: Query campaign and journey performance using the metrics available for your account.

Tools

  • add_journey_node
  • archive_journey
  • create_campaign
  • create_campaign_message
  • create_campaign_message_group
  • create_email_template
  • create_journey
  • create_journey_draft
  • create_segment
  • create_short_link
  • delete_campaign
  • delete_campaign_message
  • delete_campaign_message_group
  • delete_journey
  • delete_journey_node
  • delete_segment
  • generate_copy
  • get_campaign
  • get_campaign_message_group
  • get_campaign_metrics
  • get_creative
  • get_email_branding_styles
  • get_email_template
  • get_journey

Only use plugins from developers you trust. Anthropic does not control which tools developers make available and cannot verify that they will work as intended or that they won’t change.

View all plugins

Notion

Auto-connect

Connect your Notion workspace to search, update, and power workflows across tools

By Notion

Add Notion in Claude (opens in new tab)

HubSpot

Auto-connect

CRM context for every answer, insight, and action

By HubSpot

Add HubSpot in Claude (opens in new tab)

ClickUp

Auto-connect

Project management & collaboration for teams & agents

By ClickUp

Add ClickUp in Claude (opens in new tab)

Wispr Flow

Auto-connect

Your meetings, notes, and tasks from Wispr Flow — now native context for Claude.

By Wispr Flow

Add Wispr Flow in Claude (opens in new tab)

Google Cloud BigQuery

BigQuery: Advanced analytical insights for agents

By Google

Add Google Cloud BigQuery in Claude (opens in new tab)

Gmail

Draft replies, summarize threads, & search your inbox

By Google

Add Gmail in Claude (opens in new tab)