Attio

Search, manage, and update your Attio CRM from Claude

Add to Claude
(opens in new tab)

Access your entire CRM directly from Claude. Look up contacts and companies, find decision makers, and discover email addresses. Log notes from calls and meetings, track engagement history, and create follow-up tasks with deadlines. Search and filter your pipeline by stage, funding round, role, or location. Tap into meeting intelligence—search call recordings, access transcripts, and surface key insights. Make Attio a seamless part of your AI workflow, so you can manage relationships and close deals faster without switching tools.

Tools

  • create-note
  • create-record
  • create-task
  • get-call-recording
  • get-email-content
  • get-note-body
  • get-records-by-ids
  • list-attribute-definitions
  • list-records
  • list-workspace-members
  • list-workspace-teams
  • search-call-recordings-by-metadata
  • search-emails-by-metadata
  • search-meetings
  • search-notes-by-metadata
  • search-records
  • semantic-search-emails
  • semantic-search-notes
  • update-task
  • update-record
  • upsert-record
  • whoami
  • list-tasks

Only use plugins from developers you trust. Anthropic does not control which tools developers make available and cannot verify that they will work as intended or that they won’t change.

View all plugins

HubSpot

Auto-connect

CRM context for every answer, insight, and action

By HubSpot

Add HubSpot in Claude (opens in new tab)

ClickUp

Auto-connect

Project management & collaboration for teams & agents

By ClickUp

Add ClickUp in Claude (opens in new tab)

monday.com

Auto-connect

monday.com project management & CRM for projects, tasks, portfolios, boards, workflows, milestones, dependencies, forms, dashboards, cross-project portfolio status, and critical paths.

By monday.com

Add monday.com in Claude (opens in new tab)

Wispr Flow

Auto-connect

Your meetings, notes, and tasks from Wispr Flow — now native context for Claude.

By Wispr Flow

Add Wispr Flow in Claude (opens in new tab)

Apollo.io

Auto-connect

Find leads by hiring and funding signals, enrich contacts, and manage outreach sequences

By Apollo.io

Add Apollo.io in Claude (opens in new tab)

Gmail

Draft replies, summarize threads, & search your inbox

By Google

Add Gmail in Claude (opens in new tab)