Attribution PPC & Organic - Automations.app

16 read-only skills for paid and organic acquisition, attribution models, tracking QA, reporting reconciliation, incrementality, and channel investment.

Add to Claude
(opens in new tab)

What’s included

  • attribution-ads-ga4Compare conversion action, event, counting method, interaction-date and conversion-date columns, attribution eligibility and modeled inclusion. Use when google ads versus ga4 is the primary task.
  • attribution-brand-cannibalizationSeparate brand paid and organic search intent using approved query classification and aggregated keyword reports; preserve unknown query buckets. Use when brand ppc and organic overlap is the primary…
  • attribution-budget-decisionsTranslate observed performance into a bounded plan, separating observed averages from incremental projections. Use when paid and organic investment recommendations is the primary task.
  • attribution-channel-economicsCalculate total deduplicated paid spend in the same currency and window as verified first-party outcomes. Use when blended acquisition economics is the primary task.
  • attribution-conversion-lagChoose a consistent acquisition or conversion date basis and estimate maturation only from available comparable historical cohorts. Use when conversion lag and cohort maturity is the primary task.
  • attribution-executive-readoutDescribe what changed in independently deduplicated business outcomes first; show source-attributed credit separately. Use when attribution executive summary is the primary task.
View all plugins

Notion

Auto-connect

Connect your Notion workspace to search, update, and power workflows across tools

Add Notion in Claude (opens in new tab)

Small Business

Pre-built small business workflows to help you run and grow your business. Supports a majority of the tools you already use. You approve every step that touches money or customers. Install and then ask Claude to help you get onboarded.

Add Small Business in Claude (opens in new tab)

Lovable

Auto-connect

Build, iterate, inspect, and deploy Lovable apps

Add Lovable in Claude (opens in new tab)

Google Drive

Search, read, and upload files instantly

Add Google Drive in Claude (opens in new tab)

Microsoft 365

Access SharePoint, OneDrive, Outlook, and Teams directly in Claude

Add Microsoft 365 in Claude (opens in new tab)

Slack

Auto-connect

Send messages, create canvases, and fetch Slack data

Add Slack in Claude (opens in new tab)