Audible

Ask for audiobook recommendations & preview audiobooks

Add to Claude
(opens in new tab)

Use this connector to get audiobook recommendations and previews from Audible. Ask by genre, mood, topic or anything else that comes to mind.

Note: If you're outside the United States, results may redirect you to your local marketplace. Audiobook availability varies by region.

Tools

  • Recommend

Only use plugins from developers you trust. Anthropic does not control which tools developers make available and cannot verify that they will work as intended or that they won’t change.

View all plugins

Spotify

Music and podcast recommendations, just for you.

Add Spotify in Claude (opens in new tab)

Readwise

Save, read, search, and learn

Add Readwise in Claude (opens in new tab)

O’Reilly

Discover O'Reilly's expert learning content

Add O’Reilly in Claude (opens in new tab)

Beckett

Save what you work on with Claude as projects, checklists, reminders, and more. Plan your week, organize notes, save recipes, build meal plans and grocery lists, or track your workouts. Open everything in beckett on your phone or computer and keep working on it with Claude.

Add Beckett in Claude (opens in new tab)

Exporter.dev

New

Search and read your Linear and Notion, and see what changed.

Add Exporter.dev in Claude (opens in new tab)

Google Drive

Search, read, and upload files instantly

Add Google Drive in Claude (opens in new tab)