august

Understand your users with august Digital Twins

Add to Claude
(opens in new tab)

august builds digital twins of your users trained on your own data to think, decide, and respond the way each person actually would.

This connector lets you interview your twins one-on-one, run full focus groups or send surveys to whole segments directly in Claude.

Pressure-test messaging, validate a positioning shift, or get a read on a launch in minutes instead of weeks. Built for product, marketing, and research teams who need user insight at the speed of the work.

Getting your twins ready

No workspace yet? Just ask to "set me up on august" and Claude will create one on the spot (name it, pick your vertical, done). From there, connect your data and let august build twins from your user data.

Try these prompts first:

"Ask a power user what almost made them cancel last month"

"Run a focus group on our new onboarding flow and show me where the segments disagree"

"Survey trial users on the one feature they went looking for and could not find"

"Ask my support lead’s twin what is eating their week"

"How would a skeptical new signup describe what we do after five minutes?"

Tools

  • add_focus_group_stimuli
  • archive_segment
  • ask_question
  • ask_question_about_figma
  • cancel_survey
  • create_focus_group
  • create_organization
  • create_segment
  • create_survey
  • design_survey
  • end_focus_group
  • get_figma_connection
  • get_focus_group_results
  • get_interview_transcript
  • get_segment
  • get_segment_members
  • get_survey
  • get_survey_progress
  • get_survey_results
  • list_conversations
  • list_focus_groups
  • list_organizations
  • list_segments
  • list_surveys

Only use plugins from developers you trust. Anthropic does not control which tools developers make available and cannot verify that they will work as intended or that they won’t change.

View all plugins

Google Cloud BigQuery

BigQuery: Advanced analytical insights for agents

By Google

Add Google Cloud BigQuery in Claude (opens in new tab)

Notion

Auto-connect

Connect your Notion workspace to search, update, and power workflows across tools

By Notion

Add Notion in Claude (opens in new tab)

Supabase

Auto-connect

Manage databases, authentication, and storage

By Supabase

Add Supabase in Claude (opens in new tab)

Airtable

Bring your structured data to Claude

By Airtable

Add Airtable in Claude (opens in new tab)

Cloudflare

Build websites and applications, and manage your Cloudflare account

By Cloudflare

Add Cloudflare in Claude (opens in new tab)

Lovable

Auto-connect

Build, iterate, inspect, and deploy Lovable apps

By Lovable

Add Lovable in Claude (opens in new tab)