Aura

Company intelligence & workforce analytics

Add to Claude
(opens in new tab)

Enables users to search company databases, analyze employee headcount trends, track hiring and attrition rates, explore corporate structures, and benchmark workforce metrics across industries

Tools

  • find_companies
  • get_company_subsidiaries
  • get_monthly_headcount
  • analyze_employee_growth
  • breakdown_by_job_function
  • analyze_seniority_levels

Only use plugins from developers you trust. Anthropic does not control which tools developers make available and cannot verify that they will work as intended or that they won’t change.

View all plugins

Google Cloud BigQuery

BigQuery: Advanced analytical insights for agents

By Google

Add Google Cloud BigQuery in Claude (opens in new tab)

Notion

Auto-connect

Connect your Notion workspace to search, update, and power workflows across tools

By Notion

Add Notion in Claude (opens in new tab)

Supabase

Auto-connect

Manage databases, authentication, and storage

By Supabase

Add Supabase in Claude (opens in new tab)

Airtable

Bring your structured data to Claude

By Airtable

Add Airtable in Claude (opens in new tab)

Cloudflare

Build websites and applications, and manage your Cloudflare account

By Cloudflare

Add Cloudflare in Claude (opens in new tab)

Lovable

Auto-connect

Build, iterate, inspect, and deploy Lovable apps

By Lovable

Add Lovable in Claude (opens in new tab)