Aurora

Search your Consilio matters, docs, and more.

Add to Claude
(opens in new tab)

Aurora is a read-only connector that puts your Consilio engagement, document, and other data at Claude's fingertips. Ask Claude to find a matter by client or alpha-code, list the workspaces inside it, run a full-text search across documents. AI-powered investigations let Claude follow an answer across matters, workspaces, and documents in a single conversation — automatically narrowing ambiguous queries to the right context and citing a direct source URL on every record. Every response is scoped to what you're already entitled to see on the Consilio web products.

Tools

  • searchMatters
  • searchWorkspaces
  • searchDocuments
  • searchTickets

Only use plugins from developers you trust. Anthropic does not control which tools developers make available and cannot verify that they will work as intended or that they won’t change.

View all plugins

Google Drive

Search, read, and upload files instantly

By Google

Add Google Drive in Claude (opens in new tab)

Microsoft 365

Access SharePoint, OneDrive, Outlook, and Teams directly in Claude

By Anthropic

Add Microsoft 365 in Claude (opens in new tab)

Slack

Auto-connect

Send messages, create canvases, and fetch Slack data

By Slack

Add Slack in Claude (opens in new tab)

Notion

Auto-connect

Connect your Notion workspace to search, update, and power workflows across tools

By Notion

Add Notion in Claude (opens in new tab)

Atlassian

Auto-connect

Search, read and update Jira, Confluence, Bitbucket, Loom and other Atlassian apps with your existing Atlassian permissions.

By Atlassian

Add Atlassian in Claude (opens in new tab)

Linear

Auto-connect

Manage issues, projects & team workflows in Linear

By Linear (Linear Orbit, Inc.)

Add Linear in Claude (opens in new tab)