Auth0

Essential Auth0 skills including quickstarts, migration from other providers, and Multi-Factor Authentication (MFA).

  • Install in
  • Plugin source View source
  • Installs 4,680

Add authentication to any app with Auth0. This plugin detects your framework, scaffolds the right Auth0 SDK integration, and guides you through login, logout, sessions, and protected routes — using current SDK patterns.

Other plugins

Frontend Design

Frontend design skill for UI/UX implementation

Superpowers

Core skills library for Claude Code: TDD, debugging, collaboration patterns, and proven techniques

Code Review

Automated code review for pull requests using multiple specialized agents with confidence-based scoring

Context7

Upstash Context7 MCP server for up-to-date documentation lookup. Connects to Context7's hosted remote MCP server (https://mcp.context7.com/mcp) — no local Node.js or npx required — to pull version-specific documentation and code examples directly from source repositories into your LLM context. Authenticate with Context7 when prompted.

Code Simplifier

Agent that simplifies and refines code for clarity, consistency, and maintainability while preserving functionality

Playwright

Browser automation and end-to-end testing MCP server by Microsoft. Enables Claude to interact with web pages, take screenshots, fill forms, click elements, and perform automated browser testing workflows.