Autodesk Fusion

Create, modify, and inspect CAD geometry in Fusion

Add to Claude
(opens in new tab)

The Fusion MCP server connects Claude to a live Autodesk Fusion session, allowing Claude to send tool requests and perform real-time modeling and command-based operations directly in Fusion.

Key features:

• Real-time interaction with Fusion: Send commands to an active Fusion session and see results immediately in your design workspace.

• Session-based modeling: Create, modify, and inspect 3D geometry, sketches, and features through natural language prompts.

• Live command execution: Execute Fusion operations such as creating primitives, applying modifications, and querying design data without leaving Claude.

• Local-only connection: The MCP server runs on your machine, keeping your design data private and secure.

This server requires Autodesk Fusion. If you don't already have it, [download Fusion](https://www.autodesk.com/products/fusion-360/overview) to get started.

Requirements:

• Fusion must be installed and running locally.

• The MCP server must be enabled in Fusion under Preferences > General > API > Fusion MCP Server.

• Claude Desktop must be installed and configured with the correct port.

**Terms:** Your use of this connector is subject to the Autodesk [Terms of Use](https://www.autodesk.com/company/terms-of-use/en/general-terms).

View all plugins

Google Drive

Search, read, and upload files instantly

Add Google Drive in Claude (opens in new tab)

Gmail

Draft replies, summarize threads, & search your inbox

Add Gmail in Claude (opens in new tab)

Google Calendar

Manage your schedule and coordinate meetings effortlessly

Add Google Calendar in Claude (opens in new tab)

Microsoft 365

Access SharePoint, OneDrive, Outlook, and Teams directly in Claude

Add Microsoft 365 in Claude (opens in new tab)

Canva

Auto-connect

Search, create, autofill, and export Canva designs

Add Canva in Claude (opens in new tab)

Slack

Auto-connect

Send messages, create canvases, and fetch Slack data

Add Slack in Claude (opens in new tab)