Autodesk Product Help

Securely access Autodesk's help documentation

Add to Claude
(opens in new tab)

The Autodesk Product Help MCP Server connects AI agents directly to Autodesk's official product documentation, enabling accurate, real-time answers across 110+ products. As a secure, read-only interface, it allows AI tools to search, navigate, and retrieve trusted Autodesk help content. This enables support for natural language queries, accelerates onboarding, and provides a reliable foundation for intelligent agents built on authoritative Autodesk product documentation.

Tools

  • get_available_products
  • search_help_content

Only use plugins from developers you trust. Anthropic does not control which tools developers make available and cannot verify that they will work as intended or that they won’t change.

View all plugins

Vercel

Auto-connect

Analyze, debug, and manage projects and deployments

By Vercel

Add Vercel in Claude (opens in new tab)

Context7

Up-to-date docs for LLMs and AI code editors

By Context7

Add Context7 in Claude (opens in new tab)

Stripe

Payment processing and financial infrastructure tools

By Stripe

Add Stripe in Claude (opens in new tab)

Microsoft Learn

Search trusted Microsoft docs to power your development

By Microsoft

Add Microsoft Learn in Claude (opens in new tab)

Exa

Auto-connect

Web Search + Code Docs Search

By Exa

Add Exa in Claude (opens in new tab)

Clinical Trials

Access ClinicalTrials.gov data

By Anthropic

Add Clinical Trials in Claude (opens in new tab)