Autofix Bot

Code review agent detecting vulnerabilities, quality issues, secrets. 5,000+ analyzers for CVEs.

  • Install in
  • Made by DeepSource Corp
  • Plugin source View source
  • Installs 61

Code review agent that detects security vulnerabilities, code quality issues, and hardcoded secrets. Combines 5,000+ static analyzers to scan your code and dependencies for CVEs.

Other plugins

Frontend Design

Frontend design skill for UI/UX implementation

Superpowers

Core skills library for Claude Code: TDD, debugging, collaboration patterns, and proven techniques

Code Review

Automated code review for pull requests using multiple specialized agents with confidence-based scoring

Context7

Upstash Context7 MCP server for up-to-date documentation lookup. Connects to Context7's hosted remote MCP server (https://mcp.context7.com/mcp) — no local Node.js or npx required — to pull version-specific documentation and code examples directly from source repositories into your LLM context. Authenticate with Context7 when prompted.

Code Simplifier

Agent that simplifies and refines code for clarity, consistency, and maintainability while preserving functionality

Playwright

Browser automation and end-to-end testing MCP server by Microsoft. Enables Claude to interact with web pages, take screenshots, fill forms, click elements, and perform automated browser testing workflows.