Automation Anywhere Code

Build, run, test and maintain Automation Anywhere solutions from plain-language requests or a design document (PDD or SDD), working directly in your Control Room through its API: Processes (forms, approvals, decisions, AI agent steps) that call API Tasks and TaskBots for Windows/macOS, plus AI Skills, AI Agents, Document Automation and schedules. Every solution is built inside a Process so it can grow. Includes guided onboarding, a build playbook, and a self-improving learnings log.

Add to Claude
(opens in new tab)

What’s included

  • buildBuild Automation Anywhere solutions from a plain-language description or a design document (PDD or SDD), directly in Control Room through its API -- a Process (start form, steps, approvals and forms f…
  • explainExplain an Automation Anywhere Process (and everything it calls) as a full Process Design Document in markdown, written from the saved code alone -- the process flow, every decision with its exact con…
  • improveReview, record and share what the AA Code CE has learned from your real work -- the errors it hit and their true causes, API behaviors, node shapes and platform quirks it confirmed -- so the plugin ke…
  • onboardingGuided, one-time-per-machine setup that connects this plugin's "build" skill to a real Automation Anywhere Control Room tenant -- collects the Control Room URL/username/API key, validates them by actu…

  • PreToolUseRuns before a tool call
  • SessionStartRuns when a session starts
  • StopRuns when Claude finishes responding
  • UserPromptSubmitRuns when a prompt is submitted
View all plugins

Superpowers

Core skills library for Claude Code: TDD, debugging, collaboration patterns, and proven techniques

Add Superpowers in Claude (opens in new tab)

Supabase

Auto-connect

Manage databases, authentication, and storage

Add Supabase in Claude (opens in new tab)

Vercel

Auto-connect

Analyze, debug, and manage projects and deployments

Add Vercel in Claude (opens in new tab)

Playwright

Browser automation and end-to-end testing MCP server by Microsoft. Enables Claude to interact with web pages, take screenshots, fill forms, click elements, and perform automated browser testing workflows.

Add Playwright in Claude (opens in new tab)

Cloudflare

Build websites and applications, and manage your Cloudflare account

Add Cloudflare in Claude (opens in new tab)

Netlify

Create, deploy, manage, and secure websites on Netlify.

Add Netlify in Claude (opens in new tab)