Automox

Talk to your Automox console in natural language. Manage devices, patches, and policies.

Add to Claude
(opens in new tab)

The official Automox MCP server, packaged as a Claude Desktop Extension. Connects Claude to your Automox environment so you can manage devices, check compliance posture, run policies, prepare for Patch Tuesday, browse the worklet catalog, drive Splashtop remote-control sessions, and more — all by asking. Exposes 133 MCP tools across 18 domains (devices, policies, patches, groups, webhooks, worklets, vulnerability sync, audit, reports, Splashtop remote control, and more), 14 MCP resources (including interactive MCP App UIs for compliance triage, patch-approval review, policy blast-radius review, remediation-apply review, and RBAC access certification), and 6 workflow prompts (audit_policy, investigate_device, onboard_group, patch_tuesday, security_posture, triage_failure). Read-only mode and modular tool loading are supported via optional configuration.

Tools

  • advanced_device_search
  • apply_policy_changes
  • apply_remediation_actions
  • assign_policies_to_saved_search
  • audit_events_ocsf
  • audit_trail_user_activity
  • batch_update_devices
  • check_group_exclusion_status
  • check_window_active
  • clone_policy
  • create_data_extract
  • create_global_api_key
  • create_policy_window
  • create_saved_search
  • create_server_group
  • create_user_api_key
  • create_webhook
  • create_zone
  • decide_patch_approval
  • delete_action_set
  • delete_action_sets_bulk
  • delete_device
  • delete_global_api_key
  • delete_policy

Only use plugins from developers you trust. Anthropic does not control which tools developers make available and cannot verify that they will work as intended or that they won’t change.

View all plugins

Google Drive

Search, read, and upload files instantly

Add Google Drive in Claude (opens in new tab)

Gmail

Draft replies, summarize threads, & search your inbox

Add Gmail in Claude (opens in new tab)

Google Calendar

Manage your schedule and coordinate meetings effortlessly

Add Google Calendar in Claude (opens in new tab)

Microsoft 365

Access SharePoint, OneDrive, Outlook, and Teams directly in Claude

Add Microsoft 365 in Claude (opens in new tab)

Canva

Auto-connect

Search, create, autofill, and export Canva designs

Add Canva in Claude (opens in new tab)

Slack

Auto-connect

Send messages, create canvases, and fetch Slack data

Add Slack in Claude (opens in new tab)