AUTONOMAD

Flights, hotels and tours booked in one payment, and changed when plans change, all from Claude

Add to Claude
(opens in new tab)

Tell Claude the trip you want, and AUTONOMAD finds real flights, hotels and tours. When you've picked, Claude gives you one link to book them all together with a single payment, confirmed in seconds and saved to Apple Wallet. No booking each piece separately.

Once you're booked, Claude can tell you what changed on your trip, like a moved flight. Add Trip Concierge and you can just ask Claude to rebook or cancel, even mid-trip.

Planning with friends? Group trips, where everyone votes and pays only their own share, are only on the AUTONOMAD website, IOS & Android app.

Tools

  • search_hotels
  • search_flights
  • search_activities
  • search_events
  • search_dining
  • create_booking_intent
  • get_capabilities
  • get_updates
  • message_autonomad
  • preview_booking_change
  • cancel_booking
  • request_booking_change

Only use plugins from developers you trust. Anthropic does not control which tools developers make available and cannot verify that they will work as intended or that they won’t change.

View all plugins

Google Calendar

Manage your schedule and coordinate meetings effortlessly

Add Google Calendar in Claude (opens in new tab)

Microsoft 365

Access SharePoint, OneDrive, Outlook, and Teams directly in Claude

Add Microsoft 365 in Claude (opens in new tab)

Wispr Flow

Auto-connect

Your meetings, notes, and tasks from Wispr Flow — now native context for Claude.

Add Wispr Flow in Claude (opens in new tab)

Booking.com

Find hotels, homes and more

Add Booking.com in Claude (opens in new tab)

Expedia

Plan travel: search flights and hotels with real-time prices and maps

Add Expedia in Claude (opens in new tab)

Kiwi.com

Search flights in Claude

Add Kiwi.com in Claude (opens in new tab)