AutoRFP.ai

Search your RFP content library, check live project status, and draft with approved answers in Claude.

Add to Claude
(opens in new tab)

AutoRFP.ai is an AI RFP Software with source-grounded answers. This connector brings your live RFP, DDQ and security questionnaire projects and AI library into Claude.

Ask what's outstanding across your current RFP projects, list the questions still waiting on answers, and search every record in your content library without leaving the conversation.

Draft with content your team has already written and approved. When you're answering a security questionnaire, building a proposal section, or replying to a due diligence questionnaire, Claude works from your reviewed answers for an accuracy-first response.

Requires an AutoRFP.ai account.

Tools

  • get_project
  • list_content
  • list_content_usage
  • list_projects
  • list_requirements
  • list_tags
  • search_content

Only use plugins from developers you trust. Anthropic does not control which tools developers make available and cannot verify that they will work as intended or that they won’t change.

View all plugins

HubSpot

Auto-connect

CRM context for every answer, insight, and action

By HubSpot

Add HubSpot in Claude (opens in new tab)

Apollo.io

Auto-connect

Find leads by hiring and funding signals, enrich contacts, and manage outreach sequences

By Apollo.io

Add Apollo.io in Claude (opens in new tab)

Salesforce - Beta

Sell, serve, and operate at scale with Salesforce.

By Salesforce

Add Salesforce - Beta in Claude (opens in new tab)

Pipedrive

Find deals, update records, manage activities and work with your live CRM data using natural language.

By Pipedrive

Add Pipedrive in Claude (opens in new tab)

Jotform

Create forms, surveys, quizzes & analyze submissions

By Jotform

Add Jotform in Claude (opens in new tab)

Tally

Create beautiful forms

By Tally Forms

Add Tally in Claude (opens in new tab)