Autosheet

Agent for Google Sheets work

Add to Claude
(opens in new tab)

Autosheet lets Claude run a specialized spreadsheet agent directly in Google Sheets. Describe what you need in plain language and give it a Google Sheets URL — the agent inspects the spreadsheet, plans the steps, performs work, and reports back.

Delegate most work involving a Google Sheet including simply reading data or inspecting structure — it's reliable, fast, token-efficient, and helps keep context clean.

Everyday tasks:

Create, fix, and explain formulas

Build charts, pivot tables, analyses, reports, and dashboards

Format and style cells, ranges, and entire sheets

Clean up and restructure data into organized rows, columns, and sheets

Consolidate multiple spreadsheets into one

Row-by-row bulk processing with AI at up to 1,000 rows per minute:

Classify large datasets

Enrich and categorize product catalogs for e-commerce and merchandising

Generate, rewrite, and translate content at scale for SEO and localization

Enrich and score leads for sales outbound through bulk web search

Clean, standardize, and deduplicate messy data

Teams use Autosheet wherever work lives in a spreadsheet: accounting, finance, HR, inventory, education, and more.

How it works:

Give Claude a prompt and a Google Sheets URL or ID. Autosheet launches an agent on that spreadsheet and returns the result.

Authentication through OAuth: you grant access to your own Google Sheets. Works with any spreadsheet you can edit.

Built by Talarian, the team behind GPT for Sheets – Autosheet (7M+ installs on the Google Workspace Marketplace). New accounts start with free trial credits.

Tools

  • autosheet_follow_up_agent
  • autosheet_get_account
  • autosheet_get_agent
  • autosheet_start_agent_google_sheets_spreadsheet
  • autosheet_stop_agent
  • autosheet_copy_tab_from_one_spreadsheet_to_another

Only use plugins from developers you trust. Anthropic does not control which tools developers make available and cannot verify that they will work as intended or that they won’t change.

View all plugins

Google Drive

Search, read, and upload files instantly

By Google

Add Google Drive in Claude (opens in new tab)

Microsoft 365

Access SharePoint, OneDrive, Outlook, and Teams directly in Claude

By Anthropic

Add Microsoft 365 in Claude (opens in new tab)

Slack

Auto-connect

Send messages, create canvases, and fetch Slack data

By Slack

Add Slack in Claude (opens in new tab)

Notion

Auto-connect

Connect your Notion workspace to search, update, and power workflows across tools

By Notion

Add Notion in Claude (opens in new tab)

Atlassian

Auto-connect

Search, read and update Jira, Confluence, Bitbucket, Loom and other Atlassian apps with your existing Atlassian permissions.

By Atlassian

Add Atlassian in Claude (opens in new tab)

Linear

Auto-connect

Manage issues, projects & team workflows in Linear

By Linear (Linear Orbit, Inc.)

Add Linear in Claude (opens in new tab)