auxi

Check brand compliance, insert bios, tombstones and library slides, and generate new slides in PowerPoint with auxi.

Add to Claude
(opens in new tab)

auxi lets Claude work directly in your open PowerPoint presentation through the auxi add-in.

Check a deck against your brand guidelines and fix off-brand fonts and colors. Insert team bios, deal tombstones and slides from your organization's content library. Review a deck's storyline and draft new slides with Darwin.

Requires an active auxi license and Microsoft PowerPoint with the auxi add-in installed, running and signed in, with a presentation open. Inserting bios, tombstones and library slides requires the organization's content library to be set up in auxi by an admin.

Tools

  • brand_check
  • change_fonts
  • checker_fix
  • checker_scan
  • darwin_add_slides
  • darwin_fill_slides
  • darwin_generate_slides
  • darwin_image_to_slide
  • darwin_pdf_to_powerpoint
  • darwin_rebrand
  • darwin_resize
  • darwin_sanitise
  • darwin_summarise
  • darwin_translate
  • edit_colors
  • executive_summary
  • find_features
  • get_asset_folders
  • get_bio_filters
  • get_presentation_colors
  • get_theme_info
  • get_tombstone_filters
  • insert_asset
  • insert_bios

Only use plugins from developers you trust. Anthropic does not control which tools developers make available and cannot verify that they will work as intended or that they won’t change.

View all plugins

Google Drive

Search, read, and upload files instantly

Add Google Drive in Claude (opens in new tab)

Gmail

Draft replies, summarize threads, & search your inbox

Add Gmail in Claude (opens in new tab)

Google Calendar

Manage your schedule and coordinate meetings effortlessly

Add Google Calendar in Claude (opens in new tab)

Microsoft 365

Access SharePoint, OneDrive, Outlook, and Teams directly in Claude

Add Microsoft 365 in Claude (opens in new tab)

Canva

Auto-connect

Search, create, autofill, and export Canva designs

Add Canva in Claude (opens in new tab)

Slack

Auto-connect

Send messages, create canvases, and fetch Slack data

Add Slack in Claude (opens in new tab)