Auxi

Work on PowerPoint presentations through auxi: the auxi connector plus a skill that teaches Claude which tool answers which request. The auxi add-in must be running in PowerPoint for most tools.

Add to Claude
(opens in new tab)

What’s included

  • auxiOperate PowerPoint through auxi: edit, format, check and brand-check slides and decks. Use this skill for any PowerPoint request, even a small one: a presentation, deck, slides or .pptx; aligning, siz…
View all plugins

Canva

Auto-connect

Search, create, autofill, and export Canva designs

Add Canva in Claude (opens in new tab)

Figma

Auto-connect

Generate diagrams and better code from Figma context

Add Figma in Claude (opens in new tab)

Frontend Design

Frontend design skill for UI/UX implementation

Add Frontend Design in Claude (opens in new tab)

vidIQ

Research and create for YouTube, Instagram & TikTok

Add vidIQ in Claude (opens in new tab)

Adobe

Design, combine, and edit with Adobe pro tools

Add Adobe in Claude (opens in new tab)

Design

Accelerate design workflows — critique, design system management, UX writing, accessibility audits, research synthesis, and dev handoff. From exploration to pixel-perfect specs.

Add Design in Claude (opens in new tab)