Avanquest PDF API Extension

MCP server for the Avanquest PDF API, offering scalable tools for PDF conversion, merging, compression, splitting, and advanced document processing automation.

Add to Claude
(opens in new tab)

MCP server enabling Claude Desktop to access powerful PDF tools via the Avanquest PDF API. Features include converting PDFs to multiple formats and back, merging and splitting files, compression, page editing, password protection, watermarking, and advanced analysis of tags, forms, signatures, and attachments.

Tools

  • pdf_convert_to_word
  • pdf_convert_to_powerpoint
  • pdf_convert_to_excel
  • pdf_merge
  • pdf_compress
  • pdf_split
  • pdf_to_text
  • pdf_delete_pages
  • pdf_rotate
  • html_to_pdf
  • img_to_pdf
  • txt_to_pdf
  • pdf_password_protect
  • pdf_unlock
  • pdf_resize
  • pdf_to_json
  • pdf_add_watermark
  • pdf_analyze_tag
  • pdf_insight
  • pdf_document_extract
  • pdf_ocr
  • sign_pdf

Only use plugins from developers you trust. Anthropic does not control which tools developers make available and cannot verify that they will work as intended or that they won’t change.

View all plugins

Google Drive

Search, read, and upload files instantly

By Google

Add Google Drive in Claude (opens in new tab)

Gmail

Draft replies, summarize threads, & search your inbox

By Google

Add Gmail in Claude (opens in new tab)

Google Calendar

Manage your schedule and coordinate meetings effortlessly

By Google

Add Google Calendar in Claude (opens in new tab)

Microsoft 365

Access SharePoint, OneDrive, Outlook, and Teams directly in Claude

By Anthropic

Add Microsoft 365 in Claude (opens in new tab)

Canva

Auto-connect

Search, create, autofill, and export Canva designs

By Canva

Add Canva in Claude (opens in new tab)

Slack

Auto-connect

Send messages, create canvases, and fetch Slack data

By Slack

Add Slack in Claude (opens in new tab)