AWS Agents

Build, deploy, and operate AI agents on AWS. Skills for scaffolding agents with Amazon Bedrock AgentCore (Strands, LangGraph), connecting tools via Gateway and MCP, multi-agent and A2A orchestration, memory, Cedar policies, evaluation, observability, debugging traces and logs, and production hardening (inbound auth, IAM, rate limiting, cold-start tuning).

  • Install in
  • Plugin source View source
  • Installs 3,717

Build, deploy, and operate AI agents on AWS. Skills for scaffolding agents with Amazon Bedrock AgentCore, connecting tools, memory, policies, evaluation, debugging, and production hardening.

Other plugins

Frontend Design

Frontend design skill for UI/UX implementation

Superpowers

Core skills library for Claude Code: TDD, debugging, collaboration patterns, and proven techniques

Code Review

Automated code review for pull requests using multiple specialized agents with confidence-based scoring

Context7

Upstash Context7 MCP server for up-to-date documentation lookup. Connects to Context7's hosted remote MCP server (https://mcp.context7.com/mcp) — no local Node.js or npx required — to pull version-specific documentation and code examples directly from source repositories into your LLM context. Authenticate with Context7 when prompted.

Code Simplifier

Agent that simplifies and refines code for clarity, consistency, and maintainability while preserving functionality

Playwright

Browser automation and end-to-end testing MCP server by Microsoft. Enables Claude to interact with web pages, take screenshots, fill forms, click elements, and perform automated browser testing workflows.