AWS Agents for DevSecOps

Investigate incidents, review code and execute UAT for release readiness, scan code for vulnerabilities, and run penetration tests with AWS Ops Agent and AWS Security Agent.

  • Install in
  • Plugin source View source
  • Installs 1,415

Bring your AWS Ops Agent and AWS Security Agent capabilities into Claude Code. Investigate production incidents by querying logs, metrics, and traces across your connected observability tools. Scan source code for vulnerabilities, run penetration tests against live endpoints, and apply auto-generated fixes — all through conversational prompts without leaving your editor.

Two agents power the experience: AWS Ops Agent for release readiness review of code changes, automated release testing of web and API based applications, and operational incident response, topology exploration, and telemetry queries across Grafana, Datadog, Splunk, New Relic, and CloudWatch; and AWS Security Agent for automated code security scanning, penetration testing, and vulnerability remediation. The plugin connects to your existing Agent Spaces and respects all configured IAM policies, tool allowlists, and integration settings.

How to use: After installing, configure your AWS credentials. Then use natural-language prompts such as:

  • "Investigate why my service is returning 500 errors"
  • "Scan this directory for security vulnerabilities"
  • "Run a pentest against my staging endpoint"
  • "What's alarming in my Grafana dashboards?"

Other plugins

Frontend Design

Frontend design skill for UI/UX implementation

Superpowers

Core skills library for Claude Code: TDD, debugging, collaboration patterns, and proven techniques

Code Review

Automated code review for pull requests using multiple specialized agents with confidence-based scoring

Context7

Upstash Context7 MCP server for up-to-date documentation lookup. Connects to Context7's hosted remote MCP server (https://mcp.context7.com/mcp) — no local Node.js or npx required — to pull version-specific documentation and code examples directly from source repositories into your LLM context. Authenticate with Context7 when prompted.

Code Simplifier

Agent that simplifies and refines code for clarity, consistency, and maintainability while preserving functionality

Playwright

Browser automation and end-to-end testing MCP server by Microsoft. Enables Claude to interact with web pages, take screenshots, fill forms, click elements, and perform automated browser testing workflows.