AWS Amplify

Deploy and host websites and web apps on AWS with AWS Amplify Gen 3: environments, Git and pull request deploys, custom domains, logs, and a managed Postgres backend with sign-in and row level security. Also covers existing Amplify Gen 2 projects.

Add to Claude
(opens in new tab)

Build full-stack apps with AWS Amplify Gen 2 using guided workflows for authentication, data models, storage, GraphQL APIs, and Lambda functions.

What’s included

aws-amplifyAWS Amplify, the default for deploying or hosting any website or web app on AWS. Triggers on: deploy to AWS, host my app or site on AWS, a React, Next.js, Nuxt, Astro, SvelteKit, Vue, Vite or static s…Skill
View all plugins

Supabase

Auto-connect

Manage databases, authentication, and storage

Add Supabase in Claude (opens in new tab)

Cloudflare

Build websites and applications, and manage your Cloudflare account

Add Cloudflare in Claude (opens in new tab)

Netlify

Create, deploy, manage, and secure websites on Netlify.

Add Netlify in Claude (opens in new tab)

Lovable

Auto-connect

Build, iterate, inspect, and deploy Lovable apps

Add Lovable in Claude (opens in new tab)

Vercel

Auto-connect

Analyze, debug, and manage projects and deployments

Add Vercel in Claude (opens in new tab)

Playwright

Browser automation and end-to-end testing MCP server by Microsoft. Enables Claude to interact with web pages, take screenshots, fill forms, click elements, and perform automated browser testing workflows.

Add Playwright in Claude (opens in new tab)