AWS API MCP Server

The AWS API MCP Server lets AI assistants manage AWS resources using AWS CLI commands. It acts as a secure bridge, enabling creation, updates, and management across all AWS services.

Add to Claude
(opens in new tab)

The AWS API MCP Server lets AI assistants manage AWS resources using AWS CLI commands. It acts as a secure bridge, enabling creation, updates, and management across all AWS services.

Tools

  • suggest_aws_commands
  • call_aws

Only use plugins from developers you trust. Anthropic does not control which tools developers make available and cannot verify that they will work as intended or that they won’t change.

View all plugins

Google Drive

Search, read, and upload files instantly

By Google

Add Google Drive in Claude (opens in new tab)

Gmail

Draft replies, summarize threads, & search your inbox

By Google

Add Gmail in Claude (opens in new tab)

Google Calendar

Manage your schedule and coordinate meetings effortlessly

By Google

Add Google Calendar in Claude (opens in new tab)

Microsoft 365

Access SharePoint, OneDrive, Outlook, and Teams directly in Claude

By Anthropic

Add Microsoft 365 in Claude (opens in new tab)

Canva

Auto-connect

Search, create, autofill, and export Canva designs

By Canva

Add Canva in Claude (opens in new tab)

Slack

Auto-connect

Send messages, create canvases, and fetch Slack data

By Slack

Add Slack in Claude (opens in new tab)