AWS Context
Anthropic verifiedGround coding agents in your organization's knowledge with AWS Context: retrieve from your agent context graph, correct or extend it, and record sessions.
- Made by Amazon Web Services
Other plugins
Frontend Design
Anthropic verifiedFrontend design skill for UI/UX implementation
Superpowers
Anthropic verifiedCore skills library for Claude Code: TDD, debugging, collaboration patterns, and proven techniques
Code Review
Anthropic verifiedAutomated code review for pull requests using multiple specialized agents with confidence-based scoring
Context7
Anthropic verifiedUpstash Context7 MCP server for up-to-date documentation lookup. Connects to Context7's hosted remote MCP server (https://mcp.context7.com/mcp) — no local Node.js or npx required — to pull version-specific documentation and code examples directly from source repositories into your LLM context. Authenticate with Context7 when prompted.
Code Simplifier
Anthropic verifiedAgent that simplifies and refines code for clarity, consistency, and maintainability while preserving functionality
Playwright
Anthropic verifiedBrowser automation and end-to-end testing MCP server by Microsoft. Enables Claude to interact with web pages, take screenshots, fill forms, click elements, and perform automated browser testing workflows.