AWS Continuum

Discover, prioritize, validate, and remediate security risks across the software development lifecycle with AWS Continuum, right from your coding agent. See which risks are real and drive each one to a tested fix.

Other plugins

Frontend Design

Frontend design skill for UI/UX implementation

Superpowers

Core skills library for Claude Code: TDD, debugging, collaboration patterns, and proven techniques

Code Review

Automated code review for pull requests using multiple specialized agents with confidence-based scoring

Context7

Upstash Context7 MCP server for up-to-date documentation lookup. Connects to Context7's hosted remote MCP server (https://mcp.context7.com/mcp) — no local Node.js or npx required — to pull version-specific documentation and code examples directly from source repositories into your LLM context. Authenticate with Context7 when prompted.

Code Simplifier

Agent that simplifies and refines code for clarity, consistency, and maintainability while preserving functionality

Playwright

Browser automation and end-to-end testing MCP server by Microsoft. Enables Claude to interact with web pages, take screenshots, fill forms, click elements, and perform automated browser testing workflows.