AWS Core

Build, deploy, and operate applications on AWS. Skills to author infrastructure-as-code (CDK, CloudFormation), use core services (Lambda, API Gateway, Step Functions, ECS/Fargate, ECR, IAM, Amazon Bedrock with Knowledge Bases and Guardrails, AWS Blocks), select and operate databases across relational, key-value, document, wide-column, graph, time-series, and in-memory engines (Aurora PostgreSQL/MySQL, Aurora DSQL, RDS, Oracle Database@AWS, DynamoDB, DocumentDB, Keyspaces, Neptune, Timestream

  • Install in
  • Plugin sourceView source
  • Installs6,716

Build, deploy, and operate applications on AWS. Skills to author infrastructure-as-code, use core services, and complete common tasks.

Other plugins

Frontend Design

Frontend design skill for UI/UX implementation

Superpowers

Core skills library for Claude Code: TDD, debugging, collaboration patterns, and proven techniques

Code Review

Automated code review for pull requests using multiple specialized agents with confidence-based scoring

Context7

Upstash Context7 MCP server for up-to-date documentation lookup. Connects to Context7's hosted remote MCP server (https://mcp.context7.com/mcp) — no local Node.js or npx required — to pull version-specific documentation and code examples directly from source repositories into your LLM context. Authenticate with Context7 when prompted.

Code Simplifier

Agent that simplifies and refines code for clarity, consistency, and maintainability while preserving functionality

Playwright

Browser automation and end-to-end testing MCP server by Microsoft. Enables Claude to interact with web pages, take screenshots, fill forms, click elements, and perform automated browser testing workflows.