AWS Data Analytics

Data lake, analytics, search, streaming, ETL, and orchestration workflows with S3 Tables, AWS Glue, Athena, Amazon Redshift, Amazon OpenSearch Service, Amazon MSK, Amazon Managed Service for Apache Flink, Amazon MWAA, Amazon SageMaker Catalog, and Amazon EMR. Covers managed Iceberg tables on S3 Tables, ingestion from JDBC databases (Oracle, SQL Server, PostgreSQL, MySQL, RDS), Amazon Redshift, Snowflake, BigQuery, and DynamoDB, AWS Glue Data Catalog inventory and asset discovery, federated

  • Install in
  • Plugin source View source
  • Installs 2,680

Data lake, analytics, and ETL workflows with S3 Tables, AWS Glue, and Athena.

Other plugins

Frontend Design

Frontend design skill for UI/UX implementation

Superpowers

Core skills library for Claude Code: TDD, debugging, collaboration patterns, and proven techniques

Code Review

Automated code review for pull requests using multiple specialized agents with confidence-based scoring

Context7

Upstash Context7 MCP server for up-to-date documentation lookup. Connects to Context7's hosted remote MCP server (https://mcp.context7.com/mcp) — no local Node.js or npx required — to pull version-specific documentation and code examples directly from source repositories into your LLM context. Authenticate with Context7 when prompted.

Code Simplifier

Agent that simplifies and refines code for clarity, consistency, and maintainability while preserving functionality

Playwright

Browser automation and end-to-end testing MCP server by Microsoft. Enables Claude to interact with web pages, take screenshots, fill forms, click elements, and perform automated browser testing workflows.