AWS Marketplace

Discover, evaluate, and buy solutions for the cloud

Add to Claude
(opens in new tab)

Access AWS Marketplace directly from Claude to discover, evaluate, and procure cloud solutions. AWS Marketplace MCP helps you find the ideal technology solution from over 30K software, data, and services on AWS Marketplace, compare alternatives, and request private offers from sellers. Get contextual suggestions, relevant insights, and next best action suggestions as your explore AWS Marketplace catalog - all within Claude.

Tools

  • ask_aws_marketplace
  • generate_aws_marketplace_file_upload_url
  • get_aws_marketplace_uploaded_files
  • delete_aws_marketplace_uploaded_file
  • get_aws_marketplace_recommendations_report
  • get_aws_marketplace_comparisons_report
  • get_aws_marketplace_evaluation_report
  • delete_aws_marketplace_conversation
  • get_aws_marketplace_solution
  • get_aws_marketplace_related_solutions
  • search_aws_marketplace_solutions

Only use plugins from developers you trust. Anthropic does not control which tools developers make available and cannot verify that they will work as intended or that they won’t change.

View all plugins

Wispr Flow

Auto-connect

Your meetings, notes, and tasks from Wispr Flow — now native context for Claude.

Add Wispr Flow in Claude (opens in new tab)

Notion

Auto-connect

Connect your Notion workspace to search, update, and power workflows across tools

Add Notion in Claude (opens in new tab)

Atlassian

Auto-connect

Search, read and update Jira, Confluence, Bitbucket, Loom and other Atlassian apps with your existing Atlassian permissions.

Add Atlassian in Claude (opens in new tab)

HubSpot

Auto-connect

CRM context for every answer, insight, and action

Add HubSpot in Claude (opens in new tab)

Linear

Auto-connect

Manage issues, projects & team workflows in Linear

Add Linear in Claude (opens in new tab)

Granola

Auto-connect

The AI notepad for meetings, now in Claude. Ask about your notes, transcripts and meeting context.

Add Granola in Claude (opens in new tab)