AWS MCP

Give agents secure access to AWS via MCP

Add to Claude
(opens in new tab)

The AWS MCP Server is a managed server that gives agents access to AWS through MCP. Agents can search AWS documentation and retrieve service information without authentication. To execute AWS API calls, run Python scripts in a sandboxed environment, or follow curated skills, agents authenticate through your existing IAM credentials.

All capabilities are available through a single endpoint with CloudWatch metrics and IAM-based access controls. CloudTrail logs all API calls for audit visibility.

Tools

  • aws___call_aws
  • aws___get_presigned_url
  • aws___get_regional_availability
  • aws___get_tasks
  • aws___list_regions
  • aws___read_documentation
  • aws___retrieve_skill
  • aws___run_script
  • aws___search_documentation

Only use plugins from developers you trust. Anthropic does not control which tools developers make available and cannot verify that they will work as intended or that they won’t change.

View all plugins

Vercel

Auto-connect

Analyze, debug, and manage projects and deployments

By Vercel

Add Vercel in Claude (opens in new tab)

Supabase

Auto-connect

Manage databases, authentication, and storage

By Supabase

Add Supabase in Claude (opens in new tab)

Context7

Up-to-date docs for LLMs and AI code editors

By Context7

Add Context7 in Claude (opens in new tab)

Cloudflare

Build websites and applications, and manage your Cloudflare account

By Cloudflare

Add Cloudflare in Claude (opens in new tab)

Datadog

Auto-connect

Debug and resolve issues using Datadog telemetry

By Datadog

Add Datadog in Claude (opens in new tab)

Netlify

Create, deploy, manage, and secure websites on Netlify.

By Netlify

Add Netlify in Claude (opens in new tab)