AWS Serverless

Design, build, deploy, test, and debug serverless applications with AWS Serverless services.

  • Install in
  • Plugin source View source
  • Installs 8,742

Build, deploy, test, and debug serverless applications on AWS directly from your editor. This plugin equips Claude with deep knowledge of AWS Lambda, API Gateway, EventBridge, and Step Functions, along with an MCP server that enables direct interaction with your AWS serverless resources. It supports project scaffolding with SAM CLI and CDK, event-driven architecture design, multi-environment deployments, and CI/CD pipeline setup.

The plugin includes three specialized skills. The core AWS Lambda skill covers full-lifecycle serverless development — from initializing projects and configuring event sources (DynamoDB, SQS, Kinesis, Kafka) to performance tuning, cold-start mitigation, and observability with CloudWatch and X-Ray. The AWS Serverless Deployment skill handles infrastructure-as-code generation, SAM template validation, container-based local testing, and production deployment workflows. The AWS Lambda Durable Functions skill enables building resilient, long-running multi-step applications with automatic state persistence, saga patterns, and human-in-the-loop callbacks.

Defaults to TypeScript and CDK, but supports Python, JavaScript, CloudFormation, and SAM — just ask. Requires AWS CLI credentials and SAM CLI to be installed.

How to use: The plugin's skills activate automatically based on context. Try prompts like "Create a new Lambda function triggered by an SQS queue", "Deploy my serverless app using SAM", "Set up an EventBridge rule to route events to my Lambda", "Build a durable function workflow with retry and checkpoint logic", or "Help me debug cold starts in my Lambda function".

Other plugins

Frontend Design

Frontend design skill for UI/UX implementation

Superpowers

Core skills library for Claude Code: TDD, debugging, collaboration patterns, and proven techniques

Code Review

Automated code review for pull requests using multiple specialized agents with confidence-based scoring

Context7

Upstash Context7 MCP server for up-to-date documentation lookup. Connects to Context7's hosted remote MCP server (https://mcp.context7.com/mcp) — no local Node.js or npx required — to pull version-specific documentation and code examples directly from source repositories into your LLM context. Authenticate with Context7 when prompted.

Code Simplifier

Agent that simplifies and refines code for clarity, consistency, and maintainability while preserving functionality

Playwright

Browser automation and end-to-end testing MCP server by Microsoft. Enables Claude to interact with web pages, take screenshots, fill forms, click elements, and perform automated browser testing workflows.