AWS Startup Advisor

AWS Startup Advisor puts an AWS Startups Solutions Architect in your coding assistant. It recommends the smallest architecture that fits your stage, credits, and team, then can scaffold it, migrate you from Azure, Google Cloud, Heroku, or Render, move your model calls to Amazon Bedrock, and investigate production incidents. It also answers your AWS Activate credits eligibility questions and finds startup offers you can use.

Other plugins

Frontend Design

Frontend design skill for UI/UX implementation

Superpowers

Core skills library for Claude Code: TDD, debugging, collaboration patterns, and proven techniques

Code Review

Automated code review for pull requests using multiple specialized agents with confidence-based scoring

Context7

Upstash Context7 MCP server for up-to-date documentation lookup. Connects to Context7's hosted remote MCP server (https://mcp.context7.com/mcp) — no local Node.js or npx required — to pull version-specific documentation and code examples directly from source repositories into your LLM context. Authenticate with Context7 when prompted.

Code Simplifier

Agent that simplifies and refines code for clarity, consistency, and maintainability while preserving functionality

Playwright

Browser automation and end-to-end testing MCP server by Microsoft. Enables Claude to interact with web pages, take screenshots, fill forms, click elements, and perform automated browser testing workflows.