AWS Startups Solution Architecture

Technical AWS solutions for the problems startups get stuck on, from the AWS Startups Solution Architecture team. Multi-tenant SaaS isolation enforced in IAM rather than application code, and running a judgment agent such as an LLM reviewer inside a CI path. Startup here means the technical constraints are startup constraints: no dedicated platform or security team, a cost ceiling that is someone's runway, and a deadline that is a funding milestone. Draws all general-purpose AWS service depth

Add to Claude
(opens in new tab)

What’s included

  • agentcore-patternsThis skill should be used when an automated agent's output is published under its own identity and carries weight in someone else's work, such as a reviewer whose verdict lands on a pull request, and…
  • cost-regression-checkThis skill should be used when a company that pays its AWS bill from a fixed monthly ceiling, often funded by credits, asks what a pull request or other infrastructure-as-code change (Terraform, AWS C…
  • hcls-stack-checkReads an AWS account's resource inventory (a live AWS Resource Explorer pull, or a local export) and reports two facts per resource: whether its service is on AWS's published HIPAA Eligible Services R…
  • multi-tenant-isolationThis skill should be used when designing or fixing tenant isolation for a multi-tenant SaaS on AWS, where a team with no dedicated security engineer must make a cross-tenant leak structurally impossib…
  • self-hosted-llm-batch-inferenceThis skill should be used when a startup without a dedicated ML platform team needs recurring, latency-tolerant offline inference for a self-hosted 1B to 8B generative language model on AWS while mini…
  • self-hosted-llm-servingThis skill should be used when a startup that pays every GPU replica from a fixed cost ceiling and cannot commit to capacity for years decides whether to serve an open-weight or fine-tuned LLM online…
View all plugins

Supabase

Auto-connect

Manage databases, authentication, and storage

Add Supabase in Claude (opens in new tab)

Vercel

Auto-connect

Analyze, debug, and manage projects and deployments

Add Vercel in Claude (opens in new tab)

Superpowers

Core skills library for Claude Code: TDD, debugging, collaboration patterns, and proven techniques

Add Superpowers in Claude (opens in new tab)

Cloudflare

Build websites and applications, and manage your Cloudflare account

Add Cloudflare in Claude (opens in new tab)

Netlify

Create, deploy, manage, and secure websites on Netlify.

Add Netlify in Claude (opens in new tab)

Datadog

Auto-connect

Debug and resolve issues using Datadog telemetry

Add Datadog in Claude (opens in new tab)