AWS Transform

Migrate, modernize, and upgrade codebases to AWS. Transforms .NET Framework to .NET 8/10, mainframe COBOL to Java, VMware VMs to EC2, SQL Server to Aurora, and upgrades Java/Python/Node.js versions and AWS SDKs. AWS Transform - continuous modernization analyzes codebases for tech debt, security issues, and upgrade opportunities, then remediates them.

  • Install in
  • Plugin source View source
  • Installs 378

Migrate, modernize, and upgrade codebases to AWS with guided, multi-phase workflows. AWS Transform handles .NET Framework to .NET 8/10, mainframe COBOL to Java, VMware VMs to EC2, SQL Server to Aurora, and language/SDK version upgrades for Java, Python, and Node.js. It connects to the AWS Transform MCP server to run assessments, generate migration plans, and execute transformations — all with human-in-the-loop checkpoints at every stage.

The plugin also provides continuous modernization analysis: scan your repositories for tech debt, security vulnerabilities, and upgrade opportunities, then remediate them directly. Each transformation follows a strict assess → plan → transform → validate workflow so nothing is skipped, and state is persisted between sessions so you can resume where you left off.

How to use: Ask Claude to perform a migration or analysis task. Example prompts:

  • migrate .NET Framework to .NET 8 — start a guided .NET modernization
  • assess this codebase for tech debt — run continuous modernization analysis
  • find security vulnerabilities in my repos — scan for CVEs and security issues
  • convert SQL Server to Aurora — plan and execute a database migration
  • modernize my mainframe COBOL — transform COBOL to Java
  • move VMware to EC2 — migrate virtual machines to AWS
  • upgrade Java to version 21 — upgrade language and SDK versions

Other plugins

Frontend Design

Frontend design skill for UI/UX implementation

Superpowers

Core skills library for Claude Code: TDD, debugging, collaboration patterns, and proven techniques

Code Review

Automated code review for pull requests using multiple specialized agents with confidence-based scoring

Context7

Upstash Context7 MCP server for up-to-date documentation lookup. Connects to Context7's hosted remote MCP server (https://mcp.context7.com/mcp) — no local Node.js or npx required — to pull version-specific documentation and code examples directly from source repositories into your LLM context. Authenticate with Context7 when prompted.

Code Simplifier

Agent that simplifies and refines code for clarity, consistency, and maintainability while preserving functionality

Playwright

Browser automation and end-to-end testing MCP server by Microsoft. Enables Claude to interact with web pages, take screenshots, fill forms, click elements, and perform automated browser testing workflows.