AWS Web Search

Current, cited web results for Claude from an Amazon-operated web index, served through your own AWS account.

Add to Claude
(opens in new tab)

Give Claude current information from the web with Web Search on Amazon Bedrock AgentCore. Each result includes a title, URL, publication date and an extract relevant to the query, so Claude can cite every claim. Searches run through an AgentCore Gateway in your own AWS account, and queries are served inside AWS rather than sent to a third-party search engine. Administrators can set a domain blocklist on the gateway that applies to every search, and Claude can narrow a search to specific domains or a publication-date window.

Tools

  • amazon-web-search___WebSearch

Only use plugins from developers you trust. Anthropic does not control which tools developers make available and cannot verify that they will work as intended or that they won’t change.

View all plugins

Atlassian

Auto-connect

Search, read and update Jira, Confluence, Bitbucket, Loom and other Atlassian apps with your existing Atlassian permissions.

By Atlassian

Add Atlassian in Claude (opens in new tab)

Linear

Auto-connect

Manage issues, projects & team workflows in Linear

By Linear (Linear Orbit, Inc.)

Add Linear in Claude (opens in new tab)

Wispr Flow

Auto-connect

Your meetings, notes, and tasks from Wispr Flow — now native context for Claude.

By Wispr Flow

Add Wispr Flow in Claude (opens in new tab)

Notion

Auto-connect

Connect your Notion workspace to search, update, and power workflows across tools

By Notion

Add Notion in Claude (opens in new tab)

Supabase

Auto-connect

Manage databases, authentication, and storage

By Supabase

Add Supabase in Claude (opens in new tab)

Vercel

Auto-connect

Analyze, debug, and manage projects and deployments

By Vercel

Add Vercel in Claude (opens in new tab)