Axe Accessibility

Deque's accessibility toolkit for coding agents. Get accessible UI effortlessly - your agent builds, tests, and remediates accessibility in the loop, so it's never a separate, manual chore. Currently powers the Axe MCP Server scan -> remediate -> verify workflow, plus on-request guided tests for keyboard access, interactive elements, and modal dialogs; expanding over time.

Add to Claude
(opens in new tab)

What’s included

  • Axe MCP ServerRuns on your computer

  • mcp-auditThis skill should be used when the user asks to "audit accessibility", "fix all a11y issues on this page", "run the accessibility loop", "remediate accessibility until clean", "scan and fix localhost"…
  • mcp-generate-instructionsThis skill should be used when the user asks to "generate accessibility instructions", "add axe instructions to my repo", "bake a11y into my coding agent", "create copilot-instructions for accessibili…
  • mcp-setupThis skill should be used when the user asks to "set up Axe MCP", "configure the Axe MCP Server", "install axe accessibility tooling", "connect Axe MCP", "authenticate axe", or runs /axe-accessibility…
  • mcp-usageThis skill should be used whenever the Axe MCP Server tools (analyze, remediate) are available and the task involves accessibility, a11y, WCAG conformance, keyboard navigation, modal dialogs, accessib…
View all plugins

Playwright

Browser automation and end-to-end testing MCP server by Microsoft. Enables Claude to interact with web pages, take screenshots, fill forms, click elements, and perform automated browser testing workflows.

Add Playwright in Claude (opens in new tab)

Superpowers

Core skills library for Claude Code: TDD, debugging, collaboration patterns, and proven techniques

Add Superpowers in Claude (opens in new tab)

Supabase

Auto-connect

Manage databases, authentication, and storage

Add Supabase in Claude (opens in new tab)

Cloudflare

Build websites and applications, and manage your Cloudflare account

Add Cloudflare in Claude (opens in new tab)

Netlify

Create, deploy, manage, and secure websites on Netlify.

Add Netlify in Claude (opens in new tab)

Lovable

Auto-connect

Build, iterate, inspect, and deploy Lovable apps

Add Lovable in Claude (opens in new tab)