Azure

Transform Claude into an Azure expert. This plugin integrates the Azure MCP server and specialized Azure skills to mo...

  • Install in
  • Installs 7,462

Transform Claude into an Azure expert. This plugin integrates the Azure MCP server and specialized Azure skills to move beyond generic advice. It enables Claude to perform real-world tasks: listing resources, validating deployments, diagnosing infrastructure issues, and optimizing costs across 50+ Azure services.

View all plugins

Google Drive

Search, read, and upload files instantly

Add Google Drive in Claude (opens in new tab)

Gmail

Draft replies, summarize threads, & search your inbox

Add Gmail in Claude (opens in new tab)

Google Calendar

Manage your schedule and coordinate meetings effortlessly

Add Google Calendar in Claude (opens in new tab)

Microsoft 365

Access SharePoint, OneDrive, Outlook, and Teams directly in Claude

Add Microsoft 365 in Claude (opens in new tab)

Canva

Auto-connect

Search, create, autofill, and export Canva designs

Add Canva in Claude (opens in new tab)

Slack

Auto-connect

Send messages, create canvases, and fetch Slack data

Add Slack in Claude (opens in new tab)