Azure Cosmos DB Assistant

Expert assistant for Azure Cosmos DB — data modeling, query optimization, performance tuning, and best practices.

  • Install in
  • Installs 1,644

Expert assistant for Azure Cosmos DB — data modeling, query optimization, performance tuning, and best practices.

View all plugins

Google Drive

Search, read, and upload files instantly

Add Google Drive in Claude (opens in new tab)

Gmail

Draft replies, summarize threads, & search your inbox

Add Gmail in Claude (opens in new tab)

Google Calendar

Manage your schedule and coordinate meetings effortlessly

Add Google Calendar in Claude (opens in new tab)

Microsoft 365

Access SharePoint, OneDrive, Outlook, and Teams directly in Claude

Add Microsoft 365 in Claude (opens in new tab)

Canva

Auto-connect

Search, create, autofill, and export Canva designs

Add Canva in Claude (opens in new tab)

Slack

Auto-connect

Send messages, create canvases, and fetch Slack data

Add Slack in Claude (opens in new tab)