Azure MCP Server

Provides Model Context Protocol (MCP) integration and tooling for Azure.

Add to Claude
(opens in new tab)

All Azure MCP tools in a single server. The Azure MCP Server implements the [MCP specification](https://modelcontextprotocol.io) to create a seamless connection between AI agents and Azure services.

View all plugins

Google Drive

Search, read, and upload files instantly

By Google

Add Google Drive in Claude (opens in new tab)

Gmail

Draft replies, summarize threads, & search your inbox

By Google

Add Gmail in Claude (opens in new tab)

Google Calendar

Manage your schedule and coordinate meetings effortlessly

By Google

Add Google Calendar in Claude (opens in new tab)

Microsoft 365

Access SharePoint, OneDrive, Outlook, and Teams directly in Claude

By Anthropic

Add Microsoft 365 in Claude (opens in new tab)

Canva

Auto-connect

Search, create, autofill, and export Canva designs

By Canva

Add Canva in Claude (opens in new tab)

Slack

Auto-connect

Send messages, create canvases, and fetch Slack data

By Slack

Add Slack in Claude (opens in new tab)