Azure MCP Server

Provides Model Context Protocol (MCP) integration and tooling for Azure.

Add to Claude
(opens in new tab)

All Azure MCP tools in a single server. The Azure MCP Server implements the [MCP specification](https://modelcontextprotocol.io) to create a seamless connection between AI agents and Azure services.

View all plugins

Google Drive

Search, read, and upload files instantly

Add Google Drive in Claude (opens in new tab)

Gmail

Draft replies, summarize threads, & search your inbox

Add Gmail in Claude (opens in new tab)

Google Calendar

Manage your schedule and coordinate meetings effortlessly

Add Google Calendar in Claude (opens in new tab)

Microsoft 365

Access SharePoint, OneDrive, Outlook, and Teams directly in Claude

Add Microsoft 365 in Claude (opens in new tab)

Canva

Auto-connect

Search, create, autofill, and export Canva designs

Add Canva in Claude (opens in new tab)

Slack

Auto-connect

Send messages, create canvases, and fetch Slack data

Add Slack in Claude (opens in new tab)