Azure Skills

Microsoft Azure MCP integration for cloud resource management, deployments, and Azure services. Manage your Azure inf...

  • Install in
  • Installs 803

Microsoft Azure MCP integration for cloud resource management, deployments, and Azure services. Manage your Azure infrastructure, monitor applications, and deploy resources directly from Claude Code.

View all plugins

Google Drive

Search, read, and upload files instantly

Add Google Drive in Claude (opens in new tab)

Gmail

Draft replies, summarize threads, & search your inbox

Add Gmail in Claude (opens in new tab)

Google Calendar

Manage your schedule and coordinate meetings effortlessly

Add Google Calendar in Claude (opens in new tab)

Microsoft 365

Access SharePoint, OneDrive, Outlook, and Teams directly in Claude

Add Microsoft 365 in Claude (opens in new tab)

Canva

Auto-connect

Search, create, autofill, and export Canva designs

Add Canva in Claude (opens in new tab)

Slack

Auto-connect

Send messages, create canvases, and fetch Slack data

Add Slack in Claude (opens in new tab)