Azure SQL Developer

Agent skills for Azure SQL Developer, the Azure SQL Database engine running locally in a container. Teaches your agen...

  • Install in
  • Made by Microsoft
  • Plugin source View source
  • Installs 54

Agent skills for Azure SQL Developer, the Azure SQL Database engine running locally in a container. Teaches your agent to run the engine, connect, migrate, scaffold, build RAG, wire CI, and go local-to-cloud, using the real Private Preview image instead of the SQL Server image.

Other plugins

Frontend Design

Frontend design skill for UI/UX implementation

Superpowers

Core skills library for Claude Code: TDD, debugging, collaboration patterns, and proven techniques

Code Review

Automated code review for pull requests using multiple specialized agents with confidence-based scoring

Context7

Upstash Context7 MCP server for up-to-date documentation lookup. Connects to Context7's hosted remote MCP server (https://mcp.context7.com/mcp) — no local Node.js or npx required — to pull version-specific documentation and code examples directly from source repositories into your LLM context. Authenticate with Context7 when prompted.

Code Simplifier

Agent that simplifies and refines code for clarity, consistency, and maintainability while preserving functionality

Playwright

Browser automation and end-to-end testing MCP server by Microsoft. Enables Claude to interact with web pages, take screenshots, fill forms, click elements, and perform automated browser testing workflows.