B12

B12 plugin with two skills: Website Generator (create a B12 website from a brief description) and B12 Website Editor (edit a live B12 website using Claude's browser access in Claude Cowork).

Add to Claude
(opens in new tab)

What’s included

  • b12-website-editorEdit and improve a live B12 website using Claude's browser access in Claude Cowork. Claude can take screenshots, scroll, click, and type directly into the B12 editor to apply design changes, add secti…
  • website-generatorThis skill allows you to create a professional, engaging, and user-friendly website in seconds using AI. To create a website, you need to provide a brief description of your project or business (goals…
View all plugins

Google Drive

Search, read, and upload files instantly

Add Google Drive in Claude (opens in new tab)

Microsoft 365

Access SharePoint, OneDrive, Outlook, and Teams directly in Claude

Add Microsoft 365 in Claude (opens in new tab)

Slack

Auto-connect

Send messages, create canvases, and fetch Slack data

Add Slack in Claude (opens in new tab)

Notion

Auto-connect

Connect your Notion workspace to search, update, and power workflows across tools

Add Notion in Claude (opens in new tab)

Atlassian

Auto-connect

Search, read and update Jira, Confluence, Bitbucket, Loom and other Atlassian apps with your existing Atlassian permissions.

Add Atlassian in Claude (opens in new tab)

Shopify

Build, manage, and analyze your Shopify store

Add Shopify in Claude (opens in new tab)