B12 Website Generator

Create a website in seconds! Generate, design, write code, and write copy for your website. Powered by B12. Contact: hello@b12.io

Add to Claude
(opens in new tab)

This extension allows you to create a professional, engaging, and user-friendly website in seconds using AI. To create a website, you need to provide a name for your project/business, along with a description of the project/business (goals, structure, etc.).

Tools

  • generate_website

Only use plugins from developers you trust. Anthropic does not control which tools developers make available and cannot verify that they will work as intended or that they won’t change.

View all plugins

Google Drive

Search, read, and upload files instantly

By Google

Add Google Drive in Claude (opens in new tab)

Gmail

Draft replies, summarize threads, & search your inbox

By Google

Add Gmail in Claude (opens in new tab)

Google Calendar

Manage your schedule and coordinate meetings effortlessly

By Google

Add Google Calendar in Claude (opens in new tab)

Microsoft 365

Access SharePoint, OneDrive, Outlook, and Teams directly in Claude

By Anthropic

Add Microsoft 365 in Claude (opens in new tab)

Canva

Auto-connect

Search, create, autofill, and export Canva designs

By Canva

Add Canva in Claude (opens in new tab)

Slack

Auto-connect

Send messages, create canvases, and fetch Slack data

By Slack

Add Slack in Claude (opens in new tab)