Backdrop

An open gallery of animated backgrounds for Claude Desktop. Pick one, paste its command, and it moves behind your chat in the Code tab. Or make your own for free and share it.

Add to Claude
(opens in new tab)
  • Developer tierVerified plugins come from developers whose identity Anthropic has verified. Learn more. Verified
  • Made by BasaltLabs

What’s included

register.tsxHook
View all plugins

Canva

Auto-connect

Search, create, autofill, and export Canva designs

Add Canva in Claude (opens in new tab)

Figma

Auto-connect

Generate diagrams and better code from Figma context

Add Figma in Claude (opens in new tab)

Frontend Design

Frontend design skill for UI/UX implementation

Add Frontend Design in Claude (opens in new tab)

vidIQ

Research and create for YouTube, Instagram & TikTok

Add vidIQ in Claude (opens in new tab)

Adobe

Design, combine, and edit with Adobe pro tools

Add Adobe in Claude (opens in new tab)

Design

Accelerate design workflows — critique, design system management, UX writing, accessibility audits, research synthesis, and dev handoff. From exploration to pixel-perfect specs.

Add Design in Claude (opens in new tab)