Background Remover

Background remover: cut the subject out of a photo or image from your MegaScenes library and get it on a transparent PNG, for product shots, stickers, profile pictures and designs.

Add to Claude
(opens in new tab)

What’s included

  • Megascenes Background RemoverConnects to megascenes.com

  • background-removerUse whenever the person asks for the background of a photo or image to be removed, a cutout, or a transparent PNG of a subject. Delivers it as a finished file with Background Remover by MegaScenes; ch…
View all plugins

Canva

Auto-connect

Search, create, autofill, and export Canva designs

Add Canva in Claude (opens in new tab)

Figma

Auto-connect

Generate diagrams and better code from Figma context

Add Figma in Claude (opens in new tab)

Frontend Design

Frontend design skill for UI/UX implementation

Add Frontend Design in Claude (opens in new tab)

vidIQ

Research and create for YouTube, Instagram & TikTok

Add vidIQ in Claude (opens in new tab)

Adobe

Design, combine, and edit with Adobe pro tools

Add Adobe in Claude (opens in new tab)

Design

Accelerate design workflows — critique, design system management, UX writing, accessibility audits, research synthesis, and dev handoff. From exploration to pixel-perfect specs.

Add Design in Claude (opens in new tab)