• Developer tierVerified plugins come from developers whose identity Anthropic has verified. Learn more. Verified
  • Made by Unknown

Backlog MCP Server connects Claude to Nulab's Backlog — a project management, issue tracking, and Git/SVN platform used by teams worldwide. Manage projects, issues, comments, wikis, and version-control activity directly from your conversations.

View all plugins

Google Drive

Search, read, and upload files instantly

By Google

Add Google Drive in Claude (opens in new tab)

Gmail

Draft replies, summarize threads, & search your inbox

By Google

Add Gmail in Claude (opens in new tab)

Google Calendar

Manage your schedule and coordinate meetings effortlessly

By Google

Add Google Calendar in Claude (opens in new tab)

Microsoft 365

Access SharePoint, OneDrive, Outlook, and Teams directly in Claude

By Anthropic

Add Microsoft 365 in Claude (opens in new tab)

Canva

Auto-connect

Search, create, autofill, and export Canva designs

By Canva

Add Canva in Claude (opens in new tab)

Slack

Auto-connect

Send messages, create canvases, and fetch Slack data

By Slack

Add Slack in Claude (opens in new tab)