Backstory

Get answers on every deal

Add to Claude
(opens in new tab)

Backstory connects Claude to your team's deal and account history - every email, meeting, call, and CRM record. Ask about pipeline risk, stakeholder engagement, or next steps. Get answers based on what actually happened, not just what got logged in your CRM.

Tools

  • account_company_news
  • ask_sales_ai_about_account
  • ask_sales_ai_about_opportunity
  • backstory_home
  • fetch_records
  • find_account
  • find_record_by_crm_id
  • get_account_status
  • get_engaged_people
  • get_opportunity_engaged_people
  • get_opportunity_scorecard
  • get_opportunity_status
  • get_recent_account_activity
  • get_recent_opportunity_activity
  • get_scorecard
  • preview_records
  • situation_search
  • top_records

Only use plugins from developers you trust. Anthropic does not control which tools developers make available and cannot verify that they will work as intended or that they won’t change.

View all plugins

HubSpot

Auto-connect

CRM context for every answer, insight, and action

By HubSpot

Add HubSpot in Claude (opens in new tab)

Wispr Flow

Auto-connect

Your meetings, notes, and tasks from Wispr Flow — now native context for Claude.

By Wispr Flow

Add Wispr Flow in Claude (opens in new tab)

Notion

Auto-connect

Connect your Notion workspace to search, update, and power workflows across tools

By Notion

Add Notion in Claude (opens in new tab)

Atlassian

Auto-connect

Search, read and update Jira, Confluence, Bitbucket, Loom and other Atlassian apps with your existing Atlassian permissions.

By Atlassian

Add Atlassian in Claude (opens in new tab)

Linear

Auto-connect

Manage issues, projects & team workflows in Linear

By Linear (Linear Orbit, Inc.)

Add Linear in Claude (opens in new tab)

Granola

Auto-connect

The AI notepad for meetings, now in Claude. Ask about your notes, transcripts and meeting context.

By Granola

Add Granola in Claude (opens in new tab)