BambooHR

Look up employees, check time off, run reports, and manage goals and hiring

Add to Claude
(opens in new tab)

Connect BambooHR to Claude to look up employee records, manage time off, run HR reports, track hiring, and keep goals moving. Claude can tell you who reports to whom and pull an employee's job history, check who's out this week and how much PTO someone has left, submit and approve time off requests, run reports saved in BambooHR or build ad hoc queries against your employee data, review applicants and where they sit in the pipeline, and create or update goals and milestones. Customers hiring through BambooHR's employer of record offering can also see global workers, outstanding onboarding steps, and which countries they can hire in. Useful for answering people questions in the middle of another task, pulling headcount or turnover numbers before a meeting, clearing a backlog of time off requests, or checking a candidate's status without opening the ATS. Every request runs as the BambooHR user who connected and operates under that account's access.

Tools

  • calculate-date
  • close-goal
  • convert-remote-currency
  • create-application-comment
  • create-goal
  • create-goal-comment
  • create-time-off-request
  • delete-goal
  • delete-goal-comment
  • get-alignable-goal-options
  • get-application-details
  • get-applications
  • get-bhr-global-worker
  • get-data-from-dataset-v2
  • get-employee
  • get-employee-table-data
  • get-employees-directory
  • get-field-options-v1-2
  • get-fields-from-dataset-v1-2
  • get-goal-aggregate
  • get-goals-aggregate-v1_2
  • get-goals-filters-v1_2
  • get-job-summaries
  • get-remote-contractor-eligibility-questionnaire-schema

Only use plugins from developers you trust. Anthropic does not control which tools developers make available and cannot verify that they will work as intended or that they won’t change.

View all plugins

Gusto

Query and analyze your Gusto data

By Gusto

Add Gusto in Claude (opens in new tab)

Ashby

Search, analyze, and act on your recruiting data

By Ashby

Add Ashby in Claude (opens in new tab)

Lattice

Lattice, wherever you work.

By Lattice

Add Lattice in Claude (opens in new tab)

Deel

Manage your global workforce, right in Claude.

By Deel

Add Deel in Claude (opens in new tab)

Metaview

The AI platform for recruiting.

By Metaview

Add Metaview in Claude (opens in new tab)

Teamtailor

Chat with your recruitment data: jobs, candidates, pipelines, and todos from Teamtailor.

By Teamtailor

Add Teamtailor in Claude (opens in new tab)