Barcode Generator

Turn a list of products or things into barcode labels to print, with names and prices, on Avery sheets, plain paper or a label printer. Or make a Wi-Fi card, a sign with a QR code, a label for a shipping case, or one UPC, EAN or ISBN code as an SVG.

Add to Claude
(opens in new tab)

What’s included

  • Pagespool for ZintConnects to api.pagespool.com

  • barcode-generatorUse when someone needs a barcode, a QR code or a sheet of barcode labels to print, such as price labels for a shop or a market stall, inventory or asset stickers, numbered labels, library or shelf lab…
View all plugins

Adobe

Design, combine, and edit with Adobe pro tools

Add Adobe in Claude (opens in new tab)

Small Business

Pre-built small business workflows to help you run and grow your business. Supports a majority of the tools you already use. You approve every step that touches money or customers. Install and then ask Claude to help you get onboarded.

Add Small Business in Claude (opens in new tab)

Miro

Access and create new content on Miro boards

Add Miro in Claude (opens in new tab)

Google Drive

Search, read, and upload files instantly

Add Google Drive in Claude (opens in new tab)

Microsoft 365

Access SharePoint, OneDrive, Outlook, and Teams directly in Claude

Add Microsoft 365 in Claude (opens in new tab)

Canva

Auto-connect

Search, create, autofill, and export Canva designs

Add Canva in Claude (opens in new tab)