Baremetrics

Read-only access to Baremetrics SaaS analytics — metrics, customers, subscriptions, plans, charges, and events.

Add to Claude
(opens in new tab)

Read-only access to Baremetrics SaaS analytics — metrics, customers, subscriptions, plans, charges, and events.

Tools

  • get_account
  • list_sources
  • get_metrics_summary
  • get_metric
  • get_metric_customers
  • get_metric_plans
  • get_cohorts
  • list_customers
  • get_customer
  • list_customer_events
  • list_subscriptions
  • get_subscription
  • list_plans
  • get_plan
  • list_charges
  • get_charge
  • list_events

Only use plugins from developers you trust. Anthropic does not control which tools developers make available and cannot verify that they will work as intended or that they won’t change.

View all plugins

Google Drive

Search, read, and upload files instantly

By Google

Add Google Drive in Claude (opens in new tab)

Gmail

Draft replies, summarize threads, & search your inbox

By Google

Add Gmail in Claude (opens in new tab)

Google Calendar

Manage your schedule and coordinate meetings effortlessly

By Google

Add Google Calendar in Claude (opens in new tab)

Microsoft 365

Access SharePoint, OneDrive, Outlook, and Teams directly in Claude

By Anthropic

Add Microsoft 365 in Claude (opens in new tab)

Canva

Auto-connect

Search, create, autofill, and export Canva designs

By Canva

Add Canva in Claude (opens in new tab)

Slack

Auto-connect

Send messages, create canvases, and fetch Slack data

By Slack

Add Slack in Claude (opens in new tab)