Base44

Build and deploy Base44 full-stack apps with CLI project management and JavaScript/TypeScript SDK development skills

  • Developer tierVerified plugins come from developers whose identity Anthropic has verified. Learn more. Verified
  • Install in
  • Installs 1,826

Build and deploy Base44 full-stack apps with CLI project management and JavaScript/TypeScript SDK development skills

What’s included

  • base44-cliThe base44 CLI is used for EVERYTHING related to base44 projects: resource configuration (entities, backend functions, realtime actors, ai agents), initialization and actions (resource creation, deplo…
  • base44-remote-devDevelop a Base44 app remotely from your own coding agent (Claude Code, claude.ai, or any MCP client) by connecting it to the Base44 sandbox. Cloud agents connect over MCP; local agents can connect ove…
  • base44-sandboxDevelop a Base44 app remotely inside Base44's cloud sandbox using your own agent — no local checkout and no deploy/push commands. The implementation is remote: writing a resource file into the sandbox…
  • base44-sdkThe base44 SDK is the library to communicate with base44 services. In projects, you use it to communicate with remote resources (entities, backend functions, realtime actors, ai agents) and to write b…
  • base44-troubleshooterTroubleshoot production issues using backend function logs and workflow run history. Use when investigating app errors, debugging function calls, diagnosing why a scheduled job or automation failed, o…
View all plugins

Google Drive

Search, read, and upload files instantly

Add Google Drive in Claude (opens in new tab)

Gmail

Draft replies, summarize threads, & search your inbox

Add Gmail in Claude (opens in new tab)

Google Calendar

Manage your schedule and coordinate meetings effortlessly

Add Google Calendar in Claude (opens in new tab)

Microsoft 365

Access SharePoint, OneDrive, Outlook, and Teams directly in Claude

Add Microsoft 365 in Claude (opens in new tab)

Canva

Auto-connect

Search, create, autofill, and export Canva designs

Add Canva in Claude (opens in new tab)

Slack

Auto-connect

Send messages, create canvases, and fetch Slack data

Add Slack in Claude (opens in new tab)