Base44

Build and manage Base44 apps

Add to Claude
(opens in new tab)

Create, edit, and manage Base44 apps directly from Claude. Describe what you want to build and Base44 will generate a full-stack project for you — with data models, backend logic, and a working UI. Query your app's data, update entity schemas, and iterate on existing projects without ever leaving Claude. Make Base44 a native part of your AI workflow — an AI-powered app builder that turns ideas into production-ready apps, faster.

Tools

  • create_base44_app
  • edit_base44_app
  • list_user_apps
  • list_entity_schemas
  • query_entities

Only use plugins from developers you trust. Anthropic does not control which tools developers make available and cannot verify that they will work as intended or that they won’t change.

View all plugins

Supabase

Auto-connect

Manage databases, authentication, and storage

By Supabase

Add Supabase in Claude (opens in new tab)

Cloudflare

Build websites and applications, and manage your Cloudflare account

By Cloudflare

Add Cloudflare in Claude (opens in new tab)

Lovable

Auto-connect

Build, iterate, inspect, and deploy Lovable apps

By Lovable

Add Lovable in Claude (opens in new tab)

Notion

Auto-connect

Connect your Notion workspace to search, update, and power workflows across tools

By Notion

Add Notion in Claude (opens in new tab)

Figma

Auto-connect

Generate diagrams and better code from Figma context

By Figma

Add Figma in Claude (opens in new tab)

Superpowers

Core skills library for Claude Code: TDD, debugging, collaboration patterns, and proven techniques

Skills and hooks · obra/superpowers

Add Superpowers in Claude (opens in new tab)