Basic Docs

Fill out government forms with Claude: the W-9, the I-9, USCIS forms like the I-130 and the N-400, and the U.S. passport application (DS-11). Claude finds the form, explains each box in the agency's own words, fills it with what you say and gives you a link to check, sign and download the PDF. Ask what a visa asks for, or make an invoice or a résumé. Not legal advice, and it hands nothing in. Answers stay in the link; a PDF you send is deleted after 24 hours. Free, no account.

Add to Claude
(opens in new tab)

What’s included

  • BasicdocsConnects to mcp.basicdocs.app

  • basicdocs-digital-nomad-visaA digital nomad visa for a remote worker, from their income: the countries that income reaches, one chosen, and its documents and forms. All in the government's own words, in the order to do them. Use…
  • basicdocs-documentsAn invoice, a receipt, an estimate, a timesheet, a résumé or a cover letter made from what the person says in the chat. A PDF made on basicdocs.app that they check and download, and change when they a…
  • basicdocs-formsGovernment forms filled out from the chat: the W-9, the I-9, USCIS forms (I-130, N-400), the U.S. passport application (DS-11), and forms of Germany and other countries. Finds the form for a task, giv…
  • basicdocs-freelancer-usIRS forms for a freelancer or contractor paid by US clients: the W-9, the W-8BEN, the SS-4 for an employer identification number and the 1040-ES for estimated tax. What each asks, filled, and where ea…
  • basicdocs-merge-pdfMerging PDFs on basicdocs.app/merge-pdf: the files joined in the order the person chooses, in their browser, and never uploaded. Use when the person asks how to merge, combine or join PDFs, put severa…
  • basicdocs-movingThe first steps after moving to a country or a city, in order: registering an address, the tax number, health insurance and the residence permit. Each from the agency's own page, with every official f…
View all plugins

Google Drive

Search, read, and upload files instantly

Add Google Drive in Claude (opens in new tab)

Microsoft 365

Access SharePoint, OneDrive, Outlook, and Teams directly in Claude

Add Microsoft 365 in Claude (opens in new tab)

Slack

Auto-connect

Send messages, create canvases, and fetch Slack data

Add Slack in Claude (opens in new tab)

Notion

Auto-connect

Connect your Notion workspace to search, update, and power workflows across tools

Add Notion in Claude (opens in new tab)

Atlassian

Auto-connect

Search, read and update Jira, Confluence, Bitbucket, Loom and other Atlassian apps with your existing Atlassian permissions.

Add Atlassian in Claude (opens in new tab)

Vercel

Auto-connect

Analyze, debug, and manage projects and deployments

Add Vercel in Claude (opens in new tab)