Basic Money
Anthropic verifiedBank, card and brokerage statements to spreadsheets, each one checked to add up.
- Made by system operator
Other plugins
Frontend Design
Anthropic verifiedFrontend design skill for UI/UX implementation
Superpowers
Anthropic verifiedCore skills library for Claude Code: TDD, debugging, collaboration patterns, and proven techniques
Code Review
Anthropic verifiedAutomated code review for pull requests using multiple specialized agents with confidence-based scoring
Context7
Anthropic verifiedUpstash Context7 MCP server for up-to-date documentation lookup. Connects to Context7's hosted remote MCP server (https://mcp.context7.com/mcp) — no local Node.js or npx required — to pull version-specific documentation and code examples directly from source repositories into your LLM context. Authenticate with Context7 when prompted.
Code Simplifier
Anthropic verifiedAgent that simplifies and refines code for clarity, consistency, and maintainability while preserving functionality
Playwright
Anthropic verifiedBrowser automation and end-to-end testing MCP server by Microsoft. Enables Claude to interact with web pages, take screenshots, fill forms, click elements, and perform automated browser testing workflows.