Basic Music
Anthropic verifiedChord shapes, easier chords with a capo, tunings, strums, a metronome and songs to play.
- Made by system operator
Other plugins
Frontend Design
Anthropic verifiedFrontend design skill for UI/UX implementation
Superpowers
Anthropic verifiedCore skills library for Claude Code: TDD, debugging, collaboration patterns, and proven techniques
Code Review
Anthropic verifiedAutomated code review for pull requests using multiple specialized agents with confidence-based scoring
Context7
Anthropic verifiedUpstash Context7 MCP server for up-to-date documentation lookup. Connects to Context7's hosted remote MCP server (https://mcp.context7.com/mcp) — no local Node.js or npx required — to pull version-specific documentation and code examples directly from source repositories into your LLM context. Authenticate with Context7 when prompted.
Code Simplifier
Anthropic verifiedAgent that simplifies and refines code for clarity, consistency, and maintainability while preserving functionality
Playwright
Anthropic verifiedBrowser automation and end-to-end testing MCP server by Microsoft. Enables Claude to interact with web pages, take screenshots, fill forms, click elements, and perform automated browser testing workflows.