Baton

Persistent memory for long-running work: tasks, decisions and next steps survive between Claude Code sessions. Runs in Claude Code (terminal, IDE, the desktop app's Code tab); in a claude.ai chat the hooks do not load. Every task is a folder with a logbook, and four local hooks keep it that way: a session opens on the board of what is whose move, a turn that leaves this session's work unrecorded is handed back, a message that names a task brings up its record (and a long session is told to

Add to Claude
(opens in new tab)

What’s included

  • baton-doctorCheck that Baton's hooks actually run on this machine, not only that Baton is installed - shows when each hook last ran. Use when the human asks whether Baton is working, when the session-start board…
  • baton-inventoryMap the work already on this machine into Baton task folders. Use once right after installing Baton, or when asked to find where past work lives, to categorise it and to reconstruct the logbooks.
  • baton-keyWalk the human through getting an OpenRouter key and storing it for Baton's review tools (baton_review, baton_sift, baton_corpus), without the key ever entering the conversation. Use when a review too…
  • baton-planStart a large or multi-direction task the Baton way. Set the goal first, run up to two parallel research rounds from several angles, keep facts with sources apart from open questions, and build the pl…
  • baton-taskForm the task before researching or acting on it. Recognise when a conversation has become a task or a decision, read back what was already done and decided, and write the goal and a checkable criteri…

  • PostToolBatch
  • SessionStartRuns when a session starts
  • StopRuns when Claude finishes responding
  • UserPromptSubmitRuns when a prompt is submitted
View all plugins

Small Business

Pre-built small business workflows to help you run and grow your business. Supports a majority of the tools you already use. You approve every step that touches money or customers. Install and then ask Claude to help you get onboarded.

Add Small Business in Claude (opens in new tab)

Notion

Auto-connect

Connect your Notion workspace to search, update, and power workflows across tools

Add Notion in Claude (opens in new tab)

Atlassian

Auto-connect

Search, read and update Jira, Confluence, Bitbucket, Loom and other Atlassian apps with your existing Atlassian permissions.

Add Atlassian in Claude (opens in new tab)

Linear

Auto-connect

Manage issues, projects & team workflows in Linear

Add Linear in Claude (opens in new tab)

ClickUp

Auto-connect

Project management & collaboration for teams & agents

Add ClickUp in Claude (opens in new tab)

Zoom for Claude

Auto-connect

Search, recap, and act on your Zoom meetings

Add Zoom for Claude in Claude (opens in new tab)