Beautiful.ai

The new Beautiful.ai plugin builds and edits presentations with you, in the chat. Describe what you need and get a designed deck in your workspace, on your Brand Kit. Then keep going on that deck or any you already have: rewrite, add or redesign slides, add images, restructure. It checks how each slide renders and fixes what looks wrong. Export to PDF or PowerPoint, share, or open it in the editor. Disconnect the old Beautiful.ai connector to avoid duplicate tools.

Other plugins

Frontend Design

Frontend design skill for UI/UX implementation

Superpowers

Core skills library for Claude Code: TDD, debugging, collaboration patterns, and proven techniques

Code Review

Automated code review for pull requests using multiple specialized agents with confidence-based scoring

Context7

Upstash Context7 MCP server for up-to-date documentation lookup. Connects to Context7's hosted remote MCP server (https://mcp.context7.com/mcp) — no local Node.js or npx required — to pull version-specific documentation and code examples directly from source repositories into your LLM context. Authenticate with Context7 when prompted.

Code Simplifier

Agent that simplifies and refines code for clarity, consistency, and maintainability while preserving functionality

Playwright

Browser automation and end-to-end testing MCP server by Microsoft. Enables Claude to interact with web pages, take screenshots, fill forms, click elements, and perform automated browser testing workflows.