Beautiful.ai MCP

Build and edit presentations

Add to Claude
(opens in new tab)

Beautiful.ai connector for the Beautiful.ai plugin. Builds and edits presentations with you, in the chat. Describe what you need and get a designed deck in your workspace, on your Brand Kit. Then keep going on that deck or any you already have: rewrite, add or redesign slides, restructure, add images from stock photos, web search or your Team Assets. It checks how each slide renders and fixes what looks wrong. Export to PDF or PowerPoint, share, or open it in the editor. The connector's shared knowledge base is written only by Beautiful.ai staff admins and curated by our team.

Tools

  • create_password_protected_link
  • create_presentation
  • create_public_link
  • create_slide
  • create_upload_url
  • export_presentation
  • find_image_asset
  • find_presentation_templates
  • find_presentations
  • find_shared_slides
  • find_team_slide_templates
  • find_workspace_users
  • get_context
  • get_presentation
  • get_presentation_links
  • get_presentation_theme
  • get_slide
  • get_slide_examples
  • get_team_slide_template
  • list_icons
  • list_shared_knowledge_notes
  • list_shared_themes
  • list_slide_templates
  • list_themes

Only use plugins from developers you trust. Anthropic does not control which tools developers make available and cannot verify that they will work as intended or that they won’t change.

View all plugins

Small Business

Pre-built small business workflows to help you run and grow your business. Supports a majority of the tools you already use. You approve every step that touches money or customers. Install and then ask Claude to help you get onboarded.

Add Small Business in Claude (opens in new tab)

Canva

Auto-connect

Search, create, autofill, and export Canva designs

Add Canva in Claude (opens in new tab)

Figma

Auto-connect

Generate diagrams and better code from Figma context

Add Figma in Claude (opens in new tab)

Frontend Design

Frontend design skill for UI/UX implementation

Add Frontend Design in Claude (opens in new tab)

Adobe

Design, combine, and edit with Adobe pro tools

Add Adobe in Claude (opens in new tab)

ClickUp

Auto-connect

Project management & collaboration for teams & agents

Add ClickUp in Claude (opens in new tab)