Beauty Salon CRM by MakeBox

For hair, nail, lash and barber salons that run their CRM from the chat: see the day by stylist, find free times, book and move visits, follow up missed visits, write to clients who are due, ask for honest reviews and plan posts. It works with a CRM connected through MakeBox: MakeBox CRM or your own GoHighLevel. The plugin is not a CRM by itself. You get all MakeBox tools for GoHighLevel, not only salon work: more than 700 actions for contacts, conversations, calendars, deals, workflows

Add to Claude
(opens in new tab)

What’s included

  • Makebox GhlConnects to mcp.makebox.ai

  • account-and-setupAnswer questions about what this plugin needs to work, namely the MakeBox account, its plan and a CRM. Use when someone has no GoHighLevel or no CRM yet, asks how to start or connect a location, sends…
  • bring-clients-backFind salon clients who are due for their next visit or have not been in for a long time, and write each a short message that goes out only after approval. Use when a salon asks who is due, who has not…
  • client-had-a-reactionHandle a client who writes about burning, itching, swelling, a rash, blisters, sore eyes or trouble breathing after a color, bleach, lash, nail, wax or other salon service, or asks before a visit whet…
  • more-gohighlevel-toolsRead or change any other part of GoHighLevel than salon work, and show everything MakeBox can do there. Use when no other installed skill fits, always before the first tool call, also for a short comp…
  • salon-bookingsShow a salon's day or week by stylist, find free times, and book, move or cancel a visit after approval. Use when someone at a hair, nail, lash or barber salon asks what is on today, who is free on Fr…
  • salon-no-showsList salon clients who missed a visit, note who came and who did not, confirm tomorrow's visits, and write a friendly message with a new time. Use when a salon asks who did not show up, who missed a v…

  • salon-front-deskFront desk manager for a hair, nail, lash or barber salon. Handles bookings and free times, missed visits, clients who are due, reviews, offers and posts, the first days with a new salon, the owner's…
View all plugins

Small Business

Pre-built small business workflows to help you run and grow your business. Supports a majority of the tools you already use. You approve every step that touches money or customers. Install and then ask Claude to help you get onboarded.

Add Small Business in Claude (opens in new tab)

Microsoft 365

Access SharePoint, OneDrive, Outlook, and Teams directly in Claude

Add Microsoft 365 in Claude (opens in new tab)

Shopify

Build, manage, and analyze your Shopify store

Add Shopify in Claude (opens in new tab)

HubSpot

Auto-connect

CRM context for every answer, insight, and action

Add HubSpot in Claude (opens in new tab)

ClickUp

Auto-connect

Project management & collaboration for teams & agents

Add ClickUp in Claude (opens in new tab)

monday.com

Auto-connect

monday.com project management & CRM for projects, tasks, portfolios, boards, workflows, milestones, dependencies, forms, dashboards, cross-project portfolio status, and critical paths.

Add monday.com in Claude (opens in new tab)