Beckett

Notes that organize themselves, plus your tasks and reminders, calendar, grocery lists, recipes and meal plans, watchlists, birthdays, and habits. Claude can find and update any of it. To start, select Connect on the plugin's Connectors tab and sign in or create an account.

Other plugins

Frontend Design

Frontend design skill for UI/UX implementation

Superpowers

Core skills library for Claude Code: TDD, debugging, collaboration patterns, and proven techniques

Code Review

Automated code review for pull requests using multiple specialized agents with confidence-based scoring

Context7

Upstash Context7 MCP server for up-to-date documentation lookup. Connects to Context7's hosted remote MCP server (https://mcp.context7.com/mcp) — no local Node.js or npx required — to pull version-specific documentation and code examples directly from source repositories into your LLM context. Authenticate with Context7 when prompted.

Code Simplifier

Agent that simplifies and refines code for clarity, consistency, and maintainability while preserving functionality

Playwright

Browser automation and end-to-end testing MCP server by Microsoft. Enables Claude to interact with web pages, take screenshots, fill forms, click elements, and perform automated browser testing workflows.