Beehiiv

beehiiv newsletter, podcast and community platform. Draft and edit posts, manage subscribers and segments, set up automations, schedule podcast episodes, moderate communities, and read analytics.

Add to Claude
(opens in new tab)

What’s included

  • audit-websiteRun a read-only, scored audit of a beehiiv website for broken or disabled internal links, missing SEO fields, navigation, redirect chains, image alt text and AI crawler visibility. Use when someone as…
  • automation-dropoffFind where subscribers disengage or leave in a beehiiv automation such as a welcome series, and explain why. Use when someone asks how their welcome sequence or an automation is performing, where read…
  • brand-newsletterSet the post theme, post template theme, and footer to match the publication's brand colours and style from a site URL, logo, or colours you provide. Use when someone wants their newsletter emails to…
  • build-segmentTurn a plain-language description of an audience into a beehiiv subscriber segment and report how many readers it matches. Use when someone wants to find, group, target, or count subscribers by engage…
  • design-websiteGive a beehiiv website a distinctive look that fits the newsletter's subject, audience, and voice, applied to the draft from a palette and type plan the publisher reviews. Use when someone wants to re…
  • draft-postWrite a new beehiiv post draft in the publication's own voice from notes, a transcript, an outline, a link, or a topic. Use when someone wants a new issue, their first post, or source material turned…
View all plugins

Microsoft 365

Access SharePoint, OneDrive, Outlook, and Teams directly in Claude

Add Microsoft 365 in Claude (opens in new tab)

Slack

Auto-connect

Send messages, create canvases, and fetch Slack data

Add Slack in Claude (opens in new tab)

Notion

Auto-connect

Connect your Notion workspace to search, update, and power workflows across tools

Add Notion in Claude (opens in new tab)

ClickUp

Auto-connect

Project management & collaboration for teams & agents

Add ClickUp in Claude (opens in new tab)

Zoom for Claude

Auto-connect

Search, recap, and act on your Zoom meetings

Add Zoom for Claude in Claude (opens in new tab)

Small Business

Pre-built small business workflows to help you run and grow your business. Supports a majority of the tools you already use. You approve every step that touches money or customers. Install and then ask Claude to help you get onboarded.

Add Small Business in Claude (opens in new tab)