beehiiv

Connect your beehiiv workspace to draft, design, analyze, and more.

Add to Claude
(opens in new tab)

Claude can plug directly into your beehiiv workspace, delivering deeper insights and more tactical support for your business. It has access to your entire beehiiv ecosystem, from podcasts and automations to segments, products, monetization data, and more. Use it to streamline your operations and spend more time on the work that matters.

Tools

  • add_automation_step
  • add_segment_to_newsletter_list
  • ban_community_member
  • create_community_invite
  • delete_automation_step
  • delete_automation_trigger
  • delete_podcast_episode
  • delete_podcast_show
  • discover_publications
  • duplicate_post
  • duplicate_post_template
  • duplicate_product
  • edit_automation_email_content
  • edit_page
  • edit_post
  • edit_post_content
  • edit_post_template
  • edit_post_template_content
  • generate_image
  • get_ad_report
  • get_asset
  • get_author
  • get_automation
  • get_automation_email_content

Only use plugins from developers you trust. Anthropic does not control which tools developers make available and cannot verify that they will work as intended or that they won’t change.

View all plugins

Small Business

Pre-built small business workflows to help you run and grow your business. Supports a majority of the tools you already use. You approve every step that touches money or customers. Install and then ask Claude to help you get onboarded.

Skills · anthropics/knowledge-work-plugins

Add Small Business in Claude (opens in new tab)

Shopify

Build, manage, and analyze your Shopify store

By Shopify

Add Shopify in Claude (opens in new tab)

HubSpot

Auto-connect

CRM context for every answer, insight, and action

By HubSpot

Add HubSpot in Claude (opens in new tab)

Gmail

Draft replies, summarize threads, & search your inbox

By Google

Add Gmail in Claude (opens in new tab)

Microsoft 365

Access SharePoint, OneDrive, Outlook, and Teams directly in Claude

By Anthropic

Add Microsoft 365 in Claude (opens in new tab)

Canva

Auto-connect

Search, create, autofill, and export Canva designs

By Canva

Add Canva in Claude (opens in new tab)