Belvo MCP

Understand your finances on your own terms

Add to Claude
(opens in new tab)

Ask Claude about your own financial life and get answers grounded in your real data.

Add Belvo as a connector and Claude can use your own financial information when you ask about your money. Get a clearer picture of where you stand, understand patterns you might not notice on your own, and think through decisions with answers based on your real numbers. Available for bank accounts and INSS records in Brazil, and SAT and IMSS records in Mexico.

Connect in minutes: add Belvo and link your first source.

Secure access: Belvo reads your data and can refresh your connections, but never moves money or changes your accounts.

You're in control: you decide what to connect and can disconnect anytime.

Tools

  • fiscal_list_financial_statements
  • fiscal_list_invoices
  • fiscal_list_tax_compliance_status
  • fiscal_list_tax_retentions
  • fiscal_list_tax_returns
  • fiscal_list_tax_status
  • get_connection_link
  • imss_list_current_employments
  • imss_list_employment_records
  • inss_list_employments
  • inss_list_owners
  • list_connections
  • list_products
  • open_finance_list_accounts
  • open_finance_list_bills
  • open_finance_list_investments
  • open_finance_list_owners
  • open_finance_list_transactions
  • open_finance_search_transactions

Only use plugins from developers you trust. Anthropic does not control which tools developers make available and cannot verify that they will work as intended or that they won’t change.

View all plugins

Google Cloud BigQuery

BigQuery: Advanced analytical insights for agents

By Google

Add Google Cloud BigQuery in Claude (opens in new tab)

Notion

Auto-connect

Connect your Notion workspace to search, update, and power workflows across tools

By Notion

Add Notion in Claude (opens in new tab)

Supabase

Auto-connect

Manage databases, authentication, and storage

By Supabase

Add Supabase in Claude (opens in new tab)

Airtable

Bring your structured data to Claude

By Airtable

Add Airtable in Claude (opens in new tab)

Cloudflare

Build websites and applications, and manage your Cloudflare account

By Cloudflare

Add Cloudflare in Claude (opens in new tab)

Lovable

Auto-connect

Build, iterate, inspect, and deploy Lovable apps

By Lovable

Add Lovable in Claude (opens in new tab)