Benchling

Access Benchling's scientific AI for research in Claude

Add to Claude
(opens in new tab)

Benchling is the leading R&D platform built for AI-first science. This connector brings Benchling's best-in-class scientific AI directly into Claude, giving scientists, informaticians, and R&D leaders access to purpose-built research intelligence without leaving their workflow.

Ask complex questions about your research and get back structured, traceable answers drawn from your Benchling data, with the domain depth that general AI tools can't match.

To use, AI Chat must be enabled in your Benchling account.

Tools

  • benchling_agent
  • benchling_task_status
  • benchling_agent_edit_entry

Only use plugins from developers you trust. Anthropic does not control which tools developers make available and cannot verify that they will work as intended or that they won’t change.

View all plugins

PubMed

Search biomedical literature from PubMed

By Anthropic

Add PubMed in Claude (opens in new tab)

athletedata

Connect Garmin, WHOOP, Oura, Apple Health and 40+ apps so Claude can analyse your training, sleep and HRV and send workouts straight to your watch.

By HealthspanOS AG

Add athletedata in Claude (opens in new tab)

Clinical Trials

Access ClinicalTrials.gov data

By Anthropic

Add Clinical Trials in Claude (opens in new tab)

OpenAlex

Search 250M+ research papers, citations and authors

By OurResearch

Add OpenAlex in Claude (opens in new tab)

Hevy

Hevy is a mobile app for tracking gym workouts. Analyse your workouts, build programs and save them to Hevy.

By Hevy Studios S.L.

Add Hevy in Claude (opens in new tab)

bioRxiv

Access bioRxiv and medRxiv preprint data

By Anthropic

Add bioRxiv in Claude (opens in new tab)