Benevity

Find and engage with verified nonprofits

Add to Claude
(opens in new tab)

Search for trusted causes to donate to or volunteer with from Benevity's database of more than 2.3 million verified nonprofits.

Tools

  • Benevity Nonprofit Search
  • Benevity Get Nonprofit Details

Only use plugins from developers you trust. Anthropic does not control which tools developers make available and cannot verify that they will work as intended or that they won’t change.

View all plugins

Google Drive

Search, read, and upload files instantly

Add Google Drive in Claude (opens in new tab)

Gmail

Draft replies, summarize threads, & search your inbox

Add Gmail in Claude (opens in new tab)

Google Calendar

Manage your schedule and coordinate meetings effortlessly

Add Google Calendar in Claude (opens in new tab)

Microsoft 365

Access SharePoint, OneDrive, Outlook, and Teams directly in Claude

Add Microsoft 365 in Claude (opens in new tab)

Canva

Auto-connect

Search, create, autofill, and export Canva designs

Add Canva in Claude (opens in new tab)

Slack

Auto-connect

Send messages, create canvases, and fetch Slack data

Add Slack in Claude (opens in new tab)