Better Stack

Cloud hosting, observability, error tracking, real user monitoring, incident management, AI SRE and an MCP server.

Add to Claude
(opens in new tab)

What’s included

  • chart-alertsGuide for creating and managing Better Stack chart alerts. Load when asked to set up alerting, create alerts on charts, or configure monitoring thresholds.
  • chart-generationComplete reference for chart types, units, and settings on Better Stack dashboards. Load right before creating charts - after the queries are built with the query skills.
  • chart-stylingBetter Stack chart styling and advanced settings reference - series colors and order, number chart coloring thresholds, heatmap color categories, gauge bounds, y-axis tuning, custom units, and the per…
  • collector-queriesProven metrics queries for Better Stack Collector sources (the source tool's Platform "Collector") - per-host node_* metrics, per-container and per-service container_resources_*, requests and errors b…
  • connect-betterstackConnect the Better Stack MCP server and check that it works. Use when the user installs the Better Stack plugin or asks to set it up, when a Better Stack request comes in but no Better Stack tools (su…
  • dashboard-builderGuide for building Better Stack dashboards. Load when asked to create a dashboard or add multiple charts in Better Stack.
View all plugins

Supabase

Auto-connect

Manage databases, authentication, and storage

Add Supabase in Claude (opens in new tab)

Vercel

Auto-connect

Analyze, debug, and manage projects and deployments

Add Vercel in Claude (opens in new tab)

Netlify

Create, deploy, manage, and secure websites on Netlify.

Add Netlify in Claude (opens in new tab)

Datadog

Auto-connect

Debug and resolve issues using Datadog telemetry

Add Datadog in Claude (opens in new tab)

Cloudflare

Build websites and applications, and manage your Cloudflare account

Add Cloudflare in Claude (opens in new tab)

Sentry

Search, query, and debug errors intelligently

Add Sentry in Claude (opens in new tab)