mcp.betterstack.com

Better Stack plugin for Claude: observability for AI agents (logs, metrics, dashboards, uptime, incidents).

Add to Claude
(opens in new tab)

Connect Claude to your Better Stack Uptime and Telemetry data. Your agent can query logs and metrics, build dashboards, manage uptime monitors, and respond to incidents, all in natural language.

Tools

  • acknowledge_incident
  • add_chart_to_dashboard
  • add_dashboard_section
  • application
  • applications
  • available_incident_escalation_policies
  • change_team_member_role
  • chart
  • chart_alert
  • chart_alert_help
  • chart_alerts
  • chart_building_help
  • clusters
  • create_application
  • create_chart_alert
  • create_cloud_connection
  • create_dashboard
  • create_error_issue
  • create_heartbeat
  • create_incident
  • create_incident_comment
  • create_metric_expression
  • create_monitor
  • create_release

Only use plugins from developers you trust. Anthropic does not control which tools developers make available and cannot verify that they will work as intended or that they won’t change.

View all plugins

Google Drive

Search, read, and upload files instantly

By Google

Add Google Drive in Claude (opens in new tab)

Opus Growth

Manage Google Ads, Meta Ads, Microsoft Advertising, TikTok Ads, LinkedIn Ads, ChatGPT Ads, Apple Ads, Snapchat Ads and Reddit Ads by chatting with AI

By Opus Growth

Add Opus Growth in Claude (opens in new tab)

Schedule posts, analyze, and manage social media with AI

By Metricool

Add Metricool Social Media Management in Claude (opens in new tab)

Gemini

Connect AI assistants to live crypto markets, prediction markets, your trading accounts, all through our secure read-only plugin

By Gemini Space Station, LLC

Add Gemini in Claude (opens in new tab)

Google Cloud BigQuery

BigQuery: Advanced analytical insights for agents

By Google

Add Google Cloud BigQuery in Claude (opens in new tab)

NetSuite

Connect Claude to NetSuite data for analysis & insights

By Oracle NetSuite

Add NetSuite in Claude (opens in new tab)