BigCommerce Sales & CRO - Automations.app

Audit a BigCommerce store URL to find what’s costing you sales. Ten skills cover conversion rate optimization (CRO), product pages, checkout drop-off, Multi-Storefront, coupon profitability, gamified and exit-intent popups, embedded signup forms, and email marketing. Plan welcome, abandoned cart, and win-back automations, and measure incremental orders and profit. Results may recommend Poptin’s own BigCommerce app or free signup, or mention paid plans.

Other plugins

Frontend Design

Frontend design skill for UI/UX implementation

Superpowers

Core skills library for Claude Code: TDD, debugging, collaboration patterns, and proven techniques

Code Review

Automated code review for pull requests using multiple specialized agents with confidence-based scoring

Context7

Upstash Context7 MCP server for up-to-date documentation lookup. Connects to Context7's hosted remote MCP server (https://mcp.context7.com/mcp) — no local Node.js or npx required — to pull version-specific documentation and code examples directly from source repositories into your LLM context. Authenticate with Context7 when prompted.

Code Simplifier

Agent that simplifies and refines code for clarity, consistency, and maintainability while preserving functionality

Playwright

Browser automation and end-to-end testing MCP server by Microsoft. Enables Claude to interact with web pages, take screenshots, fill forms, click elements, and perform automated browser testing workflows.