Bigdata.com

Financial news, SEC filings, earnings call transcripts, fundamentals, sentiment, market data and stock research for AI, with every answer cited. The sources that move markets.

Add to Claude
(opens in new tab)

Bigdata.com grounds financial research in licensed, cited content spanning 25+ years: 300+ premium news sources including Benzinga and MT Newswires, 10-K, 10-Q and 8-K filings plus filings from 50+ countries, earnings call transcripts, broker research, 30+ years of fundamentals, and sentiment signals. Every claim traces back to a real source.

Read every 10-K so you don’t have to. Ask about a company and get the filings, transcripts and estimates that matter, ranked, cited and collapsed into one answer.

Know their move before the press release. Track competitors across news, filings and sentiment while the signal is still forming.

Pull company, ETF, country and market tearsheets. Check the earnings calendar. Screen names by sector or metric. Search your own private documents alongside the public corpus, cited the same way. Entity resolution maps names and tickers automatically, with no lookups.

Built for investors, analysts and portfolio managers running stock research, earnings previews and recaps, pre-FOMC briefings, competitor tracking and due diligence. Connects in seconds, no setup.

Tools

  • bigdata_company_tearsheet
  • bigdata_country_tearsheet
  • bigdata_create_watchlist
  • bigdata_delete_watchlist
  • bigdata_edit_watchlist
  • bigdata_etf_tearsheet
  • bigdata_events_calendar
  • bigdata_fetch_document
  • bigdata_get_watchlist
  • bigdata_help
  • bigdata_list_connectors
  • bigdata_list_documents
  • bigdata_list_tags
  • bigdata_market_tearsheet
  • bigdata_mcp_instructions
  • bigdata_portfolio_tearsheet
  • bigdata_screen_companies
  • bigdata_search
  • bigdata_sentiment_tearsheet
  • bigdata_upload_document
  • bigdata_watchlist_search
  • find_entities
  • find_securities
  • get_securities

Only use plugins from developers you trust. Anthropic does not control which tools developers make available and cannot verify that they will work as intended or that they won’t change.

View all plugins

Google Drive

Search, read, and upload files instantly

By Google

Add Google Drive in Claude (opens in new tab)

Microsoft 365

Access SharePoint, OneDrive, Outlook, and Teams directly in Claude

By Anthropic

Add Microsoft 365 in Claude (opens in new tab)

Slack

Auto-connect

Send messages, create canvases, and fetch Slack data

By Slack

Add Slack in Claude (opens in new tab)

Notion

Auto-connect

Connect your Notion workspace to search, update, and power workflows across tools

By Notion

Add Notion in Claude (opens in new tab)

Atlassian

Auto-connect

Search, read and update Jira, Confluence, Bitbucket, Loom and other Atlassian apps with your existing Atlassian permissions.

By Atlassian

Add Atlassian in Claude (opens in new tab)

Linear

Auto-connect

Manage issues, projects & team workflows in Linear

By Linear (Linear Orbit, Inc.)

Add Linear in Claude (opens in new tab)