Bigdata.com

Official Bigdata.com plugin providing financial research, analytics, and intelligence tools powered by Bigdata MCP.

  • Install in
  • Plugin source View source
  • Installs 1,872

Official Bigdata.com plugin providing financial research, analytics, and intelligence tools powered by Bigdata MCP.

Other plugins

Frontend Design

Frontend design skill for UI/UX implementation

Superpowers

Core skills library for Claude Code: TDD, debugging, collaboration patterns, and proven techniques

Code Review

Automated code review for pull requests using multiple specialized agents with confidence-based scoring

Context7

Upstash Context7 MCP server for up-to-date documentation lookup. Connects to Context7's hosted remote MCP server (https://mcp.context7.com/mcp) — no local Node.js or npx required — to pull version-specific documentation and code examples directly from source repositories into your LLM context. Authenticate with Context7 when prompted.

Code Simplifier

Agent that simplifies and refines code for clarity, consistency, and maintainability while preserving functionality

Playwright

Browser automation and end-to-end testing MCP server by Microsoft. Enables Claude to interact with web pages, take screenshots, fill forms, click elements, and perform automated browser testing workflows.