BiggerPockets

Underwrite real estate deals and search BiggerPockets' investing library.

Add to Claude
(opens in new tab)

BiggerPockets brings real estate investment analysis into Claude.

Run the same deal calculators investors use on BiggerPockets.com — buy-and-hold rental, BRRRR, fix-and-flip, wholesale, rehab estimate, mortgage payment, and the 70% rule — and get back the headline numbers: monthly cash flow, cap rate, cash-on-cash ROI, NOI, maximum allowable offer, and total cash needed. Optional multi-year projections show how a deal pencils out over a 30-year hold.

You can also search BiggerPockets' library of forum discussions and blog articles in natural language. Results combine semantic and keyword matches, each labeled with its source, title, link, and relevance score, so you can follow any answer back to the original thread.

Connect by signing in with your BiggerPockets account. Content search is available to all members; the deal calculators require BiggerPockets Pro or an active free Pro trial.

Tools

  • brrrr_calculator
  • flip_calculator
  • health_check
  • mortgage_calculator
  • rehab_estimator_calculator
  • rental_calculator
  • search
  • seventy_percent_rule_calculator
  • wholesale_calculator

Only use plugins from developers you trust. Anthropic does not control which tools developers make available and cannot verify that they will work as intended or that they won’t change.

View all plugins

Jotform

Create forms, surveys, quizzes & analyze submissions

By Jotform

Add Jotform in Claude (opens in new tab)

OpenAlex

Search 250M+ research papers, citations and authors

By OurResearch

Add OpenAlex in Claude (opens in new tab)

Claude Academy

Search, read, and work through Claude Academy courses and tutorials

By Anthropic

Add Claude Academy in Claude (opens in new tab)

Kahoot!

Create kahoots instantly

By Kahoot! ASA

Add Kahoot! in Claude (opens in new tab)

Quizlet

Flashcards, instantly

By Quizlet

Add Quizlet in Claude (opens in new tab)

Menti

Make Mentimeter presentations

By Mentimeter

Add Menti in Claude (opens in new tab)