BigID

The BigID plugin includes the official BigID MCP connector with a set of optimized skills to help explore, manage, and action your data

Add to Claude
(opens in new tab)

What’s included

  • BigidConnects to bigid-mcp.bigid.cloud

  • bigid-access-graphBuild an interactive access graph from BigID Access Intelligence (ACI) data showing relationships between users, groups, permissions, and data resources. Use this skill whenever the user asks "who can…
  • bigid-create-assessment-templateBuilds and creates a brand-new BigID PIA custom template (the reusable form definition) from an uploaded Word/Excel/PDF document, or by interviewing the user if none is provided. Parses headings, tabl…
  • bigid-create-jira-tickets-for-policy-violationsTurn BigID Security Posture risk cases for a given policy into Jira tickets, one ticket per data source. Use this whenever the user wants to "ticket," "file," or "track" BigID findings, mentions a Big…
  • bigid-regulations-and-frameworksGenerates a compliance evidence report (PDF) using live BigID MCP data, mapped against a named regulation, law, executive order, or supervisory framework — or an uploaded custom policy. Trigger only w…
  • bigid-security-postureTriages BigID DSPM security cases, ranking credential-exposure (passwords, tokens, keys, secrets) above everything else. Use when the user asks about security posture, DSPM cases, "what should I fix f…
  • bigid-shadowai-and-ai-riskTriages BigID DSPM security cases scoped to AI risk and Shadow AI -- credentials or regulated data sitting inside AI/LLM platforms, vector stores, model packages, and training datasets, plus AI assets…
View all plugins

Small Business

Pre-built small business workflows to help you run and grow your business. Supports a majority of the tools you already use. You approve every step that touches money or customers. Install and then ask Claude to help you get onboarded.

Add Small Business in Claude (opens in new tab)

Notion

Auto-connect

Connect your Notion workspace to search, update, and power workflows across tools

Add Notion in Claude (opens in new tab)

Atlassian

Auto-connect

Search, read and update Jira, Confluence, Bitbucket, Loom and other Atlassian apps with your existing Atlassian permissions.

Add Atlassian in Claude (opens in new tab)

Linear

Auto-connect

Manage issues, projects & team workflows in Linear

Add Linear in Claude (opens in new tab)

ClickUp

Auto-connect

Project management & collaboration for teams & agents

Add ClickUp in Claude (opens in new tab)

monday.com

Auto-connect

monday.com project management & CRM for projects, tasks, portfolios, boards, workflows, milestones, dependencies, forms, dashboards, cross-project portfolio status, and critical paths.

Add monday.com in Claude (opens in new tab)