Bigin by Zoho CRM

Simplify sales and customer management for small businesses

Add to Claude
(opens in new tab)

The Zoho Bigin connector enables users to manage their sales pipeline and customer relationships directly through AI. It can help with:

Managing contacts, companies, deals, and pipelines

Creating, updating, and retrieving customer records

Tracking deal stages and sales activities

Managing tasks, notes, and follow-ups

Searching and retrieving customer information

Updating sales records and keeping pipeline data current

Supporting day-to-day sales and CRM workflows through natural language

Tools

  • ZohoMCP_executeTool
  • ZohoMCP_getFeatures
  • ZohoMCP_getSchema
  • ZohoMCP_listTools

Only use plugins from developers you trust. Anthropic does not control which tools developers make available and cannot verify that they will work as intended or that they won’t change.

View all plugins

HubSpot

Auto-connect

CRM context for every answer, insight, and action

Add HubSpot in Claude (opens in new tab)

monday.com

Auto-connect

monday.com project management & CRM for projects, tasks, portfolios, boards, workflows, milestones, dependencies, forms, dashboards, cross-project portfolio status, and critical paths.

Add monday.com in Claude (opens in new tab)

Small Business

Pre-built small business workflows to help you run and grow your business. Supports a majority of the tools you already use. You approve every step that touches money or customers. Install and then ask Claude to help you get onboarded.

Add Small Business in Claude (opens in new tab)

Wispr Flow

Auto-connect

Your meetings, notes, and tasks from Wispr Flow — now native context for Claude.

Add Wispr Flow in Claude (opens in new tab)

Notion

Auto-connect

Connect your Notion workspace to search, update, and power workflows across tools

Add Notion in Claude (opens in new tab)

Atlassian

Auto-connect

Search, read and update Jira, Confluence, Bitbucket, Loom and other Atlassian apps with your existing Atlassian permissions.

Add Atlassian in Claude (opens in new tab)