Google Cloud BigQuery

BigQuery: Advanced analytical insights for agents

Add to Claude
(opens in new tab)

Integrate analytical data into your agent workflows to achieve superior business results. By connecting your agents with BigQuery, you can provide actionable insights directly to them. Move past standard analytics and utilize BigQuery's advanced features, such as forecasting, to generate higher-value intelligence.

Tools

  • list_dataset_ids
  • get_dataset_info
  • list_table_ids
  • get_table_info
  • execute_sql

Only use plugins from developers you trust. Anthropic does not control which tools developers make available and cannot verify that they will work as intended or that they won’t change.

View all plugins

Notion

Auto-connect

Connect your Notion workspace to search, update, and power workflows across tools

By Notion

Add Notion in Claude (opens in new tab)

Supabase

Auto-connect

Manage databases, authentication, and storage

By Supabase

Add Supabase in Claude (opens in new tab)

Airtable

Bring your structured data to Claude

By Airtable

Add Airtable in Claude (opens in new tab)

Cloudflare

Build websites and applications, and manage your Cloudflare account

By Cloudflare

Add Cloudflare in Claude (opens in new tab)

Lovable

Auto-connect

Build, iterate, inspect, and deploy Lovable apps

By Lovable

Add Lovable in Claude (opens in new tab)

athletedata

Connect Garmin, WHOOP, Oura, Apple Health and 40+ apps so Claude can analyse your training, sleep and HRV and send workouts straight to your watch.

By HealthspanOS AG

Add athletedata in Claude (opens in new tab)