BigQuery Data Analytics
Connect, query, and generate data insights for BigQuery datasets and data.
- Install in
- Made byGoogle LLC
- Plugin sourceView source
- Installs553
Connect, query, and generate data insights for BigQuery datasets and data.
Other plugins
Frontend Design
Anthropic verifiedFrontend design skill for UI/UX implementation
Superpowers
Anthropic verifiedCore skills library for Claude Code: TDD, debugging, collaboration patterns, and proven techniques
Code Review
Anthropic verifiedAutomated code review for pull requests using multiple specialized agents with confidence-based scoring
Context7
Anthropic verifiedUpstash Context7 MCP server for up-to-date documentation lookup. Connects to Context7's hosted remote MCP server (https://mcp.context7.com/mcp) — no local Node.js or npx required — to pull version-specific documentation and code examples directly from source repositories into your LLM context. Authenticate with Context7 when prompted.
Code Simplifier
Anthropic verifiedAgent that simplifies and refines code for clarity, consistency, and maintainability while preserving functionality
Playwright
Anthropic verifiedBrowser automation and end-to-end testing MCP server by Microsoft. Enables Claude to interact with web pages, take screenshots, fill forms, click elements, and perform automated browser testing workflows.