BILL

Finance answers, where you are

Add to Claude
(opens in new tab)

Connect BILL to Claude for instant visibility into your company's payables, receivables, and spend. Search bills, payments, invoices, and card transactions, and summarize what's due, outstanding, or trending. Access is read-only and runs as each signed-in user: same data, same access, same permissions as BILL itself.

Tools

  • payables_find_payment_by_confirmation
  • payables_get_bill
  • payables_get_payment
  • payables_list_bills
  • payables_list_payments
  • payables_list_recurring_bill_templates
  • receivables_get_invoice
  • receivables_list_invoices
  • spend_list_budgets
  • spend_list_transactions

Only use plugins from developers you trust. Anthropic does not control which tools developers make available and cannot verify that they will work as intended or that they won’t change.

View all plugins

Intuit QuickBooks

Categorize bank transactions, reconcile accounts, send invoices, and run reports with QuickBooks in Claude.

By Intuit QuickBooks

Add Intuit QuickBooks in Claude (opens in new tab)

Intuit Accountant Suite

Beta

Categorize, reconcile, close and report on QuickBooks client books, built for accounting and bookkeeping firms.

By Intuit QuickBooks

Add Intuit Accountant Suite in Claude (opens in new tab)

Pennylane

Ask Claude about your Pennylane data: invoices, bank transactions, ledger, financial statements and VAT, read-only.

By Pennylane

Add Pennylane in Claude (opens in new tab)

AnythingMCP

Connect Claude to SAP, weclapp, DATEV, Odoo, Etsy, Shopware, Billbee, Sendcloud, Deutsche Bahn, Telegram, Bundesbank & 180+ business APIs — or turn any REST, SOAP, GraphQL or SQL API into MCP tools.

By helpcode.ai

Add AnythingMCP in Claude (opens in new tab)

Gemini

Connect AI assistants to live crypto markets, prediction markets, your trading accounts, all through our secure read-only plugin

By Gemini Space Station, LLC

Add Gemini in Claude (opens in new tab)

etoro

etoro. Where Our Collective Intelligence Meets Your Claude

By etoro

Add etoro in Claude (opens in new tab)