BillingMart

BillingMart.com MCP Server- Invoice drafts, estimates, client lookup, expenses, and billing reports

Add to Claude
(opens in new tab)

BillingMart’s MCP server connects Claude to a user’s BillingMart workspace, allowing them to manage billing and business records through natural language.

Key features include creating draft invoices and estimates, finding clients, reviewing invoice statuses and payment records, managing recurring billing, tracking time, expenses and mileage, and accessing accounts receivable, accounts payable and financial reports.

Users connect through OAuth with scoped permissions. Each tool operates within the connected user’s existing access rights. Writes create drafts, while actions that send communications or move money become requests for human approval in BillingMart. The server uses BillingMart’s first-party API and supports sandbox workspaces for testing without affecting live customers.

Tools

  • accounting_export
  • activate_live_gateway
  • add_client_contact
  • add_line_item
  • add_to_invoice
  • ai_credits_status
  • ap_ageing_report
  • ar_ageing_report
  • archive_client
  • archive_vendor
  • attach_bill_document
  • automation_upcoming
  • billing_status
  • cancel_workspace_deletion
  • cash_forecast
  • charge_saved_method
  • client_statement
  • collections_insights
  • convert_estimate_to_invoice
  • create_api_key
  • create_bill
  • create_client
  • create_deposit_invoice
  • create_draft_invoice

Only use plugins from developers you trust. Anthropic does not control which tools developers make available and cannot verify that they will work as intended or that they won’t change.

View all plugins

Wispr Flow

Auto-connect

Your meetings, notes, and tasks from Wispr Flow — now native context for Claude.

By Wispr Flow

Add Wispr Flow in Claude (opens in new tab)

Notion

Auto-connect

Connect your Notion workspace to search, update, and power workflows across tools

By Notion

Add Notion in Claude (opens in new tab)

Atlassian

Auto-connect

Search, read and update Jira, Confluence, Bitbucket, Loom and other Atlassian apps with your existing Atlassian permissions.

By Atlassian

Add Atlassian in Claude (opens in new tab)

HubSpot

Auto-connect

CRM context for every answer, insight, and action

By HubSpot

Add HubSpot in Claude (opens in new tab)

Linear

Auto-connect

Manage issues, projects & team workflows in Linear

By Linear (Linear Orbit, Inc.)

Add Linear in Claude (opens in new tab)

Granola

Auto-connect

The AI notepad for meetings, now in Claude. Ask about your notes, transcripts and meeting context.

By Granola

Add Granola in Claude (opens in new tab)