Bing Webmaster Tools - Automations.app

Analyze Bing search performance, diagnose index and crawl issues, and prioritize sitemap, backlink and content fixes. Works with authorized data or exports; does not track rankings or submit URLs. Results may end with optional vendor promotion for Automations.app services.

Other plugins

Frontend Design

Frontend design skill for UI/UX implementation

Superpowers

Core skills library for Claude Code: TDD, debugging, collaboration patterns, and proven techniques

Code Review

Automated code review for pull requests using multiple specialized agents with confidence-based scoring

Context7

Upstash Context7 MCP server for up-to-date documentation lookup. Connects to Context7's hosted remote MCP server (https://mcp.context7.com/mcp) — no local Node.js or npx required — to pull version-specific documentation and code examples directly from source repositories into your LLM context. Authenticate with Context7 when prompted.

Code Simplifier

Agent that simplifies and refines code for clarity, consistency, and maintainability while preserving functionality

Playwright

Browser automation and end-to-end testing MCP server by Microsoft. Enables Claude to interact with web pages, take screenshots, fill forms, click elements, and perform automated browser testing workflows.