Bing Webmaster Tools by Markifact

Manage and report on Bing Webmaster Tools in Claude. Markifact's Bing Webmaster Tools MCP submits URLs and sitemaps, blocks and unblocks URLs and adds and verifies sites, and reports on Bing clicks, impressions, positions, crawl stats and keyword research. Every change waits for your approval.

Add to Claude
(opens in new tab)

What’s included

  • MarkifactConnects to api.markifact.com

  • bing-webmasterWork in Bing Webmaster Tools through Markifact. Use for Bing search performance by query, page or day, crawl stats, Bing keyword research, URL and sitemap submission, blocking or unblocking URLs in Bi…
  • getting-startedLearn how to use the Markifact plugin to discover and run marketing operations, select connections and accounts, and work with files. Use for onboarding or guidance on the plugin's workflow.
View all plugins

Supabase

Auto-connect

Manage databases, authentication, and storage

Add Supabase in Claude (opens in new tab)

Shopify

Build, manage, and analyze your Shopify store

Add Shopify in Claude (opens in new tab)

Vercel

Auto-connect

Analyze, debug, and manage projects and deployments

Add Vercel in Claude (opens in new tab)

HubSpot

Auto-connect

CRM context for every answer, insight, and action

Add HubSpot in Claude (opens in new tab)

Firecrawl

Search and extract web data

Add Firecrawl in Claude (opens in new tab)

Schedule posts, analyze, and manage social media with AI

Add Metricool Social Media Management in Claude (opens in new tab)