Bio Research

Connect to preclinical research tools and databases (literature search, genomics analysis, target prioritization) to accelerate early-stage life sciences R&D

Add to Claude
(opens in new tab)

Bio Research consolidates 10 MCP server integrations and 6 analysis skills into a single package for life science researchers. Search biomedical literature via PubMed and preprint servers, access journal articles, explore drug target databases, and browse clinical trial registries — all from one plugin.

The plugin includes deep analysis workflows: run automated quality control on single-cell RNA-seq data, use scvi-tools for batch correction and cell type annotation, or launch nf-core bioinformatics pipelines for RNA-seq, variant calling, and ATAC-seq on local or public GEO/SRA data.

For translational work, generate FDA/NIH-compliant clinical trial protocols, convert lab instrument output files to Allotrope Simple Model format (supporting 40+ instrument types), and apply a systematic research problem selection framework.

Common workflows include literature review, single-cell analysis, sequencing pipelines, drug discovery research, and clinical trial design. Use commands like /start to see available tools and get oriented.

Other plugins

Slack

Slack AI tools for users and developers: interact with your workspace via the Slack MCP server and use skills to develop Slack apps.

Data

Write SQL, explore datasets, and generate insights faster. Build visualizations and dashboards, and turn raw data into clear stories for stakeholders.

Adobe

Brings together Adobe Creative Cloud tools for images, vectors, design, and video. Edit multiple assets at once, adapt for different platforms, and complete multi-step creative workflows for polished results.

ZoomInfo

Search companies and contacts, enrich leads, find lookalikes, and get AI-ranked contact recommendations. Pre-built skills chain multiple ZoomInfo tools into complete B2B sales workflows.

Apollo

Prospect, enrich leads, load outreach sequences, and query sales analytics with Apollo.io — one-click MCP server integration for Claude Code and Cowork.

BigQuery

Connect, query, and generate data insights for BigQuery datasets and data.