BioRender

BioRender MCP server for creating and accessing scientific illustrations

Add to Claude
(opens in new tab)

What’s included

View all plugins

Canva

Auto-connect

Search, create, autofill, and export Canva designs

Add Canva in Claude (opens in new tab)

Figma

Auto-connect

Generate diagrams and better code from Figma context

Add Figma in Claude (opens in new tab)

Frontend Design

Frontend design skill for UI/UX implementation

Add Frontend Design in Claude (opens in new tab)

vidIQ

Research and create for YouTube, Instagram & TikTok

Add vidIQ in Claude (opens in new tab)

Adobe

Design, combine, and edit with Adobe pro tools

Add Adobe in Claude (opens in new tab)

Design

Accelerate design workflows — critique, design system management, UX writing, accessibility audits, research synthesis, and dev handoff. From exploration to pixel-perfect specs.

Add Design in Claude (opens in new tab)