BioRender

Search the BioRender library, find your files, and generate new scientific figures directly from Claude.

Add to Claude
(opens in new tab)

Search BioRender's library of scientific templates, find your files, and generate custom first-draft figures with AI. Results and previews appear right in your conversation, and every item links back to BioRender so you can open and keep editing.

Tools

  • search-biorender
  • render-figure
  • custom-figure-get-preview-job
  • custom-figure-create-session
  • custom-figure-get-session
  • custom-figure-confirm-preview

Only use plugins from developers you trust. Anthropic does not control which tools developers make available and cannot verify that they will work as intended or that they won’t change.

View all plugins

Canva

Auto-connect

Search, create, autofill, and export Canva designs

By Canva

Add Canva in Claude (opens in new tab)

Figma

Auto-connect

Generate diagrams and better code from Figma context

By Figma

Add Figma in Claude (opens in new tab)

Frontend Design

Frontend design skill for UI/UX implementation

Skills · anthropics/claude-plugins-official

Add Frontend Design in Claude (opens in new tab)

vidIQ

Research and create for YouTube, Instagram & TikTok

By vidIQ

Add vidIQ in Claude (opens in new tab)

PubMed

Search biomedical literature from PubMed

By Anthropic

Add PubMed in Claude (opens in new tab)

Adobe

Design, combine, and edit with Adobe pro tools

By Adobe Inc.

Add Adobe in Claude (opens in new tab)