bioRxiv

Access bioRxiv and medRxiv preprint data

Add to Claude
(opens in new tab)

The bioRxiv Connector gives Claude access to bioRxiv and medRxiv preprint servers, hosting research papers in biological and medical sciences posted before peer review.

Tools

  • search_biorxiv_publications
  • search_by_funder
  • get_categories
  • get_preprint
  • search_published_articles
  • search_publisher_articles
  • search_preprints
  • get_content_statistics
View all plugins

PubMed

Search biomedical literature from PubMed

By Anthropic

Add PubMed in Claude (opens in new tab)

Firecrawl

Search and extract web data

By Firecrawl

Add Firecrawl in Claude (opens in new tab)

Bio Research

Connect to preclinical research tools and databases (literature search, genomics analysis, target prioritization) to accelerate early-stage life sciences R&D

Skills · anthropics/knowledge-work-plugins

Add Bio Research in Claude (opens in new tab)

Elicit

Search and analyze scientific papers

By Elicit, inc.

Add Elicit in Claude (opens in new tab)

bioRxiv

Access to bioRxiv and medRxiv preprint data. The bioRxiv Connector gives Claude access to bioRxiv and medRxiv preprint servers, hosting research papers in biological and medical sciences posted before peer review.

anthropics/life-sciences

Add bioRxiv in Claude (opens in new tab)

SciSpace

Search 280M+ research papers for literature reviews, then build evidence tables with AI columns for methods, results, limitations and datasets

By SciSpace

Add SciSpace in Claude (opens in new tab)