Bird

Send email, SMS, and WhatsApp, place calls, verify users, and run your agent's inbox

Add to Claude
(opens in new tab)

Bird is the communications infrastructure AI agents operate. Every agent eventually has to reach a human — verify a sign-up, confirm an order, chase an invoice, answer an inbox, place a call. Connect Bird and Claude does all of it for real: email, SMS, and WhatsApp on Bird's own sending infrastructure and carrier connections, calls on Bird SIP trunks, live events to every open browser and app over Bird Realtime — with a delivery timestamp or the exact failure reason instead of a guess.

And Claude doesn't just send through Bird — it can own the endpoints. It claims its agent a durable email address in one call and answers what arrives there. It buys a phone number, gets it verified for texting, and registers the 10DLC campaign behind it. It sets up a SIP trunk and proves the caller ID with a real verification call. Addresses, numbers, trunks, and the compliance behind them — acquired in conversation.

Whatever your account can do, Claude can do here. The tools are generated from Bird's live API — the same surface Bird's own dashboard runs on — so the list your client shows is always the current one and grows as Bird does. Some of it works before you even connect: grade any domain's live email authentication, analyze headers and DMARC reports, or search Bird's docs, no account needed.

You sign in with Bird when you connect, so there is no API key to paste and no secret sitting in a config file. Claude gets only the permissions you already hold, and you can revoke them from your Bird profile.

A good first ask: "Send me a test email and tell me the moment it's delivered." Building an agent? "Claim yourself an email address and reply to whatever arrives."

Tools

  • api_keys_create
  • audiences_add_contacts
  • audiences_create
  • audiences_delete
  • audiences_get
  • audiences_list
  • audiences_list_contacts
  • audiences_remove_contact
  • audiences_remove_contacts
  • audiences_update
  • billing_plans_get
  • billing_plans_list
  • compliance_identities_list
  • compliance_requirements
  • compliance_submissions_create
  • compliance_submissions_resupply
  • contact_properties_archive
  • contact_properties_create
  • contact_properties_get
  • contact_properties_list
  • contact_properties_unarchive
  • contact_properties_update
  • contacts_batch
  • contacts_create

Only use plugins from developers you trust. Anthropic does not control which tools developers make available and cannot verify that they will work as intended or that they won’t change.

View all plugins

Gmail

Draft replies, summarize threads, & search your inbox

By Google

Add Gmail in Claude (opens in new tab)

Microsoft 365

Access SharePoint, OneDrive, Outlook, and Teams directly in Claude

By Anthropic

Add Microsoft 365 in Claude (opens in new tab)

Slack

Auto-connect

Send messages, create canvases, and fetch Slack data

By Slack

Add Slack in Claude (opens in new tab)

Shopify

Build, manage, and analyze your Shopify store

By Shopify

Add Shopify in Claude (opens in new tab)

HubSpot

Auto-connect

CRM context for every answer, insight, and action

By HubSpot

Add HubSpot in Claude (opens in new tab)

Schedule posts, analyze, and manage social media with AI

By Metricool

Add Metricool Social Media Management in Claude (opens in new tab)