Bitdefender

Bitdefender connector has a collection of free tools which help users avoid malware, phishing attempts, and counterfeit websites which includes:

Add to Claude
(opens in new tab)

Bitdefender connector has a collection of free tools which help users avoid malware, phishing attempts, and counterfeit websites which includes:

Link Checker

Phone Number

Password Generator

Digital Footprint Checker

Product Recommendations

Tools

  • digital-footprint-checker
  • get-product-details
  • link-checker
  • list-products
  • password-generator
  • phone-number-checker

Only use plugins from developers you trust. Anthropic does not control which tools developers make available and cannot verify that they will work as intended or that they won’t change.

View all plugins

Wispr Flow

Auto-connect

Your meetings, notes, and tasks from Wispr Flow — now native context for Claude.

By Wispr Flow

Add Wispr Flow in Claude (opens in new tab)

Notion

Auto-connect

Connect your Notion workspace to search, update, and power workflows across tools

By Notion

Add Notion in Claude (opens in new tab)

Atlassian

Auto-connect

Search, read and update Jira, Confluence, Bitbucket, Loom and other Atlassian apps with your existing Atlassian permissions.

By Atlassian

Add Atlassian in Claude (opens in new tab)

HubSpot

Auto-connect

CRM context for every answer, insight, and action

By HubSpot

Add HubSpot in Claude (opens in new tab)

Linear

Auto-connect

Manage issues, projects & team workflows in Linear

By Linear (Linear Orbit, Inc.)

Add Linear in Claude (opens in new tab)

Granola

Auto-connect

The AI notepad for meetings, now in Claude. Ask about your notes, transcripts and meeting context.

By Granola

Add Granola in Claude (opens in new tab)