Create, track, and manage Bitly links and QR Codes directly from Claude without switching contexts. Access 27 comprehensive tools spanning link creation, analytics, organizational management, and more—making this the most complete link management solution available in any AI assistant.
Tools
- create_short_link
- get_short_link_details
- update_short_link
- delete_short_link
- expand
- custom_backhalf
- link_metrics
- link_clicks_summary
- link_countries
- link_cities
- link_devices
- link_referrers
- link_referring_domains
- create_qr_code
- get_qr_code
- get_qr_code_image
- update_qr_code
- get_group_qr_codes
- get_user
- get_organizations
- get_groups
- get_group_details
- get_group_short_links
- get_group_short_links_sorted
Only use plugins from developers you trust. Anthropic does not control which tools developers make available and cannot verify that they will work as intended or that they won’t change.



