Bitmovin

Teach Claude how to integrate the Bitmovin Web Player SDK (v8 and Player Web X). Covers installation, DRM, ads, analytics, subtitles, React/Next.js/Vue patterns, and common pitfalls.

  • Developer tierVerified plugins come from developers whose identity Anthropic has verified. Learn more. Verified

What’s included

  • bitmovinHub skill for Bitmovin video infrastructure. Use when the user mentions Bitmovin, asks about video playback, encoding, transcoding, streaming, player integration, video analytics, content delivery opt…
  • bitmovin-encoding-liveGuide a user through creating and starting a Bitmovin live encoding (RTMP, redundant RTMP, SRT, or a custom-built template assembled from the user's free-text use case using the Encoding Template sche…
  • bitmovin-encoding-vodGuide a user through creating and starting a Bitmovin VOD encoding (H.264 per-title, H.264 fixed ladder, AV1 per-title for UGC, H.264 hardware-accelerated sports clips, or a custom-built template asse…
  • bitmovin-observability-ad-reportSnapshot-style ad operations report for a Bitmovin Analytics license. Use whenever someone asks for an "ad ops report", "ad health check", "ad funnel", "weekly ad review", "VAST error breakdown", "adv…
  • bitmovin-observability-collector-integrationIntegrate the Bitmovin Observability (Analytics) collector into any video player on any platform. Use WHENEVER a developer wants to add Bitmovin Analytics / Observability tracking, "set up the collect…
  • bitmovin-observability-root-cause-analysisRoot-cause analysis for a video QoE metric that moved — startup time, rebuffer ratio, error rate, bitrate, video-start-failures — using the Bitmovin Observability MCP. Use whenever someone asks WHY a…
View all plugins

Google Drive

Search, read, and upload files instantly

Add Google Drive in Claude (opens in new tab)

Gmail

Draft replies, summarize threads, & search your inbox

Add Gmail in Claude (opens in new tab)

Google Calendar

Manage your schedule and coordinate meetings effortlessly

Add Google Calendar in Claude (opens in new tab)

Microsoft 365

Access SharePoint, OneDrive, Outlook, and Teams directly in Claude

Add Microsoft 365 in Claude (opens in new tab)

Canva

Auto-connect

Search, create, autofill, and export Canva designs

Add Canva in Claude (opens in new tab)

Slack

Auto-connect

Send messages, create canvases, and fetch Slack data

Add Slack in Claude (opens in new tab)