Bitmovin

Connect Bitmovin to access player, observability, encoding, ads and more in one place

Add to Claude
(opens in new tab)

Your entire Bitmovin platform, now in Claude. Analyze Observability data, get insights on your ad performance, stream video with Player, manage Encoding jobs, run Stream Lab tests, manage support tickets, and much more. With MCP Apps, visualize QoE and ad metrics through interactive charts and stream DASH or HLS playback directly in the chat.

Tools

  • encoding_ask_bitmovin_encoding
  • general_docs_ask_bitmovin_docs
  • general_docs_fetch_docs_page
  • general_docs_search_bitmovin_sdk_examples
  • observability_analyzeImpression
  • observability_fetchImpressions
  • observability_getAvailableFilters
  • observability_getAvailableMetrics
  • observability_getImpressionOverview
  • observability_peekAllLicenses
  • observability_query
  • observability_queryGroupBy
  • observability_queryTotal
  • observability_searchFilters
  • observability_searchMetrics
  • player_describe_player_config
  • player_get_license
  • player_list_license_domains
  • player_list_licenses
  • player_render_stream
  • player_validate_player_config
  • streamlab_createStream
  • streamlab_createStreamTarget
  • streamlab_deleteStream

Only use plugins from developers you trust. Anthropic does not control which tools developers make available and cannot verify that they will work as intended or that they won’t change.

View all plugins

vidIQ

Research and create for YouTube, Instagram & TikTok

Add vidIQ in Claude (opens in new tab)

Picsart Media Studio

Turn your clips and photos into finished videos

Add Picsart Media Studio in Claude (opens in new tab)

Zillow

Search homes, rentals, neighborhoods, and affordability

Add Zillow in Claude (opens in new tab)

Motion

Browse existing Motion chats, messages, job status, and saved exports.

Add Motion in Claude (opens in new tab)

Eddie AI

Turn hours of footage into a story you can share. Multicam? Synced. Separate audio? Handled. A-roll and B-roll? Logged. Everything else? Eddie's got your back.

Add Eddie AI in Claude (opens in new tab)

Taplio

Run your LinkedIn by talking to Claude. Schedule content, pull inspiration from 5M+ viral posts, and get your analytics as plain answers.

Add Taplio in Claude (opens in new tab)