Bitpanda

Build with Bitpanda

Add to Claude
(opens in new tab)

The Bitpanda Claude Plugin provides skills that enable the assistant to analyse your portfolio, monitor live crypto markets, query account data, track asset prices, and evaluate trading performance on Bitpanda.

Tools

  • get_portfolio_history
  • get_portfolio_holdings
  • get_ticker
  • list_assets
  • list_available_currencies
  • list_operation_history
  • get_api_key_info
  • get_crypto_asset_networks
  • get_margin_leverage_multipliers
  • list_cards
  • list_card_transactions and list_earn_configs

Only use plugins from developers you trust. Anthropic does not control which tools developers make available and cannot verify that they will work as intended or that they won’t change.

View all plugins

Intuit QuickBooks

Categorize bank transactions, reconcile accounts, send invoices, and run reports with QuickBooks in Claude.

By Intuit QuickBooks

Add Intuit QuickBooks in Claude (opens in new tab)

Intuit Accountant Suite

Beta

Categorize, reconcile, close and report on QuickBooks client books, built for accounting and bookkeeping firms.

By Intuit QuickBooks

Add Intuit Accountant Suite in Claude (opens in new tab)

Pennylane

Ask Claude about your Pennylane data: invoices, bank transactions, ledger, financial statements and VAT, read-only.

By Pennylane

Add Pennylane in Claude (opens in new tab)

AnythingMCP

Connect Claude to SAP, weclapp, DATEV, Odoo, Etsy, Shopware, Billbee, Sendcloud, Deutsche Bahn, Telegram, Bundesbank & 180+ business APIs — or turn any REST, SOAP, GraphQL or SQL API into MCP tools.

By helpcode.ai

Add AnythingMCP in Claude (opens in new tab)

Gemini

Connect AI assistants to live crypto markets, prediction markets, your trading accounts, all through our secure read-only plugin

By Gemini Space Station, LLC

Add Gemini in Claude (opens in new tab)

etoro

etoro. Where Our Collective Intelligence Meets Your Claude

By etoro

Add etoro in Claude (opens in new tab)