Bitrise MCP

Set up and manage mobile CI/CD on Bitrise: build, test, and distribute iOS, Android, Flutter, and React Native apps from your AI assistant.

Add to Claude
(opens in new tab)

The Bitrise MCP Server gives AI assistants secure, full access to the Bitrise mobile CI/CD platform. Manage your entire mobile delivery pipeline conversationally: register and configure apps, trigger and monitor builds, manage artifacts and caches, orchestrate pipelines, and ship releases to the App Store and Google Play.

Tools

  • abort_build
  • abort_pipeline
  • add_member_to_group
  • add_testers_to_tester_group
  • codepush_create_deployment
  • codepush_delete_deployment
  • codepush_delete_update
  • codepush_generate_update_upload_url
  • codepush_get_deployment
  • codepush_get_metrics
  • codepush_get_update
  • codepush_get_update_status
  • codepush_list_deployments
  • codepush_list_updates
  • codepush_patch_update
  • codepush_promote_deployment
  • codepush_rollback_deployment
  • codepush_update_deployment
  • create_connected_app
  • create_outgoing_webhook
  • create_tester_group
  • create_workspace_group
  • delete_all_cache_items
  • delete_app

Only use plugins from developers you trust. Anthropic does not control which tools developers make available and cannot verify that they will work as intended or that they won’t change.

View all plugins

Atlassian

Auto-connect

Search, read and update Jira, Confluence, Bitbucket, Loom and other Atlassian apps with your existing Atlassian permissions.

By Atlassian

Add Atlassian in Claude (opens in new tab)

Supabase

Auto-connect

Manage databases, authentication, and storage

By Supabase

Add Supabase in Claude (opens in new tab)

Vercel

Auto-connect

Analyze, debug, and manage projects and deployments

By Vercel

Add Vercel in Claude (opens in new tab)

Linear

Auto-connect

Manage issues, projects & team workflows in Linear

By Linear (Linear Orbit, Inc.)

Add Linear in Claude (opens in new tab)

Context7

Up-to-date docs for LLMs and AI code editors

By Context7

Add Context7 in Claude (opens in new tab)

Cloudflare

Build websites and applications, and manage your Cloudflare account

By Cloudflare

Add Cloudflare in Claude (opens in new tab)