Bitsight

Ask about security ratings, vendor risk, findings, alerts, and threat intelligence in plain language, using your existing Bitsight access.

Add to Claude
(opens in new tab)

The Bitsight MCP server connects Claude to your organization's Bitsight data and the full Bitsight API. Instead of building an integration or writing API calls by hand, ask in plain language and Claude finds the right operation across 1,000+ endpoints covering security ratings, findings, alerts, vendor portfolios, third-party risk, and threat intelligence.

Key capabilities:

- Discover the API: list API groups, list and search operations, and read full OpenAPI schemas.

- Read Bitsight data: pull company ratings, findings, alerts, vendor portfolios, and threat intelligence into the conversation.

- Make changes with your approval: write operations such as creating an alert or updating a vendor record show the exact action and parameters first, and only run after you explicitly confirm.

- Search the Bitsight Knowledge Base for product guidance without leaving the conversation.

Works with Security Posture Management (SPM), Continuous Monitoring (CM), Vendor Risk Management (VRM), and Bitsight Threat Intelligence (CTI). The server uses your own identity and respects your Bitsight role-based access controls, access groups, and subscriptions, so it never reaches data you aren't already entitled to see. Bitsight does not store API responses and does not use MCP traffic to train AI models.

Tools

  • invoke_mutate_api
  • invoke_query_api
  • list_api_groups
  • list_apis
  • read_api_schema
  • resolve_term
  • search_apis
  • search_kb
  • submit_api_advice

Only use plugins from developers you trust. Anthropic does not control which tools developers make available and cannot verify that they will work as intended or that they won’t change.

View all plugins

Notion

Auto-connect

Connect your Notion workspace to search, update, and power workflows across tools

Add Notion in Claude (opens in new tab)

Supabase

Auto-connect

Manage databases, authentication, and storage

Add Supabase in Claude (opens in new tab)

Small Business

Pre-built small business workflows to help you run and grow your business. Supports a majority of the tools you already use. You approve every step that touches money or customers. Install and then ask Claude to help you get onboarded.

Add Small Business in Claude (opens in new tab)

Cloudflare

Build websites and applications, and manage your Cloudflare account

Add Cloudflare in Claude (opens in new tab)

Airtable

Bring your structured data to Claude

Add Airtable in Claude (opens in new tab)

Lovable

Auto-connect

Build, iterate, inspect, and deploy Lovable apps

Add Lovable in Claude (opens in new tab)