Black Diamond

Client, portfolio, and performance data for advisors

Add to Claude
(opens in new tab)

Connect Claude to Black Diamond and get answers from your data in plain language, without switching screens or running manual lookups.

Look up clients and accounts, pull performance and holdings down to the tax lot, track private fund activity, and review fees and transactions. Find rebalancing and tax loss harvesting opportunities, launch rebalance sessions, and run client reports on demand.

Built for advisors and operations teams prepping for client meetings, researching billing questions, or scanning the book for opportunities.

Tools

  • blackdiamond_ask_data_warehouse
  • blackdiamond_get_navigation_links
  • blackdiamond_get_user_context
  • blackdiamond_invoke_tool
  • blackdiamond_search_help_documentation
  • blackdiamond_search_tools

Only use plugins from developers you trust. Anthropic does not control which tools developers make available and cannot verify that they will work as intended or that they won’t change.

View all plugins

Retiring January 2027. Send QuickBooks invoices, estimates, payment links; get reports, bills, customers, leads, payroll, benchmarks and loans. Move to Intuit QuickBooks to keep working in Claude.

By Intuit QuickBooks

Add [Retiring] Intuit QuickBooks in Claude (opens in new tab)

Shopify

Build, manage, and analyze your Shopify store

By Shopify

Add Shopify in Claude (opens in new tab)

HubSpot

Auto-connect

CRM context for every answer, insight, and action

By HubSpot

Add HubSpot in Claude (opens in new tab)

monday.com

Auto-connect

monday.com project management & CRM for projects, tasks, portfolios, boards, workflows, milestones, dependencies, forms, dashboards, cross-project portfolio status, and critical paths.

By monday.com

Add monday.com in Claude (opens in new tab)

Stripe

Payment processing and financial infrastructure tools

By Stripe

Add Stripe in Claude (opens in new tab)

Apollo.io

Auto-connect

Find leads by hiring and funding signals, enrich contacts, and manage outreach sequences

By Apollo.io

Add Apollo.io in Claude (opens in new tab)