Black Duck Security Scanner

AI-powered security vulnerability scanning via Black Duck Signal.

Add to Claude
(opens in new tab)

Black Duck MCP brings Signal's AI-powered security analysis directly into Claude Desktop. Scan git changes, individual files, or full projects for security vulnerabilities. Results are exposed as MCP resources for detailed AI-driven analysis. Note: scanned source content is transmitted to Black Duck's remote analysis endpoint for processing.

Tools

  • run_changes_security_scan
  • run_security_scan

Only use plugins from developers you trust. Anthropic does not control which tools developers make available and cannot verify that they will work as intended or that they won’t change.

View all plugins

Google Drive

Search, read, and upload files instantly

By Google

Add Google Drive in Claude (opens in new tab)

Gmail

Draft replies, summarize threads, & search your inbox

By Google

Add Gmail in Claude (opens in new tab)

Google Calendar

Manage your schedule and coordinate meetings effortlessly

By Google

Add Google Calendar in Claude (opens in new tab)

Microsoft 365

Access SharePoint, OneDrive, Outlook, and Teams directly in Claude

By Anthropic

Add Microsoft 365 in Claude (opens in new tab)

Canva

Auto-connect

Search, create, autofill, and export Canva designs

By Canva

Add Canva in Claude (opens in new tab)

Slack

Auto-connect

Send messages, create canvases, and fetch Slack data

By Slack

Add Slack in Claude (opens in new tab)