Blackbaud

Search, explore, and query Blackbaud data

Add to Claude
(opens in new tab)

Query, explore, and combine Blackbaud data directly from Claude. The Blackbaud MCP server brings your nonprofit data into Claude's AI workspace—securely surfacing constituent details, event records, and donation insights without writing a single line of code. Ask natural questions and get live answers, powered by Blackbaud's SKY API and MCP integration.

Tools

  • get_constituent_details
  • search_for_constituent_by_name
  • search_for_event_by_name
  • get_event_details
  • get_gift_details
  • generate_content

Only use plugins from developers you trust. Anthropic does not control which tools developers make available and cannot verify that they will work as intended or that they won’t change.

View all plugins

Retiring January 2027. Send QuickBooks invoices, estimates, payment links; get reports, bills, customers, leads, payroll, benchmarks and loans. Move to Intuit QuickBooks to keep working in Claude.

By Intuit QuickBooks

Add [Retiring] Intuit QuickBooks in Claude (opens in new tab)

Google Calendar

Manage your schedule and coordinate meetings effortlessly

By Google

Add Google Calendar in Claude (opens in new tab)

Microsoft 365

Access SharePoint, OneDrive, Outlook, and Teams directly in Claude

By Anthropic

Add Microsoft 365 in Claude (opens in new tab)

Shopify

Build, manage, and analyze your Shopify store

By Shopify

Add Shopify in Claude (opens in new tab)

HubSpot

Auto-connect

CRM context for every answer, insight, and action

By HubSpot

Add HubSpot in Claude (opens in new tab)

monday.com

Auto-connect

monday.com project management & CRM for projects, tasks, portfolios, boards, workflows, milestones, dependencies, forms, dashboards, cross-project portfolio status, and critical paths.

By monday.com

Add monday.com in Claude (opens in new tab)