BlackRock Advisor Center

BlackRock Advisor Center 360° skills for AC360 capability routing, guided benchmark selection, guided portfolio building, portfolio observations and opportunities, wealth projections, portfolio review, and capital gains and tax analysis using Advisor Center MCP tools.

Add to Claude
(opens in new tab)

What’s included

  • ac360-capability-routerRoutes Advisor Center workflow requests that belong in the web experience or cannot be completed by another loaded skill or direct tool. Use when asked to open the tax evaluator, run a tax analysis, r…
  • guided-benchmark-selectionHelps choose or confirm a benchmark subject for portfolio comparison. Use when asked what benchmark fits, to compare a portfolio to a model or index, to set a benchmark, or to use an advisor-saved por…
  • guided-portfolio-builderBuilds, imports, modifies or clones portfolios after the advisor confirms the holdings and write action. Use when asked to build from tickers or weights, create a portfolio from a statement, start fro…
  • portfolio-observations-and-opportunitiesReviews returned portfolio opportunity checks, fund-health details, Funds to Explore, and approved follow-up links. Use when asked to show opportunities, explain why a fund is flagged, open fund detai…
  • portfolio-reviewReviews a saved portfolio, household or model with Advisor Center analytics in four sections rendered inline in the chat — portfolio snapshot, stress scenarios, opportunities, fund health and Funds to…
  • tax-and-capital-gains-analysisAnalyses capital gains distribution exposure for a saved portfolio, household or model with Advisor Center analytics in one section rendered inline in the chat — estimate status, distribution cut-offs…
  • wealth-projectionsExplains modeled performance, projected wealth, methodology, advisory-fee treatment, and unsupported performance or projection requests. Use when asked to show modeled performance, project wealth, exp…
View all plugins

HubSpot

Auto-connect

CRM context for every answer, insight, and action

Add HubSpot in Claude (opens in new tab)

Small Business

Pre-built small business workflows to help you run and grow your business. Supports a majority of the tools you already use. You approve every step that touches money or customers. Install and then ask Claude to help you get onboarded.

Add Small Business in Claude (opens in new tab)

Stripe

Payment processing and financial infrastructure tools

Add Stripe in Claude (opens in new tab)

Equity Research

Equity research tools: earnings analysis, initiating coverage reports, and research workflows

Add Equity Research in Claude (opens in new tab)

Ready-to-run workflows for financial advisors in Claude Cowork, drawing live data from the tools their firm already uses through third-party connectors. The plugin holds no client data, and the advisor approves any write back to an external system. Claude gathers, organizes, summarizes, compares and presents information, while the advisor exercises judgment, makes the recommendation and gives the advice. For financial professional use only; not investment, legal, or tax advice.

Add Claude for Financial Advisors in Claude (opens in new tab)

Private Equity

Private equity deal sourcing and workflow tools: company discovery, CRM integration, and founder outreach

Add Private Equity in Claude (opens in new tab)