BlackRock Advisor Center

Build, analyze, and compare portfolios for advisors

Add to Claude
(opens in new tab)

Description

Analyze client portfolios, understand risk, stress test market scenarios, and compare investment alternatives. BlackRock Advisor Center brings Advisor Center 360° insights and analytics into Claude, so financial advisors can review a portfolio, see what drives risk, evaluate concentration and cost, and explore changes across ETFs, mutual funds, individual bonds, SMAs, model portfolios, and alternatives.

What you can do:

• Analyze a portfolio across asset allocation, exposures, expenses, risk factors, and concentration

• Understand what drives risk across holdings, asset classes, sectors, and factors

• Stress test historical or hypothetical scenarios and see which positions drive the outcome

• Identify triggers such as excess cash, concentrated stock, fund concentration, or unintended exposures

• Compare investment alternatives, including ETFs, mutual funds, individual bonds, SMAs, model portfolios, and alternatives, and evaluate potential changes

• Browse model portfolios and construct proposed allocations.

Try prompts like:

• "Review this client portfolio and tell me what stands out"

• "What's driving the risk in this portfolio, and which holdings contribute most?"

• "Is this portfolio too concentrated in any single stock or sector?"

• "Stress test this portfolio against a 20% market drop"

• "How would this portfolio hold up in a recession or if rates rise?"

• "Is this portfolio holding too much cash, and what if I put it to work?"

• "Show me the impact on risk and cost if I replace this fund"

• "Compare this client portfolio against this model portfolio"

• "Find a model portfolio for a moderate-risk income client"

• "Show me ETFs, mutual funds, individual bonds, SMAs, model portfolios, or alternatives I could evaluate for this portfolio"

All analysis is advisor driven. You bring the questions and client context, and the connector provides objective portfolio insights and analytics. It does not provide investment advice, recommend or place trades.

Tools

  • acknowledge_terms
  • analyze_characteristics
  • analyze_esg
  • analyze_fund_health
  • analyze_opportunities
  • analyze_portfolio
  • analyze_risk
  • analyze_scenarios
  • build_comparison_link
  • clone_household_portfolio
  • clone_portfolio
  • compare_performance
  • create_household_portfolio
  • create_portfolio
  • get_advisor_center_link
  • get_analysis_date
  • get_model
  • get_portfolio
  • list_household_portfolios
  • list_models
  • list_portfolios
  • project_wealth
  • search_products
  • search_securities

Only use plugins from developers you trust. Anthropic does not control which tools developers make available and cannot verify that they will work as intended or that they won’t change.

View all plugins

Small Business

Pre-built small business workflows to help you run and grow your business. Supports a majority of the tools you already use. You approve every step that touches money or customers. Install and then ask Claude to help you get onboarded.

Add Small Business in Claude (opens in new tab)

Stripe

Payment processing and financial infrastructure tools

Add Stripe in Claude (opens in new tab)

Retiring January 2027. Send QuickBooks invoices, estimates, payment links; get reports, bills, customers, leads, payroll, benchmarks and loans. Move to Intuit QuickBooks to keep working in Claude.

Add [Retiring] Intuit QuickBooks in Claude (opens in new tab)

Bigdata.com

Financial news, SEC filings, earnings call transcripts, fundamentals, sentiment, market data and stock research for AI, with every answer cited. The sources that move markets.

Add Bigdata.com in Claude (opens in new tab)

Intuit QuickBooks

Do your QuickBooks Online bookkeeping in Claude. New to QuickBooks? Create your company right in Claude and connect your bank to get started. Categorize and match transactions, reconcile accounts, and run reports like P&L, balance sheet, cash flow and A/R and A/P aging. Create and send invoices, estimates and payment links, and record bills, expenses and payments, always with a preview and your confirmation first. Switch between companies in one conversation.

Add Intuit QuickBooks in Claude (opens in new tab)

PitchBook Premium

PitchBook data, embedded in the way you work.

Add PitchBook Premium in Claude (opens in new tab)