Blackthorn Forge MCP for Native Salesforce Event Management

Blackthorn's MCP server for Salesforce events: create, query, and report on events, attendees, tickets, sessions, forms, and email campaigns, over 100 available tools, live against your org.

Add to Claude
(opens in new tab)

Blackthorn Events turns Salesforce into an event platform; this MCP server lets Claude operate it directly, no exports, no copy-paste.

Connect with Salesforce OAuth 2.0 + PKCE and Claude gets 94 tools across the event lifecycle:

- Reporting: dashboards, event metrics, ROI, pipeline/finance snapshots, registration funnels, attendee status, session popularity, email performance, donation reports, CSV export.

- Events, sessions & tickets: create/update events, ticket types, sessions; clone an event (dry-run preview first) in seconds.

- Attendees & registrations: create, update, look up, and manage records.

- Speakers & sponsors: create and update records tied to your events.

- Forms: build registration forms, add questions, create managed dropdowns.

- Email & audiences: browse templates, list segments/audiences, schedule campaigns, pull performance metrics.

- Escape hatch: a SOQL query tool (SELECT-only, LIMIT-enforced) and an object-describe tool for anything else.

- Every write is guarded: deletes require an explicit confirm flag, and the server resolves event names to Salesforce IDs for you, it never asks for a raw record ID or echoes internal field names into chat.

Salesforce stays the system of record. Reads/writes go through standard Salesforce APIs into the Blackthorn-managed objects your team already uses, no shadow database, no bulk copy of your CRM data. Claude never sees your Salesforce password; refresh tokens are encrypted at rest.

Typical asks: "What's registration looking like for the Q3 conference, give me the funnel and where people drop off," "Clone last year's user conference into a new event for October," "Add a dietary-restrictions question to the registration form," "Which sponsors haven't been invoiced yet," "Export the VIP segment as a CSV," or "Schedule the reminder email for everyone who hasn't checked in yet."

Built for planners, marketers, and ops teams running events on Blackthorn's Salesforce-native package.

Tools

  • salesforce_sobject_create
  • salesforce_sobject_get
  • salesforce_sobject_update
  • salesforce_soql_query

Only use plugins from developers you trust. Anthropic does not control which tools developers make available and cannot verify that they will work as intended or that they won’t change.

View all plugins

Jotform

Create forms, surveys, quizzes & analyze submissions

Add Jotform in Claude (opens in new tab)

Jotform App Builder

Build and manage no-code apps with AI. Create CRM apps, event apps, school apps, and internal tools. Customize layouts, automate workflows, and publish and share apps.

Add Jotform App Builder in Claude (opens in new tab)

OpenAlex

Search 250M+ research papers, citations and authors

Add OpenAlex in Claude (opens in new tab)

Claude Academy

Search, read, and work through Claude Academy courses and tutorials

Add Claude Academy in Claude (opens in new tab)

Kahoot!

Create kahoots instantly

Add Kahoot! in Claude (opens in new tab)

Quizlet

Flashcards, instantly

Add Quizlet in Claude (opens in new tab)