Blaxel

Blaxel agent skills for building and deploying AI workloads. Includes the Blaxel SDK skill for creating cloud sandboxes and deploying agents, and the Blaxel CLI skill for managing Blaxel resources from the command line.

Add to Claude
(opens in new tab)

What’s included

  • blaxel-cliManage Blaxel resources from the command line using the bl CLI. Deploy agents, sandboxes, jobs, and MCP servers. Also installs the Blaxel CLI if not present.
  • blaxel-sdkUse when creating cloud sandboxes (microVMs) to run code, start dev servers, and generate live preview URLs. Also covers deploying AI agents, MCP servers, batch jobs, and Agent Drives (shared filesyst…
View all plugins

Supabase

Auto-connect

Manage databases, authentication, and storage

Add Supabase in Claude (opens in new tab)

Superpowers

Core skills library for Claude Code: TDD, debugging, collaboration patterns, and proven techniques

Add Superpowers in Claude (opens in new tab)

Vercel

Auto-connect

Analyze, debug, and manage projects and deployments

Add Vercel in Claude (opens in new tab)

Cloudflare

Build websites and applications, and manage your Cloudflare account

Add Cloudflare in Claude (opens in new tab)

Netlify

Create, deploy, manage, and secure websites on Netlify.

Add Netlify in Claude (opens in new tab)

Playwright

Browser automation and end-to-end testing MCP server by Microsoft. Enables Claude to interact with web pages, take screenshots, fill forms, click elements, and perform automated browser testing workflows.

Add Playwright in Claude (opens in new tab)