Blaze SQL

Query SQL Server, Azure SQL, Microsoft Fabric, Azure Synapse, PostgreSQL, MySQL, MariaDB, Oracle, SAP HANA, Redshift & more, with shared context, governance, observability. Works in Claude dashboards.

Add to Claude
(opens in new tab)

BlazeSQL lets Claude query your database or warehouse with all the necessary context to get the correct answers.

Connect to Snowflake, BigQuery, Redshift, Microsoft SQL Server, Azure SQL Database, PostgreSQL, MySQL, AWS Athena, MariaDB, SQL Anywhere, Databricks, ClickHouse, Oracle, and SAP HANA.

With context management, observability, and comprehensive access controls, BlazeSQL turns Claude into an enterprise-ready AI Data Analyst for reliable self-service across your entire company.

As a comprehensive Business Intelligence layer, BlazeSQL also enables visualization, dashboards, advanced statistical analysis, predictive analytics, scheduled reports, and custom PDF or interactive HTML reports.

Tools

  • describe_tables
  • execute_sql
  • graph_sql_result
  • list_dashboards
  • list_saved_queries
  • list_schemas
  • list_tables
  • read_dashboard
  • read_saved_query
  • search_dashboards
  • search_saved_queries
  • suggest_schema_context_update

Only use plugins from developers you trust. Anthropic does not control which tools developers make available and cannot verify that they will work as intended or that they won’t change.

View all plugins

Google Cloud BigQuery

BigQuery: Advanced analytical insights for agents

By Google

Add Google Cloud BigQuery in Claude (opens in new tab)

Notion

Auto-connect

Connect your Notion workspace to search, update, and power workflows across tools

By Notion

Add Notion in Claude (opens in new tab)

Supabase

Auto-connect

Manage databases, authentication, and storage

By Supabase

Add Supabase in Claude (opens in new tab)

Airtable

Bring your structured data to Claude

By Airtable

Add Airtable in Claude (opens in new tab)

Cloudflare

Build websites and applications, and manage your Cloudflare account

By Cloudflare

Add Cloudflare in Claude (opens in new tab)

Lovable

Auto-connect

Build, iterate, inspect, and deploy Lovable apps

By Lovable

Add Lovable in Claude (opens in new tab)