Blender

Natural language interface with the Python API and documentation

Add to Claude
(opens in new tab)

Blender MCP offers a natural language interface with Blender's Python API, improving access to documentation, and allowing users to explore and understand complex setups.

An add-on is required to use the MCP Server, please follow the [instructions](https://lab.blender.org/mcp-server/#addon).

View all plugins

Google Drive

Search, read, and upload files instantly

Add Google Drive in Claude (opens in new tab)

Gmail

Draft replies, summarize threads, & search your inbox

Add Gmail in Claude (opens in new tab)

Google Calendar

Manage your schedule and coordinate meetings effortlessly

Add Google Calendar in Claude (opens in new tab)

Microsoft 365

Access SharePoint, OneDrive, Outlook, and Teams directly in Claude

Add Microsoft 365 in Claude (opens in new tab)

Canva

Auto-connect

Search, create, autofill, and export Canva designs

Add Canva in Claude (opens in new tab)

Slack

Auto-connect

Send messages, create canvases, and fetch Slack data

Add Slack in Claude (opens in new tab)