Bling MCP

Access and manage your Bling directly in Claude.

Add to Claude
(opens in new tab)

Bling MCP is the official Model Context Protocol connector for Bling, Brazil's leading e-commerce platform. It seamlessly connects your Bling ERP account to Claude, allowing you to query, manage, and automate your retail and online operations in natural language without writing a single line of code.

Key Capabilities:

- Sales & Orders: Query open sales orders, track order statuses, and monitor fulfillment across multiple marketplaces.

- Inventory Management: Check real-time stock balances across warehouses and identify items near stockout.

- Invoicing & Fiscal (NF-e): Verify tax document status, check pending NF-e invoices, and monitor fiscal compliance.

- Financial Health: Get instant visibility into daily revenue summaries, accounts receivable/payable, and cash flow.

- Token-Efficient Design: Features a curated set of 49 targeted commands designed to minimize token usage and keep AI sessions cost-effective.

- Pre-built Business Skills: Access ready-to-use workflows, including Daily Retail Cockpit, Stockout Radar, and Financial Health diagnostics.

Security & Governance:

Your ERP data remains secure with Bling as your single source of truth. Authentication requires direct OAuth login, strictly respecting your existing user permissions and LGPD privacy standards.

Who It's For:

E-commerce sellers, multi-channel merchants, and developers who rely on Claude to manage, analyze, and automate their daily business operations.

Tools

  • authorizeNfe
  • createAccountPayable
  • createAccountReceivable
  • createContact
  • createProduct
  • createProductCategory
  • createProductGroup
  • createProductSupplier
  • createProposal
  • createPurchaseOrder
  • createSalesOrder
  • createStock
  • generateSalesOrderNfe
  • getAccountReceivableBoletos
  • getBordero
  • getCompanyBasicData
  • getContact
  • getNfe
  • getProduct
  • getProposal
  • getPurchaseOrder
  • getSalesOrder
  • getStockBalance
  • listAccountPayables

Only use plugins from developers you trust. Anthropic does not control which tools developers make available and cannot verify that they will work as intended or that they won’t change.

View all plugins

Atlassian

Auto-connect

Search, read and update Jira, Confluence, Bitbucket, Loom and other Atlassian apps with your existing Atlassian permissions.

Add Atlassian in Claude (opens in new tab)

Linear

Auto-connect

Manage issues, projects & team workflows in Linear

Add Linear in Claude (opens in new tab)

Wispr Flow

Auto-connect

Your meetings, notes, and tasks from Wispr Flow — now native context for Claude.

Add Wispr Flow in Claude (opens in new tab)

Notion

Auto-connect

Connect your Notion workspace to search, update, and power workflows across tools

Add Notion in Claude (opens in new tab)

Superpowers

Core skills library for Claude Code: TDD, debugging, collaboration patterns, and proven techniques

Add Superpowers in Claude (opens in new tab)

Supabase

Auto-connect

Manage databases, authentication, and storage

Add Supabase in Claude (opens in new tab)