BlockchainQuery

Free blockchain data access across 60+ networks. Live lookups for balances, transactions, blocks, tokens, staking, governance, and domain resolution — powered by Pocket Network's decentralized RPC infrastructure. No API key required.

Add to Claude
(opens in new tab)

BlockchainQuery gives Claude real-time access to blockchain data across 60+ networks through Pocket Network's decentralized RPC gateway. Query balances, transactions, blocks, smart contracts, token metadata, staking positions, governance proposals, and domain resolution — all without API keys or authentication.

Supported protocols: EVM (Ethereum, Arbitrum, Base, Polygon, Optimism, and 35+ more), Solana, Cosmos (Osmosis, Pocket, Akash, and 10+ more), Sui, Near, and Tron.

Provided as a free public good by the Pocket Network Foundation.

Tools

  • list_chains
  • get_chain_info
  • evm_call
  • evm_get_balance
  • evm_get_block
  • evm_get_transaction
  • evm_get_receipt
  • evm_get_logs
  • evm_estimate_gas
  • evm_get_token_info
  • evm_call_contract
  • solana_get_balance
  • solana_get_account
  • solana_get_block
  • solana_get_transaction
  • solana_get_signatures
  • cosmos_get_balance
  • cosmos_get_staking
  • cosmos_get_validators
  • cosmos_get_transaction
  • cosmos_get_governance
  • cosmos_get_block
  • sui_get_balance
  • sui_get_object

Only use plugins from developers you trust. Anthropic does not control which tools developers make available and cannot verify that they will work as intended or that they won’t change.

View all plugins

Google Drive

Search, read, and upload files instantly

By Google

Add Google Drive in Claude (opens in new tab)

Gmail

Draft replies, summarize threads, & search your inbox

By Google

Add Gmail in Claude (opens in new tab)

Google Calendar

Manage your schedule and coordinate meetings effortlessly

By Google

Add Google Calendar in Claude (opens in new tab)

Microsoft 365

Access SharePoint, OneDrive, Outlook, and Teams directly in Claude

By Anthropic

Add Microsoft 365 in Claude (opens in new tab)

Canva

Auto-connect

Search, create, autofill, and export Canva designs

By Canva

Add Canva in Claude (opens in new tab)

Slack

Auto-connect

Send messages, create canvases, and fetch Slack data

By Slack

Add Slack in Claude (opens in new tab)