Blockworks

Crypto research and market data from Blockworks: search research, news and governance documents, query asset, protocol and market datasets, read Blockworks' monitoring coverage of industry developments, and read your watchlists.

Add to Claude
(opens in new tab)

What’s included

  • BlockworksConnects to mcp.blockworks.com

  • crypto-researchAnswer crypto questions with Blockworks data. Use when the user asks about a crypto asset, protocol, exchange, fund, token unlock, governance proposal, market metric such as price, TVL, fees, revenue,…

  • /researchResearch a crypto asset, protocol or topic with Blockworks data and write a cited brief.

  • crypto-analystCrypto research analyst that answers multi-part questions about assets, protocols and markets with Blockworks documents and datasets. Use for comparisons, deep dives and questions that need both numbe…
View all plugins

Vercel

Auto-connect

Analyze, debug, and manage projects and deployments

Add Vercel in Claude (opens in new tab)

PubMed

Search biomedical literature from PubMed

Add PubMed in Claude (opens in new tab)

Firecrawl

Search and extract web data

Add Firecrawl in Claude (opens in new tab)

Context7

Up-to-date docs for LLMs and AI code editors

Add Context7 in Claude (opens in new tab)

Small Business

Pre-built small business workflows to help you run and grow your business. Supports a majority of the tools you already use. You approve every step that touches money or customers. Install and then ask Claude to help you get onboarded.

Add Small Business in Claude (opens in new tab)

Stripe

Payment processing and financial infrastructure tools

Add Stripe in Claude (opens in new tab)