Bloodwork

Your blood test results in Claude: every value against your lab's own range, how each one moved over time, and the reference for any marker.

Add to Claude
(opens in new tab)

What’s included

  • BloodworkConnects to mcp.bloodwork.md

  • bloodwork-own-resultsRead the person's own blood test results in Bloodwork: their reports, one marker over time, and what the lab flagged high or low. Use when the person asks about their own blood tests: what was out of…
  • bloodwork-referenceLook up blood tests in the Bloodwork reference: what a marker measures, its published reference ranges, the tests in a panel and the tests followed for a condition. Use when the person asks what a blo…
View all plugins

PubMed

Search biomedical literature from PubMed

Add PubMed in Claude (opens in new tab)

Strava

Analyze, summarize, and explore your Strava data

Add Strava in Claude (opens in new tab)

Function Health

Lab test insights, health answers, nutrition plans

Add Function Health in Claude (opens in new tab)

HealthEx

Connect your health records for personalized insights

Add HealthEx in Claude (opens in new tab)

Health Data Avatar (HDA)

Your complete health history structured for Claude

Add Health Data Avatar (HDA) in Claude (opens in new tab)

Alma

Your nutrition data, inside every Claude conversation.

Add Alma in Claude (opens in new tab)