Bloomberg Law

Legal intelligence powered by Bloomberg AI

Add to Claude
(opens in new tab)

Connect Claude to Bloomberg Law MCP for access to a market-leading collection of federal and state court dockets. Search across cases, parties, courts, judges, filings, and keywords. Retrieve docket details and filing information; monitor matters with alerts and tracks; and surface litigation insights. Built for legal teams that need reliable docket research, case monitoring, and workflow integration powered by Bloomberg Law.

Tools

  • BLAW__docket_download_entry
  • BLAW__docket_execute_alert_creation
  • BLAW__docket_execute_filing_request
  • BLAW__docket_execute_track_creation
  • BLAW__docket_execute_update_dockets
  • BLAW__docket_get_docket_cost
  • BLAW__docket_get_entries
  • BLAW__docket_get_filing
  • BLAW__docket_get_metadata
  • BLAW__docket_get_outcome_prediction
  • BLAW__docket_get_pleading_cost
  • BLAW__docket_preview_alert_creation
  • BLAW__docket_preview_filing_request
  • BLAW__docket_preview_track_creation
  • BLAW__docket_preview_update_dockets
  • BLAW__docket_search
  • BLAW__docket_visualize_search_results

Only use plugins from developers you trust. Anthropic does not control which tools developers make available and cannot verify that they will work as intended or that they won’t change.

View all plugins

Google Drive

Search, read, and upload files instantly

Add Google Drive in Claude (opens in new tab)

Microsoft 365

Access SharePoint, OneDrive, Outlook, and Teams directly in Claude

Add Microsoft 365 in Claude (opens in new tab)

Slack

Auto-connect

Send messages, create canvases, and fetch Slack data

Add Slack in Claude (opens in new tab)

Notion

Auto-connect

Connect your Notion workspace to search, update, and power workflows across tools

Add Notion in Claude (opens in new tab)

Atlassian

Auto-connect

Search, read and update Jira, Confluence, Bitbucket, Loom and other Atlassian apps with your existing Atlassian permissions.

Add Atlassian in Claude (opens in new tab)

Vercel

Auto-connect

Analyze, debug, and manage projects and deployments

Add Vercel in Claude (opens in new tab)