BlueConic

Connect Claude to your BlueConic CDP and explore tenant data through dynamically generated MCP tools.

Add to Claude
(opens in new tab)

BlueConic MCP runs locally, loads your tenant's OpenAPI specification at startup, and exposes BlueConic's read-only GET endpoints as MCP tools. The same codebase also works with Cursor, VS Code, and other stdio-based MCP clients.

View all plugins

Google Drive

Search, read, and upload files instantly

By Google

Add Google Drive in Claude (opens in new tab)

Gmail

Draft replies, summarize threads, & search your inbox

By Google

Add Gmail in Claude (opens in new tab)

Google Calendar

Manage your schedule and coordinate meetings effortlessly

By Google

Add Google Calendar in Claude (opens in new tab)

Microsoft 365

Access SharePoint, OneDrive, Outlook, and Teams directly in Claude

By Anthropic

Add Microsoft 365 in Claude (opens in new tab)

Canva

Auto-connect

Search, create, autofill, and export Canva designs

By Canva

Add Canva in Claude (opens in new tab)

Slack

Auto-connect

Send messages, create canvases, and fetch Slack data

By Slack

Add Slack in Claude (opens in new tab)