Bluefish

Agentic Marketing for the Fortune 500

Add to Claude
(opens in new tab)

Ground every AI marketing decision with Bluefish data, directly in Claude. See why your brand's visibility, favorability and accuracy moved, which sources drove the change and where competitors are gaining. Then use that signal to build content briefs, campaign recommendations and executive reports, benchmarked by channel, product line or audience.

Tools

  • ai_citations
  • ai_sources
  • brand_positioning_scores
  • brand_safety_scores
  • explain_concepts
  • get_brand_account_config
  • list_accounts
  • list_job_dates
  • search_concepts
  • search_responses

Only use plugins from developers you trust. Anthropic does not control which tools developers make available and cannot verify that they will work as intended or that they won’t change.

View all plugins

HubSpot

Auto-connect

CRM context for every answer, insight, and action

Add HubSpot in Claude (opens in new tab)

Schedule posts, analyze, and manage social media with AI

Add Metricool Social Media Management in Claude (opens in new tab)

Windsor.ai

Instagram, Meta Ads, Google Ads, Google Analytics, Google Search Console, Google Business Profile, YouTube, TikTok, LinkedIn & 350+ sources. Report on them and manage ads and posts.

Add Windsor.ai in Claude (opens in new tab)

Windsor.ai for Social Media

Analyze and post organic social content across Instagram, Facebook, TikTok, YouTube, LinkedIn, Threads and Google Business Profile. Reply to comments and reviews, update videos and listings.

Add Windsor.ai for Social Media in Claude (opens in new tab)

Jotform

Create forms, surveys, quizzes & analyze submissions

Add Jotform in Claude (opens in new tab)

Tally

Create beautiful forms

Add Tally in Claude (opens in new tab)