Bluesky Posts Skills by Automations.app

Independent writing skills developed by Automations.app for use with Bluesky. Not affiliated with, sponsored by, or endorsed by Bluesky. Fifteen instruction-only workflows for drafting, accessibility, threads, editorial planning, public evidence and review; no live integration or posting.

Add to Claude
(opens in new tab)
  • Developer tierVerified plugins come from developers whose identity Anthropic has verified. Learn more. Verified
  • Made by Automations.app
  • Categories Marketing, Websites

What’s included

  • bluesky-accessible-mediaCreate human-readable media descriptions, alt text and visual-copy QA for organic Bluesky posts.
  • bluesky-account-identity-briefPin the correct Bluesky handle, DID, account identity, audience and brand voice before drafting or reporting.
  • bluesky-content-repurpose-calendarPlan a balanced Bluesky editorial calendar from existing approved assets without scheduling or publishing.
  • bluesky-conversation-boundary-reviewReview proposed reply, thread and quote-post audience boundaries before a human publishes; distinguish current observed controls from preferences.
  • bluesky-disclosure-and-claims-reviewReview organic post drafts for commercial relationships, evidence-backed claims, privacy and editorial transparency before a human publishes.
  • bluesky-editorial-experimentDesign a small human-reviewed Bluesky content experiment with defensible comparison, decision rules and integrity checks.
View all plugins

Shopify

Build, manage, and analyze your Shopify store

Add Shopify in Claude (opens in new tab)

HubSpot

Auto-connect

CRM context for every answer, insight, and action

Add HubSpot in Claude (opens in new tab)

Firecrawl

Search and extract web data

Add Firecrawl in Claude (opens in new tab)

Schedule posts, analyze, and manage social media with AI

Add Metricool Social Media Management in Claude (opens in new tab)

Windsor.ai

Instagram, Meta Ads, Google Ads, Google Analytics, Google Search Console, Google Business Profile, YouTube, TikTok, LinkedIn & 350+ sources. Report on them and manage ads and posts.

Add Windsor.ai in Claude (opens in new tab)

Playwright

Browser automation and end-to-end testing MCP server by Microsoft. Enables Claude to interact with web pages, take screenshots, fill forms, click elements, and perform automated browser testing workflows.

Add Playwright in Claude (opens in new tab)