Board Game Design

Make a board or card game about your family, friends or idea: rules, board and cards, tested in 2,000 simulated games, ready to print.

Add to Claude
(opens in new tab)

What’s included

board-game-designUse when someone wants to make, create or design a game to play together: a board game, card game or party game for family, friends, a couple, a club or a present. Also when they ask for a game idea,…Skill
View all plugins

Adobe

Design, combine, and edit with Adobe pro tools

Add Adobe in Claude (opens in new tab)

Small Business

Pre-built small business workflows to help you run and grow your business. Supports a majority of the tools you already use. You approve every step that touches money or customers. Install and then ask Claude to help you get onboarded.

Add Small Business in Claude (opens in new tab)

Miro

Access and create new content on Miro boards

Add Miro in Claude (opens in new tab)

Google Drive

Search, read, and upload files instantly

Add Google Drive in Claude (opens in new tab)

Microsoft 365

Access SharePoint, OneDrive, Outlook, and Teams directly in Claude

Add Microsoft 365 in Claude (opens in new tab)

Canva

Auto-connect

Search, create, autofill, and export Canva designs

Add Canva in Claude (opens in new tab)