BoardWise

Calm board-defense guidance for licensed pros.

Add to Claude
(opens in new tab)

BoardWise is a read-only educational MCP server for licensed professionals — nurses, physicians, pharmacists, social workers, CDL holders, and others — facing state licensing-board matters. Claude can use it to look up jurisdiction-specific response deadlines, generate structured outlines for response letters, search BoardWise's library of educational guides, and surface curated resources for situations like complaints, CEU audits, consent agreements, hearing notices, and self-reports. All responses are general educational information (not legal advice). No personal or case data is transmitted, stored, or sent to third parties.

Tools

  • get_board_guidance
  • get_response_letter_guidance
  • find_relevant_guide
  • get_resources

Only use plugins from developers you trust. Anthropic does not control which tools developers make available and cannot verify that they will work as intended or that they won’t change.

View all plugins

Vercel

Auto-connect

Analyze, debug, and manage projects and deployments

By Vercel

Add Vercel in Claude (opens in new tab)

Context7

Up-to-date docs for LLMs and AI code editors

By Context7

Add Context7 in Claude (opens in new tab)

Indeed

Search for jobs on Indeed

By Indeed

Add Indeed in Claude (opens in new tab)

Stripe

Payment processing and financial infrastructure tools

By Stripe

Add Stripe in Claude (opens in new tab)

Microsoft Learn

Search trusted Microsoft docs to power your development

By Microsoft

Add Microsoft Learn in Claude (opens in new tab)

Exa

Auto-connect

Web Search + Code Docs Search

By Exa

Add Exa in Claude (opens in new tab)