BoldTrail

Take action with BoldTrail

Add to Claude
(opens in new tab)

BoldTrail plugin connects Claude to your BoldTrail account so you can work your database in plain language.

What you can do:

- Find contacts by name, status, tag or owning agent, and open a contact's full profile and timeline

- Add new contacts, update contact details and add notes

- See who is showing buying or selling intent: hot leads, new registrations, property views, questions, and showing or valuation requests

- Create and complete tasks, and book appointments with contacts

- Send a text or an email to a contact, or start a phone call (BoldTrail connects the call or returns the number, based on your call settings)

- Find Smart Campaigns and assign one to a contact

- Review a contact's property search alerts, turn them on or off, change or delete them, or get a link to set one up in BoldTrail

- Work with ponds (shared lead pools), offices and office members

- Get a short, prioritized to-do list for your day

Who it is for: real estate agents, team leads and brokers who use BoldTrail. You sign in with your BoldTrail account. The plugin only recognizes the contacts, offices, and records associated with your BoldTrail account and role. Every action is performed as you.

Limitations: texts and emails are sent immediately (pending your review and approval). Scheduling texts and emails is not currently supported. Deleting contacts, bulk messaging, property listing search and BoldTrail account settings are not available. A BoldTrail account is required.

Tools

  • addNoteToContact
  • assignCampaignToContact
  • bridgeCallToContact
  • coach
  • completeTask
  • createContact
  • createPond
  • createSearchAlert
  • createTask
  • deleteSearchAlert
  • getAppointments
  • getContactActivityStream
  • getContacts
  • getFullContactDetailsById
  • getNonPondContacts
  • getOfficeMembers
  • getPondContacts
  • getSearchAlerts
  • getTasks
  • goToSearchAlertsPage
  • listCampaigns
  • listOffices
  • listPonds
  • sendEmailToContact

Only use plugins from developers you trust. Anthropic does not control which tools developers make available and cannot verify that they will work as intended or that they won’t change.

View all plugins

HubSpot

Auto-connect

CRM context for every answer, insight, and action

By HubSpot

Add HubSpot in Claude (opens in new tab)

Wispr Flow

Auto-connect

Your meetings, notes, and tasks from Wispr Flow — now native context for Claude.

By Wispr Flow

Add Wispr Flow in Claude (opens in new tab)

Notion

Auto-connect

Connect your Notion workspace to search, update, and power workflows across tools

By Notion

Add Notion in Claude (opens in new tab)

Atlassian

Auto-connect

Search, read and update Jira, Confluence, Bitbucket, Loom and other Atlassian apps with your existing Atlassian permissions.

By Atlassian

Add Atlassian in Claude (opens in new tab)

Linear

Auto-connect

Manage issues, projects & team workflows in Linear

By Linear (Linear Orbit, Inc.)

Add Linear in Claude (opens in new tab)

Granola

Auto-connect

The AI notepad for meetings, now in Claude. Ask about your notes, transcripts and meeting context.

By Granola

Add Granola in Claude (opens in new tab)