BoldTrail BackOffice

Simplify real estate transactions and automate back-office tasks with BoldTrail BackOffice — built for faster, smarter workflow

Add to Claude
(opens in new tab)

Use BoldTrail BackOffice to track real estate transactions, send documents for e-signature, and keep checklists and commissions moving through the connected BoldTrail BackOffice integration.

Tools

  • add_transaction_checklist
  • add_transaction_checklists
  • add_transaction_comment
  • add_transaction_task_comment
  • apply_buyer_offer_checklist_template
  • apply_commission_plan
  • approve_review_document
  • approve_task_exemption
  • assign_commission_plan_to_user
  • assign_document_to_transaction_task
  • complete_buyer_offer_task
  • complete_transaction_task
  • convert_document_to_signature_package
  • create_buyer_offer
  • create_contact
  • create_incoming_transaction
  • create_signature_package
  • create_transaction
  • create_transaction_checklist_task
  • create_user
  • delete_buyer_offer
  • delete_contact
  • delete_transaction
  • delete_transaction_checklist

Only use plugins from developers you trust. Anthropic does not control which tools developers make available and cannot verify that they will work as intended or that they won’t change.

View all plugins

Wispr Flow

Auto-connect

Your meetings, notes, and tasks from Wispr Flow — now native context for Claude.

By Wispr Flow

Add Wispr Flow in Claude (opens in new tab)

Notion

Auto-connect

Connect your Notion workspace to search, update, and power workflows across tools

By Notion

Add Notion in Claude (opens in new tab)

Atlassian

Auto-connect

Search, read and update Jira, Confluence, Bitbucket, Loom and other Atlassian apps with your existing Atlassian permissions.

By Atlassian

Add Atlassian in Claude (opens in new tab)

HubSpot

Auto-connect

CRM context for every answer, insight, and action

By HubSpot

Add HubSpot in Claude (opens in new tab)

Linear

Auto-connect

Manage issues, projects & team workflows in Linear

By Linear (Linear Orbit, Inc.)

Add Linear in Claude (opens in new tab)

Granola

Auto-connect

The AI notepad for meetings, now in Claude. Ask about your notes, transcripts and meeting context.

By Granola

Add Granola in Claude (opens in new tab)