bolna

Manage Bolna voice AI agents and review call history and transcripts from Claude.

Add to Claude
(opens in new tab)

Bolna is a voice AI platform for building and running phone-calling agents. This connector lets Claude manage your Bolna agents: list and inspect agent configurations, review call history and full transcripts, view call batches, check your account info and wallet balance, and create or update agents.

This connector cannot place calls, start batches, purchase phone numbers, or spend balance.

Read tools: list agents, get agent details, list call history, get call details and transcript, list call batches, get account info and wallet balance.

Write tools: create an agent, update an agent's prompts and settings and deleting an agent.

Sign in with your Bolna account via OAuth. Requires a Bolna account.

Tools

  • create_agent
  • delete_agent
  • get_agent
  • get_execution
  • get_user_info
  • list_agent_executions
  • list_agents
  • list_batches
  • update_agent

Only use plugins from developers you trust. Anthropic does not control which tools developers make available and cannot verify that they will work as intended or that they won’t change.

View all plugins

Atlassian

Auto-connect

Search, read and update Jira, Confluence, Bitbucket, Loom and other Atlassian apps with your existing Atlassian permissions.

Add Atlassian in Claude (opens in new tab)

Linear

Auto-connect

Manage issues, projects & team workflows in Linear

Add Linear in Claude (opens in new tab)

ClickUp

Auto-connect

Project management & collaboration for teams & agents

Add ClickUp in Claude (opens in new tab)

Small Business

Pre-built small business workflows to help you run and grow your business. Supports a majority of the tools you already use. You approve every step that touches money or customers. Install and then ask Claude to help you get onboarded.

Add Small Business in Claude (opens in new tab)

Wispr Flow

Auto-connect

Your meetings, notes, and tasks from Wispr Flow — now native context for Claude.

Add Wispr Flow in Claude (opens in new tab)

Gmail

Draft replies, summarize threads, & search your inbox

Add Gmail in Claude (opens in new tab)