Bolta for Social Media checks

Bolta's checks in words: Claude shows what will happen and waits for your yes before anything public, approved, turned down or final in Bolta. Install next to bolta.

Add to Claude
(opens in new tab)

What’s included

bolta-checksAsk the user before any Bolta action that is public, approved, turned down or final. Use when about to call a Bolta tool that posts, replies, reacts, approves, schedules, turns a post down, deletes, p…Skill
View all plugins

Gmail

Draft replies, summarize threads, & search your inbox

Add Gmail in Claude (opens in new tab)

Microsoft 365

Access SharePoint, OneDrive, Outlook, and Teams directly in Claude

Add Microsoft 365 in Claude (opens in new tab)

Slack

Auto-connect

Send messages, create canvases, and fetch Slack data

Add Slack in Claude (opens in new tab)

ClickUp

Auto-connect

Project management & collaboration for teams & agents

Add ClickUp in Claude (opens in new tab)

Small Business

Pre-built small business workflows to help you run and grow your business. Supports a majority of the tools you already use. You approve every step that touches money or customers. Install and then ask Claude to help you get onboarded.

Add Small Business in Claude (opens in new tab)

Instagram

Answer Instagram DMs and comments from Claude: sign in with Instagram to see your conversations and comments and send the replies you approve, or paste a conversation to get a reply drafted in your voice, a quick read of the lead and a suggested next step.

Add Instagram in Claude (opens in new tab)