Boltz

Predict structures, screen molecules and proteins, and design binders with Boltz from Claude Code.

  • Install in
  • Plugin source View source
  • Installs 197

Predict structures, screen molecules and proteins, and design binders with Boltz from Claude Code.

Other plugins

Frontend Design

Frontend design skill for UI/UX implementation

Superpowers

Core skills library for Claude Code: TDD, debugging, collaboration patterns, and proven techniques

Code Review

Automated code review for pull requests using multiple specialized agents with confidence-based scoring

Context7

Upstash Context7 MCP server for up-to-date documentation lookup. Connects to Context7's hosted remote MCP server (https://mcp.context7.com/mcp) — no local Node.js or npx required — to pull version-specific documentation and code examples directly from source repositories into your LLM context. Authenticate with Context7 when prompted.

Code Simplifier

Agent that simplifies and refines code for clarity, consistency, and maintainability while preserving functionality

Playwright

Browser automation and end-to-end testing MCP server by Microsoft. Enables Claude to interact with web pages, take screenshots, fill forms, click elements, and perform automated browser testing workflows.