Bondery

A personal relationship manager (PRM) for the people who matter. Brief yourself before a meeting, get to know someone, save a conversation, and know who to reach out to.

Add to Claude
(opens in new tab)

What’s included

  • BonderyConnects to api.usebondery.com

  • catch-upBrief the user on one person before a meeting, a call, or a catch-up. Reads identity, recent interactions, important dates, relationships, groups, and tags. Read only.
  • get-to-knowDeep research on one person before you meet them, using what Bondery holds. Covers what they do, what you have in common, and who you both know. Read only.
  • onboardingIntroduce Bondery and the skills a person can use. Run after install, and when the user asks what Bondery is or what it can do.
  • reach-outShow who to contact this week. Lists overdue keep-in-touch contacts and upcoming important-date reminders as two separate lists. Read only.
  • rememberSave a person, a conversation, or a note in Bondery. Searches first so a duplicate never lands. Replaces important dates as a whole list. Needs Full access.
  • share-personEmail a contact card to one or more people. Previews the fields first and waits for the user to confirm the recipients and fields. Needs Full access.
View all plugins

Notion

Auto-connect

Connect your Notion workspace to search, update, and power workflows across tools

Add Notion in Claude (opens in new tab)

Shopify

Build, manage, and analyze your Shopify store

Add Shopify in Claude (opens in new tab)

HubSpot

Auto-connect

CRM context for every answer, insight, and action

Add HubSpot in Claude (opens in new tab)

Granola

Auto-connect

The AI notepad for meetings, now in Claude. Ask about your notes, transcripts and meeting context.

Add Granola in Claude (opens in new tab)

Zoom for Claude

Auto-connect

Search, recap, and act on your Zoom meetings

Add Zoom for Claude in Claude (opens in new tab)

monday.com

Auto-connect

monday.com project management & CRM for projects, tasks, portfolios, boards, workflows, milestones, dependencies, forms, dashboards, cross-project portfolio status, and critical paths.

Add monday.com in Claude (opens in new tab)