Bonsai

CRM, proposals, contracts, time tracking and invoices for freelancers and consultants

Add to Claude
(opens in new tab)

Bonsai is the all-in-one CRM and business tool for freelancers, solopreneurs, and consultants. It puts your clients, proposals, projects, time, and invoices in one place, so you don't need a separate app for each.

Connect Bonsai to Claude and run your client work by asking, from first lead to final invoice. Less admin, more time for paid work.

Key features:

- CRM: Add contacts and companies, keep notes, and see each client's emails, meetings, documents, and invoices. Everything about a client in one place, without digging through your inbox.

Try: "Add Alex Rivera at Acme as a contact."

- Deals: Track leads, set deal values, and move deals through your pipeline stages. You always know what work is coming and which leads need a follow-up.

Try: "Add a $12,000 deal for Acme."

- Proposals and contracts: Draft proposals, contracts, and quotes from your templates, with pricing and taxes. You review and send from Bonsai. A client-ready document in minutes.

Try: "Draft a web design proposal for Acme."

- Projects: Create projects, set budgets in money or hours, and manage tasks and due dates. Work stays on schedule, and you see a budget running out before it does.

Try: "Start a $5,000 website project for Acme."

- Time tracking: Log hours to a project or task and see what's still unbilled. Every billable hour is recorded, so none go unpaid.

Try: "Log 2 hours on the Acme project."

- Invoices: Create one-off, recurring, or subscription invoices, add line items, and bill your tracked time. Invoices are ready as soon as the work is done.

Try: "Invoice Acme for 10 hours at $150."

Tools

  • create_comment
  • create_company
  • create_contact
  • create_deal
  • create_doc
  • create_invoice
  • create_invoice_item
  • create_note
  • create_note_link
  • create_project
  • create_project_budget
  • create_task
  • create_time_entry
  • destroy_invoice
  • destroy_invoice_item
  • destroy_note
  • destroy_note_link
  • destroy_project_budget
  • destroy_task
  • get_company
  • get_doc
  • get_note
  • get_task
  • list_board_groups

Only use plugins from developers you trust. Anthropic does not control which tools developers make available and cannot verify that they will work as intended or that they won’t change.

View all plugins

HubSpot

Auto-connect

CRM context for every answer, insight, and action

By HubSpot

Add HubSpot in Claude (opens in new tab)

monday.com

Auto-connect

monday.com project management & CRM for projects, tasks, portfolios, boards, workflows, milestones, dependencies, forms, dashboards, cross-project portfolio status, and critical paths.

By monday.com

Add monday.com in Claude (opens in new tab)

Retiring January 2027. Send QuickBooks invoices, estimates, payment links; get reports, bills, customers, leads, payroll, benchmarks and loans. Move to Intuit QuickBooks to keep working in Claude.

By Intuit QuickBooks

Add [Retiring] Intuit QuickBooks in Claude (opens in new tab)

Atlassian

Auto-connect

Search, read and update Jira, Confluence, Bitbucket, Loom and other Atlassian apps with your existing Atlassian permissions.

By Atlassian

Add Atlassian in Claude (opens in new tab)

Shopify

Build, manage, and analyze your Shopify store

By Shopify

Add Shopify in Claude (opens in new tab)

Linear

Auto-connect

Manage issues, projects & team workflows in Linear

By Linear (Linear Orbit, Inc.)

Add Linear in Claude (opens in new tab)