Bonusly
Anthropic verifiedBonusly recognition, rewards, and reporting tools for Claude Code.
Other plugins
Frontend Design
Anthropic verifiedFrontend design skill for UI/UX implementation
Superpowers
Anthropic verifiedCore skills library for Claude Code: TDD, debugging, collaboration patterns, and proven techniques
Code Review
Anthropic verifiedAutomated code review for pull requests using multiple specialized agents with confidence-based scoring
Context7
Anthropic verifiedUpstash Context7 MCP server for up-to-date documentation lookup. Connects to Context7's hosted remote MCP server (https://mcp.context7.com/mcp) — no local Node.js or npx required — to pull version-specific documentation and code examples directly from source repositories into your LLM context. Authenticate with Context7 when prompted.
Code Simplifier
Anthropic verifiedAgent that simplifies and refines code for clarity, consistency, and maintainability while preserving functionality
Playwright
Anthropic verifiedBrowser automation and end-to-end testing MCP server by Microsoft. Enables Claude to interact with web pages, take screenshots, fill forms, click elements, and perform automated browser testing workflows.