Booking.com

Find hotels, homes and more

Add to Claude
(opens in new tab)

Get your trip started with Booking.com directly on Claude. Search, compare, and find your next stay – from a pet-friendly beach house in Miami to a sleek 5-star hotel near the Eiffel Tower, just ask. Filter by what matters most to you, like price, ratings and facilities. Finding what you're looking for has never been easier. Your ideal stay – just a prompt away.

Tools

  • accommodations_search

Only use plugins from developers you trust. Anthropic does not control which tools developers make available and cannot verify that they will work as intended or that they won’t change.