Borders
Anthropic verifiedBorder and airport waits now, the usual week, when to leave and which crossing to take.
- Made by system operator
Other plugins
Frontend Design
Anthropic verifiedFrontend design skill for UI/UX implementation
Superpowers
Anthropic verifiedCore skills library for Claude Code: TDD, debugging, collaboration patterns, and proven techniques
Code Review
Anthropic verifiedAutomated code review for pull requests using multiple specialized agents with confidence-based scoring
Context7
Anthropic verifiedUpstash Context7 MCP server for up-to-date documentation lookup. Connects to Context7's hosted remote MCP server (https://mcp.context7.com/mcp) — no local Node.js or npx required — to pull version-specific documentation and code examples directly from source repositories into your LLM context. Authenticate with Context7 when prompted.
Code Simplifier
Anthropic verifiedAgent that simplifies and refines code for clarity, consistency, and maintainability while preserving functionality
Playwright
Anthropic verifiedBrowser automation and end-to-end testing MCP server by Microsoft. Enables Claude to interact with web pages, take screenshots, fill forms, click elements, and perform automated browser testing workflows.