Bota

Search, read and play back your Bota recordings and transcripts in Claude

Add to Claude
(opens in new tab)

Bota connects Claude to the recordings from your Bota device: meetings, calls and conversations away from your desk. Ask Claude what was decided, who said what, or what came out of last week’s meetings, and it searches your whole recording history by meaning, not just exact words, then answers with the recording it came from.

Results appear in an interactive Bota card. Press Play to hear the exact moment that matched your question, or open the full transcript with speakers and timestamps and tap any line to play from there.

Bota is read-only. Claude can search, read and play your recordings, but can’t change, share or delete them. Claude reads recordings only when you ask about them.

Tools

  • fetch
  • list_recordings
  • search
  • get_recording_media
  • get_recording_audio

Only use plugins from developers you trust. Anthropic does not control which tools developers make available and cannot verify that they will work as intended or that they won’t change.

View all plugins

ClickUp

Auto-connect

Project management & collaboration for teams & agents

By ClickUp

Add ClickUp in Claude (opens in new tab)

Wispr Flow

Auto-connect

Your meetings, notes, and tasks from Wispr Flow — now native context for Claude.

By Wispr Flow

Add Wispr Flow in Claude (opens in new tab)

Gmail

Draft replies, summarize threads, & search your inbox

By Google

Add Gmail in Claude (opens in new tab)

Microsoft 365

Access SharePoint, OneDrive, Outlook, and Teams directly in Claude

By Anthropic

Add Microsoft 365 in Claude (opens in new tab)

Slack

Auto-connect

Send messages, create canvases, and fetch Slack data

By Slack

Add Slack in Claude (opens in new tab)

Notion

Auto-connect

Connect your Notion workspace to search, update, and power workflows across tools

By Notion

Add Notion in Claude (opens in new tab)