Botify

Your work is moving into AI tools. Your Botify data should move with it. Botify MCP connects the AI assistants you already use — ChatGPT, Claude, and your own — straight to Botify, so anyone on your team can get answers and get work done without opening the platform.

Add to Claude
(opens in new tab)

What’s included

  • botify-mcpCall Botify MCP tools correctly, and fan a tool out with batch_run so lists of URLs or rows never enter the conversation. Use whenever the user is on the Botify MCP, asks to run a tool on many URLs, p…
  • botify-tables-sqlQuery Botify's data warehouse (crawl, logs, Search Console, AI visibility) through the Botify MCP tables_* tools using BigQuery Standard SQL, and turn the results into SEO and GEO (Generative Engine O…
View all plugins

Vercel

Auto-connect

Analyze, debug, and manage projects and deployments

Add Vercel in Claude (opens in new tab)

Supabase

Auto-connect

Manage databases, authentication, and storage

Add Supabase in Claude (opens in new tab)

Shopify

Build, manage, and analyze your Shopify store

Add Shopify in Claude (opens in new tab)

HubSpot

Auto-connect

CRM context for every answer, insight, and action

Add HubSpot in Claude (opens in new tab)

Firecrawl

Search and extract web data

Add Firecrawl in Claude (opens in new tab)

Schedule posts, analyze, and manage social media with AI

Add Metricool Social Media Management in Claude (opens in new tab)