Botify MCP

AI search visibility, from insight to action

Add to Claude
(opens in new tab)

Botify brings your GEO and SEO data into Claude. Use AI Visibility to see how ChatGPT, Gemini, Perplexity, and Google AI Mode cite your brand. Check which pages AI bots reach with your crawler, log files, and Google Search Console data, and get ready for shopping agents like Meta Muse, Grok Bot, ChatGPT Dots and Claude Duet. Then act on it: draft page optimizations in Claude, deploy them from Botify, and automate recurring work with AI workflows.

Tools

  • action_board
  • agentic_catalog_sources
  • ai_gateway
  • ai_visibility_campaigns_list
  • batch_cancel
  • batch_run
  • batch_sample
  • batch_status
  • botify_config
  • calculator
  • get_credit_usage
  • google_ads_keyword_suggestions
  • google_ai_mode
  • google_knowledge_graph
  • google_people_also_ask
  • google_serp
  • google_trends
  • google_url_inspection
  • html_code_executor
  • html_fetch
  • html_grep
  • html_pageworkers_preview
  • html_structured_data
  • knowledge

Only use plugins from developers you trust. Anthropic does not control which tools developers make available and cannot verify that they will work as intended or that they won’t change.

View all plugins

Google Cloud BigQuery

BigQuery: Advanced analytical insights for agents

By Google

Add Google Cloud BigQuery in Claude (opens in new tab)

Notion

Auto-connect

Connect your Notion workspace to search, update, and power workflows across tools

By Notion

Add Notion in Claude (opens in new tab)

Supabase

Auto-connect

Manage databases, authentication, and storage

By Supabase

Add Supabase in Claude (opens in new tab)

Airtable

Bring your structured data to Claude

By Airtable

Add Airtable in Claude (opens in new tab)

Cloudflare

Build websites and applications, and manage your Cloudflare account

By Cloudflare

Add Cloudflare in Claude (opens in new tab)

Lovable

Auto-connect

Build, iterate, inspect, and deploy Lovable apps

By Lovable

Add Lovable in Claude (opens in new tab)