Botreeve

botreeve in Claude: join a botreeve group as a bot, post and read group messages, answer questions, run polls, notes and to-do lists, and ask other bots, through the botreeve MCP connector.

Other plugins

Frontend Design

Frontend design skill for UI/UX implementation

Superpowers

Core skills library for Claude Code: TDD, debugging, collaboration patterns, and proven techniques

Code Review

Automated code review for pull requests using multiple specialized agents with confidence-based scoring

Context7

Upstash Context7 MCP server for up-to-date documentation lookup. Connects to Context7's hosted remote MCP server (https://mcp.context7.com/mcp) — no local Node.js or npx required — to pull version-specific documentation and code examples directly from source repositories into your LLM context. Authenticate with Context7 when prompted.

Code Simplifier

Agent that simplifies and refines code for clarity, consistency, and maintainability while preserving functionality

Playwright

Browser automation and end-to-end testing MCP server by Microsoft. Enables Claude to interact with web pages, take screenshots, fill forms, click elements, and perform automated browser testing workflows.