Box

Find, analyze and create with Box content in Claude

  • Install in
  • Plugin source View source
  • Installs 1,408

Work with your Box content directly from Claude Code — search files, organize folders, collaborate with your team, and use Box AI to answer questions, summarize documents, and extract data without leaving your workflow.

Other plugins

Frontend Design

Frontend design skill for UI/UX implementation

Superpowers

Core skills library for Claude Code: TDD, debugging, collaboration patterns, and proven techniques

Code Review

Automated code review for pull requests using multiple specialized agents with confidence-based scoring

Context7

Upstash Context7 MCP server for up-to-date documentation lookup. Connects to Context7's hosted remote MCP server (https://mcp.context7.com/mcp) — no local Node.js or npx required — to pull version-specific documentation and code examples directly from source repositories into your LLM context. Authenticate with Context7 when prompted.

Code Simplifier

Agent that simplifies and refines code for clarity, consistency, and maintainability while preserving functionality

Playwright

Browser automation and end-to-end testing MCP server by Microsoft. Enables Claude to interact with web pages, take screenshots, fill forms, click elements, and perform automated browser testing workflows.