Box

Find, analyze and create with Box content in Claude

Add to Claude
(opens in new tab)

Connect Claude to your enterprise content in Box. Search for files, select or @-mention them as context, and ask questions across documents with Box AI. Claude can work with supported Word, Excel, PowerPoint and PDF files, preserving details such as formulas, charts and page layout. Preview content beside the conversation, request revisions, and save new or updated files - including Claude Docs - directly to Box.

Use general-purpose and industry-specific skills to guide common Box tasks and workflows in financial services, life sciences and legal. Existing Box permissions and governance controls apply, and administrators manage which tools are available. Binary file uploads and downloads require an administrator to enable the relevant Box MCP Server tools.

Tools

  • who_am_i
  • search_folders_by_name
  • list_folder_content_by_folder_id
  • search_files_keyword
  • search_files_metadata
  • ai_qa_single_file
  • ai_qa_multi_file
  • ai_qa_hub
  • ai_extract_freeform
  • ai_extract_structured
  • get_file_content
  • upload_file
  • upload_file_version
  • create_folder
  • list_tasks
  • list_hubs
  • get_hub_details
  • get_hub_items
  • get_file_details
  • get_folder_details

Only use plugins from developers you trust. Anthropic does not control which tools developers make available and cannot verify that they will work as intended or that they won’t change.

View all plugins

Google Drive

Search, read, and upload files instantly

By Google

Add Google Drive in Claude (opens in new tab)

Microsoft 365

Access SharePoint, OneDrive, Outlook, and Teams directly in Claude

By Anthropic

Add Microsoft 365 in Claude (opens in new tab)

Slack

Auto-connect

Send messages, create canvases, and fetch Slack data

By Slack

Add Slack in Claude (opens in new tab)

Notion

Auto-connect

Connect your Notion workspace to search, update, and power workflows across tools

By Notion

Add Notion in Claude (opens in new tab)

Atlassian

Auto-connect

Search, read and update Jira, Confluence, Bitbucket, Loom and other Atlassian apps with your existing Atlassian permissions.

By Atlassian

Add Atlassian in Claude (opens in new tab)

Linear

Auto-connect

Manage issues, projects & team workflows in Linear

By Linear (Linear Orbit, Inc.)

Add Linear in Claude (opens in new tab)