Branchline

See your repository's Git history live beside the chat: a branch graph with tags and HEAD, how each branch stands against main, and which merged branches can go. It updates by itself and never changes the repository without asking.

Add to Claude
(opens in new tab)

What’s included

register.tsxHook
View all plugins

Superpowers

Core skills library for Claude Code: TDD, debugging, collaboration patterns, and proven techniques

Add Superpowers in Claude (opens in new tab)

Supabase

Auto-connect

Manage databases, authentication, and storage

Add Supabase in Claude (opens in new tab)

Playwright

Browser automation and end-to-end testing MCP server by Microsoft. Enables Claude to interact with web pages, take screenshots, fill forms, click elements, and perform automated browser testing workflows.

Add Playwright in Claude (opens in new tab)

Cloudflare

Build websites and applications, and manage your Cloudflare account

Add Cloudflare in Claude (opens in new tab)

Atlassian

Auto-connect

Search, read and update Jira, Confluence, Bitbucket, Loom and other Atlassian apps with your existing Atlassian permissions.

Add Atlassian in Claude (opens in new tab)

Figma

Auto-connect

Generate diagrams and better code from Figma context

Add Figma in Claude (opens in new tab)