Brand Tone Skills - Automations.app

12 independent AI agent skills for brand tone strategy, voice and tone guides, messaging, on-brand copy, terminology, product microcopy, localization and consistency review.

Add to Claude
(opens in new tab)

What’s included

  • brand-voice-agent-handoffConvert an approved brand voice guide into concise, reusable AI writing context, templates and review instructions. Use when handing brand rules to ChatGPT, Claude or other AI agents without inventing…
  • brand-voice-auditAudit approved brand writing samples, identify recurring voice traits, language patterns and inconsistencies, and separate observed evidence from guesses. Use for voice discovery or assessing content…
  • brand-voice-channel-adaptationAdapt one approved message into consistent website, email, social, in-app and sales variants with channel-appropriate structure and tone. Use for coordinated campaigns or editorial rollout, not for au…
  • brand-voice-consistency-reviewReview a batch of copy against supplied approved voice rules, terminology and claims evidence. Identify brand drift, prioritize concrete revisions and keep a transparent audit rubric without inventing…
  • brand-voice-guide-builderCreate a practical brand voice and tone style guide from approved examples, audience needs, positioning and editorial rules. Use when a team or AI assistant needs a reusable on-brand writing standard.…
  • brand-voice-localizationAdapt supplied brand copy for another language or market while preserving the brand voice, factual meaning, terminology and cultural suitability. Use for translation review, localization and transcrea…
View all plugins

Google Drive

Search, read, and upload files instantly

Add Google Drive in Claude (opens in new tab)

Microsoft 365

Access SharePoint, OneDrive, Outlook, and Teams directly in Claude

Add Microsoft 365 in Claude (opens in new tab)

Slack

Auto-connect

Send messages, create canvases, and fetch Slack data

Add Slack in Claude (opens in new tab)

Notion

Auto-connect

Connect your Notion workspace to search, update, and power workflows across tools

Add Notion in Claude (opens in new tab)

Atlassian

Auto-connect

Search, read and update Jira, Confluence, Bitbucket, Loom and other Atlassian apps with your existing Atlassian permissions.

Add Atlassian in Claude (opens in new tab)

Figma

Auto-connect

Generate diagrams and better code from Figma context

Add Figma in Claude (opens in new tab)