Brand Voice

Discover your brand voice from existing documents and conversations, generate enforceable guidelines, and validate AI-generated content against your established tone and positioning.

Add to Claude
(opens in new tab)

Brand Voice transforms scattered brand materials into enforceable AI guardrails — automatically. It searches across Notion, Google Drive, Confluence, Gong, Slack, and meeting transcripts to distill your strongest brand signals into a single source of truth, then applies them to every piece of AI-generated content. The more your team creates with Claude, the more consistent your brand becomes.

Consistent AI-Generated Content Across Teams:
A marketing or sales team is using Claude to generate emails, proposals, and posts — but without shared guidelines, every person's output sounds different. Brand Voice gives everyone on the team the same guardrails so AI-generated content is consistent regardless of who's prompting.

New Hire Onboarding:
A new sales or marketing hire needs to start producing content immediately. Instead of shadowing senior teammates for weeks to absorb brand voice, they use Brand Voice to generate on-brand content from day one — Claude already knows how the company sounds.

Getting Brand Guidelines Out of People's Heads:
Brand knowledge lives with a few senior people and scattered documents, not somewhere Claude can use it. Brand Voice pulls it all together into guidelines Claude can actually act on — so institutional knowledge stops being a bottleneck.

What’s included

  • brand-voice-enforcementThis skill applies brand guidelines to content creation. It should be used when the user asks to "write an email", "draft a proposal", "create a pitch deck", "write a LinkedIn post", "draft a presenta…
  • discover-brandThis skill orchestrates autonomous discovery of brand materials across enterprise platforms (Notion, Confluence, Google Drive, Box, SharePoint, Figma, Gong, Granola, Slack). It should be used when the…
  • guideline-generationThis skill generates, creates, or builds brand voice guidelines from source materials. It should be used when the user asks to "generate brand guidelines", "create a style guide", "extract brand voice…

  • /discover-brandSearch connected platforms for brand materials and produce a discovery report
  • /enforce-voiceApply brand guidelines to content creation
  • /generate-guidelinesGenerate brand voice guidelines from documents, transcripts, discovery reports, or any combination

  • content-generationGenerates brand-aligned sales and marketing content by applying brand guidelines to specific content requests. Use this agent for long-form content, batch generation, or when multiple brand constraint…
  • conversation-analysisAnalyzes sales call transcripts to extract brand voice patterns, messaging effectiveness, and tone variations. Use this agent when processing multiple transcripts or performing deep pattern recognitio…
  • discover-brandAutonomously searches enterprise platforms to discover brand-related documents, transcripts, and design assets. Use when the user wants to build brand guidelines but doesn't know where materials are,…
  • document-analysisAnalyzes brand documents to extract voice attributes, messaging, terminology, and examples. Use this agent when processing multiple brand documents or performing cross-document pattern recognition. <e…
  • quality-assuranceValidates content and brand guidelines against brand standards. Use this agent to check compliance, consistency, completeness, and open question coverage before finalizing output. <example> Context: T…
View all plugins

Notion

Auto-connect

Connect your Notion workspace to search, update, and power workflows across tools

Add Notion in Claude (opens in new tab)

Zoom for Claude

Auto-connect

Search, recap, and act on your Zoom meetings

Add Zoom for Claude in Claude (opens in new tab)

Google Drive

Search, read, and upload files instantly

Add Google Drive in Claude (opens in new tab)

Microsoft 365

Access SharePoint, OneDrive, Outlook, and Teams directly in Claude

Add Microsoft 365 in Claude (opens in new tab)

Slack

Auto-connect

Send messages, create canvases, and fetch Slack data

Add Slack in Claude (opens in new tab)

Atlassian

Auto-connect

Search, read and update Jira, Confluence, Bitbucket, Loom and other Atlassian apps with your existing Atlassian permissions.

Add Atlassian in Claude (opens in new tab)