Brandfetch

Make everything Claude creates on-brand

Add to Claude
(opens in new tab)

Make everything Claude creates look and sound on-brand. Brandfetch pulls a brand's full identity, its logos, colors, fonts, and voice, into your conversation, so Claude can generate decks, emails, and assets grounded in how a company actually looks and talks. Backed by Brandfetch's index of 50M+ brands.

Tools

  • brand_search
  • build_logo_urls
  • enrich_transaction
  • get_asset_base64
  • get_brand
  • get_brand_context

Only use plugins from developers you trust. Anthropic does not control which tools developers make available and cannot verify that they will work as intended or that they won’t change.

View all plugins

Canva

Auto-connect

Search, create, autofill, and export Canva designs

By Canva

Add Canva in Claude (opens in new tab)

Figma

Auto-connect

Generate diagrams and better code from Figma context

By Figma

Add Figma in Claude (opens in new tab)

vidIQ

Research and create for YouTube, Instagram & TikTok

By vidIQ

Add vidIQ in Claude (opens in new tab)

Adobe

Design, combine, and edit with Adobe pro tools

By Adobe Inc.

Add Adobe in Claude (opens in new tab)

Miro

Access and create new content on Miro boards

By Miro

Add Miro in Claude (opens in new tab)

HyperFrames by HeyGen

Edit videos, build motion effects, hooks and captions with Claude.

By HeyGen Technologies

Add HyperFrames by HeyGen in Claude (opens in new tab)