Brave (AppleScript)

Control Brave Browser tabs, windows, and navigation

Add to Claude
(opens in new tab)

This extension allows Claude to interact with Brave Browser, enabling tab management, navigation, page content reading, and browser automation. It uses Brave's AppleScript API to control the browser programmatically.

This extension is not affiliated with or endorsed by Brave Software, Inc.

Tools

  • open_url
  • get_current_tab
  • list_tabs
  • close_tab
  • switch_to_tab
  • reload_tab
  • go_back
  • go_forward
  • execute_javascript
  • get_page_content

Only use plugins from developers you trust. Anthropic does not control which tools developers make available and cannot verify that they will work as intended or that they won’t change.

View all plugins

Google Drive

Search, read, and upload files instantly

By Google

Add Google Drive in Claude (opens in new tab)

Gmail

Draft replies, summarize threads, & search your inbox

By Google

Add Gmail in Claude (opens in new tab)

Google Calendar

Manage your schedule and coordinate meetings effortlessly

By Google

Add Google Calendar in Claude (opens in new tab)

Microsoft 365

Access SharePoint, OneDrive, Outlook, and Teams directly in Claude

By Anthropic

Add Microsoft 365 in Claude (opens in new tab)

Canva

Auto-connect

Search, create, autofill, and export Canva designs

By Canva

Add Canva in Claude (opens in new tab)

Slack

Auto-connect

Send messages, create canvases, and fetch Slack data

By Slack

Add Slack in Claude (opens in new tab)