Braze

Braze Marketers can use this connector to answer questions, analyze trends, and provide insights.

Add to Claude
(opens in new tab)

Provides access to Braze tools across 16 categories including campaigns, canvases, catalogs, events, KPIs, templates, media library, and more. Limited write support covers content blocks, email templates, and media library asset uploads.

Tools

  • create_content_block
  • create_email_template
  • create_media_library_asset
  • get_campaign_dataseries
  • get_campaign_details
  • get_campaign_list
  • get_canvas_data_series
  • get_canvas_data_summary
  • get_canvas_details
  • get_canvas_list
  • get_catalog_item
  • get_catalog_items
  • get_catalogs
  • get_content_block_info
  • get_content_blocks
  • get_custom_attributes
  • get_dau_data_series
  • get_email_template_info
  • get_email_templates
  • get_events
  • get_events_data_series
  • get_events_list
  • get_integration_job_sync_status
  • get_integration_list

Only use plugins from developers you trust. Anthropic does not control which tools developers make available and cannot verify that they will work as intended or that they won’t change.

View all plugins

Gmail

Draft replies, summarize threads, & search your inbox

By Google

Add Gmail in Claude (opens in new tab)

Microsoft 365

Access SharePoint, OneDrive, Outlook, and Teams directly in Claude

By Anthropic

Add Microsoft 365 in Claude (opens in new tab)

Canva

Auto-connect

Search, create, autofill, and export Canva designs

By Canva

Add Canva in Claude (opens in new tab)

Slack

Auto-connect

Send messages, create canvases, and fetch Slack data

By Slack

Add Slack in Claude (opens in new tab)

Figma

Auto-connect

Generate diagrams and better code from Figma context

By Figma

Add Figma in Claude (opens in new tab)

vidIQ

Research and create for YouTube, Instagram & TikTok

By vidIQ

Add vidIQ in Claude (opens in new tab)