Breezing

Crypto accounting for Xero, QuickBooks and Bexio Alternative: Categorize, reconcile and book crypto in your ledger

Add to Claude
(opens in new tab)

Breezing is crypto accounting software for accountants, finance teams and Web3 businesses. It imports transactions from more than 70 blockchains and exchanges, prices them in your base currency, computes cost basis and net gain or loss, and books journals to Xero, QuickBooks Online and Bexio.

The Breezing connector gives Claude the same Public API your team uses behind the dashboard. Claude can list companies, wallets, transactions, balances, contacts, rules, reports and tasks. It can categorize transactions by assigning accounts from your chart of accounts, create and apply rules for recurring patterns, group trades and internal transfers, lock closed periods, start balance and net gain or loss calculations, generate token and account reports, and trigger the sync to your accounting platform.

What it never does: the connector cannot move funds. Breezing reads blockchain and exchange data through public addresses and read-only exchange keys, and it has no ability to sign transactions or transfer assets. It also never deletes records. Destructive actions stay in the Breezing dashboard.

Every tool that changes data is flagged, so Claude asks you to confirm before it writes. Access uses a Breezing API key you create in your company settings, scoped to the companies you choose with read or write permission per company, and you can revoke it at any time.

Setup: sign in to Breezing, create an API key under Company settings, then add the Breezing connector in Claude and paste the key on the authorization page. Documentation: https://learn.breezing.io/mcp/introduction

Tools

  • active_issues_list
  • active_issues_refresh
  • assets_list
  • assets_update
  • balances_calculate
  • balances_get
  • bexio_accounts_refresh
  • bexio_sync
  • companies_list
  • company_get
  • company_update
  • contacts_create
  • contacts_get
  • contacts_list
  • contacts_update
  • ngl_calculate
  • qbo_accounts_create
  • qbo_accounts_refresh
  • qbo_classes_refresh
  • qbo_entities_refresh
  • qbo_sync
  • reports_create_account
  • reports_create_explorer_balances
  • reports_create_token

Only use plugins from developers you trust. Anthropic does not control which tools developers make available and cannot verify that they will work as intended or that they won’t change.

View all plugins

Atlassian

Auto-connect

Search, read and update Jira, Confluence, Bitbucket, Loom and other Atlassian apps with your existing Atlassian permissions.

By Atlassian

Add Atlassian in Claude (opens in new tab)

Linear

Auto-connect

Manage issues, projects & team workflows in Linear

By Linear (Linear Orbit, Inc.)

Add Linear in Claude (opens in new tab)

Wispr Flow

Auto-connect

Your meetings, notes, and tasks from Wispr Flow — now native context for Claude.

By Wispr Flow

Add Wispr Flow in Claude (opens in new tab)

Notion

Auto-connect

Connect your Notion workspace to search, update, and power workflows across tools

By Notion

Add Notion in Claude (opens in new tab)

Supabase

Auto-connect

Manage databases, authentication, and storage

By Supabase

Add Supabase in Claude (opens in new tab)

Vercel

Auto-connect

Analyze, debug, and manage projects and deployments

By Vercel

Add Vercel in Claude (opens in new tab)