Breezy HR MCP

Turn a conversation with Claude into actual work. Connect to Breezy to manage your hiring workflow, from job creation to reporting on hiring activity

Add to Claude
(opens in new tab)

The Breezy MCP server connects Claude directly to your Breezy Hire instance to view and interact with position and candidate data. The integration enables users to complete a wide range of tasks using natural language, from viewing candidate and position data to emailing candidates and analyzing hiring pipelines and workflows. This conversational approach streamlines and simplifies recruiting functions across your hiring team.

Tools

  • add_candidate
  • add_candidate_by_resume
  • add_candidate_document
  • add_candidate_scorecard
  • add_position
  • create_webhook_endpoint
  • delete_webhook_endpoint
  • get_candidate
  • get_candidate_assessments
  • get_candidate_background_checks
  • get_candidate_conversation
  • get_candidate_custom_attributes
  • get_candidate_custom_fields
  • get_candidate_documents
  • get_candidate_meta
  • get_candidate_questionnaires
  • get_candidate_resume
  • get_candidate_stream
  • get_company
  • get_company_questionnaire
  • get_company_template
  • get_pipeline
  • get_position
  • get_position_custom_attributes

Only use plugins from developers you trust. Anthropic does not control which tools developers make available and cannot verify that they will work as intended or that they won’t change.

View all plugins

Wispr Flow

Auto-connect

Your meetings, notes, and tasks from Wispr Flow — now native context for Claude.

By Wispr Flow

Add Wispr Flow in Claude (opens in new tab)

Notion

Auto-connect

Connect your Notion workspace to search, update, and power workflows across tools

By Notion

Add Notion in Claude (opens in new tab)

Atlassian

Auto-connect

Search, read and update Jira, Confluence, Bitbucket, Loom and other Atlassian apps with your existing Atlassian permissions.

By Atlassian

Add Atlassian in Claude (opens in new tab)

HubSpot

Auto-connect

CRM context for every answer, insight, and action

By HubSpot

Add HubSpot in Claude (opens in new tab)

Linear

Auto-connect

Manage issues, projects & team workflows in Linear

By Linear (Linear Orbit, Inc.)

Add Linear in Claude (opens in new tab)

Granola

Auto-connect

The AI notepad for meetings, now in Claude. Ask about your notes, transcripts and meeting context.

By Granola

Add Granola in Claude (opens in new tab)