Brek - Hotel Wholesale Booking

Search and compare hotels with public and private wholesale rates.

Add to Claude
(opens in new tab)

Search hotels, compare public and private wholesale rates, and book on Brek with transparent markups. Brek also helps travelers inspect property details, compare room offers, and review breakfast, refundability, and cancellation terms. Exact private prices, sign-in, payment, and booking are completed securely on brek.com.

Tools

  • get_accommodation_details
  • get_accommodation_offers
  • search_accommodations

Only use plugins from developers you trust. Anthropic does not control which tools developers make available and cannot verify that they will work as intended or that they won’t change.

View all plugins

Shopify

Build, manage, and analyze your Shopify store

Add Shopify in Claude (opens in new tab)

SlickTrip

Search flights, hotels and seats, then get alerted the moment a price drops.

Add SlickTrip in Claude (opens in new tab)

Yelp

Discover and connect with local services, restaurants, and nearby businesses

Add Yelp in Claude (opens in new tab)

AccuWeather®

Hyper-local forecasts & alerts

Add AccuWeather® in Claude (opens in new tab)

eDreams

Find flights and hotels

Add eDreams in Claude (opens in new tab)

Mapbox

Location infrastructure for AI. Build maps, dashboards, and apps with live location data.

Add Mapbox in Claude (opens in new tab)