Brevo

Analyze campaigns, know your audience and create drafts

Add to Claude
(opens in new tab)

Connect Brevo to Claude to analyze email campaign performance and A/B test results, look up contacts, and explore audience segments in plain language, all without leaving your conversation. Claude can also generate HTML email templates, draft email campaigns, and draft SMS campaigns, saved directly to your Brevo account for you to review before sending. Claude will never send or schedule email campaigns, and will never delete anything on your behalf. Available on all Brevo plans.

Tools

  • accounts_get_account
  • senders_get_senders
  • contacts_get_contacts
  • attributes_get_attributes
  • lists_get_lists
  • lists_get_list
  • contact_import_export_get_contacts_from_list
  • segments_get_segments
  • contacts_get_contact_info
  • contacts_get_contact_stats
  • email_campaign_management_get_email_campaigns
  • email_campaign_management_create_email_campaign
  • email_campaign_management_get_email_campaign
  • campaign_analytics_get_ab_test_campaign_result
  • sms_campaigns_get_sms_campaigns
  • sms_campaigns_create_sms_campaign
  • sms_campaigns_get_sms_campaign
  • templates_get_smtp_templates
  • templates_create_smtp_template
  • templates_get_smtp_template
  • templates_send_test_template

Only use plugins from developers you trust. Anthropic does not control which tools developers make available and cannot verify that they will work as intended or that they won’t change.

View all plugins

Gmail

Draft replies, summarize threads, & search your inbox

By Google

Add Gmail in Claude (opens in new tab)

Microsoft 365

Access SharePoint, OneDrive, Outlook, and Teams directly in Claude

By Anthropic

Add Microsoft 365 in Claude (opens in new tab)

Slack

Auto-connect

Send messages, create canvases, and fetch Slack data

By Slack

Add Slack in Claude (opens in new tab)

Shopify

Build, manage, and analyze your Shopify store

By Shopify

Add Shopify in Claude (opens in new tab)

HubSpot

Auto-connect

CRM context for every answer, insight, and action

By HubSpot

Add HubSpot in Claude (opens in new tab)

Schedule posts, analyze, and manage social media with AI

By Metricool

Add Metricool Social Media Management in Claude (opens in new tab)