Brevo Skills – Automations.app

12 Brevo skills for contact consent, segments, email campaigns, automation, double opt-in, transactional email, testing, reporting, and deliverability.

Add to Claude
(opens in new tab)

What’s included

  • brevo-ab-testingDesign Brevo email campaign A/B tests, choose appropriate success measures and avoid declaring winners from noisy data.
  • brevo-account-auditAudit Brevo settings and aggregate reports to prioritize consent, sender authentication, campaign, automation and transactional email fixes.
  • brevo-api-and-webhook-planningPlan Brevo reporting access or review webhook data handling using approved account scopes, minimal fields and synthetic fixtures.
  • brevo-automation-workflowsPlan Brevo automations with verified triggers, delays, splits, re-entry, exit rules and suitable messaging channel.
  • brevo-campaign-draftsDraft a Brevo email campaign or newsletter with audience criteria, subject, preview text, merge fallbacks and a pre-send review.
  • brevo-contacts-and-consentPrepare a Brevo contact import or migration, preserve channel consent and blocklists, and validate attribute mappings.
View all plugins

Small Business

Pre-built small business workflows to help you run and grow your business. Supports a majority of the tools you already use. You approve every step that touches money or customers. Install and then ask Claude to help you get onboarded.

Add Small Business in Claude (opens in new tab)

Gmail

Draft replies, summarize threads, & search your inbox

Add Gmail in Claude (opens in new tab)

Microsoft 365

Access SharePoint, OneDrive, Outlook, and Teams directly in Claude

Add Microsoft 365 in Claude (opens in new tab)

Slack

Auto-connect

Send messages, create canvases, and fetch Slack data

Add Slack in Claude (opens in new tab)

Shopify

Build, manage, and analyze your Shopify store

Add Shopify in Claude (opens in new tab)

HubSpot

Auto-connect

CRM context for every answer, insight, and action

Add HubSpot in Claude (opens in new tab)