Brex

Intelligent finance automation

Add to Claude
(opens in new tab)

Connect Brex to Claude for automating your company's finances. Finance monitors compliance and runs powerful queries. Employees get personalized memo guidance, policy answers, and status updates. Permission-based access ensures admin oversight while streamlining management.

Tools

  • get_card_by_id
  • get_expense_policy
  • get_reimbursement_payout_date
  • get_user_by_id
  • get_user_myself
  • list_my_cards
  • list_my_expenses
  • list_my_limits
  • list_users
  • list_users_by_name_or_email

Only use plugins from developers you trust. Anthropic does not control which tools developers make available and cannot verify that they will work as intended or that they won’t change.

View all plugins

Stripe

Payment processing and financial infrastructure tools

Add Stripe in Claude (opens in new tab)

Retiring January 2027. Send QuickBooks invoices, estimates, payment links; get reports, bills, customers, leads, payroll, benchmarks and loans. Move to Intuit QuickBooks to keep working in Claude.

Add [Retiring] Intuit QuickBooks in Claude (opens in new tab)

Small Business

Pre-built small business workflows to help you run and grow your business. Supports a majority of the tools you already use. You approve every step that touches money or customers. Install and then ask Claude to help you get onboarded.

Add Small Business in Claude (opens in new tab)

Xero

Access your Xero financials from any conversation

Add Xero in Claude (opens in new tab)

NetSuite

Connect Claude to NetSuite data for analysis & insights

Add NetSuite in Claude (opens in new tab)

freee

freeeの各種プロダクトへのデータ下書作成、自動登録、登録済みデータの分析 / Draft, register, and analyze data across freee products

Add freee in Claude (opens in new tab)