Bria AI
Anthropic verified- Plugin sourceView source
Other plugins
Frontend Design
Anthropic verifiedFrontend design skill for UI/UX implementation
Superpowers
Anthropic verifiedCore skills library for Claude Code: TDD, debugging, collaboration patterns, and proven techniques
Code Review
Anthropic verifiedAutomated code review for pull requests using multiple specialized agents with confidence-based scoring
Context7
Anthropic verifiedUpstash Context7 MCP server for up-to-date documentation lookup. Connects to Context7's hosted remote MCP server (https://mcp.context7.com/mcp) — no local Node.js or npx required — to pull version-specific documentation and code examples directly from source repositories into your LLM context. Authenticate with Context7 when prompted.
Code Simplifier
Anthropic verifiedAgent that simplifies and refines code for clarity, consistency, and maintainability while preserving functionality
Playwright
Anthropic verifiedBrowser automation and end-to-end testing MCP server by Microsoft. Enables Claude to interact with web pages, take screenshots, fill forms, click elements, and perform automated browser testing workflows.