Brightcove

Manage Brightcove videos, players, live streams, analytics and more from Claude.

Add to Claude
(opens in new tab)

Brightcove is a leading video platform for hosting, managing, and delivering video. The Brightcove MCP server connects Claude to your Brightcove account so you can work with your video content in plain language.

With it you can:

- Search, create, and update videos, playlists, folders, labels, and custom fields

- Start and monitor ingests, and manage captions, audio tracks, and metadata

- Create and configure players and embeds

- Create and manage live jobs and schedules

- Query video and account analytics

- Manage playback authorization, playback rights, and delivery rules

- Work with Gallery, Interactivity, Audience, and Social

- Manage Cloud Playout channels and SSAI ad configurations

The server exposes roughly 460 tools across the Brightcove platform. Read-only tools run immediately; tools that change or delete data are marked as destructive, so your assistant asks for confirmation before it runs them.

You need an MCP client that supports remote servers with OAuth, and a Brightcove account with the MCP server enabled. Sign-in uses OAuth 2.0, and every action runs under your account's permissions.

Tools

  • accounts_list_user_accounts
  • ad_insights_get_ad_consumption_over_time
  • ad_insights_get_ad_placement_rate
  • ad_insights_get_attention_index
  • ad_insights_get_completion_breakdown_by_dimension
  • ad_insights_get_completion_rates_by_dimension
  • ad_insights_get_content_engagement_values
  • ad_insights_get_impact_by_dimension
  • ad_insights_get_impact_chart
  • ad_insights_get_key_metrics
  • ad_insights_get_usage_trends_over_time
  • ad_insights_list_milestones
  • analytics_count_threshold
  • analytics_get_account_ccu
  • analytics_get_available_date_range
  • analytics_get_client_ad_mode_events
  • analytics_get_live_events
  • analytics_get_live_timeseries
  • analytics_get_realtime_viewers
  • analytics_get_server_side_ads_served
  • analytics_get_ssai_ad_requests
  • analytics_get_ssai_impressions
  • analytics_get_ssai_session_summary
  • analytics_get_summary

Only use plugins from developers you trust. Anthropic does not control which tools developers make available and cannot verify that they will work as intended or that they won’t change.

View all plugins

vidIQ

Research and create for YouTube, Instagram & TikTok

By vidIQ

Add vidIQ in Claude (opens in new tab)

Picsart Media Studio

Turn your clips and photos into finished videos

By PicsArt, Inc.

Add Picsart Media Studio in Claude (opens in new tab)

Zillow

Search homes, rentals, neighborhoods, and affordability

By Zillow Inc.

Add Zillow in Claude (opens in new tab)

Motion

Browse existing Motion chats, messages, job status, and saved exports.

By Mosaic

Add Motion in Claude (opens in new tab)

Eddie AI

Turn hours of footage into a story you can share. Multicam? Synced. Separate audio? Handled. A-roll and B-roll? Logged. Everything else? Eddie's got your back.

By Press Play Labs, Inc.

Add Eddie AI in Claude (opens in new tab)

Taplio

Run your LinkedIn by talking to Claude. Schedule content, pull inspiration from 5M+ viral posts, and get your analytics as plain answers.

By Taplio

Add Taplio in Claude (opens in new tab)