Bright Data

Web scraping, Google search, data extraction & MCP via Bright Data. Bot detection, CAPTCHA bypass, 40+ sites, 7 skills

Integrates Bright Data's web infrastructure into Claude Code, giving your agent the ability to scrape any webpage as clean markdown (bypassing bot detection, CAPTCHAs, and JavaScript rendering), search Google with structured JSON results, and extract structured data from 40+ major websites including Amazon, LinkedIn, Instagram, TikTok, YouTube, Facebook, Reddit, and more. The plugin provides 9 skills spanning web scraping, search, structured data feeds, a guided scraper builder, and access to 60+ MCP tools for advanced browser automation and data collection.

The scraper builder skill walks you through a 6-phase workflow for creating production-ready scrapers — from requirements gathering and site reconnaissance to selector extraction, pagination handling, and final assembly. Background skills provide best-practice references for Bright Data's Web Unlocker, SERP API, Web Scraper API, Browser API, and Python SDK, ensuring your agent writes correct, efficient integration code.

How to use — try prompts like: "Scrape https://example.com as markdown" to fetch any webpage as clean text, "Search Google for 'best hiking trails in Colorado'" to get structured search results, "Get the product details from this Amazon URL" or "Extract the Instagram profile data for @natgeo" to pull structured data from supported platforms. Use "Build me a scraper for product listings on this site" to launch the guided scraper builder, or "Use Bright Data MCP to search and scrape results about renewable energy" to orchestrate the full suite of 60+ MCP tools for complex data collection workflows.

Other plugins

Frontend Design

Frontend design skill for UI/UX implementation

Superpowers

Core skills library for Claude Code: TDD, debugging, collaboration patterns, and proven techniques

Code Review

Automated code review for pull requests using multiple specialized agents with confidence-based scoring

Context7

Upstash Context7 MCP server for up-to-date documentation lookup. Connects to Context7's hosted remote MCP server (https://mcp.context7.com/mcp) — no local Node.js or npx required — to pull version-specific documentation and code examples directly from source repositories into your LLM context. Authenticate with Context7 when prompted.

Code Simplifier

Agent that simplifies and refines code for clarity, consistency, and maintainability while preserving functionality

Playwright

Browser automation and end-to-end testing MCP server by Microsoft. Enables Claude to interact with web pages, take screenshots, fill forms, click elements, and perform automated browser testing workflows.