Brightdeck

Create presentations and slides, compatible with PowerPoint

Add to Claude
(opens in new tab)

Use A.I. Slides by Brightdeck to create PowerPoint presentations right inside Claude. Describe the deck you need and Brightdeck generates a beautifully designed presentation with tables, charts, and illustrations that exports to native PowerPoint (.pptx) and is fully compatible with PowerPoint, Google Slides, and Keynote.

Brightdeck can also add slides to a deck you already have or edit your existing decks. New slides match your existing fonts, colors, and layouts, so the rest of the presentation stays exactly as your team built it.

Available features include:

- Generate a full presentation from a topic, outline, or prompt

- Turn documents, reports, and rough notes into a slide deck

- Add new slides to an existing PowerPoint without breaking its design

- Speaker notes on every slide

- Refine slide content in a chat-based conversation

- Export and download as PowerPoint (.pptx) or PDF — fully editable shapes and text, not flat images

Tools

  • deck_answer_questions
  • deck_approve_plan
  • deck_create_blank_presentation
  • deck_create_presentation
  • deck_create_presentation_v2
  • deck_export_pdf_url
  • deck_export_pptx_url
  • deck_get_presentation
  • deck_get_share_link
  • deck_get_task_status
  • deck_list_permissions
  • deck_list_presentations
  • deck_revoke_permission
  • deck_share_presentation
  • deck_update_presentation

Only use plugins from developers you trust. Anthropic does not control which tools developers make available and cannot verify that they will work as intended or that they won’t change.

View all plugins

Adobe

Design, combine, and edit with Adobe pro tools

By Adobe Inc.

Add Adobe in Claude (opens in new tab)

Miro

Access and create new content on Miro boards

By Miro

Add Miro in Claude (opens in new tab)

Google Drive

Search, read, and upload files instantly

By Google

Add Google Drive in Claude (opens in new tab)

Microsoft 365

Access SharePoint, OneDrive, Outlook, and Teams directly in Claude

By Anthropic

Add Microsoft 365 in Claude (opens in new tab)

Canva

Auto-connect

Search, create, autofill, and export Canva designs

By Canva

Add Canva in Claude (opens in new tab)

Slack

Auto-connect

Send messages, create canvases, and fetch Slack data

By Slack

Add Slack in Claude (opens in new tab)