Brightflag

Connect to Brightflag to interact with matter, vendor and spend data within Claude.

Add to Claude
(opens in new tab)

Brightflag is the intuitive, AI-powered Enterprise Legal Management platform that empowers corporate legal teams and outside counsel to unlock business growth. Connect to Brightflag to interact with matter, vendor and spend data within Claude.

Tools

  • get_invoice
  • get_invoice_review
  • get_invoice_workflow
  • get_matter_spend_and_budget
  • get_spend_configuration
  • get_spend_overview
  • list_departments
  • list_entities
  • list_geos
  • list_matter_categories
  • list_users
  • list_vendors
  • resolve_filter_name
  • search_cost_center_budgets
  • search_invoices
  • search_matter_attributes
  • search_matters
  • search_timekeeper_rates

Only use plugins from developers you trust. Anthropic does not control which tools developers make available and cannot verify that they will work as intended or that they won’t change.

View all plugins

IP Legal

Runs first-pass trademark clearance and freedom-to-operate triage, screens invention disclosures for initial patentability, drafts and triages cease-and-desist letters and DMCA takedowns (send and respond), checks open source compliance, reviews IP clauses, and tracks registrations and renewal deadlines.

Add IP Legal in Claude (opens in new tab)

Litigation Legal

Manages the litigation portfolio — matters, deadlines, holds, demands, outside counsel — and does the work: claim charts (patent and civil), chronologies, depo prep, privilege logs, brief drafting. Adapts to how you work litigation: in-house, firm, or solo.

Add Litigation Legal in Claude (opens in new tab)

Employment Legal

Reviews hires and terminations for jurisdiction-specific risk flags, classifies workers against the controlling state test, tracks leave deadlines before they're missed, runs internal investigations, and drafts policies with state supplements where the law differs.

Add Employment Legal in Claude (opens in new tab)

CoCounsel Legal

CoCounsel Legal delivers comprehensive Westlaw Deep Research reports with inline, linked citations to Westlaw and Practical Law sources.

Add CoCounsel Legal in Claude (opens in new tab)

SuperLawyer

Answer Korean law questions, analyze case documents, and browse your cases

Add SuperLawyer in Claude (opens in new tab)

Regulatory Legal

Watches regulatory feeds, diffs new rules against your policy library, tracks comment deadlines and open gaps, and writes the digest your team reads Monday morning.

Add Regulatory Legal in Claude (opens in new tab)