BrightHire

Search, summarize and analyze hiring data

Add to Claude
(opens in new tab)

Retrieve and analyze hiring data, including scheduled interview context and prep materials, AI-generated notes and post-interview summaries, interviewer scorecards and candidate assessments from your ATS (e.g., Greenhouse), structured interview guides with questions and competencies, and job descriptions for open positions.

Tools

  • search
  • get_scheduled_interviews
  • get_interview_context
  • get_interview_summary
  • get_call_ai_notes
  • get_transcripts
  • get_candidate_summary
  • get_scorecards
  • get_job_description
  • get_interview_guide
  • get_coaching_report

Only use plugins from developers you trust. Anthropic does not control which tools developers make available and cannot verify that they will work as intended or that they won’t change.

View all plugins

Wispr Flow

Auto-connect

Your meetings, notes, and tasks from Wispr Flow — now native context for Claude.

By Wispr Flow

Add Wispr Flow in Claude (opens in new tab)

Google Calendar

Manage your schedule and coordinate meetings effortlessly

By Google

Add Google Calendar in Claude (opens in new tab)

Microsoft 365

Access SharePoint, OneDrive, Outlook, and Teams directly in Claude

By Anthropic

Add Microsoft 365 in Claude (opens in new tab)

Notion

Auto-connect

Connect your Notion workspace to search, update, and power workflows across tools

By Notion

Add Notion in Claude (opens in new tab)

Granola

Auto-connect

The AI notepad for meetings, now in Claude. Ask about your notes, transcripts and meeting context.

By Granola

Add Granola in Claude (opens in new tab)

Zoom for Claude

Auto-connect

Search, recap, and act on your Zoom meetings

By Zoom

Add Zoom for Claude in Claude (opens in new tab)