Brisk Teaching

Turn your ideas into interactive student activities, standards-aligned materials, and teaching resources

Add to Claude
(opens in new tab)

The Brisk Teaching connector brings your classroom toolkit into Claude. Create interactive student activities, quizzes, standards-aligned lessons, and more right in the tools you already use. Just describe what you need, and Brisk builds it in your account with easy-to-share links, so you can turn your ideas into classroom-ready materials in seconds. Edit, refine, and bring them to your students whenever you're ready.

Tools

  • create_teaching_resource
  • create_boost_activity
  • generate_next_ideas
  • create_batch_feedback_assignment
  • list_standards
  • get_boost_activity
  • get_teacher_context
  • finalize_boost_activity
  • get_teaching_resource

Only use plugins from developers you trust. Anthropic does not control which tools developers make available and cannot verify that they will work as intended or that they won’t change.

View all plugins

Diffit

Quality, classroom-ready resources for anything

By Diffit

Add Diffit in Claude (opens in new tab)

MagicSchool AI

Save teaching materials directly to your MagicSchool Resource Library

By MagicSchool

Add MagicSchool AI in Claude (opens in new tab)

Jotform

Create forms, surveys, quizzes & analyze submissions

By Jotform

Add Jotform in Claude (opens in new tab)

OpenAlex

Search 250M+ research papers, citations and authors

By OurResearch

Add OpenAlex in Claude (opens in new tab)

Claude Academy

Search, read, and work through Claude Academy courses and tutorials

By Anthropic

Add Claude Academy in Claude (opens in new tab)

Kahoot!

Create kahoots instantly

By Kahoot! ASA

Add Kahoot! in Claude (opens in new tab)