Broken Link Checker

Find the broken links and missing images of your website, or of one page, and get a short list of repairs. Claude groups the dead links by cause and tells you for each where it is, what is wrong and what to do.

Add to Claude
(opens in new tab)

What’s included

  • Pagespool for Broken LinksConnects to api.pagespool.com

  • broken-link-checkerUse before checking a website or a page for broken links, dead links, 404 errors or missing images, for example after a move or a relaunch, or when a visitor or a search tool reported dead links. Says…
View all plugins

Supabase

Auto-connect

Manage databases, authentication, and storage

Add Supabase in Claude (opens in new tab)

Vercel

Auto-connect

Analyze, debug, and manage projects and deployments

Add Vercel in Claude (opens in new tab)

Playwright

Browser automation and end-to-end testing MCP server by Microsoft. Enables Claude to interact with web pages, take screenshots, fill forms, click elements, and perform automated browser testing workflows.

Add Playwright in Claude (opens in new tab)

Datadog

Auto-connect

Debug and resolve issues using Datadog telemetry

Add Datadog in Claude (opens in new tab)

Netlify

Create, deploy, manage, and secure websites on Netlify.

Add Netlify in Claude (opens in new tab)

Sentry

Search, query, and debug errors intelligently

Add Sentry in Claude (opens in new tab)