Bronto

Query your Observability data in plain language, then turn what you find into monitors, saved searches, and Investigation Reports.

Add to Claude
(opens in new tab)

Bronto is an observability data platform built for petabyte scale: sub-second search across 12 months of always-hot retention, no rehydration, no waiting on archives.

This connector gives Claude direct access to your live telemetry. Ask what's happening in production and Claude works the way an engineer would: find the relevant datasets, inspect their schemas and field values, build precise filters, then search raw events or aggregate them into trends and percentiles. You describe what you're looking for instead of needing the query language up front.

Investigations don't have to end when you find the answer. Claude can turn the query that exposed a problem into a monitor so it's caught automatically next time, save the useful views for your team as timeseries, top-lists, tables or geomaps, and attach an investigation playbook that runs when the monitor fires — so on-call starts from a diagnosis rather than a blank page. Monitors are always created muted, so nothing pages anyone until you've reviewed it in Bronto.

You can also ask about coverage itself: which datasets are ingesting but unmonitored, which are heavily ingested but never searched, which have gone stale, and where errors are concentrated.

What Claude can do:

Discover datasets, inspect schemas, and search raw telemetry events over any time range

Aggregate with counts, sums, averages, percentiles, grouping, and time bucketing

Create, find, and re-run saved searches with tags and custom visualizations

Create threshold and no-data monitors, muted for review, with optional AI investigation prompts

Health-check existing monitors to spot ones that have silently stopped working

Audit per-dataset monitoring, search, and ingestion coverage, and pull org-wide error summaries at no search cost

Authentication uses your existing Bronto login — OAuth, SSO, or Google Social — and admins control which login methods are permitted for MCP access. Connect the endpoint for your data region, EU or US.

Tools

  • create_monitor
  • create_saved_search
  • get_all_datasets_keys
  • get_coverage
  • get_datasets
  • get_datasets_by_name
  • get_error_summary
  • get_key_values
  • get_keys
  • get_saved_searches
  • get_usage
  • run_saved_search
  • search_logs
  • search_monitors
  • timeseries
  • validate_monitors

Only use plugins from developers you trust. Anthropic does not control which tools developers make available and cannot verify that they will work as intended or that they won’t change.

View all plugins

Supabase

Auto-connect

Manage databases, authentication, and storage

By Supabase

Add Supabase in Claude (opens in new tab)

Vercel

Auto-connect

Analyze, debug, and manage projects and deployments

By Vercel

Add Vercel in Claude (opens in new tab)

Datadog

Auto-connect

Debug and resolve issues using Datadog telemetry

By Datadog

Add Datadog in Claude (opens in new tab)

Sentry

Search, query, and debug errors intelligently

By Sentry.io

Add Sentry in Claude (opens in new tab)

Atlassian

Auto-connect

Search, read and update Jira, Confluence, Bitbucket, Loom and other Atlassian apps with your existing Atlassian permissions.

By Atlassian

Add Atlassian in Claude (opens in new tab)

Linear

Auto-connect

Manage issues, projects & team workflows in Linear

By Linear (Linear Orbit, Inc.)

Add Linear in Claude (opens in new tab)