Browser Use

Give Claude a real browser — your Chrome or a Browser Use Cloud browser. Use it whenever a task involves a website or web app: browsing, scraping and data extraction, filling forms, testing sites, taking screenshots, automating web workflows.

  • Install in
  • Plugin source View source
  • Installs 930

Give Claude a real browser — your Chrome or a Browser Use Cloud browser. Use it whenever a task involves a website or web app: browsing, scraping and data extraction, filling forms, testing sites, taking screenshots, automating web workflows.

Other plugins

Frontend Design

Frontend design skill for UI/UX implementation

Superpowers

Core skills library for Claude Code: TDD, debugging, collaboration patterns, and proven techniques

Code Review

Automated code review for pull requests using multiple specialized agents with confidence-based scoring

Context7

Upstash Context7 MCP server for up-to-date documentation lookup. Connects to Context7's hosted remote MCP server (https://mcp.context7.com/mcp) — no local Node.js or npx required — to pull version-specific documentation and code examples directly from source repositories into your LLM context. Authenticate with Context7 when prompted.

Code Simplifier

Agent that simplifies and refines code for clarity, consistency, and maintainability while preserving functionality

Playwright

Browser automation and end-to-end testing MCP server by Microsoft. Enables Claude to interact with web pages, take screenshots, fill forms, click elements, and perform automated browser testing workflows.