Bruno

Discover, inspect, edit, and run your Bruno API collections from Claude. Requests, folders, and environments stay as plain files on your machine.

Add to Claude
(opens in new tab)

What’s included

BrunoRuns on your computerConnector
View all plugins

Atlassian

Auto-connect

Search, read and update Jira, Confluence, Bitbucket, Loom and other Atlassian apps with your existing Atlassian permissions.

Add Atlassian in Claude (opens in new tab)

Linear

Auto-connect

Manage issues, projects & team workflows in Linear

Add Linear in Claude (opens in new tab)

Small Business

Pre-built small business workflows to help you run and grow your business. Supports a majority of the tools you already use. You approve every step that touches money or customers. Install and then ask Claude to help you get onboarded.

Add Small Business in Claude (opens in new tab)

Google Drive

Search, read, and upload files instantly

Add Google Drive in Claude (opens in new tab)

Microsoft 365

Access SharePoint, OneDrive, Outlook, and Teams directly in Claude

Add Microsoft 365 in Claude (opens in new tab)

Slack

Auto-connect

Send messages, create canvases, and fetch Slack data

Add Slack in Claude (opens in new tab)