Bubble Letter Generator

Turn a name, a list of names, a few words or the alphabet into bubble letters: a colored sign, graffiti style, a page to color in for each name, or letters to cut out for a wall. As a PDF to print, a picture of a single sign and an SVG for cutting machines.

Add to Claude
(opens in new tab)

What’s included

  • Pagespool for FontForgeConnects to api.pagespool.com

  • bubble-letter-generatorUse when someone wants a name, a list of names, a few words or the alphabet in bubble letters, balloon letters, puffy letters or graffiti letters, for a door sign, name tags, coat hooks, place cards,…
View all plugins

Adobe

Design, combine, and edit with Adobe pro tools

Add Adobe in Claude (opens in new tab)

Small Business

Pre-built small business workflows to help you run and grow your business. Supports a majority of the tools you already use. You approve every step that touches money or customers. Install and then ask Claude to help you get onboarded.

Add Small Business in Claude (opens in new tab)

Miro

Access and create new content on Miro boards

Add Miro in Claude (opens in new tab)

Google Drive

Search, read, and upload files instantly

Add Google Drive in Claude (opens in new tab)

Microsoft 365

Access SharePoint, OneDrive, Outlook, and Teams directly in Claude

Add Microsoft 365 in Claude (opens in new tab)

Canva

Auto-connect

Search, create, autofill, and export Canva designs

Add Canva in Claude (opens in new tab)