Bubble

Build web and native mobile apps from Claude, with the database, user accounts, and hosting included. You can see and change every part of them visually.

Add to Claude
(opens in new tab)

Build web and native mobile apps on Bubble from Claude. With the Bubble MCP (beta), Claude can create a new app in your Bubble account or connect to one you already have, then build the screens and logic you describe. It shares preview links so you can watch the app take shape.

Your app runs on Bubble, so there's no separate database, login system, or host to set up. User accounts, privacy rules that control who sees what, hosting, and security come included. Your web app and your iOS and Android apps share one backend. When you're ready to launch, you deploy from the Bubble editor in one click and publish to the App Store and Google Play Store from there too.

Bubble is a fully visual app builder, so everything Claude builds stays visible and editable in the editor. You can read your app's logic as plain-language steps, fix what's off yourself, and keep changing the app long after the chat ends. No code required.

You can also ask Claude to:

- Connect your app to other services, like Stripe or your own API

- Match a design from a Figma file or a screenshot

- Look up records in your app's development or live database

- Clear out workflows and fields you no longer use

- Import an app you started in Claude Code and keep building on it visually

Founders and teams build SaaS products, marketplaces, client portals, and internal tools on Bubble, and more than 6 million builders use it. Building through Claude doesn't use Bubble AI credits, though your Claude plan's usage limits may apply. Getting started is free.

Tools

  • acknowledge_undo_recovery
  • apply_changes
  • assign_style
  • bulk_create_things
  • change_workflow_item_type
  • check_app_issues
  • check_app_name
  • check_node_issues
  • create_action
  • create_api_call
  • create_api_collection
  • create_app
  • create_branch
  • create_color_token
  • create_conditional
  • create_custom_state
  • create_data_type
  • create_element
  • create_event
  • create_field
  • create_font_token
  • create_global_expression
  • create_mobile_view
  • create_option

Only use plugins from developers you trust. Anthropic does not control which tools developers make available and cannot verify that they will work as intended or that they won’t change.

View all plugins

Canva

Auto-connect

Search, create, autofill, and export Canva designs

By Canva

Add Canva in Claude (opens in new tab)

Atlassian

Auto-connect

Search, read and update Jira, Confluence, Bitbucket, Loom and other Atlassian apps with your existing Atlassian permissions.

By Atlassian

Add Atlassian in Claude (opens in new tab)

Figma

Auto-connect

Generate diagrams and better code from Figma context

By Figma

Add Figma in Claude (opens in new tab)

Linear

Auto-connect

Manage issues, projects & team workflows in Linear

By Linear (Linear Orbit, Inc.)

Add Linear in Claude (opens in new tab)

Adobe

Design, combine, and edit with Adobe pro tools

By Adobe Inc.

Add Adobe in Claude (opens in new tab)

Wispr Flow

Auto-connect

Your meetings, notes, and tasks from Wispr Flow — now native context for Claude.

By Wispr Flow

Add Wispr Flow in Claude (opens in new tab)