Buffer

Plan, schedule and analyze your social media posts

Add to Claude
(opens in new tab)

Buffer is the social media tool for planning, scheduling and analyzing your posts. Connect once, and Claude can work across every channel in your Buffer account.

Ask Claude to:

* Turn notes, docs, blog posts and meeting transcripts into posts for each channel

* Check what’s performing: reactions, comments and reach across channels and date ranges, or post by post

* Schedule posts to your queue, set a specific time, or publish right away

* Save ideas to your Ideas board and turn them into posts when you’re ready

* Keep content organized with reusable templates and tags

Works with all major social media networks: Instagram, Facebook, LinkedIn, X, TikTok, YouTube, Pinterest, Threads, Bluesky, Mastodon, Google Business Profile, and Substack.

Want to review before anything goes out? Ask Claude to save posts as drafts, and nothing publishes until you approve it in Buffer. Otherwise, scheduled posts publish automatically.

Built for small businesses, creators and marketing teams who want to post to social consistently and get better insights into their content.

Tools

  • create_idea
  • create_post
  • delete_post
  • edit_post
  • get_account
  • get_aggregated_post_metrics
  • get_channel
  • get_post
  • list_channels
  • list_idea_groups
  • list_ideas
  • list_posts
  • get_post_template
  • list_post_templates
  • create_post_template
  • update_post_template
  • delete_post_template
  • get_tag
  • list_tags
  • create_tag
  • update_tag
  • delete_tag

Only use plugins from developers you trust. Anthropic does not control which tools developers make available and cannot verify that they will work as intended or that they won’t change.

View all plugins

Schedule posts, analyze, and manage social media with AI

By Metricool

Add Metricool Social Media Management in Claude (opens in new tab)

Opus Growth

Manage Google Ads, Meta Ads, Microsoft Advertising, TikTok Ads, LinkedIn Ads, ChatGPT Ads, Apple Ads, Snapchat Ads and Reddit Ads by chatting with AI

By Opus Growth

Add Opus Growth in Claude (opens in new tab)

Granola

The AI notepad for meetings, now in Claude. Ask about your notes, transcripts and meeting context.

By Granola

Add Granola in Claude (opens in new tab)

Fireflies

Search, summarize and act on your Fireflies meetings, and send Fred, the Fireflies AI assistant, to work across every call.

By Fireflies AI Corp

Add Fireflies in Claude (opens in new tab)

Ahrefs

SEO & AI search analytics

By Ahrefs Pte. Ltd.

Add Ahrefs in Claude (opens in new tab)

Google Drive

Search, read, and upload files instantly

By Google

Add Google Drive in Claude (opens in new tab)