Build with WordPress

Craft production-grade WordPress sites and applications. Everything from themes and plugins to commerce and deployment.

Build WordPress themes, plugins, custom blocks, and online stores with Claude. It writes clean, well-structured code, whether you're scaffolding a block plugin, making changes to a theme, adding commerce to a site, or starting a brand new project.

The plugin includes a guided site builder that takes you from an idea to a working site. There's also a site auditor that checks accessibility, design, and performance. It fixes what it finds, then re-checks until everything passes. Skills for WooCommerce and Jetpack let you add commerce, preview, and deploy.

How to use: Ask Claude to build WordPress projects and the right skills activate automatically. Try prompts like "I need a custom block that displays team member cards," "Help me plan a WooCommerce store for my bakery," "I want my site to feel more modern and clean," or "Check my site for accessibility and performance issues." Works with WordPress Studio for previews and deployment.

Other plugins

Frontend Design

Frontend design skill for UI/UX implementation

Superpowers

Core skills library for Claude Code: TDD, debugging, collaboration patterns, and proven techniques

Code Review

Automated code review for pull requests using multiple specialized agents with confidence-based scoring

Context7

Upstash Context7 MCP server for up-to-date documentation lookup. Connects to Context7's hosted remote MCP server (https://mcp.context7.com/mcp) — no local Node.js or npx required — to pull version-specific documentation and code examples directly from source repositories into your LLM context. Authenticate with Context7 when prompted.

Code Simplifier

Agent that simplifies and refines code for clarity, consistency, and maintainability while preserving functionality

Playwright

Browser automation and end-to-end testing MCP server by Microsoft. Enables Claude to interact with web pages, take screenshots, fill forms, click elements, and perform automated browser testing workflows.