Buildkite

Official Buildkite skills for Claude Code, Cursor, and other AI coding agents — pipelines, migration, preflight, agent runtime, CLI, and API

  • Install in
  • Plugin source View source
  • Installs 590

Official Buildkite skills for Claude Code, Cursor, and other AI coding agents — pipelines, migration, preflight, agent runtime, CLI, and API

Other plugins

Frontend Design

Frontend design skill for UI/UX implementation

Superpowers

Core skills library for Claude Code: TDD, debugging, collaboration patterns, and proven techniques

Code Review

Automated code review for pull requests using multiple specialized agents with confidence-based scoring

Context7

Upstash Context7 MCP server for up-to-date documentation lookup. Connects to Context7's hosted remote MCP server (https://mcp.context7.com/mcp) — no local Node.js or npx required — to pull version-specific documentation and code examples directly from source repositories into your LLM context. Authenticate with Context7 when prompted.

Code Simplifier

Agent that simplifies and refines code for clarity, consistency, and maintainability while preserving functionality

Playwright

Browser automation and end-to-end testing MCP server by Microsoft. Enables Claude to interact with web pages, take screenshots, fill forms, click elements, and perform automated browser testing workflows.