Bulk Edit Listings for Etsy

Bulk edit Etsy listings: change prices, add tags, set category, colour or occasion, and switch the shipping profile on many listings at once. See every listing before and after, schedule the change, and undo edits.

Add to Claude
(opens in new tab)

What’s included

  • MakeboxConnects to mcp.makebox.ai

  • bulk-edit-attributesSet the category, colour, occasion or holiday on many Etsy listings at once, with a preview and approval. Use when a seller wants to fill in attributes in bulk, move listings to another category, or c…
  • bulk-edit-pricesChange prices on many Etsy listings at once, by percentage or to one fixed price, with a before and after table and approval. Use when a seller wants to raise, lower or set prices for several listings…
  • bulk-edit-tagsAdd tags to many Etsy listings at once, clear all their tags, or set materials, with a preview and approval. Use when a seller wants the same tag or material on several listings, seasonal tags across…
  • change-shipping-profileMove several Etsy listings to another delivery profile, with the rates buyers will pay shown first. Use when a seller wants to change shipping, switch the shipping profile or fix postage on many listi…
  • schedule-bulk-editSchedule price, tag or attribute changes for many Etsy listings to go live at a chosen day and time, or show and cancel what is planned. Use when a seller wants a bulk change later, over night, or on…
  • undo-bulk-editUndo a bulk edit of Etsy listings and put back the old prices, tags or materials. Use when a seller says undo, revert, go back, or that a bulk change was a mistake.
View all plugins

Shopify

Build, manage, and analyze your Shopify store

Add Shopify in Claude (opens in new tab)

HubSpot

Auto-connect

CRM context for every answer, insight, and action

Add HubSpot in Claude (opens in new tab)

Small Business

Pre-built small business workflows to help you run and grow your business. Supports a majority of the tools you already use. You approve every step that touches money or customers. Install and then ask Claude to help you get onboarded.

Add Small Business in Claude (opens in new tab)

Windsor.ai for E-commerce

New

Report on and update your shopping feeds, marketplaces and stores from Claude through Windsor.ai: Google Merchant Center, Amazon Seller Central, Shopify, WooCommerce, Klaviyo and BigCommerce. Ask about Merchant Center product issues, Amazon sales by ASIN, sales, orders, average order value, top products, stock and Klaviyo revenue. Add, update and delete Google Merchant Center products, update Amazon listings and prices, update Shopify products, inventory, discounts, collections and tags and

Add Windsor.ai for E-commerce in Claude (opens in new tab)

Sales

Prep calls, summarize and follow up, research accounts, review deals and pipeline, and write the forecast, using the CRM, email, calendar and chat tools your team already uses, or uploaded files. Updates records, drafts or sends email, posts to chat and books meetings when you ask.

Add Sales in Claude (opens in new tab)

Squarespace

Find a domain name for your next idea, and run your Squarespace store's orders, products and customers, all from Claude.

Add Squarespace in Claude (opens in new tab)