Bulk Photo & Video Upload for Etsy

Upload photos and videos from a folder to many Etsy listings. Claude matches each file to the right listing, you check the match, then the files are added. Set the main photo and write alt text too.

Add to Claude
(opens in new tab)

What’s included

  • MakeboxConnects to mcp.makebox.ai

  • add-listing-videosAdd a video from the computer or a link to an Etsy listing, or swap the video that is there. Use when a seller wants to upload, replace or remove a listing video, or asks what video Etsy accepts.
  • bulk-upload-photosUpload product photos from a folder or links to one or many Etsy listings, matching each file to its listing first. Use when a seller wants to add, bulk upload or import photos to Etsy listings, or ha…
  • find-photo-gapsFind Etsy listings with few photos, no video, no alt text or a weak main photo, and list what to add first. Use when a seller asks which listings need better photos, wants a photo audit, or has new ph…
  • main-photo-and-alt-textChoose the main photo of an Etsy listing and write alt text for its photos. Use when a seller asks which photo should be first, wants to change the main image, or needs alt text or image descriptions…
  • photos-for-optionsLink listing photos to options such as colours or styles on Etsy, so buyers see the right picture when they choose. Use when a seller wants variation photos, a photo for each colour, or says the pictu…
View all plugins

Adobe

Design, combine, and edit with Adobe pro tools

Add Adobe in Claude (opens in new tab)

Small Business

Pre-built small business workflows to help you run and grow your business. Supports a majority of the tools you already use. You approve every step that touches money or customers. Install and then ask Claude to help you get onboarded.

Add Small Business in Claude (opens in new tab)

Miro

Access and create new content on Miro boards

Add Miro in Claude (opens in new tab)

Google Drive

Search, read, and upload files instantly

Add Google Drive in Claude (opens in new tab)

Microsoft 365

Access SharePoint, OneDrive, Outlook, and Teams directly in Claude

Add Microsoft 365 in Claude (opens in new tab)

Canva

Auto-connect

Search, create, autofill, and export Canva designs

Add Canva in Claude (opens in new tab)