Business API Inbox for WhatsApp

Manage your TimelinesAI WhatsApp Business API inbox from Claude: find the chats that need a reply, then reply, send approved templates, label, assign and close chats. You need a WhatsApp Business API number connected to TimelinesAI. No number yet? You can set one up in TimelinesAI. For sales and support teams. Every action runs under your TimelinesAI permissions. Messages are real, so check them before sending.

  • Made by IniTech Software (TimelinesAI)
  • Plugin source View source

Other plugins

Frontend Design

Frontend design skill for UI/UX implementation

Superpowers

Core skills library for Claude Code: TDD, debugging, collaboration patterns, and proven techniques

Code Review

Automated code review for pull requests using multiple specialized agents with confidence-based scoring

Context7

Upstash Context7 MCP server for up-to-date documentation lookup. Connects to Context7's hosted remote MCP server (https://mcp.context7.com/mcp) — no local Node.js or npx required — to pull version-specific documentation and code examples directly from source repositories into your LLM context. Authenticate with Context7 when prompted.

Code Simplifier

Agent that simplifies and refines code for clarity, consistency, and maintainability while preserving functionality

Playwright

Browser automation and end-to-end testing MCP server by Microsoft. Enables Claude to interact with web pages, take screenshots, fill forms, click elements, and perform automated browser testing workflows.