Business Context Skills - Automations.app

12 business context skills for shared business knowledge, KPI definitions, account mapping, audience context, currencies, targets, reporting rules, privacy and AI-agent analysis.

Add to Claude
(opens in new tab)

What’s included

  • business-context-account-mappingBuild a safe mapping of businesses, client workspaces, source accounts, properties and permitted reporting groups.
  • business-context-agent-briefPrepare a concise, scoped business context brief for an AI assistant using authorized facts, metric definitions and assumptions.
  • business-context-audience-segmentsDraft business audience definitions and segment inclusion rules for analysis without profiling individuals or exposing personal information.
  • business-context-conflict-freshnessAudit business definitions, targets and notes for conflicting scope, approval, version and effective dates; draft a resolution plan.
  • business-context-currency-timezoneSpecify reporting currency, FX source and date, time zone and calendar cutoffs without silently combining incompatible metrics.
  • business-context-intakeTurn business notes into clear, reusable context records with facts, evidence, scope, owner and effective dates.
View all plugins

Notion

Auto-connect

Connect your Notion workspace to search, update, and power workflows across tools

Add Notion in Claude (opens in new tab)

Vercel

Auto-connect

Analyze, debug, and manage projects and deployments

Add Vercel in Claude (opens in new tab)

Granola

Auto-connect

The AI notepad for meetings, now in Claude. Ask about your notes, transcripts and meeting context.

Add Granola in Claude (opens in new tab)

Context7

Up-to-date docs for LLMs and AI code editors

Add Context7 in Claude (opens in new tab)

Zoom for Claude

Auto-connect

Search, recap, and act on your Zoom meetings

Add Zoom for Claude in Claude (opens in new tab)

Small Business

Pre-built small business workflows to help you run and grow your business. Supports a majority of the tools you already use. You approve every step that touches money or customers. Install and then ask Claude to help you get onboarded.

Add Small Business in Claude (opens in new tab)