Business Websites by Sitelas

Build and run your business website from Claude: for plumbers, electricians, HVAC, roofers, handymen, painters, landscapers, movers, auto shops, spas, gyms, clinics and other local businesses. Quote forms, replies to new enquiries drafted here, price and service updates by chat, and your own domain.

Other plugins

Frontend Design

Frontend design skill for UI/UX implementation

Superpowers

Core skills library for Claude Code: TDD, debugging, collaboration patterns, and proven techniques

Code Review

Automated code review for pull requests using multiple specialized agents with confidence-based scoring

Context7

Upstash Context7 MCP server for up-to-date documentation lookup. Connects to Context7's hosted remote MCP server (https://mcp.context7.com/mcp) — no local Node.js or npx required — to pull version-specific documentation and code examples directly from source repositories into your LLM context. Authenticate with Context7 when prompted.

Code Simplifier

Agent that simplifies and refines code for clarity, consistency, and maintainability while preserving functionality

Playwright

Browser automation and end-to-end testing MCP server by Microsoft. Enables Claude to interact with web pages, take screenshots, fill forms, click elements, and perform automated browser testing workflows.