BusyCal

Manage your calendars, events, tasks, and availability in BusyCal.

Add to Claude
(opens in new tab)

Search events and tasks, check your availability, find free time, and create or update calendar items — all through BusyCal on your Mac.

Tools

  • list_accounts
  • list_calendars
  • selected_items
  • query_items
  • query_events
  • query_tasks
  • query_availability
  • find_next_available
  • create_natural_language_item
  • create_event
  • create_task
  • duplicate_item
  • open_item
  • move_event
  • defer_task
  • complete_task
  • uncomplete_task
  • update_event
  • update_task
  • delete_event
  • delete_task

Only use plugins from developers you trust. Anthropic does not control which tools developers make available and cannot verify that they will work as intended or that they won’t change.

View all plugins

Google Drive

Search, read, and upload files instantly

By Google

Add Google Drive in Claude (opens in new tab)

Gmail

Draft replies, summarize threads, & search your inbox

By Google

Add Gmail in Claude (opens in new tab)

Google Calendar

Manage your schedule and coordinate meetings effortlessly

By Google

Add Google Calendar in Claude (opens in new tab)

Microsoft 365

Access SharePoint, OneDrive, Outlook, and Teams directly in Claude

By Anthropic

Add Microsoft 365 in Claude (opens in new tab)

Canva

Auto-connect

Search, create, autofill, and export Canva designs

By Canva

Add Canva in Claude (opens in new tab)

Slack

Auto-connect

Send messages, create canvases, and fetch Slack data

By Slack

Add Slack in Claude (opens in new tab)