BWG Global Research

Primary Research & Data. Actionable Intelligence.

Add to Claude
(opens in new tab)

Giving investors direct access to our proprietary primary research through the AI tools they already use and have customized. Search our Library, gain access to our upcoming research schedule and get yourself added to upcoming forums based on out subscription entitlements.

Tools

  • bwg_cancel_event_registration
  • bwg_forward_schedule
  • bwg_forward_schedule_changes
  • bwg_my_registered_events
  • bwg_register_event
  • bwg_search_documents
  • bwg_search_shared_custom_library
  • fetch
  • fetch_shared_custom_library

Only use plugins from developers you trust. Anthropic does not control which tools developers make available and cannot verify that they will work as intended or that they won’t change.

View all plugins

Google Cloud BigQuery

BigQuery: Advanced analytical insights for agents

By Google

Add Google Cloud BigQuery in Claude (opens in new tab)

Notion

Auto-connect

Connect your Notion workspace to search, update, and power workflows across tools

By Notion

Add Notion in Claude (opens in new tab)

Supabase

Auto-connect

Manage databases, authentication, and storage

By Supabase

Add Supabase in Claude (opens in new tab)

Airtable

Bring your structured data to Claude

By Airtable

Add Airtable in Claude (opens in new tab)

Cloudflare

Build websites and applications, and manage your Cloudflare account

By Cloudflare

Add Cloudflare in Claude (opens in new tab)

Lovable

Auto-connect

Build, iterate, inspect, and deploy Lovable apps

By Lovable

Add Lovable in Claude (opens in new tab)