Cafeteria

Ask what young consumers think: brand mentions, demographics and real responses from Cafeteria's Gen Next research, scoped to your organization's data.

Add to Claude
(opens in new tab)

Cafeteria collects answers from young consumers (Gen Next) through short question sessions in the Cafeteria app. This connector lets brand and research teams with a Cafeteria account query the responses their organization has access to, straight from Claude.

What you can do:

- Find what's most mentioned: ranked brands, products, people, shows and songs for a topic, with mention and unique-respondent counts, filterable by age, gender and US state.

- Analyze named brands or topics: mention counts, unique respondents, age/gender/state breakdowns and sample verbatim responses for each, side by side.

- Run read-only ClickHouse SQL against documented Cafeteria tables for slices the other tools don't cover (results capped at 1,000 rows).

- When the data doesn't cover a question, see an offer for a custom research table and, only if you ask for it, send that request to the Cafeteria team.

Requirements and limits: you need a Cafeteria account. Sign-in uses OAuth, and every query is scoped server-side to the tables your organization is licensed for. The data tools are read-only; the only write action notifies the Cafeteria team about a custom table you asked for. Results depend on the data available to your organization and the filters you choose.

Tools

  • custom_table_offer
  • mention_count
  • query_cafeteria_tables
  • request_custom_table
  • top_entities

Only use plugins from developers you trust. Anthropic does not control which tools developers make available and cannot verify that they will work as intended or that they won’t change.

View all plugins

Google Cloud BigQuery

BigQuery: Advanced analytical insights for agents

By Google

Add Google Cloud BigQuery in Claude (opens in new tab)

Notion

Auto-connect

Connect your Notion workspace to search, update, and power workflows across tools

By Notion

Add Notion in Claude (opens in new tab)

Supabase

Auto-connect

Manage databases, authentication, and storage

By Supabase

Add Supabase in Claude (opens in new tab)

HubSpot

Auto-connect

CRM context for every answer, insight, and action

By HubSpot

Add HubSpot in Claude (opens in new tab)

Schedule posts, analyze, and manage social media with AI

By Metricool

Add Metricool Social Media Management in Claude (opens in new tab)

Windsor.ai

Instagram, Meta Ads, Google Ads, Google Analytics, Google Search Console, Google Business Profile, YouTube, TikTok, LinkedIn & 350+ sources. Report on them and manage ads and posts.

By Windsor.ai

Add Windsor.ai in Claude (opens in new tab)