CAISey

CAISey gives CAIS platform users access to alternative investment products data made available on the platform.

Add to Claude
(opens in new tab)

CAISey is an AI-assisted research and information tool embedded directly into the CAIS platform. It helps financial advisors who are CAIS platform users quickly evaluate and compare alternative investment products available on the CAIS platform using plain-language information drawn from materials made available by asset managers.

Tools

  • ask_caisey
  • get_caisey_session
  • list_caisey_sessions
  • render_citation_page

Only use plugins from developers you trust. Anthropic does not control which tools developers make available and cannot verify that they will work as intended or that they won’t change.

View all plugins

Intuit Accountant Suite

Beta

Categorize, reconcile, close and report on QuickBooks client books, built for accounting and bookkeeping firms.

Add Intuit Accountant Suite in Claude (opens in new tab)

Intuit QuickBooks

Categorize bank transactions, reconcile accounts, send invoices, and run reports with QuickBooks in Claude.

Add Intuit QuickBooks in Claude (opens in new tab)

Pennylane

Ask Claude about your Pennylane data: invoices, bank transactions, ledger, financial statements and VAT, read-only.

Add Pennylane in Claude (opens in new tab)

AnythingMCP

Connect Claude to SAP, weclapp, DATEV, Odoo, Etsy, Shopware, Billbee, Sendcloud, Deutsche Bahn, Telegram, Bundesbank & 180+ business APIs — or turn any REST, SOAP, GraphQL or SQL API into MCP tools.

Add AnythingMCP in Claude (opens in new tab)

Gemini

Connect AI assistants to live crypto markets, prediction markets, your trading accounts, all through our secure read-only plugin

Add Gemini in Claude (opens in new tab)

etoro

etoro. Where Our Collective Intelligence Meets Your Claude

Add etoro in Claude (opens in new tab)