Calendly

Manage scheduling and access meeting recaps

Add to Claude
(opens in new tab)

Schedule smarter and stay on top of meetings with Calendly in Claude. Create and update Event Types, share scheduling links, adjust availability, and book meetings through simple conversations. Plus, find and summarize meeting recaps, revisit key decisions and action items, and access transcripts — all without leaving Claude.

Tools

  • event_types-create_event_type
  • event_types-update_event_type
  • event_types-list_event_types
  • event_types-get_event_type
  • event_types-list_event_type_available_times
  • event_types-list_event_type_availability_schedule
  • event_types-update_event_type_availability_schedule
  • locations-list_user_meeting_locations
  • meetings-list_events
  • meetings-get_event
  • meetings-cancel_event
  • meetings-create_invitee
  • meetings-list_event_invitees
  • meetings-get_event_invitee
  • scheduling_links-create_single_use_scheduling_link
  • shares-create_share
  • availability-list_user_availability_schedules
  • availability-get_user_availability_schedule
  • availability-list_user_busy_times
  • meetings-create_invitee_no_show
  • meetings-get_invitee_no_show
  • meetings-delete_invitee_no_show
  • routing_forms-list_routing_forms
  • routing_forms-get_routing_form

Only use plugins from developers you trust. Anthropic does not control which tools developers make available and cannot verify that they will work as intended or that they won’t change.

View all plugins

Google Calendar

Manage your schedule and coordinate meetings effortlessly

By Google

Add Google Calendar in Claude (opens in new tab)

Microsoft 365

Access SharePoint, OneDrive, Outlook, and Teams directly in Claude

By Anthropic

Add Microsoft 365 in Claude (opens in new tab)

Wispr Flow

Auto-connect

Your meetings, notes, and tasks from Wispr Flow — now native context for Claude.

By Wispr Flow

Add Wispr Flow in Claude (opens in new tab)

Superhuman Mail

Auto-connect

The best email & calendar assistant for Gmail & Outlook

By Superhuman Mail

Add Superhuman Mail in Claude (opens in new tab)

Affinity

Search, update, and prep deals without switching tabs.

By Affinity

Add Affinity in Claude (opens in new tab)

Circleback

Search and access context from meetings

By Circleback

Add Circleback in Claude (opens in new tab)