/call Me

Claude calls or texts your phone (iPhone or Android) when it needs you, and what you say or type comes back into the session. Needs the /call-me app. Runs a local MCP server, hooks and background monitors, keeps its files in ~/.aiphone, and contacts only callmemcp.com.

Add to Claude
(opens in new tab)

What’s included

  • CallmeRuns on your computer

  • call-meCall or text your human's actual phone (iPhone or Android) and handle replies from the /call-me app. Use when the user says "call me", "ring me", "phone me if something comes up", "text my phone", ask…

  • SessionEndRuns when a session ends
  • SessionStartRuns when a session starts
  • StopRuns when Claude finishes responding
  • UserPromptSubmitRuns when a prompt is submitted
View all plugins

Gmail

Draft replies, summarize threads, & search your inbox

Add Gmail in Claude (opens in new tab)

Microsoft 365

Access SharePoint, OneDrive, Outlook, and Teams directly in Claude

Add Microsoft 365 in Claude (opens in new tab)

Slack

Auto-connect

Send messages, create canvases, and fetch Slack data

Add Slack in Claude (opens in new tab)

ClickUp

Auto-connect

Project management & collaboration for teams & agents

Add ClickUp in Claude (opens in new tab)

Indeed

Search for jobs on Indeed

Add Indeed in Claude (opens in new tab)

Small Business

Pre-built small business workflows to help you run and grow your business. Supports a majority of the tools you already use. You approve every step that touches money or customers. Install and then ask Claude to help you get onboarded.

Add Small Business in Claude (opens in new tab)