CallMeMCP Phone

Your agent calls or texts your phone (iPhone or Android) and gets your spoken answer back as text. Hosted MCP at callmemcp.com, no code in this plugin. Needs the /call-me app from callmemcp.com.

Add to Claude
(opens in new tab)
  • Developer tierVerified plugins come from developers whose identity Anthropic has verified. Learn more. Verified
  • Made by Serdar Oztetik

What’s included

  • CallmemcpConnects to callmemcp.com

  • callmemcpCall or text the user's own phone through CallMeMCP when they ask for it ("call me", "text me when it's done", "ring me if you get stuck"). Uses the callmemcp MCP tools. Every call or text is shown to…
View all plugins

Gmail

Draft replies, summarize threads, & search your inbox

Add Gmail in Claude (opens in new tab)

Microsoft 365

Access SharePoint, OneDrive, Outlook, and Teams directly in Claude

Add Microsoft 365 in Claude (opens in new tab)

Slack

Auto-connect

Send messages, create canvases, and fetch Slack data

Add Slack in Claude (opens in new tab)

ClickUp

Auto-connect

Project management & collaboration for teams & agents

Add ClickUp in Claude (opens in new tab)

Small Business

Pre-built small business workflows to help you run and grow your business. Supports a majority of the tools you already use. You approve every step that touches money or customers. Install and then ask Claude to help you get onboarded.

Add Small Business in Claude (opens in new tab)

Marketing

Create content, plan campaigns, and analyze performance across marketing channels. Maintain brand voice consistency, track competitors, and report on what's working.

Add Marketing in Claude (opens in new tab)