Campaign Monitor
Report, audit, and draft campaigns in plain language
Add to Claude (opens in new tab)Campaign Monitor is a marketing platform for creating, sending and measuring campaigns. Once connected, you can check performance, understand your audience and draft your next campaign, all in plain language.
See what’s working
“Summarise my last four campaigns and tell me what’s working.”
Opens, clicks, bounces and unsubscribes for any sent campaign, plus the content that went out and a screenshot of it.
Work out what changed
“Click through has been dropping. What’s driving it?”
Compares campaigns over time and explains the pattern using subject lines, send dates and content.
Check before you send
“Audit my latest draft against email best practices.”
Flags issues like subject line length, missing preview text, and link and image problems, without changing anything.
Understand your audience
“Build a segment of subscribers who haven’t engaged in 90 days.”
Shows your lists, their custom fields and segmentation options, previews the segment with an estimated size, and saves it once you approve.
Draft your next campaign
“Draft a win-back email for inactive subscribers in our brand.”
Builds the email with your brand colours and fonts, sets the subject line and preview text, and saves it as a draft to review and send in Campaign Monitor.
For agencies, ask across every client account you manage in one question.
The connector can’t send or schedule campaigns, change subscribers or billing, or export subscriber data, and it only sees what you can already see in Campaign Monitor. It also can’t see personal information about individual subscribers, such as names, email addresses or who opened what.
To connect, an administrator enables the connection under Settings > API & Integrations. You then sign in on Campaign Monitor’s own sign-in page.
Tools
- audit_campaign
- call_get_api
- create_segment
- draft_campaign_add_button_block
- draft_campaign_add_image_block
- draft_campaign_add_social_links_block
- draft_campaign_add_text_block
- draft_campaign_create
- draft_campaign_finalise_email
- draft_campaign_get_branding
- draft_campaign_get_email_summary
- draft_campaign_remove_block
- draft_campaign_replace_button_block
- draft_campaign_replace_image_block
- draft_campaign_replace_social_links_block
- draft_campaign_replace_text_block
- draft_campaign_update_global_styles
- draft_campaign_update_section_style
- get_campaign_content
- get_campaign_performance
- get_campaign_screenshot
- get_segmentation_capabilities
- list_subscriber_lists
- preview_segment
Only use plugins from developers you trust. Anthropic does not control which tools developers make available and cannot verify that they will work as intended or that they won’t change.

