Campfire

Search, analyze, and export Campfire data

Add to Claude
(opens in new tab)

Search, analyze, and retrieve data from your Campfire ERP directly in Claude. Ask questions about projects, contacts, and financials in natural language. Create board decks, generate insights from your data, and make informed decisions as a native part of your AI workflow.

Tools

  • get_accounts
  • get_aging
  • get_budgets
  • get_contracts
  • get_departments
  • get_entities
  • get_tags
  • get_transactions
  • get_vendors
  • balance_sheet
  • cash_flow_statement
  • income_statement

Only use plugins from developers you trust. Anthropic does not control which tools developers make available and cannot verify that they will work as intended or that they won’t change.

View all plugins

Retiring January 2027. Send QuickBooks invoices, estimates, payment links; get reports, bills, customers, leads, payroll, benchmarks and loans. Move to Intuit QuickBooks to keep working in Claude.

By Intuit QuickBooks

Add [Retiring] Intuit QuickBooks in Claude (opens in new tab)

Stripe

Payment processing and financial infrastructure tools

By Stripe

Add Stripe in Claude (opens in new tab)

Shopify

Build, manage, and analyze your Shopify store

By Shopify

Add Shopify in Claude (opens in new tab)

HubSpot

Auto-connect

CRM context for every answer, insight, and action

By HubSpot

Add HubSpot in Claude (opens in new tab)

monday.com

Auto-connect

monday.com project management & CRM for projects, tasks, portfolios, boards, workflows, milestones, dependencies, forms, dashboards, cross-project portfolio status, and critical paths.

By monday.com

Add monday.com in Claude (opens in new tab)

Apollo.io

Auto-connect

Find leads by hiring and funding signals, enrich contacts, and manage outreach sequences

By Apollo.io

Add Apollo.io in Claude (opens in new tab)