Candid

Research nonprofits and funders using Candid's data

Add to Claude
(opens in new tab)

Bring the power of Candid's comprehensive nonprofit and funder data directly into Claude. Search millions of organizations, discover funding opportunities, and access expert knowledge and social sector news—all through natural conversation.

Tools

  • knowledge_resources
  • identify_mentioned_organizations
  • search_organizations
  • taxonomy_terms
  • identify_locations
  • current_date

Only use plugins from developers you trust. Anthropic does not control which tools developers make available and cannot verify that they will work as intended or that they won’t change.

View all plugins

Vercel

Auto-connect

Analyze, debug, and manage projects and deployments

By Vercel

Add Vercel in Claude (opens in new tab)

Context7

Up-to-date docs for LLMs and AI code editors

By Context7

Add Context7 in Claude (opens in new tab)

Stripe

Payment processing and financial infrastructure tools

By Stripe

Add Stripe in Claude (opens in new tab)

Microsoft Learn

Search trusted Microsoft docs to power your development

By Microsoft

Add Microsoft Learn in Claude (opens in new tab)

Exa

Auto-connect

Web Search + Code Docs Search

By Exa

Add Exa in Claude (opens in new tab)

Jotform

Create forms, surveys, quizzes & analyze submissions

By Jotform

Add Jotform in Claude (opens in new tab)