Canva

Create, edit, review, resize, and brand-check Canva designs with the Canva MCP server.

  • Install in
  • Plugin source View source
  • Installs 1,094

Bring your Canva design workflow into Claude. This plugin connects to Canva's MCP server to let you create, edit, review, resize, and brand-check designs through natural conversation. It includes six specialized skills: edit existing designs with a safe transaction-based protocol, resize designs for Facebook, Instagram, and LinkedIn in one step, bulk-create designs from spreadsheet data using brand templates, run brand-kit compliance checks for colors, fonts, and logo usage, get structured design feedback on visual hierarchy and accessibility, and automatically implement comment feedback on your designs.

All edits go through a preview-and-approve flow before being committed, so you stay in control. The brand-check skill audits designs across five dimensions — color palette, typography, logo treatment, copy tone, and overall consistency — and flags issues as on-brand, off-brand, or unverifiable. The resize skill handles all major social platforms in parallel with exact pixel specifications.

How to use: Once installed, just describe what you want in plain language. Try prompts like Check this Canva design against my brand kit, Resize design DABcd1234ef for all social media platforms, Bulk create designs from this spreadsheet using my brand template, Edit the headline text in my Canva design, or Give me feedback on this design's visual hierarchy. You can also ask it to read comment threads on a design and apply the suggested changes automatically.

Requires connecting to the Canva MCP server. The bulk-create skill requires a Canva Enterprise plan.

Other plugins

Frontend Design

Frontend design skill for UI/UX implementation

Superpowers

Core skills library for Claude Code: TDD, debugging, collaboration patterns, and proven techniques

Code Review

Automated code review for pull requests using multiple specialized agents with confidence-based scoring

Context7

Upstash Context7 MCP server for up-to-date documentation lookup. Connects to Context7's hosted remote MCP server (https://mcp.context7.com/mcp) — no local Node.js or npx required — to pull version-specific documentation and code examples directly from source repositories into your LLM context. Authenticate with Context7 when prompted.

Code Simplifier

Agent that simplifies and refines code for clarity, consistency, and maintainability while preserving functionality

Playwright

Browser automation and end-to-end testing MCP server by Microsoft. Enables Claude to interact with web pages, take screenshots, fill forms, click elements, and perform automated browser testing workflows.