Canva

Search, create, autofill, and export Canva designs

Add to Claude
(opens in new tab)

Browse, summarize, autofill, and even generate new Canva designs directly from Claude. Make Canva a native part of your AI workflow—an AI-powered design agent that helps you create polished visuals faster, with less friction.

Tools

  • search-designs
  • get-design
  • get-design-pages
  • get-design-content
  • search
  • fetch
  • import-design-from-url
  • get-design-import-from-url-status
  • export-design
  • get-export-formats
  • get-design-export-status
  • create-folder
  • move-item-to-folder
  • list-folder-items
  • add-comment-thread-to-design
  • generate-design
  • get-design-generation-job

Only use plugins from developers you trust. Anthropic does not control which tools developers make available and cannot verify that they will work as intended or that they won’t change.

View all plugins

Figma

Auto-connect

Generate diagrams and better code from Figma context

By Figma

Add Figma in Claude (opens in new tab)

Adobe

Design, combine, and edit with Adobe pro tools

By Adobe Inc.

Add Adobe in Claude (opens in new tab)

vidIQ

Research and create for YouTube, Instagram & TikTok

By vidIQ

Add vidIQ in Claude (opens in new tab)

Miro

Access and create new content on Miro boards

By Miro

Add Miro in Claude (opens in new tab)

HyperFrames by HeyGen

Edit videos, build motion effects, hooks and captions with Claude.

By HeyGen Technologies

Add HyperFrames by HeyGen in Claude (opens in new tab)

Mobbin

Find UI & UX design references

By Mobbin

Add Mobbin in Claude (opens in new tab)