Canva Design Skills - Automations.app

Twelve independent Canva design workflows for briefs, brand kits, social assets, ads, presentations, templates, accessibility and export.

Add to Claude
(opens in new tab)
  • Developer tierVerified plugins come from developers whose identity Anthropic has verified. Learn more. Verified
  • Made by Automations.app

What’s included

  • canva-accessible-layoutAudit Canva layout for readable text, contrast, structure and alternatives.
  • canva-ad-creativeDesign testable Canva ad concepts and placement-specific versions without launching ads.
  • canva-asset-rights-checkTrack Canva and supplied asset provenance before client or commercial handoff.
  • canva-brand-kit-reviewReview a Canva Brand Kit and map approved logos, color roles, typography and reusable assets.
  • canva-design-briefClarify the audience, objective and deliverables before building a Canva design.
  • canva-design-reviewReview a Canva design with specific, prioritized and actionable feedback.
View all plugins

Canva

Auto-connect

Search, create, autofill, and export Canva designs

Add Canva in Claude (opens in new tab)

Figma

Auto-connect

Generate diagrams and better code from Figma context

Add Figma in Claude (opens in new tab)

Frontend Design

Frontend design skill for UI/UX implementation

Add Frontend Design in Claude (opens in new tab)

Adobe

Design, combine, and edit with Adobe pro tools

Add Adobe in Claude (opens in new tab)

Design

Accelerate design workflows — critique, design system management, UX writing, accessibility audits, research synthesis, and dev handoff. From exploration to pixel-perfect specs.

Add Design in Claude (opens in new tab)

vidIQ

Research and create for YouTube, Instagram & TikTok

Add vidIQ in Claude (opens in new tab)