Capital Group

Investment and portfolio insights, right in your workflow

Add to Claude
(opens in new tab)

Access Capital Group's latest investment thinking right inside Claude. Get insights into equities, fixed income, markets and economies alongside perspectives on portfolio construction, current events and emerging opportunities. Use Capital Group's client-ready articles and charts to inform your research, due diligence and client conversations. Requires a Capital Group Capital Ideas Pro account.

What you can do:

- Get Capital Group's latest investment thinking on markets, the economy, asset classes and key investment themes.

- Explore Capital Group's twice-yearly Outlook, then ask follow-up questions to dig deeper into themes, opportunities and risks.

- View and download client-ready charts to power your storytelling and help them make better investment decisions.

Tools

  • research___knowledge_get_document
  • research___knowledge_get_image
  • research___knowledge_search

Only use plugins from developers you trust. Anthropic does not control which tools developers make available and cannot verify that they will work as intended or that they won’t change.

View all plugins

Intuit Accountant Suite

Beta

Categorize, reconcile, close and report on QuickBooks client books, built for accounting and bookkeeping firms.

Add Intuit Accountant Suite in Claude (opens in new tab)

Intuit QuickBooks

Categorize bank transactions, reconcile accounts, send invoices, and run reports with QuickBooks in Claude.

Add Intuit QuickBooks in Claude (opens in new tab)

Pennylane

Ask Claude about your Pennylane data: invoices, bank transactions, ledger, financial statements and VAT, read-only.

Add Pennylane in Claude (opens in new tab)

AnythingMCP

Connect Claude to SAP, weclapp, DATEV, Odoo, Etsy, Shopware, Billbee, Sendcloud, Deutsche Bahn, Telegram, Bundesbank & 180+ business APIs — or turn any REST, SOAP, GraphQL or SQL API into MCP tools.

Add AnythingMCP in Claude (opens in new tab)

Gemini

Connect AI assistants to live crypto markets, prediction markets, your trading accounts, all through our secure read-only plugin

Add Gemini in Claude (opens in new tab)

etoro

etoro. Where Our Collective Intelligence Meets Your Claude

Add etoro in Claude (opens in new tab)