Carbon Arc

Data infrastructure for the AI economy

Add to Claude
(opens in new tab)

The Carbon Arc MCP Server is a data infrastructure layer that converts natural language questions into real-world signals for decision-making by providing access to proprietary data.

Core Functions:

1. Ask questions like "Show me Walmart's 2025 credit card spend" and get structured data tables

2. Search for companies, locations, and metrics by name based on available data

3. Analyze trends across different time periods and geographic regions

4. Explore relationships between entities and available data

Tools

  • data_library
  • framework_to_insight
  • get_entities_from_insight
  • get_filter_options
  • get_insights_from_entity
  • ontology
  • search_docs
  • search_entities
  • search_insights
  • text_to_insight

Only use plugins from developers you trust. Anthropic does not control which tools developers make available and cannot verify that they will work as intended or that they won’t change.

View all plugins

Supabase

Auto-connect

Manage databases, authentication, and storage

By Supabase

Add Supabase in Claude (opens in new tab)

Cloudflare

Build websites and applications, and manage your Cloudflare account

By Cloudflare

Add Cloudflare in Claude (opens in new tab)

Google Cloud BigQuery

BigQuery: Advanced analytical insights for agents

By Google

Add Google Cloud BigQuery in Claude (opens in new tab)

Notion

Auto-connect

Connect your Notion workspace to search, update, and power workflows across tools

By Notion

Add Notion in Claude (opens in new tab)

Atlassian

Auto-connect

Search, read and update Jira, Confluence, Bitbucket, Loom and other Atlassian apps with your existing Atlassian permissions.

By Atlassian

Add Atlassian in Claude (opens in new tab)

Shopify

Build, manage, and analyze your Shopify store

By Shopify

Add Shopify in Claude (opens in new tab)