Carbone Skill

Official Carbone templating reference: tags, loops, conditions, formatters, aggregators, output formats

The official Carbone skill gives Claude complete knowledge of the Carbone declarative templating language. It covers the full syntax — data tags ({d.path}), complement tags ({c.path}), aliases, i18n translations, and in-template options — along with loops, conditions, formatters, aggregators, and advanced features like dynamic images, barcodes, and digital signatures. The skill ensures Claude never invents or confuses Carbone syntax with other templating languages like Mustache or Handlebars.

With this skill installed, Claude can design Carbone templates from scratch or embed correct Carbone tags into generated documents across all supported output formats: DOCX, XLSX, PPTX, ODT, ODS, HTML, Markdown, and PDF. It understands formatter chaining, conditional show/hide blocks, two-row loop declarations, spreadsheet formula placement, and enterprise features like aggregation functions.

How to use: The skill activates automatically when you ask about Carbone templates or document generation. Try prompts like: "Create a Carbone DOCX invoice template with line item loops and a total", "How do I use conditional formatting in a Carbone XLSX template?", "Add date and currency formatters to this Carbone template", or "Design a Carbone PPTX template that loops over slides with dynamic images." When paired with the Carbone MCP server, Claude can also render templates via the Carbone API.

Other plugins

Frontend Design

Frontend design skill for UI/UX implementation

Superpowers

Core skills library for Claude Code: TDD, debugging, collaboration patterns, and proven techniques

Code Review

Automated code review for pull requests using multiple specialized agents with confidence-based scoring

Context7

Upstash Context7 MCP server for up-to-date documentation lookup. Connects to Context7's hosted remote MCP server (https://mcp.context7.com/mcp) — no local Node.js or npx required — to pull version-specific documentation and code examples directly from source repositories into your LLM context. Authenticate with Context7 when prompted.

Code Simplifier

Agent that simplifies and refines code for clarity, consistency, and maintainability while preserving functionality

Playwright

Browser automation and end-to-end testing MCP server by Microsoft. Enables Claude to interact with web pages, take screenshots, fill forms, click elements, and perform automated browser testing workflows.