Cardboard

Edit videos in minutes: upload clips, cut, add titles, preview and export in chat

Add to Claude
(opens in new tab)

Cardboard is an AI video editor for turning raw footage into finished videos, from social clips and highlight reels to product demos, vlogs and event recaps. With the Cardboard app, describe the video you want and turn your clips, photos, recordings, or a link into an edit you can watch, change and export right in the chat.

Cut a long video down to its best moments, turn it into a vertical Reel, Short or TikTok, or pull highlights from hours of footage. Remove pauses, filler words and bad takes, find the exact moment someone said something, and drop in stock or archival B-roll where it fits. Add word-by-word captions, animated titles, music, sound effects and a voiceover, then reframe to keep the speaker in shot, remove the background or change the look with a color grade.

Not sure where to start? Pick from 50+ templates, called recipes, for podcast clips, travel montages, launch videos, product showcases and more, then refine the pacing, order and text until it feels right. Every edit plays in the chat, and you can undo any change.

Cardboard supports creators, bloggers, youtubers, podcasters, marketers, engineers, founders, designers, product managers, builders, editors, educators, small business owners, and teams who need video without learning a timeline. Projects are saved to your Cardboard account, so you can pick them up in any chat and export a 4K MP4 when you’re done.

Tools

  • account_usage
  • apply_timeline
  • cancel_job
  • caption_from_transcript
  • capture_web_page
  • check_timeline
  • create_project
  • detect_scenes
  • detect_silence
  • docs
  • download_media
  • export_video
  • filmstrip
  • grab_frame
  • job_status
  • list_media
  • list_projects
  • look
  • matte_media
  • measure_loudness
  • print_timeline
  • probe_media
  • process_audio
  • project_status

Only use plugins from developers you trust. Anthropic does not control which tools developers make available and cannot verify that they will work as intended or that they won’t change.

View all plugins

Canva

Auto-connect

Search, create, autofill, and export Canva designs

By Canva

Add Canva in Claude (opens in new tab)

Figma

Auto-connect

Generate diagrams and better code from Figma context

By Figma

Add Figma in Claude (opens in new tab)

Adobe

Design, combine, and edit with Adobe pro tools

By Adobe Inc.

Add Adobe in Claude (opens in new tab)

Wispr Flow

Auto-connect

Your meetings, notes, and tasks from Wispr Flow — now native context for Claude.

By Wispr Flow

Add Wispr Flow in Claude (opens in new tab)

Notion

Auto-connect

Connect your Notion workspace to search, update, and power workflows across tools

By Notion

Add Notion in Claude (opens in new tab)

Atlassian

Auto-connect

Search, read and update Jira, Confluence, Bitbucket, Loom and other Atlassian apps with your existing Atlassian permissions.

By Atlassian

Add Atlassian in Claude (opens in new tab)