CargoAi

Instant air cargo rates, quotes & tracking

Add to Claude
(opens in new tab)

Browse rates and track air cargo directly from Claude. Make CargoAi a native part of your AI workflow — an AI-powered freight agent that helps forwarders get instant quotes and monitor shipments faster, with less friction. Bring your CargoMart operations into the conversation.

Tools

  • track_shipment
  • search_rates
  • airline_contact
  • gha_information
  • subscribe_shipment
  • unsubscribe_shipment

Only use plugins from developers you trust. Anthropic does not control which tools developers make available and cannot verify that they will work as intended or that they won’t change.

View all plugins

MyGeotab MCP

Bring your fleet into Claude — analyze, manage, and act

By Geotab

Add MyGeotab MCP in Claude (opens in new tab)

Terminal49

Track ocean shipments and containers

By Terminal49, Inc.

Add Terminal49 in Claude (opens in new tab)

Shippo

Multi-carrier shipping, from a single package to high volume: compare live rates across USPS, UPS, FedEx, DHL, and 40+ carriers, then buy labels, validate addresses, and track packages.

By Shippo

Add Shippo in Claude (opens in new tab)

ShipBob

Your orders, inventory, and shipments from any prompt

By ShipBob

Add ShipBob in Claude (opens in new tab)

AfterShip Post-Purchase

Track shipments and returns with AfterShip context

By AfterShip

Add AfterShip Post-Purchase in Claude (opens in new tab)

Optilogic

AI-driven supply chain design and decision intelligence

By Optilogic

Add Optilogic in Claude (opens in new tab)