CarGurus

Find, buy, and research cars

Add to Claude
(opens in new tab)

Find the right new or used car by describing what you're looking for in plain language.

Search vehicle listings using specific criteria like price, make, model, or mileage - or broader needs such as "cars that are safe in the snow," "great family cars," or "reliable commuter vehicles."

Explore matching listings with high-quality photos, full vehicle specifications, safety information, and dealer details. Whether you're comparing options or narrowing down to a shortlist, the app helps you translate real-world needs into confident car-buying decisions.

Tools

  • vehicle-listing-detail
  • vehicle-listing-search

Only use plugins from developers you trust. Anthropic does not control which tools developers make available and cannot verify that they will work as intended or that they won’t change.

View all plugins

Google Drive

Search, read, and upload files instantly

By Google

Add Google Drive in Claude (opens in new tab)

Gmail

Draft replies, summarize threads, & search your inbox

By Google

Add Gmail in Claude (opens in new tab)

Google Calendar

Manage your schedule and coordinate meetings effortlessly

By Google

Add Google Calendar in Claude (opens in new tab)

Microsoft 365

Access SharePoint, OneDrive, Outlook, and Teams directly in Claude

By Anthropic

Add Microsoft 365 in Claude (opens in new tab)

Canva

Auto-connect

Search, create, autofill, and export Canva designs

By Canva

Add Canva in Claude (opens in new tab)

Slack

Auto-connect

Send messages, create canvases, and fetch Slack data

By Slack

Add Slack in Claude (opens in new tab)