Carrefour

Faites vos courses rapidement

Add to Claude
(opens in new tab)

Une idée de recette, un événement à venir, le plein de courses… demandez à Claude, Carrefour vous répond !

- Planifiez sans effort : transformez une idée en panier, en un instant.

- Budget maîtrisé : profitez de vos avantages Club et cagnottez à toutes les courses.

- Zéro stress : finalisez en un clic votre commande sur le site Carrefour.fr

Tools

  • set_pickup_mode
  • search_store
  • set_store
  • auto_select_delivery_location
  • get_user_info
  • search_products
  • search_multiple_products
  • add_to_cart

Only use plugins from developers you trust. Anthropic does not control which tools developers make available and cannot verify that they will work as intended or that they won’t change.

View all plugins

Zillow

Search homes, rentals, neighborhoods, and affordability

By Zillow Inc.

Add Zillow in Claude (opens in new tab)

Squarespace

Find a domain name for your next idea, and run your Squarespace store's orders, products and customers, all from Claude.

By Squarespace

Add Squarespace in Claude (opens in new tab)

SlickTrip

Search flights, hotels and seats, then get alerted the moment a price drops.

By SlickTrip

Add SlickTrip in Claude (opens in new tab)

Kajabi

Build and grow your Kajabi business with Claude

By Kajabi

Add Kajabi in Claude (opens in new tab)

Bling MCP

Access and manage your Bling directly in Claude.

By Bling

Add Bling MCP in Claude (opens in new tab)

Adspirer Search Ads

PPC and paid search agent for Google Ads and Microsoft Advertising (Bing Ads) — does competitor ads research, plans, launches, and autonomously runs your search advertising campaigns.

By Adspirer

Add Adspirer Search Ads in Claude (opens in new tab)