Carta Cap Table

Carta Cap Table plugin — skills and hooks for querying cap tables, grants, SAFEs, 409A valuations, financing rounds, and more

  • Install in
  • Plugin source View source
  • Installs 501

Carta Cap Table plugin — skills and hooks for querying cap tables, grants, SAFEs, 409A valuations, waterfall scenarios, and more

Other plugins

Frontend Design

Frontend design skill for UI/UX implementation

Superpowers

Core skills library for Claude Code: TDD, debugging, collaboration patterns, and proven techniques

Code Review

Automated code review for pull requests using multiple specialized agents with confidence-based scoring

Context7

Upstash Context7 MCP server for up-to-date documentation lookup. Connects to Context7's hosted remote MCP server (https://mcp.context7.com/mcp) — no local Node.js or npx required — to pull version-specific documentation and code examples directly from source repositories into your LLM context. Authenticate with Context7 when prompted.

Code Simplifier

Agent that simplifies and refines code for clarity, consistency, and maintainability while preserving functionality

Playwright

Browser automation and end-to-end testing MCP server by Microsoft. Enables Claude to interact with web pages, take screenshots, fill forms, click elements, and perform automated browser testing workflows.