Carta CRM

Manage the Carta CRM conversationally — search, add, update, and enrich investors, companies, contacts, deals, notes, and fundraisings via the Carta CRM MCP Server

  • Install in
  • Plugin source View source
  • Installs 411

Manage the Carta CRM conversationally — search, add, update, and enrich investors, companies, contacts, deals, notes, and fundraisings via the Carta CRM MCP Server.

Other plugins

Frontend Design

Frontend design skill for UI/UX implementation

Superpowers

Core skills library for Claude Code: TDD, debugging, collaboration patterns, and proven techniques

Code Review

Automated code review for pull requests using multiple specialized agents with confidence-based scoring

Context7

Upstash Context7 MCP server for up-to-date documentation lookup. Connects to Context7's hosted remote MCP server (https://mcp.context7.com/mcp) — no local Node.js or npx required — to pull version-specific documentation and code examples directly from source repositories into your LLM context. Authenticate with Context7 when prompted.

Code Simplifier

Agent that simplifies and refines code for clarity, consistency, and maintainability while preserving functionality

Playwright

Browser automation and end-to-end testing MCP server by Microsoft. Enables Claude to interact with web pages, take screenshots, fill forms, click elements, and perform automated browser testing workflows.