Carta Investors

Carta Investors plugin — write-capable skills for querying and updating investors data, performance benchmarks, regulatory reporting, AGM deck generation, brand extraction, and more via the Carta MCP server

Add to Claude
(opens in new tab)

Carta Investors plugin — skills for querying investor data, performance benchmarks, regulatory reporting, AGM deck generation, brand extraction, and more via the Carta MCP Server.

What’s included

  • carta-agm-deck-builderBuilds a branded AGM (annual general meeting) slide deck for LPs from a fund manager's live Carta fund data: performance and NAV trend, benchmarks, portfolio companies, capital deployed, LP geography…
  • carta-auditFund audit documents on Carta, for an auditor or a GP. TRIGGER: start or set up an audit ("start my audit", "which funds can I audit"); download, export or zip a fund's audit documents or the audit pa…
  • carta-brand-extractionCaptures a firm's brand (colors, fonts, logo, imagery) from its website and/or a deck or PDF it already has, shows it as a brand board (HTML, PDF, PPTX or React), saves it to Carta, and hands it to wh…
  • carta-closings-companionWork a fund's closings from chat: "show closing contacts for {fund}", "who are the prospects on {fund}?", "which LPs have countersigned?", "what have LPs entered so far", "invite {investor} to subscri…
  • carta-co-investorsInteractive co-investor report from Carta SPA and cap table data with clickable portfolio drill-downs. Use for co-investor analysis or asking who invested in a specific portfolio company — including a…
  • carta-consolidating-financial-reportsBuilds multi-entity consolidating financial reports in Excel: consolidating P&L (income statement), balance sheet and trial balance — one or all three. TRIGGER on "consolidating/consolidated financial…

  • /portco-financials-and-kpis-reviewOpen a financials extraction session for review and publish it. Deterministic entry into the carta-portco-financials-and-kpis skill's review route.

  • PreToolUseRuns before a tool call
View all plugins

Small Business

Pre-built small business workflows to help you run and grow your business. Supports a majority of the tools you already use. You approve every step that touches money or customers. Install and then ask Claude to help you get onboarded.

Add Small Business in Claude (opens in new tab)

Notion

Auto-connect

Connect your Notion workspace to search, update, and power workflows across tools

Add Notion in Claude (opens in new tab)

Adobe

Design, combine, and edit with Adobe pro tools

Add Adobe in Claude (opens in new tab)

Miro

Access and create new content on Miro boards

Add Miro in Claude (opens in new tab)

Google Drive

Search, read, and upload files instantly

Add Google Drive in Claude (opens in new tab)

Microsoft 365

Access SharePoint, OneDrive, Outlook, and Teams directly in Claude

Add Microsoft 365 in Claude (opens in new tab)