CARTO

The Agentic GIS Platform

Add to Claude
(opens in new tab)

CARTO brings spatial analysis, visualization, and geospatial application development to enterprise teams. Its Agentic GIS platform makes these capabilities available through the AI tools your organization already uses.

With the CARTO MCP Server, Claude can run spatial analyses, create and edit maps, build and run analytical workflows, and display interactive maps directly in the conversation. Teams can also publish CARTO Workflows as tools, allowing Claude to run data preparation and analysis processes defined around their own data and business logic.

Queries run in your connected data warehouse or lakehouse, such as BigQuery, Snowflake, Databricks, Amazon Redshift, Oracle, or PostgreSQL. Maps and workflows remain governed CARTO assets. Claude operates with your existing permissions, and actions are logged and attributable to the user.

Tools

  • admin_carto
  • calculate_isolines
  • calculate_od_matrix
  • create_map
  • create_workflow
  • delete
  • execute_async_query
  • execute_query
  • explore_data
  • export_activity_data
  • export_data
  • geocode
  • get_workspace_info
  • import_data
  • manage_api_access_tokens
  • manage_connections
  • manage_data_observatory_subscriptions
  • manage_named_sources
  • manage_oauth_clients
  • manage_users
  • organize_projects
  • read_maps
  • read_workflow_components
  • read_workflows

Only use plugins from developers you trust. Anthropic does not control which tools developers make available and cannot verify that they will work as intended or that they won’t change.

View all plugins

Supabase

Auto-connect

Manage databases, authentication, and storage

Add Supabase in Claude (opens in new tab)

Cloudflare

Build websites and applications, and manage your Cloudflare account

Add Cloudflare in Claude (opens in new tab)

Notion

Auto-connect

Connect your Notion workspace to search, update, and power workflows across tools

Add Notion in Claude (opens in new tab)

Atlassian

Auto-connect

Search, read and update Jira, Confluence, Bitbucket, Loom and other Atlassian apps with your existing Atlassian permissions.

Add Atlassian in Claude (opens in new tab)

Superpowers

Core skills library for Claude Code: TDD, debugging, collaboration patterns, and proven techniques

Add Superpowers in Claude (opens in new tab)

Vercel

Auto-connect

Analyze, debug, and manage projects and deployments

Add Vercel in Claude (opens in new tab)