Order by Cash App

Discover local food spots and order with a conversation

Add to Claude
(opens in new tab)

Order by Cash App brings local food ordering into Claude. Discover nearby restaurants, compare menus, customize your order, and check out, all in the conversation. On clients that support it, an interactive ordering view opens right in chat.

Tools

  • discover-nearby-restaurants
  • get-multiple-menus
  • get-restaurant-ordering-view
  • get-single-menu-view
  • get-single-menu
  • create-cart
  • app_create-cart

Only use plugins from developers you trust. Anthropic does not control which tools developers make available and cannot verify that they will work as intended or that they won’t change.

View all plugins

Uber Eats

Explore restaurants and dishes

By Uber

Add Uber Eats in Claude (opens in new tab)

Zomato

Fast & easy online food ordering and delivery service

By Eternal Limited

Add Zomato in Claude (opens in new tab)

Domino's India

Discover, customise, and order your favourite Domino's meals—all without leaving the conversation.

By Jubilant Foodworks Limited

Add Domino's India in Claude (opens in new tab)

Instacart

Groceries and more delivered as fast as 30 minutes

By Instacart

Add Instacart in Claude (opens in new tab)

Function Health

Lab test insights, health answers, nutrition plans

By Function

Add Function Health in Claude (opens in new tab)

Resy

Find and book restaurants instantly

By Resy

Add Resy in Claude (opens in new tab)