Cashfree

Your All in One AI Assistant

Add to Claude
(opens in new tab)

Connect Claude with Cashfree and manage your entire payments ecosystem through natural conversation. Access merchant dashboard data instantly — including payments, orders, refunds, settlements, payouts, payment links, reconciliation reports, transaction activity, and workflows — without jumping between tools or dashboards.

Built for both operational visibility and developer workflows, the connector is evolving beyond dashboard actions to support the full suite of Cashfree, Payouts, SecureID, PPI, and Partners APIs used in real-world integrations. From tracking live payment flows and debugging transactions to managing settlements and analyzing business performance, Claude becomes your unified AI-powered Cashfree assistant for every payments-related task.

Tools

  • cancel_payment_link
  • create_order
  • create_payment_link
  • create_refund
  • download_report
  • fetch_payment_link_details
  • fetch_simulation
  • generate_recon_report
  • generate_summary_report
  • get_instant_settlement_rates
  • get_merchant_free_trial_credits
  • get_next_settlement_date
  • get_on_demand_charges
  • get_on_demand_daily_limit
  • get_on_demand_eligible_funds
  • get_on_demand_settlement_activation_status
  • get_order
  • get_order_extended
  • get_orders_for_a_payment_link
  • get_payment_by_id
  • get_payment_modes
  • get_payments_for_an_order
  • get_refund
  • get_report_status

Only use plugins from developers you trust. Anthropic does not control which tools developers make available and cannot verify that they will work as intended or that they won’t change.

View all plugins

Intuit QuickBooks

Categorize bank transactions, reconcile accounts, send invoices, and run reports with QuickBooks in Claude.

By Intuit QuickBooks

Add Intuit QuickBooks in Claude (opens in new tab)

Intuit Accountant Suite

Beta

Categorize, reconcile, close and report on QuickBooks client books, built for accounting and bookkeeping firms.

By Intuit QuickBooks

Add Intuit Accountant Suite in Claude (opens in new tab)

Pennylane

Ask Claude about your Pennylane data: invoices, bank transactions, ledger, financial statements and VAT, read-only.

By Pennylane

Add Pennylane in Claude (opens in new tab)

AnythingMCP

Connect Claude to SAP, weclapp, DATEV, Odoo, Etsy, Shopware, Billbee, Sendcloud, Deutsche Bahn, Telegram, Bundesbank & 180+ business APIs — or turn any REST, SOAP, GraphQL or SQL API into MCP tools.

By helpcode.ai

Add AnythingMCP in Claude (opens in new tab)

Gemini

Connect AI assistants to live crypto markets, prediction markets, your trading accounts, all through our secure read-only plugin

By Gemini Space Station, LLC

Add Gemini in Claude (opens in new tab)

etoro

etoro. Where Our Collective Intelligence Meets Your Claude

By etoro

Add etoro in Claude (opens in new tab)