Catalyst by Zoho

Official Claude Code plugin for Catalyst by Zoho — full-stack serverless cloud platform. With Skills that covers all services, SDKs, CLI, architecture patterns, pricing, migration guides, and Zoho MCP tool-based resource management.

  • Install in
  • Plugin source View source
  • Installs 25

Official Claude Code plugin for Catalyst by Zoho — full-stack serverless cloud platform. With Skills that covers all services, SDKs, CLI, architecture patterns, pricing, migration guides, and Zoho MCP tool-based resource management.

Other plugins

Frontend Design

Frontend design skill for UI/UX implementation

Superpowers

Core skills library for Claude Code: TDD, debugging, collaboration patterns, and proven techniques

Code Review

Automated code review for pull requests using multiple specialized agents with confidence-based scoring

Context7

Upstash Context7 MCP server for up-to-date documentation lookup. Connects to Context7's hosted remote MCP server (https://mcp.context7.com/mcp) — no local Node.js or npx required — to pull version-specific documentation and code examples directly from source repositories into your LLM context. Authenticate with Context7 when prompted.

Code Simplifier

Agent that simplifies and refines code for clarity, consistency, and maintainability while preserving functionality

Playwright

Browser automation and end-to-end testing MCP server by Microsoft. Enables Claude to interact with web pages, take screenshots, fill forms, click elements, and perform automated browser testing workflows.