Catalyst by Zoho

Build, deploy and host apps.

Add to Claude
(opens in new tab)

Catalyst by Zoho is a full-stack development platform for building web applications, APIs, automation workflows, and AI-powered software. The Codex plugin helps developers use Catalyst services directly from their coding workflow, making it easier to create backends, manage databases and storage, deploy applications, automate tasks, and integrate with Zoho and external services without switching between multiple tools.

Tools

  • ZohoMCP_executeTool
  • ZohoMCP_getFeatures
  • ZohoMCP_getSchema
  • ZohoMCP_listTools

Only use plugins from developers you trust. Anthropic does not control which tools developers make available and cannot verify that they will work as intended or that they won’t change.

View all plugins

Supabase

Auto-connect

Manage databases, authentication, and storage

Add Supabase in Claude (opens in new tab)

Cloudflare

Build websites and applications, and manage your Cloudflare account

Add Cloudflare in Claude (opens in new tab)

Vercel

Auto-connect

Analyze, debug, and manage projects and deployments

Add Vercel in Claude (opens in new tab)

Datadog

Auto-connect

Debug and resolve issues using Datadog telemetry

Add Datadog in Claude (opens in new tab)

Netlify

Create, deploy, manage, and secure websites on Netlify.

Add Netlify in Claude (opens in new tab)

Notion

Auto-connect

Connect your Notion workspace to search, update, and power workflows across tools

Add Notion in Claude (opens in new tab)