CB Insights

Predictive intelligence on private companies

Add to Claude
(opens in new tab)

Unleash Claude as your private markets research agent. Source companies, build market maps, draft investment memos, and monitor competitors — all powered by CB Insights' predictive intelligence. Tap into 11M+ double-validated company profiles, leading coverage of recent equity deals, proprietary taxonomies, unique scores, hidden signals, and over 20 years of bleeding-edge technology research to identify and analyze relevant, high-potential companies ahead of your competition. Built for corporate strategists seeking acquisition targets, VCs screening deal flow, and business development teams hunting new partners. If your work involves private companies, CB Insights delivers the insight you need to make your next move first.

Tools

  • api_chatcbi
  • api_rag
  • company_advanced_search
  • get_company_acquisitions
  • get_company_competitors
  • get_company_exits
  • get_company_funding
  • get_company_investments
  • get_company_investors
  • get_company_markets
  • get_company_news
  • get_company_outlook
  • get_company_profile
  • get_company_relationships
  • get_company_revenue

Only use plugins from developers you trust. Anthropic does not control which tools developers make available and cannot verify that they will work as intended or that they won’t change.

View all plugins

Stripe

Payment processing and financial infrastructure tools

By Stripe

Add Stripe in Claude (opens in new tab)

Retiring January 2027. Send QuickBooks invoices, estimates, payment links; get reports, bills, customers, leads, payroll, benchmarks and loans. Move to Intuit QuickBooks to keep working in Claude.

By Intuit QuickBooks

Add [Retiring] Intuit QuickBooks in Claude (opens in new tab)

Xero

Access your Xero financials from any conversation

By Xero Limited

Add Xero in Claude (opens in new tab)

Hostinger Connector

Manage your Hostinger services via Claude — deploy websites, launch eCommerce stores, configure domains and DNS, control VPS servers, run email marketing campaigns, and manage your subscriptions.

By Hostinger

Add Hostinger Connector in Claude (opens in new tab)

Interactive Brokers (IBKR)

Trade, invest, analyze, and manage global markets

By Interactive Brokers

Add Interactive Brokers (IBKR) in Claude (opens in new tab)

NetSuite

Connect Claude to NetSuite data for analysis & insights

By Oracle NetSuite

Add NetSuite in Claude (opens in new tab)