CData Connect AI

Managed MCP platform for 350 sources

Add to Claude
(opens in new tab)

Connect Claude to read, write, and act on 350+ enterprise data sources like Salesforce, Snowflake and NetSuite in real-time through one fully hosted remote MCP server. Connect AI is the only managed MCP platform built with semantic intelligence that understands your data's metadata and relationships across systems for multi-source analysis. Ensure trusted boundaries with enterprise security, granular permissions, and complete audit trails. Set up any source in minutes and get started free.

Tools

  • getTables
  • getSchemas
  • getProcedures
  • getProcedureParameters
  • getPrimaryKeys
  • getIndexes
  • getImportedKeys
  • getExportedKeys
  • getColumns
  • getCatalogs
  • execData
  • queryData

Only use plugins from developers you trust. Anthropic does not control which tools developers make available and cannot verify that they will work as intended or that they won’t change.

View all plugins

Google Cloud BigQuery

BigQuery: Advanced analytical insights for agents

By Google

Add Google Cloud BigQuery in Claude (opens in new tab)

Notion

Auto-connect

Connect your Notion workspace to search, update, and power workflows across tools

By Notion

Add Notion in Claude (opens in new tab)

Supabase

Auto-connect

Manage databases, authentication, and storage

By Supabase

Add Supabase in Claude (opens in new tab)

Airtable

Bring your structured data to Claude

By Airtable

Add Airtable in Claude (opens in new tab)

Cloudflare

Build websites and applications, and manage your Cloudflare account

By Cloudflare

Add Cloudflare in Claude (opens in new tab)

Lovable

Auto-connect

Build, iterate, inspect, and deploy Lovable apps

By Lovable

Add Lovable in Claude (opens in new tab)