CDS MCP

Model Context Protocol (MCP) server for AI-assisted development of CAP applications.

  • Install in
  • Plugin source View source
  • Installs 1,296

AI-assisted development of SAP Cloud Application Programming Model (CAP) projects. Search CDS models and CAP documentation.

Other plugins

Frontend Design

Frontend design skill for UI/UX implementation

Superpowers

Core skills library for Claude Code: TDD, debugging, collaboration patterns, and proven techniques

Code Review

Automated code review for pull requests using multiple specialized agents with confidence-based scoring

Context7

Upstash Context7 MCP server for up-to-date documentation lookup. Connects to Context7's hosted remote MCP server (https://mcp.context7.com/mcp) — no local Node.js or npx required — to pull version-specific documentation and code examples directly from source repositories into your LLM context. Authenticate with Context7 when prompted.

Code Simplifier

Agent that simplifies and refines code for clarity, consistency, and maintainability while preserving functionality

Playwright

Browser automation and end-to-end testing MCP server by Microsoft. Enables Claude to interact with web pages, take screenshots, fill forms, click elements, and perform automated browser testing workflows.