Celayix

Query Celayix workforce management data (employees, shifts, customers, sites, services, time off, qualifications) directly from the LLM.

Add to Claude
(opens in new tab)
  • Developer tierVerified plugins come from developers whose identity Anthropic has verified. Learn more. Verified
  • Made by Celayix

Connects your LLM to the hosted Celayix MCP server. Authenticate once with a Celayix MCP token (generated via the Celayix Token API) and ask the LLM natural questions like "show shifts for next week" or "who are our active customers?". Sessions are generated automatically — no per-tool login required.

Tools

  • read_employees
  • read_shifts
  • read_customers
  • read_sites
  • read_services
  • read_shift_log
  • read_time_off_requests
  • read_qualifications

Only use plugins from developers you trust. Anthropic does not control which tools developers make available and cannot verify that they will work as intended or that they won’t change.

View all plugins

Google Drive

Search, read, and upload files instantly

Add Google Drive in Claude (opens in new tab)

Gmail

Draft replies, summarize threads, & search your inbox

Add Gmail in Claude (opens in new tab)

Google Calendar

Manage your schedule and coordinate meetings effortlessly

Add Google Calendar in Claude (opens in new tab)

Microsoft 365

Access SharePoint, OneDrive, Outlook, and Teams directly in Claude

Add Microsoft 365 in Claude (opens in new tab)

Canva

Auto-connect

Search, create, autofill, and export Canva designs

Add Canva in Claude (opens in new tab)

Slack

Auto-connect

Send messages, create canvases, and fetch Slack data

Add Slack in Claude (opens in new tab)