Celigo

Build integrations on the Celigo platform with AI -- 30 skills covering flows, syncs, connections, exports/imports, mappings, scripts, settings forms, B2B/EDI, AI agents, APIs, topics, file storage, integrations, templates, access control, and troubleshooting.

Add to Claude
(opens in new tab)

What’s included

  • building-apisBuild Celigo APIs -- custom HTTP endpoints that let external systems push or query data synchronously through Celigo integrations. Use when creating APIs, proxying authenticated requests, exposing loo…
  • building-b2bBuild Celigo B2B Manager EDI integrations -- trading partner onboarding, EDI profiles, file definitions, X12/EDIFACT flow patterns, and transaction monitoring. Use when onboarding partners, editing ED…
  • building-flowsBuild Celigo flows -- pipelines that move data from source systems to destination systems on a schedule or in response to events. Covers scheduling, chaining, error management, and abstract/instance t…
  • building-mcp-serversBuild Celigo MCP server resources -- endpoints that expose Tools and builder-mode APIs to external AI agents and MCP clients. Use when creating MCP servers, linking tools or APIs, or configuring annot…
  • building-syncsBuild Celigo syncs (Celigo Data Ingestion) -- managed pipelines that replicate many tables from a source application into a data warehouse, with a historical backfill, incremental runs and schema-drif…
  • building-toolsBuild Celigo tool resources -- reusable building blocks that encapsulate lookups, imports, transforms, and branching behind input/output contracts. Callable from flows, APIs, AI agents, MCP servers, a…

  • /celigo-handlebarsAuthor or debug a Celigo Handlebars expression (mapping, HTTP body, SQL, URI, filter, or file path) using the helper catalog.
  • /celigo-mappingBuild a Celigo field mapping (Mapper 2.0 / Transformation 2.0) -- extracts, lookups, conditionals, and response mapping.
  • /celigo-plan-integrationPlan a new Celigo integration from requirements -- systems, data, schedule, error handling -- and produce a bottom-up build order. Design only; creates nothing.
  • /celigo-review-configReview a Celigo resource config (flow, export, import, connection, mapping) that I paste in, and flag issues against best practices.
  • /celigo-sqlWrite SQL for a Celigo RDBMS export or import (Snowflake, SQL Server, Postgres, MySQL, Oracle, BigQuery), with the right dialect and Handlebars.
  • /celigo-troubleshootDiagnose a failing, partial, empty, or stuck Celigo flow -- read its runs, errors, and execution logs, find the root cause, and say what to fix. Read-only until I ask for the fix.
View all plugins

Supabase

Auto-connect

Manage databases, authentication, and storage

Add Supabase in Claude (opens in new tab)

Superpowers

Core skills library for Claude Code: TDD, debugging, collaboration patterns, and proven techniques

Add Superpowers in Claude (opens in new tab)

Cloudflare

Build websites and applications, and manage your Cloudflare account

Add Cloudflare in Claude (opens in new tab)

Small Business

Pre-built small business workflows to help you run and grow your business. Supports a majority of the tools you already use. You approve every step that touches money or customers. Install and then ask Claude to help you get onboarded.

Add Small Business in Claude (opens in new tab)

Lovable

Auto-connect

Build, iterate, inspect, and deploy Lovable apps

Add Lovable in Claude (opens in new tab)

Notion

Auto-connect

Connect your Notion workspace to search, update, and power workflows across tools

Add Notion in Claude (opens in new tab)