Celigo

Build and manage automations across hundreds of apps

Add to Claude
(opens in new tab)

Celigo's integrator.io is an intelligent automation platform built for limitless scale and mission critical use cases, from deterministic to fully agentic. Expose Celigo's connectivity and composite services, backed by hundreds of connectors, to give agents real business context for the problems they solve. Build and manage automations, across your business applications using natural language commands, all without compromising on security or governance.

Tools

  • cancel_flow_run
  • cancel_storage_upload
  • delete_lookup_cache_data
  • delete_resource
  • get_flow_error_retry_data
  • get_schema
  • get_skill
  • get_storage_file_download_url
  • install_template
  • list_ai_agents
  • list_apis
  • list_audit_log_entries
  • list_connections
  • list_current_jobs
  • list_edi_profiles
  • list_edi_transactions
  • list_environments
  • list_execution_logs
  • list_exports
  • list_file_definitions
  • list_flow_errors
  • list_flow_runs
  • list_flows
  • list_guardrails

Only use plugins from developers you trust. Anthropic does not control which tools developers make available and cannot verify that they will work as intended or that they won’t change.

View all plugins

Supabase

Auto-connect

Manage databases, authentication, and storage

By Supabase

Add Supabase in Claude (opens in new tab)

Vercel

Auto-connect

Analyze, debug, and manage projects and deployments

By Vercel

Add Vercel in Claude (opens in new tab)

Zapier

Automate workflows across 10k+ apps. Run one-off actions or build automations with triggers and actions for Facebook Lead Ads, Typeform, LinkedIn, Instagram, YouTube, Google Ads, Telegram, webhooks.

By Zapier

Add Zapier in Claude (opens in new tab)

Datadog

Auto-connect

Debug and resolve issues using Datadog telemetry

By Datadog

Add Datadog in Claude (opens in new tab)

Netlify

Create, deploy, manage, and secure websites on Netlify.

By Netlify

Add Netlify in Claude (opens in new tab)

Lovable

Auto-connect

Build, iterate, inspect, and deploy Lovable apps

By Lovable

Add Lovable in Claude (opens in new tab)