Cerebrium Skills

Official Cerebrium agent skills and hosted docs MCP: deploy and operate real-time AI workloads on serverless GPU and CPU (REST, streaming, WebSocket and async endpoints), with verified cerebrium.toml, hardware and autoscaling guidance.

Add to Claude
(opens in new tab)

What’s included

  • Cerebrium DocsConnects to cerebrium.ai

  • cerebriumUse for any Cerebrium task: deploying Python code to serverless GPU or CPU, writing or fixing cerebrium.toml, choosing hardware and regions, calling deployed endpoints (REST, streaming, WebSocket, asy…
View all plugins

Supabase

Auto-connect

Manage databases, authentication, and storage

Add Supabase in Claude (opens in new tab)

Vercel

Auto-connect

Analyze, debug, and manage projects and deployments

Add Vercel in Claude (opens in new tab)

Superpowers

Core skills library for Claude Code: TDD, debugging, collaboration patterns, and proven techniques

Add Superpowers in Claude (opens in new tab)

Cloudflare

Build websites and applications, and manage your Cloudflare account

Add Cloudflare in Claude (opens in new tab)

Netlify

Create, deploy, manage, and secure websites on Netlify.

Add Netlify in Claude (opens in new tab)

Datadog

Auto-connect

Debug and resolve issues using Datadog telemetry

Add Datadog in Claude (opens in new tab)