Certificate Maker

Turn a list of names into certificates to print: one finished page for each person, all in the same design, with the reason, the date and lines to sign on. For a sports club, a class, a course or a team at work.

Add to Claude
(opens in new tab)

What’s included

  • Pagespool for CairoSVGConnects to api.pagespool.com

  • certificate-makerUse when someone wants a certificate, an award or a diploma to print, a single one or one for each name on a list, such as an award for a sports team, a school class or a medal ceremony, an employee o…
View all plugins

Adobe

Design, combine, and edit with Adobe pro tools

Add Adobe in Claude (opens in new tab)

Small Business

Pre-built small business workflows to help you run and grow your business. Supports a majority of the tools you already use. You approve every step that touches money or customers. Install and then ask Claude to help you get onboarded.

Add Small Business in Claude (opens in new tab)

Miro

Access and create new content on Miro boards

Add Miro in Claude (opens in new tab)

Google Drive

Search, read, and upload files instantly

Add Google Drive in Claude (opens in new tab)

Microsoft 365

Access SharePoint, OneDrive, Outlook, and Teams directly in Claude

Add Microsoft 365 in Claude (opens in new tab)

Canva

Auto-connect

Search, create, autofill, and export Canva designs

Add Canva in Claude (opens in new tab)