Ceviche

Ask questions about your fund's bills, approvals and allocations in Ceviche. Read-only.

Add to Claude
(opens in new tab)

Ceviche is the finance operations platform for venture funds and fund administrators: bills, approvals, and allocations across funds and entities.

Ceviche MCP gives Claude read-only access to your team's books in Ceviche, so a CFO or finance lead can ask questions in plain language and get answers with exact numbers and links back to the records.

What you can ask:

- Spend by vendor, entity, project, month or quarter

- Which bills are waiting on approval, and who they're waiting on

- How a bill was allocated across funds

- Totals, counts and averages across the whole team's books, computed by Ceviche rather than estimated

How it works:

- Sign in with your Ceviche account. Claude sees exactly what you can see in Ceviche, and nothing more.

- Every tool is read-only. Claude cannot create, change, approve or pay anything.

- Ceviche MCP is turned on per team. Contact Ceviche (operations@ceviche.ai) to turn it on.

Tools

  • aggregate
  • describe
  • fetch
  • search
  • whoami

Only use plugins from developers you trust. Anthropic does not control which tools developers make available and cannot verify that they will work as intended or that they won’t change.

View all plugins

DocSend

Manage data rooms, track engagement, and move deals forward with Dropbox DocSend in Claude

Add DocSend in Claude (opens in new tab)

Airwallex

Manage global finances

Add Airwallex in Claude (opens in new tab)

Zoho Sign

Digital signature workflows for businesses

Add Zoho Sign in Claude (opens in new tab)

Papermark

Manage your data rooms and tracked documents from Claude

Add Papermark in Claude (opens in new tab)

Intralinks DealCentre AI

AI-powered access to DealCentre AI data rooms for M&A due diligence

Add Intralinks DealCentre AI in Claude (opens in new tab)

PaperOffice

Built for companies. Ready for AI agents. The headless DMS for Claude: search, read, extract, approve, send for signing and archive documents in your own account, with your permissions.

Add PaperOffice in Claude (opens in new tab)