Chameleon Control

Chameleon Control for Claude: ask about the buildings, apartments and controllers you manage in Chameleon Admin. Read-only. For Chameleon customers in the European Union.

Add to Claude
(opens in new tab)

What’s included

  • Chameleon ControlConnects to ai.chameleon-smarthome.com

  • controlHow to answer questions about Chameleon projects, buildings, apartments, controllers, heating zones and meters with the Chameleon Control connector, and how to connect it. Use whenever the user mentio…

  • /project-healthWeekly health report for one Chameleon project
View all plugins

Supabase

Auto-connect

Manage databases, authentication, and storage

Add Supabase in Claude (opens in new tab)

Vercel

Auto-connect

Analyze, debug, and manage projects and deployments

Add Vercel in Claude (opens in new tab)

Small Business

Pre-built small business workflows to help you run and grow your business. Supports a majority of the tools you already use. You approve every step that touches money or customers. Install and then ask Claude to help you get onboarded.

Add Small Business in Claude (opens in new tab)

Cloudflare

Build websites and applications, and manage your Cloudflare account

Add Cloudflare in Claude (opens in new tab)

Datadog

Auto-connect

Debug and resolve issues using Datadog telemetry

Add Datadog in Claude (opens in new tab)

Netlify

Create, deploy, manage, and secure websites on Netlify.

Add Netlify in Claude (opens in new tab)