Chamelio

Search contracts, track and start legal workflows, and ask Chamelio's AI legal agent.

Add to Claude
(opens in new tab)

Chamelio is an AI-native intelligence platform for in-house legal teams. The Chamelio connector lets Claude search your contract repository, track and start legal requests, and hand complex questions to Chamelio's AI legal agent. Ask things like "find our MSA with Acme and summarize the key terms", "which NDA requests are still waiting on legal review?" or "start a new NDA request for Anthropic".

With Chamelio in Claude you can:

• Search contracts by name or structured fields, and read extracted fields, summaries and attributes.

• See which tasks are in progress, what step each is waiting on, and who is involved.

• Start a new workflow run, such as an NDA request, after confirming the values with you.

• Get download links for signed documents from completed workflows.

• Delegate multi-contract questions and comparisons to the Chamelio agent.

Every tool runs as the signed-in Chamelio user. The connector never approves, signs, edits or deletes contracts. Requires the MCP feature, which your Chamelio admin turns on.

Tools

  • ask_chamelio_agent
  • download_file
  • follow_up_with_chamelio_agent
  • get_current_user
  • get_document
  • get_signed_documents
  • get_task
  • get_workflow_schema
  • global_search
  • initiate_workflow
  • list_document_types
  • list_org_fields
  • list_tasks
  • list_users
  • list_workflows
  • respond_to_agent_approval
  • search_documents

Only use plugins from developers you trust. Anthropic does not control which tools developers make available and cannot verify that they will work as intended or that they won’t change.

View all plugins

Wispr Flow

Auto-connect

Your meetings, notes, and tasks from Wispr Flow — now native context for Claude.

Add Wispr Flow in Claude (opens in new tab)

Notion

Auto-connect

Connect your Notion workspace to search, update, and power workflows across tools

Add Notion in Claude (opens in new tab)

Atlassian

Auto-connect

Search, read and update Jira, Confluence, Bitbucket, Loom and other Atlassian apps with your existing Atlassian permissions.

Add Atlassian in Claude (opens in new tab)

HubSpot

Auto-connect

CRM context for every answer, insight, and action

Add HubSpot in Claude (opens in new tab)

Linear

Auto-connect

Manage issues, projects & team workflows in Linear

Add Linear in Claude (opens in new tab)

Granola

Auto-connect

The AI notepad for meetings, now in Claude. Ask about your notes, transcripts and meeting context.

Add Granola in Claude (opens in new tab)