ChargebackDesk

Respond to Stripe chargebacks and disputes before the deadline: see each dispute, gather evidence from your own records and review the response. It is sent from our website, by your tap or Autopilot.

Other plugins

Frontend Design

Frontend design skill for UI/UX implementation

Superpowers

Core skills library for Claude Code: TDD, debugging, collaboration patterns, and proven techniques

Code Review

Automated code review for pull requests using multiple specialized agents with confidence-based scoring

Context7

Upstash Context7 MCP server for up-to-date documentation lookup. Connects to Context7's hosted remote MCP server (https://mcp.context7.com/mcp) — no local Node.js or npx required — to pull version-specific documentation and code examples directly from source repositories into your LLM context. Authenticate with Context7 when prompted.

Code Simplifier

Agent that simplifies and refines code for clarity, consistency, and maintainability while preserving functionality

Playwright

Browser automation and end-to-end testing MCP server by Microsoft. Enables Claude to interact with web pages, take screenshots, fill forms, click elements, and perform automated browser testing workflows.