Chariot

Manage your nonprofit's DAF donations and deposits

Add to Claude
(opens in new tab)

Manage your nonprofit's gift processing directly from Claude. Connect your Chariot account to look up, create, and reconcile donations, process checks received by mail, and edit donation details. Manage the custom properties and policies that automate your donation pipeline, read deposits, ledger transactions, and invoices, and export your data for reporting. Built for nonprofits and their finance teams, Chariot brings your entire donation workflow—records, deposits, reconciliation, and reporting—into your conversation, with secure OAuth access scoped to exactly the data and actions you authorize.

Tools

  • add_policy_clause
  • add_policy_section
  • assign_property
  • bulk_create_enum_options
  • count_donations
  • create_asset_upload_url
  • create_donation
  • create_enum_option
  • create_export
  • create_filter_view
  • create_payment_source
  • create_property
  • delete_donation
  • delete_enum_option
  • delete_filter_view
  • delete_policy
  • delete_property
  • finalize_upload
  • get_dafpay_components
  • get_deposit
  • get_donation
  • get_export
  • get_export_download_url
  • get_invoice

Only use plugins from developers you trust. Anthropic does not control which tools developers make available and cannot verify that they will work as intended or that they won’t change.

View all plugins

Stripe

Payment processing and financial infrastructure tools

By Stripe

Add Stripe in Claude (opens in new tab)

Retiring January 2027. Send QuickBooks invoices, estimates, payment links; get reports, bills, customers, leads, payroll, benchmarks and loans. Move to Intuit QuickBooks to keep working in Claude.

By Intuit QuickBooks

Add [Retiring] Intuit QuickBooks in Claude (opens in new tab)

Xero

Access your Xero financials from any conversation

By Xero Limited

Add Xero in Claude (opens in new tab)

NetSuite

Connect Claude to NetSuite data for analysis & insights

By Oracle NetSuite

Add NetSuite in Claude (opens in new tab)

freee

freeeの各種プロダクトへのデータ下書作成、自動登録、登録済みデータの分析 / Draft, register, and analyze data across freee products

By freee K.K.

Add freee in Claude (opens in new tab)

Ramp

Auto-connect

Analyze spend and handle expenses, bills and approvals in Ramp

By Ramp

Add Ramp in Claude (opens in new tab)