ChartMogul

Analyze subscribers, recurring revenue, and churn

Add to Claude
(opens in new tab)

ChartMogul’s MCP server gives AI assistants secure access to your subscription analytics and customer data. Analyze MRR, ARR, churn, retention, cohorts, subscriptions, revenue trends, and customer activity using natural language. Investigate business performance, identify growth opportunities, uncover churn drivers, explore customer relationships, and answer complex questions about your SaaS business. Built for founders and go-to-market, product, and finance teams, it turns ChartMogul data into actionable insights and faster decisions.

Tools

  • ARPA
  • ASP
  • CMRR
  • CMRR_movements
  • LTV
  • MRR_and_ARR
  • MRR_movements
  • account_retention_for_benchmarks
  • benchmarks
  • benchmarks_metadata
  • benchmarks_segmented
  • cash_flow
  • cash_flow_analytics
  • cash_flow_summary
  • cfl_reference
  • cfl_reference_for_plan_filters
  • churn_summary
  • churned_subscribers
  • cohorts
  • cohorts_summary
  • currency_fluctuation
  • currency_fluctuation_summary
  • customer_count
  • free_and_paid_subscriber_movements

Only use plugins from developers you trust. Anthropic does not control which tools developers make available and cannot verify that they will work as intended or that they won’t change.

View all plugins

Retiring January 2027. Send QuickBooks invoices, estimates, payment links; get reports, bills, customers, leads, payroll, benchmarks and loans. Move to Intuit QuickBooks to keep working in Claude.

By Intuit QuickBooks

Add [Retiring] Intuit QuickBooks in Claude (opens in new tab)

Shopify

Build, manage, and analyze your Shopify store

By Shopify

Add Shopify in Claude (opens in new tab)

HubSpot

Auto-connect

CRM context for every answer, insight, and action

By HubSpot

Add HubSpot in Claude (opens in new tab)

monday.com

Auto-connect

monday.com project management & CRM for projects, tasks, portfolios, boards, workflows, milestones, dependencies, forms, dashboards, cross-project portfolio status, and critical paths.

By monday.com

Add monday.com in Claude (opens in new tab)

Stripe

Payment processing and financial infrastructure tools

By Stripe

Add Stripe in Claude (opens in new tab)

Apollo.io

Auto-connect

Find leads by hiring and funding signals, enrich contacts, and manage outreach sequences

By Apollo.io

Add Apollo.io in Claude (opens in new tab)