Chaser

Task management and project tracking inside Slack

Add to Claude
(opens in new tab)

Chaser is a Slack-native project management and task app built for teams that already work in Slack. Instead of switching to a separate tool, your team creates, assigns, and tracks tasks right inside Slack conversations—no new app to learn and no training required.

Tools

  • tasks_acknowledge
  • tasks_complete
  • tasks_complete_for
  • tasks_complete_for_all
  • tasks_create
  • tasks_delete
  • tasks_info
  • tasks_list
  • tasks_log_time
  • tasks_reopen
  • tasks_update

Only use plugins from developers you trust. Anthropic does not control which tools developers make available and cannot verify that they will work as intended or that they won’t change.

View all plugins

Wispr Flow

Auto-connect

Your meetings, notes, and tasks from Wispr Flow — now native context for Claude.

By Wispr Flow

Add Wispr Flow in Claude (opens in new tab)

Notion

Auto-connect

Connect your Notion workspace to search, update, and power workflows across tools

By Notion

Add Notion in Claude (opens in new tab)

Atlassian

Auto-connect

Search, read and update Jira, Confluence, Bitbucket, Loom and other Atlassian apps with your existing Atlassian permissions.

By Atlassian

Add Atlassian in Claude (opens in new tab)

HubSpot

Auto-connect

CRM context for every answer, insight, and action

By HubSpot

Add HubSpot in Claude (opens in new tab)

Linear

Auto-connect

Manage issues, projects & team workflows in Linear

By Linear (Linear Orbit, Inc.)

Add Linear in Claude (opens in new tab)

Granola

Auto-connect

The AI notepad for meetings, now in Claude. Ask about your notes, transcripts and meeting context.

By Granola

Add Granola in Claude (opens in new tab)