Chatamatic

Set up comment-to-DM campaigns on Instagram, Facebook, Threads, LinkedIn and WhatsApp from your AI: when someone comments or messages a keyword, Chatamatic sends them your link, freebie or lead magnet.

Add to Claude
(opens in new tab)

What’s included

  • ChatamaticConnects to mcp.chatamatic.io

  • comment-to-dmSet up comment-to-DM and keyword DM campaigns with Chatamatic on Instagram, Facebook, WhatsApp, Threads and LinkedIn: when someone comments, DMs or messages a keyword ("Comment GUIDE and I'll send you…
View all plugins

Small Business

Pre-built small business workflows to help you run and grow your business. Supports a majority of the tools you already use. You approve every step that touches money or customers. Install and then ask Claude to help you get onboarded.

Add Small Business in Claude (opens in new tab)

Gmail

Draft replies, summarize threads, & search your inbox

Add Gmail in Claude (opens in new tab)

Microsoft 365

Access SharePoint, OneDrive, Outlook, and Teams directly in Claude

Add Microsoft 365 in Claude (opens in new tab)

Slack

Auto-connect

Send messages, create canvases, and fetch Slack data

Add Slack in Claude (opens in new tab)

Shopify

Build, manage, and analyze your Shopify store

Add Shopify in Claude (opens in new tab)

HubSpot

Auto-connect

CRM context for every answer, insight, and action

Add HubSpot in Claude (opens in new tab)