Chatbase

Official MCP server for your AI customer support chatbot and help desk: work tickets, fix wrong answers, update knowledge, review conversations, leads and calls.

Add to Claude
(opens in new tab)

The official Chatbase customer support MCP server and Claude connector. Chatbase is an AI customer support platform and AI agent builder for customer service and customer experience. Teams train AI chatbots on their own documents, help center and private data (a no-code knowledge base) and run them as live chat on their website, WhatsApp, Instagram, Messenger, Slack and email, and as AI voice agents on the phone. Human handoff goes through the Chatbase help desk, HubSpot or Salesforce. Agents also take ecommerce actions such as Shopify orders and Stripe refunds, and handle lead generation and lead capture, with leads sent to your CRM or Zapier.

What Claude can do in your Chatbase workspace:

Help desk ticketing: search, read, create and update support tickets, reply to customers, add internal notes, and check teams and statuses.

Fix wrong answers: search and export conversations and call transcripts, find the questions your AI agent could not answer, then add or edit knowledge sources (links, text, Q&A) and retrain.

Leads: read the leads and customer data your agents collect, for follow-up in your CRM.

Analytics: conversations, sentiment, escalations and ratings per agent.

Agents: create, clone and update support agents, for example one per store, brand or agency client, and configure actions and widgets.

Example requests: "Find the questions my agent couldn't answer this week and turn the top ones into Q&A." "Rank today's leads as hot, warm or cold." "Our return window is now 45 days, not 30: update my agent." "Write this week's support report for leadership."

Setup and access: remote MCP server, nothing to install. Sign in with Chatbase over OAuth 2.1, no API key. You choose permissions per resource, read-only is supported, and delete and export are off by default. Works in Claude, Claude Code and any MCP client. A Chatbase account is required.

Tools

  • chatbase_list_agents
  • chatbase_create_agent
  • chatbase_create_source
  • chatbase_search_conversations
  • chatbase_list_tickets
  • chatbase_get_agent_analytics
  • chatbase_create_ticket_message
  • chatbase_update_ticket
  • chatbase_open_app
  • chatbase_whoami
  • chatbase_chat
  • chatbase_get_agent
  • chatbase_clone_agent
  • chatbase_update_agent
  • chatbase_update_agent_styles
  • chatbase_update_agent_auto_retrain
  • chatbase_delete_agent
  • chatbase_list_sources
  • chatbase_get_source
  • chatbase_get_sources_summary
  • chatbase_update_source
  • chatbase_delete_source
  • chatbase_export_conversations
  • chatbase_update_conversation

Only use plugins from developers you trust. Anthropic does not control which tools developers make available and cannot verify that they will work as intended or that they won’t change.

View all plugins

Small Business

Pre-built small business workflows to help you run and grow your business. Supports a majority of the tools you already use. You approve every step that touches money or customers. Install and then ask Claude to help you get onboarded.

Add Small Business in Claude (opens in new tab)

Notion

Auto-connect

Connect your Notion workspace to search, update, and power workflows across tools

Add Notion in Claude (opens in new tab)

HubSpot

Auto-connect

CRM context for every answer, insight, and action

Add HubSpot in Claude (opens in new tab)

ClickUp

Auto-connect

Project management & collaboration for teams & agents

Add ClickUp in Claude (opens in new tab)

Wispr Flow

Auto-connect

Your meetings, notes, and tasks from Wispr Flow — now native context for Claude.

Add Wispr Flow in Claude (opens in new tab)

Gmail

Draft replies, summarize threads, & search your inbox

Add Gmail in Claude (opens in new tab)