Chattermill

Connect your AI agent to Chattermill customer feedback. Includes the Chattermill MCP server (sign in with your Chattermill account) and the chattermill-best-practices skill, which covers discovery, filters and deep links back into the app.

Other plugins

Frontend Design

Frontend design skill for UI/UX implementation

Superpowers

Core skills library for Claude Code: TDD, debugging, collaboration patterns, and proven techniques

Code Review

Automated code review for pull requests using multiple specialized agents with confidence-based scoring

Context7

Upstash Context7 MCP server for up-to-date documentation lookup. Connects to Context7's hosted remote MCP server (https://mcp.context7.com/mcp) — no local Node.js or npx required — to pull version-specific documentation and code examples directly from source repositories into your LLM context. Authenticate with Context7 when prompted.

Code Simplifier

Agent that simplifies and refines code for clarity, consistency, and maintainability while preserving functionality

Playwright

Browser automation and end-to-end testing MCP server by Microsoft. Enables Claude to interact with web pages, take screenshots, fill forms, click elements, and perform automated browser testing workflows.