Omnichannel Customer Support - Chatway

Manage omnichannel customer support in Claude with Chatway. Reply to customers across website live chat, WhatsApp Business, Facebook Messenger, Instagram DMs, and email in one shared inbox. Use AI to answer questions from your knowledge base, triage and assign conversations, hand off to human agents, and analyze support trends. Chatway’s customer service helpdesk includes a built-in AI chatbot, ticketing, automations, and mobile apps. Works with Shopify, WordPress, Wix, and any website.

Other plugins

Frontend Design

Frontend design skill for UI/UX implementation

Superpowers

Core skills library for Claude Code: TDD, debugging, collaboration patterns, and proven techniques

Code Review

Automated code review for pull requests using multiple specialized agents with confidence-based scoring

Context7

Upstash Context7 MCP server for up-to-date documentation lookup. Connects to Context7's hosted remote MCP server (https://mcp.context7.com/mcp) — no local Node.js or npx required — to pull version-specific documentation and code examples directly from source repositories into your LLM context. Authenticate with Context7 when prompted.

Code Simplifier

Agent that simplifies and refines code for clarity, consistency, and maintainability while preserving functionality

Playwright

Browser automation and end-to-end testing MCP server by Microsoft. Enables Claude to interact with web pages, take screenshots, fill forms, click elements, and perform automated browser testing workflows.