chDB
Anthropic verified- Plugin sourceView source
Other plugins
Frontend Design
Anthropic verifiedFrontend design skill for UI/UX implementation
Superpowers
Anthropic verifiedCore skills library for Claude Code: TDD, debugging, collaboration patterns, and proven techniques
Code Review
Anthropic verifiedAutomated code review for pull requests using multiple specialized agents with confidence-based scoring
Context7
Anthropic verifiedUpstash Context7 MCP server for up-to-date documentation lookup. Connects to Context7's hosted remote MCP server (https://mcp.context7.com/mcp) — no local Node.js or npx required — to pull version-specific documentation and code examples directly from source repositories into your LLM context. Authenticate with Context7 when prompted.
Code Simplifier
Anthropic verifiedAgent that simplifies and refines code for clarity, consistency, and maintainability while preserving functionality
Playwright
Anthropic verifiedBrowser automation and end-to-end testing MCP server by Microsoft. Enables Claude to interact with web pages, take screenshots, fill forms, click elements, and perform automated browser testing workflows.