Checkatrade

Find trusted local tradespeople and book fixed-price jobs — without leaving Claude.

Add to Claude
(opens in new tab)

Checkatrade connects Claude to the UK's trusted network of vetted,

reviewed tradespeople — plumbers, electricians, builders, handymen,

roofers, plasterers, carpenters and joiners, painters and decorators,

tilers, kitchen and bathroom fitters, locksmiths, gardeners and

landscapers, plus Gas Safe registered heating engineers and many more

trades.

Just give a UK postcode and describe the job in plain English. Whether

it's a leaking or dripping tap, a broken boiler, no hot water, a blocked

drain or toilet, a burst pipe, faulty wiring, a tripping fuse box, a roof

leak or missing tiles, damp, an odd job for a handyman, a repair, an

emergency callout, or a bigger project like a renovation, loft conversion

or extension — Claude returns ranked local results with star ratings,

review counts, Checkatrade badges, contact numbers and direct profile

links, so you can compare trades and get in touch.

For common, straightforward jobs — boiler servicing and repair, gas

safety certificates (CP12), central heating maintenance, and basic

plumbing or electrical work — Claude can also surface fixed-price

Checkatrade Express options and guide you through booking one from start

to finish: collecting your details, gathering the time slots that suit

you, and handing off to secure payment.

Every tradesperson is background-checked and rated by real customers, so

you can hire with confidence. No account, sign-up or login needed — just

a valid UK postcode and a description of what needs doing.

Tools

  • bookExpressJobV1
  • findTradespeopleV1

Only use plugins from developers you trust. Anthropic does not control which tools developers make available and cannot verify that they will work as intended or that they won’t change.

View all plugins

idealista

Find properties to buy or rent

Add idealista in Claude (opens in new tab)

Thumbtack

Find and hire local pros in Claude

Add Thumbtack in Claude (opens in new tab)

Find & book local Taskrabbit services near you

Add Taskrabbit Booking Assistance in Claude (opens in new tab)

Google Drive

Search, read, and upload files instantly

Add Google Drive in Claude (opens in new tab)

Gmail

Draft replies, summarize threads, & search your inbox

Add Gmail in Claude (opens in new tab)

Google Calendar

Manage your schedule and coordinate meetings effortlessly

Add Google Calendar in Claude (opens in new tab)