Checkly

Checkly skills for creating, testing, and managing monitoring checks with AI coding agents.

Add to Claude
(opens in new tab)

What’s included

  • checklySet up, create, test and manage monitoring checks using the Checkly CLI. Use when working with API Checks, Browser Checks, URL Monitors, ICMP Monitors, Playwright Check Suites, Heartbeat Monitors, Ale…
  • playwright-best-practices-for-agentsAgent-first best practices for writing, structuring, debugging, and stabilizing Playwright tests in TypeScript/JavaScript, built around Playwright's agent CLI (`playwright-cli`) and no-GUI agentic deb…
View all plugins

Supabase

Auto-connect

Manage databases, authentication, and storage

Add Supabase in Claude (opens in new tab)

Vercel

Auto-connect

Analyze, debug, and manage projects and deployments

Add Vercel in Claude (opens in new tab)

Cloudflare

Build websites and applications, and manage your Cloudflare account

Add Cloudflare in Claude (opens in new tab)

Datadog

Auto-connect

Debug and resolve issues using Datadog telemetry

Add Datadog in Claude (opens in new tab)

Superpowers

Core skills library for Claude Code: TDD, debugging, collaboration patterns, and proven techniques

Add Superpowers in Claude (opens in new tab)

Playwright

Browser automation and end-to-end testing MCP server by Microsoft. Enables Claude to interact with web pages, take screenshots, fill forms, click elements, and perform automated browser testing workflows.

Add Playwright in Claude (opens in new tab)