Checkly

Access and manage your monitors, tests, alerts, and status pages.

Add to Claude
(opens in new tab)

Checkly MCP is Checkly’s official MCP server, allowing you to inspect checks, test sessions, Rocky root cause analysis, result assets, status pages, incidents, and account context.

Use it when your agent needs live Checkly account context, check status, check results, test sessions, root cause analyses, result assets, status pages, incidents, account environment variables, or to trigger existing checks.

Tools

  • create-account-environment-variable
  • create-status-page-incident
  • fetch-check-result-asset
  • fetch-test-session-result-asset
  • get-account-entitlements
  • get-account-environment-variable
  • get-check-performance-summary
  • get-check-result
  • get-error-group-root-cause-analyses
  • get-root-cause-analysis
  • get-status-page
  • get-status-page-incident
  • get-test-session
  • get-test-session-result
  • invite-account-member
  • list-account-environment-variables
  • list-account-members
  • list-check-result-assets
  • list-check-results
  • list-check-stats
  • list-status-page-incidents
  • list-status-pages
  • list-test-session-result-assets
  • list-test-session-results

Only use plugins from developers you trust. Anthropic does not control which tools developers make available and cannot verify that they will work as intended or that they won’t change.

View all plugins

Atlassian

Auto-connect

Search, read and update Jira, Confluence, Bitbucket, Loom and other Atlassian apps with your existing Atlassian permissions.

By Atlassian

Add Atlassian in Claude (opens in new tab)

Supabase

Auto-connect

Manage databases, authentication, and storage

By Supabase

Add Supabase in Claude (opens in new tab)

Vercel

Auto-connect

Analyze, debug, and manage projects and deployments

By Vercel

Add Vercel in Claude (opens in new tab)

Linear

Auto-connect

Manage issues, projects & team workflows in Linear

By Linear (Linear Orbit, Inc.)

Add Linear in Claude (opens in new tab)

Context7

Up-to-date docs for LLMs and AI code editors

By Context7

Add Context7 in Claude (opens in new tab)

Cloudflare

Build websites and applications, and manage your Cloudflare account

By Cloudflare

Add Cloudflare in Claude (opens in new tab)