Checkout.com

Investigate, troubleshoot, and understand payment operations.

Add to Claude
(opens in new tab)

The Checkout.com MCP provides direct access to the documentation, guidance, and operational tools for onboarding and investigating payments in natural language. Explore our documentation and API schemas, look up payment details, payment history, entities and processing channels in your Production account (read-only).

GET ONBOARDING GUIDANCE: Ask your AI agent to use the Guide tool to help you choose the best integration path for your use case and tech stack.

FIND INFORMATION: Search through the docs, browse API schemas, read integration guides, or troubleshoot issues directly from your code editor.

INVESTIGATE PAYMENT OPERATIONS: Query payment data and statuses, and review your payment operations.

Tools

  • developer-documentation___api_search
  • developer-documentation___docs_fetch
  • developer-documentation___docs_search
  • developer-documentation___get_operation
  • developer-documentation___get_schema
  • developer-documentation___guide
  • developer-documentation___list_operations
  • developer-documentation___support_search
  • payment-actions___get_payment_actions
  • payment-actions___get_payment_details
  • payment-actions___list_entities
  • payment-actions___list_processing_channels

Only use plugins from developers you trust. Anthropic does not control which tools developers make available and cannot verify that they will work as intended or that they won’t change.

View all plugins

Intuit QuickBooks

Categorize bank transactions, reconcile accounts, send invoices, and run reports with QuickBooks in Claude.

By Intuit QuickBooks

Add Intuit QuickBooks in Claude (opens in new tab)

Intuit Accountant Suite

Beta

Categorize, reconcile, close and report on QuickBooks client books, built for accounting and bookkeeping firms.

By Intuit QuickBooks

Add Intuit Accountant Suite in Claude (opens in new tab)

Pennylane

Ask Claude about your Pennylane data: invoices, bank transactions, ledger, financial statements and VAT, read-only.

By Pennylane

Add Pennylane in Claude (opens in new tab)

AnythingMCP

Connect Claude to SAP, weclapp, DATEV, Odoo, Etsy, Shopware, Billbee, Sendcloud, Deutsche Bahn, Telegram, Bundesbank & 180+ business APIs — or turn any REST, SOAP, GraphQL or SQL API into MCP tools.

By helpcode.ai

Add AnythingMCP in Claude (opens in new tab)

Gemini

Connect AI assistants to live crypto markets, prediction markets, your trading accounts, all through our secure read-only plugin

By Gemini Space Station, LLC

Add Gemini in Claude (opens in new tab)

etoro

etoro. Where Our Collective Intelligence Meets Your Claude

By etoro

Add etoro in Claude (opens in new tab)