ChEMBL

Access the ChEMBL Database

Add to Claude
(opens in new tab)

The ChEMBL Connector gives Claude access to the ChEMBL Database, a manually curated resource of bioactive drug-like compounds with quantitative binding and functional data against biological targets.

Tools

  • get_admet
  • get_bioactivity
  • compound_search
  • drug_search
  • get_mechanism
  • target_search
View all plugins

Vercel

Auto-connect

Analyze, debug, and manage projects and deployments

By Vercel

Add Vercel in Claude (opens in new tab)

PubMed

Search biomedical literature from PubMed

By Anthropic

Add PubMed in Claude (opens in new tab)

Context7

Up-to-date docs for LLMs and AI code editors

By Context7

Add Context7 in Claude (opens in new tab)

Stripe

Payment processing and financial infrastructure tools

By Stripe

Add Stripe in Claude (opens in new tab)

mgdb: metagenomic database

New

Explore proteins and genomes from public archives

By Anthropic

Add mgdb: metagenomic database in Claude (opens in new tab)

Clinical Trials

Access ClinicalTrials.gov data

By Anthropic

Add Clinical Trials in Claude (opens in new tab)