Chess Analysis

Paste a finished chess game and see where it turned. Claude has Stockfish check every move, explains the blunders and the stronger moves, and gives you a page to print with boards and a chart. Up to twelve positions or puzzles in one PDF work too.

Add to Claude
(opens in new tab)

What’s included

  • Pagespool for StockfishConnects to api.pagespool.com

  • chess-analysisUse when someone wants a finished chess game reviewed or analyzed, from a PGN, a pasted list of moves or a score sheet, asks where they went wrong, why they lost, which moves were blunders or what the…
View all plugins

Google Drive

Search, read, and upload files instantly

Add Google Drive in Claude (opens in new tab)

Microsoft 365

Access SharePoint, OneDrive, Outlook, and Teams directly in Claude

Add Microsoft 365 in Claude (opens in new tab)

Slack

Auto-connect

Send messages, create canvases, and fetch Slack data

Add Slack in Claude (opens in new tab)

Notion

Auto-connect

Connect your Notion workspace to search, update, and power workflows across tools

Add Notion in Claude (opens in new tab)

Atlassian

Auto-connect

Search, read and update Jira, Confluence, Bitbucket, Loom and other Atlassian apps with your existing Atlassian permissions.

Add Atlassian in Claude (opens in new tab)

Linear

Auto-connect

Manage issues, projects & team workflows in Linear

Add Linear in Claude (opens in new tab)