Chrome DevTools

Control and inspect a live Chrome browser from your coding agent. Record performance traces, analyze network requests...

Control and inspect a live Chrome browser directly from your coding agent. Chrome DevTools MCP provides 29 tools spanning browser automation, performance profiling, network analysis, and debugging — giving Claude full DevTools capabilities through Puppeteer and the Chrome DevTools Protocol.

Automate browser interactions with tools for clicking, typing, filling forms, uploading files, navigating pages, and handling dialogs. Emulate mobile devices and custom viewports to test responsive designs. Record performance traces and memory snapshots to diagnose bottlenecks, run Lighthouse audits, and get actionable performance insights including CrUX field data.

Inspect network requests, read console messages with source-mapped stack traces, capture screenshots, take DOM snapshots, and execute JavaScript in the page context. A slim mode is available for lighter, basic browser tasks.

How to use: Ask Claude to interact with your running application in Chrome. Example prompts: "Open my app at localhost:3000 and click the login button", "Record a performance trace while I scroll the page and tell me what's slow", "Take a screenshot of the homepage on a mobile viewport", "Check the console for errors after submitting the form", "Run a Lighthouse audit on this page and summarize the results", "List all network requests made when the dashboard loads".

Other plugins

Frontend Design

Frontend design skill for UI/UX implementation

Superpowers

Core skills library for Claude Code: TDD, debugging, collaboration patterns, and proven techniques

Code Review

Automated code review for pull requests using multiple specialized agents with confidence-based scoring

Context7

Upstash Context7 MCP server for up-to-date documentation lookup. Connects to Context7's hosted remote MCP server (https://mcp.context7.com/mcp) — no local Node.js or npx required — to pull version-specific documentation and code examples directly from source repositories into your LLM context. Authenticate with Context7 when prompted.

Code Simplifier

Agent that simplifies and refines code for clarity, consistency, and maintainability while preserving functionality

Playwright

Browser automation and end-to-end testing MCP server by Microsoft. Enables Claude to interact with web pages, take screenshots, fill forms, click elements, and perform automated browser testing workflows.