Chronograph

Interact with your Chronograph data directly in Claude

Add to Claude
(opens in new tab)

The Chronograph MCP server allows users to query portfolio data, analyze investments, search for entities, retrieve performance metrics, and access Chronograph's help documentation. The connector is designed for private investment workflows, providing programmatic access to portfolio analytics and reporting data.

Tools

  • query-help-center-documentation
  • get-help-center-article
  • top-exposures
  • run-query
  • entity-search
  • commitment-history
  • investment-metrics

Only use plugins from developers you trust. Anthropic does not control which tools developers make available and cannot verify that they will work as intended or that they won’t change.

View all plugins

Stripe

Payment processing and financial infrastructure tools

By Stripe

Add Stripe in Claude (opens in new tab)

Retiring January 2027. Send QuickBooks invoices, estimates, payment links; get reports, bills, customers, leads, payroll, benchmarks and loans. Move to Intuit QuickBooks to keep working in Claude.

By Intuit QuickBooks

Add [Retiring] Intuit QuickBooks in Claude (opens in new tab)

Bigdata.com

Financial news, SEC filings, earnings call transcripts, fundamentals, sentiment, market data and stock research for AI, with every answer cited. The sources that move markets.

By RavenPack

Add Bigdata.com in Claude (opens in new tab)

PitchBook Premium

PitchBook data, embedded in the way you work.

By PitchBook

Add PitchBook Premium in Claude (opens in new tab)

Financial Datasets

Access stock market data

By Financial Datasets, Inc.

Add Financial Datasets in Claude (opens in new tab)

Quartr

Financial data and AI infrastructure for company research.

By Quartr

Add Quartr in Claude (opens in new tab)