Chronograph GP

Portfolio monitoring, valuations, and analytics for private capital GP teams. Portfolio-company one-pagers, fund quarterly review packs, markup/markdown briefs, TVPI attribution, and budget-vs-actuals against your Chronograph data.

Add to Claude
(opens in new tab)

What’s included

  • chronograph-budget-vs-actuals-varianceCompare portfolio company operating actuals against budget/plan, compute variances, flag off-plan companies, and roll up to the fund, using Chronograph company metrics.
  • chronograph-fund-quarterly-review-packGenerate a consolidated quarterly review pack for a single fund — a fund-level summary plus a one-pager section for every portfolio company in the fund — using Chronograph data.
  • chronograph-markup-markdown-briefIdentify which portfolio companies were marked up or down this period, quantify each change, surface the stated basis, and rank by impact on fund NAV — using Chronograph investment metrics.
  • chronograph-portfolio-company-one-pagerGenerate one-pagers and investor reports for private equity portfolio companies. Handles live data fetching via the Chronograph MCP OR an uploaded Excel model, metric formatting, AI-generated or model…
  • chronograph-tvpi-attribution-by-companyDecompose a fund's total value / TVPI into per-company contributions, split realized vs. unrealized, and rank top contributors and detractors — using Chronograph investment metrics.

  • chronograph-budget-vs-actuals-varianceBudget vs. actuals agent — compares portfolio company actuals to plan via the Chronograph company-metrics Scenario field and flags off-plan companies.
  • chronograph-fund-quarterly-review-packFund quarterly review agent — builds a consolidated review pack for a single fund with a one-pager section for every portfolio company, using Chronograph data.
  • chronograph-gp-analystEnd-to-end GP portfolio and fund analysis orchestrator — builds portfolio-company one-pagers and LP quarterly updates, fund quarterly review packs, markup/markdown briefs, TVPI attribution, and budget…
  • chronograph-markup-markdown-briefMarkup/markdown agent — identifies valuation changes by holding, quantifies them, surfaces the stated basis, and ranks by NAV impact using Chronograph investment metrics.
  • chronograph-portfolio-company-one-pagerGP report builder — generates fully styled, self-contained HTML one-pagers and LP quarterly updates for private equity portfolio companies using Chronograph MCP data or an uploaded Excel model.
  • chronograph-tvpi-attribution-by-companyTVPI attribution agent — decomposes a fund's total value into per-company contributions, split realized vs. unrealized, using Chronograph investment metrics.
View all plugins

Small Business

Pre-built small business workflows to help you run and grow your business. Supports a majority of the tools you already use. You approve every step that touches money or customers. Install and then ask Claude to help you get onboarded.

Add Small Business in Claude (opens in new tab)

Notion

Auto-connect

Connect your Notion workspace to search, update, and power workflows across tools

Add Notion in Claude (opens in new tab)

Stripe

Payment processing and financial infrastructure tools

Add Stripe in Claude (opens in new tab)

Google Drive

Search, read, and upload files instantly

Add Google Drive in Claude (opens in new tab)

Microsoft 365

Access SharePoint, OneDrive, Outlook, and Teams directly in Claude

Add Microsoft 365 in Claude (opens in new tab)

Slack

Auto-connect

Send messages, create canvases, and fetch Slack data

Add Slack in Claude (opens in new tab)