Chronograph LP

Portfolio monitoring and analytics for private capital LP teams. Cashflow forecasting, commitment pacing, look-through exposure scans, and GP-meeting prep against your Chronograph data.

Add to Claude
(opens in new tab)

What’s included

  • chronograph-cashflow-forecastForecast LP-level private capital cashflows for existing portfolios using Chronograph MCP data and a Takahashi-Alexander style model.
  • chronograph-commitment-pacing-plannerPlan forward fund commitments to reach and hold a target private capital allocation, using Chronograph portfolio data and a cashflow-projection model.
  • chronograph-gp-meeting-prepPrepare an LP (investor) to meet with their fund manager (GP) — an LP-side skill where the user is the LP, not the GP. Review the fund's latest reporting, surface what changed since last period, and d…
  • chronograph-look-through-exposure-scanAggregate an LP's look-through portfolio exposure across funds — by company, sector, geography, vintage, strategy, and currency — and surface concentration, using the Chronograph top-exposures tool.

  • chronograph-cashflow-forecastPrivate capital cashflow forecasting agent for LP-level portfolio analysis using the Chronograph MCP and a Takahashi-Alexander style model.
  • chronograph-commitment-pacing-plannerCommitment pacing agent — plans forward fund commitments to reach and hold a target private capital allocation using Chronograph data and a cashflow-projection model.
  • chronograph-gp-meeting-prepLP-side meeting preparation agent (preparing an LP to meet their GP) — reviews fund reporting, surfaces period-over-period changes, and drafts prioritized questions for GP meetings.
  • chronograph-look-through-exposure-scanLook-through exposure agent — aggregates underlying exposure across funds and surfaces concentration using the Chronograph top-exposures tool.
  • chronograph-lp-analystEnd-to-end LP portfolio analysis orchestrator — cashflow forecasting, commitment pacing, look-through exposure scans, and GP-meeting prep, all from permissioned Chronograph data. Use for LP-side portf…
View all plugins

Stripe

Payment processing and financial infrastructure tools

Add Stripe in Claude (opens in new tab)

Small Business

Pre-built small business workflows to help you run and grow your business. Supports a majority of the tools you already use. You approve every step that touches money or customers. Install and then ask Claude to help you get onboarded.

Add Small Business in Claude (opens in new tab)

Intuit QuickBooks

Do your QuickBooks Online bookkeeping in Claude. New to QuickBooks? Create your company right in Claude and connect your bank to get started. Categorize and match transactions, reconcile accounts, and run reports like P&L, balance sheet, cash flow and A/R and A/P aging. Create and send invoices, estimates and payment links, and record bills, expenses and payments, always with a preview and your confirmation first. Switch between companies in one conversation.

Add Intuit QuickBooks in Claude (opens in new tab)

Intuit Accountant Suite

Beta

Bring your client books and firm permissions into Claude. Don't have an Intuit Accountant Suite account? Create a free account to get started. Switch between clients in one conversation with the same role-based access. Categorize and match transactions, reconcile accounts, close the books, and run reports like P&L, balance sheet and A/R and A/P aging. You choose which actions need your approval, with a full audit log of completed work. Running a small business? Use Intuit QuickBooks instead.

Add Intuit Accountant Suite in Claude (opens in new tab)

This connector is retiring. It leaves the directory on Dec 22, 2026 and stops working in January 2027. To keep using QuickBooks in Claude, connect Intuit QuickBooks, or Intuit Accountant Suite [Beta] if you're an accountant. Then move your automations and skills over and disconnect this connector. Until it retires, you can still send invoices, estimates and payment links, and get reports, bills, customers, payroll and loan details.

Add [Retiring] Intuit QuickBooks in Claude (opens in new tab)

freee

Official freee plugin to work with freee Accounting, HR, Invoice and other freee products through the freee Remote MCP server, with API references and task recipes. freee API を MCP 経由で操作するためのスキル。詳細なAPIリファレンスと freee-mcp を使用した API 呼び出しガイドを提供。

Add freee in Claude (opens in new tab)