Circle Skills

Ship stablecoin apps faster. Best-practice skills for USDC payments, cross-chain transfers, wallets, and smart contracts — plus Circle's MCP server for real-time SDK and documentation guidance.

Add to Claude
(opens in new tab)

Ship stablecoin apps faster. Best-practice skills for USDC payments, cross-chain transfers, wallets, and smart contracts — plus Circle's MCP server for real-time SDK and documentation guidance.

What’s included

  • CircleConnects to api.circle.com

  • accept-agent-paymentsUse when a developer wants to monetize an API, endpoint, service, model, dataset, tool, or agent-facing resource with Circle USDC pay-per-call payments, Gateway Nanopayments, x402, HTTP 402, or Agent…
  • agent-wallet-policyView spending policy on a Circle agent wallet — per-transaction, daily, weekly, and monthly USDC caps via the `circle` CLI. Use when the user wants to inspect current limits. Setting or resetting limi…
  • bridge-stablecoinBuild browser or server USDC bridging with Circle App Kit or standalone Bridge Kit and CCTP. Supports EVM and Solana browser wallets, private-key and Circle Wallets adapters, bridge events, custom fee…
  • fund-agent-walletFund a Circle agent wallet with USDC via the `circle` CLI. payments are gas-abstracted. users can pay with USDC only, no ETH required. Covers two top-level paths — fiat on-ramp (buy USDC with USD/cred…
  • pay-via-agent-walletUse this skill when the user wants to call a paid API, look something up online, search for data, get prices, odds, or stats, or use any paid service with automatic USDC payment. Also use as a rescue…
  • recover-eco-fundsRecover USDC from a legacy Circle CLI Gateway `--method eco` deposit whose fixed refund recipient is the SCA's backing EOA. Use this skill for legacy Eco intents that are stuck, expired, waiting for r…
View all plugins

Supabase

Auto-connect

Manage databases, authentication, and storage

Add Supabase in Claude (opens in new tab)

Cloudflare

Build websites and applications, and manage your Cloudflare account

Add Cloudflare in Claude (opens in new tab)

Superpowers

Core skills library for Claude Code: TDD, debugging, collaboration patterns, and proven techniques

Add Superpowers in Claude (opens in new tab)

Vercel

Auto-connect

Analyze, debug, and manage projects and deployments

Add Vercel in Claude (opens in new tab)

Small Business

Pre-built small business workflows to help you run and grow your business. Supports a majority of the tools you already use. You approve every step that touches money or customers. Install and then ask Claude to help you get onboarded.

Add Small Business in Claude (opens in new tab)

Playwright

Browser automation and end-to-end testing MCP server by Microsoft. Enables Claude to interact with web pages, take screenshots, fill forms, click elements, and perform automated browser testing workflows.

Add Playwright in Claude (opens in new tab)