Circleback

Circleback conversational context integration. Search and access meetings, emails, calendar events, and more.

  • Install in
  • Plugin source View source
  • Installs 12,396

Circleback brings your meeting notes, transcripts, emails, and calendar events directly into Claude Code. Search across your entire conversational history to find relevant context from past meetings, review action items, or recall what was discussed with specific people or companies.

The plugin connects to Circleback's hosted MCP server using secure OAuth authentication. Access meeting transcripts, search through emails, look up calendar events, and find information about people and companies you've interacted with—all without leaving your development workflow.

How to use: Once connected, you can ask Claude natural questions about your meeting data. Try prompts like "What did we discuss in last week's product meeting?", "Find all meetings with the engineering team this month", "What action items came out of my call with [client name]?", or "Search my emails for discussions about the API integration project".

Other plugins

Frontend Design

Frontend design skill for UI/UX implementation

Superpowers

Core skills library for Claude Code: TDD, debugging, collaboration patterns, and proven techniques

Code Review

Automated code review for pull requests using multiple specialized agents with confidence-based scoring

Context7

Upstash Context7 MCP server for up-to-date documentation lookup. Connects to Context7's hosted remote MCP server (https://mcp.context7.com/mcp) — no local Node.js or npx required — to pull version-specific documentation and code examples directly from source repositories into your LLM context. Authenticate with Context7 when prompted.

Code Simplifier

Agent that simplifies and refines code for clarity, consistency, and maintainability while preserving functionality

Playwright

Browser automation and end-to-end testing MCP server by Microsoft. Enables Claude to interact with web pages, take screenshots, fill forms, click elements, and perform automated browser testing workflows.