Circleback

Search and access context from meetings

Add to Claude
(opens in new tab)

Bring context from Circleback into Claude. Search and access meeting notes, transcripts, calendar events, emails, people, companies, and more.

Tools

  • SearchMeetings
  • SearchTranscripts
  • GetTranscriptsForMeetings
  • ReadMeetings
  • FindProfiles
  • FindDomains
  • SearchCalendarEvents
  • SearchEmails
  • SearchSupportArticles

Only use plugins from developers you trust. Anthropic does not control which tools developers make available and cannot verify that they will work as intended or that they won’t change.

View all plugins

Microsoft 365

Access SharePoint, OneDrive, Outlook, and Teams directly in Claude

Add Microsoft 365 in Claude (opens in new tab)

Small Business

Pre-built small business workflows to help you run and grow your business. Supports a majority of the tools you already use. You approve every step that touches money or customers. Install and then ask Claude to help you get onboarded.

Add Small Business in Claude (opens in new tab)

Wispr Flow

Auto-connect

Your meetings, notes, and tasks from Wispr Flow — now native context for Claude.

Add Wispr Flow in Claude (opens in new tab)

Gmail

Draft replies, summarize threads, & search your inbox

Add Gmail in Claude (opens in new tab)

Google Calendar

Manage your schedule and coordinate meetings effortlessly

Add Google Calendar in Claude (opens in new tab)

Slack

Auto-connect

Send messages, create canvases, and fetch Slack data

Add Slack in Claude (opens in new tab)