CircleCI

Manage CI/CD pipelines, debug failed builds, and optimize test suites directly from Claude - no terminal required.

Add to Claude
(opens in new tab)

The CircleCI MCP Server is a remote server hosted by CircleCI that connects Claude directly to your CI/CD pipelines, giving you a conversational interface to the same pipeline, workflow, job, and artifact data you'd normally reach through the CircleCI CLI or dashboard.

With this connector, you can ask Claude to check the latest pipeline status for a project or roll back a deployment - all without leaving your conversation. When something breaks, Claude can pull the failure logs for a specific build and help you understand what went wrong, or dig into test results for a job to pinpoint which tests failed and why.

Beyond troubleshooting individual runs, the server supports broader pipeline health and efficiency work. Claude can identify underused resource classes to help you right-size compute and control costs, and list artifacts produced by your builds so you can retrieve build outputs without hunting through the UI.

It also helps with day-to-day project management: checking component versions across your fleet, and pulling usage data for cost and consumption analysis. For configuration work, it can act as a config helper - assisting with validating and troubleshooting your .circleci/config.yml setup.

In short, this MCP Server turns Claude into a working partner for CI/CD: monitoring pipeline health, debugging build and test failures, managing releases and rollbacks, and keeping an eye on cost and reliability - all through natural conversation rather than manual dashboard digging or CLI commands.

Tools

  • cancel_workflow
  • download_usage_data
  • get_deploy_component
  • get_deploy_environment
  • get_job
  • get_job_logs
  • get_job_resource_usage
  • get_me
  • get_orb
  • get_orb_source
  • get_run
  • get_workflow
  • list_deploy_component_versions
  • list_deploy_components
  • list_deploy_environments
  • list_deployments
  • list_job_artifacts
  • list_job_tests
  • list_run_workflows
  • list_runs
  • list_workflow_jobs
  • rerun_workflow
  • rollback_deploy_component
  • validate_config

Only use plugins from developers you trust. Anthropic does not control which tools developers make available and cannot verify that they will work as intended or that they won’t change.

View all plugins

Supabase

Auto-connect

Manage databases, authentication, and storage

By Supabase

Add Supabase in Claude (opens in new tab)

Vercel

Auto-connect

Analyze, debug, and manage projects and deployments

By Vercel

Add Vercel in Claude (opens in new tab)

Datadog

Auto-connect

Debug and resolve issues using Datadog telemetry

By Datadog

Add Datadog in Claude (opens in new tab)

Netlify

Create, deploy, manage, and secure websites on Netlify.

By Netlify

Add Netlify in Claude (opens in new tab)

Sentry

Search, query, and debug errors intelligently

By Sentry.io

Add Sentry in Claude (opens in new tab)

Atlassian

Auto-connect

Search, read and update Jira, Confluence, Bitbucket, Loom and other Atlassian apps with your existing Atlassian permissions.

By Atlassian

Add Atlassian in Claude (opens in new tab)