Circuit Diagram Maker

Describe a circuit and get its diagram, from a battery with an LED to an Arduino with sensors. Claude draws the parts, the values and the wires with the usual symbols, as a file to print. The drawing is not tested or checked for safety.

Add to Claude
(opens in new tab)

What’s included

  • Pagespool for SchemdrawConnects to api.pagespool.com

  • circuit-diagram-makerUse when someone wants a circuit diagram, a schematic or a wiring diagram drawn, such as a battery with a switch and an LED, resistors in series and in parallel, an Arduino, ESP32 or Raspberry Pi with…
View all plugins

Canva

Auto-connect

Search, create, autofill, and export Canva designs

Add Canva in Claude (opens in new tab)

Figma

Auto-connect

Generate diagrams and better code from Figma context

Add Figma in Claude (opens in new tab)

Frontend Design

Frontend design skill for UI/UX implementation

Add Frontend Design in Claude (opens in new tab)

vidIQ

Research and create for YouTube, Instagram & TikTok

Add vidIQ in Claude (opens in new tab)

Adobe

Design, combine, and edit with Adobe pro tools

Add Adobe in Claude (opens in new tab)

Design

Accelerate design workflows — critique, design system management, UX writing, accessibility audits, research synthesis, and dev handoff. From exploration to pixel-perfect specs.

Add Design in Claude (opens in new tab)