Cirra AI Salesforce Admin

Salesforce admin plugin for use with the Cirra AI MCP Server.

Add to Claude
(opens in new tab)

What’s included

  • Cirra AIConnects to mcp.cirra.ai

  • sf-apexGenerates and reviews Salesforce Apex code with 2026 best practices and 150-point scoring using the Cirra AI MCP Server. Use when writing Apex classes, triggers, test classes, batch jobs, or reviewing…
  • sf-auditRun a Salesforce org audit across Apex, Flows, LWC, the data model, permissions, and the other domains in the argument hint. A full scan can produce 15 documents. A scoped scan reports only the domain…
  • sf-cmsSalesforce CMS content expert. Use whenever the user wants to create, update, clone, publish, unpublish, tag, or search CMS managed content, manage CMS workspaces (spaces), folders, or channels, or ch…
  • sf-dataSalesforce data and SOQL expert. Execute SOQL queries (natural language or raw SOQL), build optimized queries with selectivity analysis, insert/update/upsert/delete records, merge the duplicate groups…
  • sf-diagramCreates Salesforce architecture diagrams using Mermaid with ASCII fallback. Use when visualizing OAuth flows, data models (ERDs), integration sequences, system landscapes, role hierarchies, or Agentfo…
  • sf-experience-cloudSalesforce Experience Cloud site expert. Use whenever the user wants to list or inspect Experience Cloud sites (communities, portals, help centers), see which Experience Builder templates are availabl…

  • PreToolUseRuns before a tool call
View all plugins

Supabase

Auto-connect

Manage databases, authentication, and storage

Add Supabase in Claude (opens in new tab)

Small Business

Pre-built small business workflows to help you run and grow your business. Supports a majority of the tools you already use. You approve every step that touches money or customers. Install and then ask Claude to help you get onboarded.

Add Small Business in Claude (opens in new tab)

Cloudflare

Build websites and applications, and manage your Cloudflare account

Add Cloudflare in Claude (opens in new tab)

Notion

Auto-connect

Connect your Notion workspace to search, update, and power workflows across tools

Add Notion in Claude (opens in new tab)

Atlassian

Auto-connect

Search, read and update Jira, Confluence, Bitbucket, Loom and other Atlassian apps with your existing Atlassian permissions.

Add Atlassian in Claude (opens in new tab)

Superpowers

Core skills library for Claude Code: TDD, debugging, collaboration patterns, and proven techniques

Add Superpowers in Claude (opens in new tab)