CiteLLM
Anthropic verifiedAnswers from your PDFs, cited to the exact passage and highlighted in an interactive viewer.
- Made by Superdocs
Other plugins
Frontend Design
Anthropic verifiedFrontend design skill for UI/UX implementation
Superpowers
Anthropic verifiedCore skills library for Claude Code: TDD, debugging, collaboration patterns, and proven techniques
Code Review
Anthropic verifiedAutomated code review for pull requests using multiple specialized agents with confidence-based scoring
Context7
Anthropic verifiedUpstash Context7 MCP server for up-to-date documentation lookup. Connects to Context7's hosted remote MCP server (https://mcp.context7.com/mcp) — no local Node.js or npx required — to pull version-specific documentation and code examples directly from source repositories into your LLM context. Authenticate with Context7 when prompted.
Code Simplifier
Anthropic verifiedAgent that simplifies and refines code for clarity, consistency, and maintainability while preserving functionality
Playwright
Anthropic verifiedBrowser automation and end-to-end testing MCP server by Microsoft. Enables Claude to interact with web pages, take screenshots, fill forms, click elements, and perform automated browser testing workflows.