CiteLLM

The verification layer for answers from your PDFs

Add to Claude
(opens in new tab)

CiteLLM is the verification layer for answers from your documents. Ask Claude about a PDF, such as figures from a 10-K, a clause in a contract or the key points of a report, and every answer comes with a precise citation: the page and passage it came from, highlighted in an interactive viewer. Click any answer to jump to its source and verify it in seconds instead of searching the document. Calculated figures show their formula, with each input highlighted. Review up to 20 PDFs and 100 answers at once, approve or flag each one, and export a highlighted PDF or an evidence report for your audit trail. Sign in with Google; your PDFs are private and temporary by default, and never used for training.

Tools

  • citellm_delete_pdf
  • citellm_open_pdf_upload
  • citellm_prepare_pdf_upload
  • citellm_read_pdf
  • citellm_read_pdf_pages
  • citellm_review_evidence
  • citellm_usage
  • citellm_validate_evidence
  • citellm_list_templates
  • citellm_save_template
  • citellm_search_pdf
  • citellm_export_pdf
  • citellm_export_report
  • citellm_export_xlsx
  • citellm_refresh_pdf_access

Only use plugins from developers you trust. Anthropic does not control which tools developers make available and cannot verify that they will work as intended or that they won’t change.

View all plugins

Wispr Flow

Auto-connect

Your meetings, notes, and tasks from Wispr Flow — now native context for Claude.

By Wispr Flow

Add Wispr Flow in Claude (opens in new tab)

Notion

Auto-connect

Connect your Notion workspace to search, update, and power workflows across tools

By Notion

Add Notion in Claude (opens in new tab)

Atlassian

Auto-connect

Search, read and update Jira, Confluence, Bitbucket, Loom and other Atlassian apps with your existing Atlassian permissions.

By Atlassian

Add Atlassian in Claude (opens in new tab)

HubSpot

Auto-connect

CRM context for every answer, insight, and action

By HubSpot

Add HubSpot in Claude (opens in new tab)

Linear

Auto-connect

Manage issues, projects & team workflows in Linear

By Linear (Linear Orbit, Inc.)

Add Linear in Claude (opens in new tab)

Granola

Auto-connect

The AI notepad for meetings, now in Claude. Ask about your notes, transcripts and meeting context.

By Granola

Add Granola in Claude (opens in new tab)