Civic IQ

Sales intelligence for selling to US state and local government: open RFPs, pre-RFP meeting signals, agency contacts and vendor spend.

Add to Claude
(opens in new tab)

Civic IQ helps companies that sell to US state and local government find and win public-sector work, from inside Claude.

Ask in plain language and Civic IQ searches its government data:

- Open and past solicitations (RFPs, RFQs and bids), filtered by keyword, agency, state, agency type and status

- Pre-RFP signals: projects agencies discuss in public council and board meetings, often months before a solicitation is published

- Decision-maker contacts at an agency, by name and job title

- Vendor spend: which vendors agencies pay, and for what, line by line

- Public contracts and purchase orders

- Government agencies near a location

- Signals from your saved Civic IQ digest workspaces

Results link to the source document, so every answer can be checked.

Civic IQ can also save a search as an alert and email you new results daily or weekly. Managing your own alerts is the only thing it changes; everything else is read-only.

Requires a Civic IQ account. A free plan is available with no credit card; it includes RFP search, signal search and limited contact lookups. Vendor spend, contracts, nearby agencies, digest workspaces and alerts are part of paid plans.

Tools

  • account_details
  • create_alert
  • delete_alert
  • discover_contracts
  • find_nearby_agencies
  • find_vendors
  • get_contacts
  • get_workspace_signals
  • list_alerts
  • list_digest_workspaces
  • search_rfps
  • search_signals
  • search_vendor
  • get_signal

Only use plugins from developers you trust. Anthropic does not control which tools developers make available and cannot verify that they will work as intended or that they won’t change.

View all plugins

Google Cloud BigQuery

BigQuery: Advanced analytical insights for agents

By Google

Add Google Cloud BigQuery in Claude (opens in new tab)

Notion

Auto-connect

Connect your Notion workspace to search, update, and power workflows across tools

By Notion

Add Notion in Claude (opens in new tab)

Supabase

Auto-connect

Manage databases, authentication, and storage

By Supabase

Add Supabase in Claude (opens in new tab)

HubSpot

Auto-connect

CRM context for every answer, insight, and action

By HubSpot

Add HubSpot in Claude (opens in new tab)

Schedule posts, analyze, and manage social media with AI

By Metricool

Add Metricool Social Media Management in Claude (opens in new tab)

Windsor.ai

Instagram, Meta Ads, Google Ads, Google Analytics, Google Search Console, Google Business Profile, YouTube, TikTok, LinkedIn & 350+ sources. Report on them and manage ads and posts.

By Windsor.ai

Add Windsor.ai in Claude (opens in new tab)