Civitatis

Search, plan, and book tours and activities worldwide with Civitatis.

Add to Claude
(opens in new tab)

Civitatis helps travelers discover and book guided tours, day trips, and activities in destinations worldwide. Ask about a city and get an interactive carousel of top-rated activities with prices, duration, and categories — filter by type (walking tours, museums, food experiences, free tours, and more).

Tap into any activity to see full details: real photos, description, cancellation policy, and traveler ratings. Check live availability by date and time slot, including options for adults and children. Add a session to your cart and get a secure checkout link to complete the booking on civitatis.com.

Planning a multi-day trip? Ask for a day-by-day itinerary and Civitatis builds one automatically from the destination's top activities, or lets you customize it with specific tours you've already found.

Built on real-time inventory and pricing from Civitatis, one of the leading online marketplaces for tours and activities, covering destinations across Europe, the Americas, and beyond.

Tools

  • add-to-cart
  • check-availability
  • check-availability-batch
  • get-activity-detail
  • list-activities
  • search-activities
  • suggest-itinerary

Only use plugins from developers you trust. Anthropic does not control which tools developers make available and cannot verify that they will work as intended or that they won’t change.

View all plugins

Booking.com

Find hotels, homes and more

By Booking BV

Add Booking.com in Claude (opens in new tab)

Expedia

Plan travel: search flights and hotels with real-time prices and maps

By Expedia Group

Add Expedia in Claude (opens in new tab)

Kiwi.com

Search flights in Claude

By Kiwi.com

Add Kiwi.com in Claude (opens in new tab)

AccuWeather®

Hyper-local forecasts & alerts

By AccuWeather Inc.

Add AccuWeather® in Claude (opens in new tab)

lastminute.com

Search, compare and book flights, dynamic packages (flight + hotel) and hotels across global airlines and hotel suppliers.

By lastminute.com

Add lastminute.com in Claude (opens in new tab)

SlickTrip

Search flights, hotels and seats, then get alerted the moment a price drops.

By SlickTrip

Add SlickTrip in Claude (opens in new tab)