CKAN MCP Server

Explore open data portals based on CKAN (dati.gov.it, data.gov, open.canada.ca, ...)

Add to Claude
(opens in new tab)

MCP server for interacting with CKAN-based open data portals. Provides tools for advanced dataset search with Solr syntax, DataStore queries for tabular data analysis, organization and group exploration, and complete metadata access.

Tools

  • ckan_package_search
  • ckan_find_relevant_datasets
  • ckan_package_show
  • ckan_list_resources
  • ckan_organization_list
  • ckan_organization_show
  • ckan_organization_search
  • ckan_datastore_search
  • ckan_datastore_search_sql
  • ckan_status_show
  • ckan_tag_list
  • ckan_group_list
  • ckan_group_show
  • ckan_group_search
  • ckan_get_mqa_quality
  • ckan_get_mqa_quality_details
  • ckan_analyze_datasets
  • ckan_catalog_stats
  • sparql_query
  • ckan_find_portals

Only use plugins from developers you trust. Anthropic does not control which tools developers make available and cannot verify that they will work as intended or that they won’t change.

View all plugins

Google Drive

Search, read, and upload files instantly

By Google

Add Google Drive in Claude (opens in new tab)

Gmail

Draft replies, summarize threads, & search your inbox

By Google

Add Gmail in Claude (opens in new tab)

Google Calendar

Manage your schedule and coordinate meetings effortlessly

By Google

Add Google Calendar in Claude (opens in new tab)

Microsoft 365

Access SharePoint, OneDrive, Outlook, and Teams directly in Claude

By Anthropic

Add Microsoft 365 in Claude (opens in new tab)

Canva

Auto-connect

Search, create, autofill, and export Canva designs

By Canva

Add Canva in Claude (opens in new tab)

Slack

Auto-connect

Send messages, create canvases, and fetch Slack data

By Slack

Add Slack in Claude (opens in new tab)