CKEditor

Install, configure, and integrate CKEditor 5 (free and premium) in any JavaScript project.

Install, configure, and integrate CKEditor 5 in any JavaScript project. This plugin provides expert guidance for setting up CKEditor's rich-text editor across vanilla JavaScript and popular frameworks including React, Vue, Angular, Next.js, Nuxt, Svelte, and more. It handles the full setup workflow: choosing an install method (npm, CDN, or ZIP), selecting an editor type (Classic, Decoupled, Inline, Balloon, or multi-root), wiring up framework wrappers, configuring plugins and toolbar items, loading CSS, and setting license keys for both free (GPL) and premium editions.

The plugin encodes CKEditor's official best practices and guards against common pitfalls — like mismatched package versions, deprecated import patterns, duplicate imports, and SSR hydration errors. It knows how to detect your existing project setup (Node version, bundler, framework) and tailors its integration steps accordingly. Premium feature support includes collaborative editing, track changes, and AI writing assistance.

How to use: Ask Claude to help with any CKEditor task and the plugin will guide the process. Try prompts like: Add CKEditor 5 to my React app, Set up CKEditor with premium features in my Next.js project, Configure the CKEditor toolbar with image upload and markdown support, or Troubleshoot my CKEditor integration — the editor isn't rendering.

View all plugins

Google Drive

Search, read, and upload files instantly

Add Google Drive in Claude (opens in new tab)

Gmail

Draft replies, summarize threads, & search your inbox

Add Gmail in Claude (opens in new tab)

Google Calendar

Manage your schedule and coordinate meetings effortlessly

Add Google Calendar in Claude (opens in new tab)

Microsoft 365

Access SharePoint, OneDrive, Outlook, and Teams directly in Claude

Add Microsoft 365 in Claude (opens in new tab)

Canva

Auto-connect

Search, create, autofill, and export Canva designs

Add Canva in Claude (opens in new tab)

Slack

Auto-connect

Send messages, create canvases, and fetch Slack data

Add Slack in Claude (opens in new tab)