Clangd LSP

C/C++ language server (clangd) for code intelligence

  • Install in
  • Plugin source View source
  • Installs 29,851

Integrates clangd, the official LLVM/Clang language server, into Claude Code to provide intelligent C and C++ code assistance. Get real-time error detection, code completion, and automatic formatting for your C/C++ projects. Supports all common file extensions including .c, .h, .cpp, .cc, .cxx, .hpp, and .hxx.

Key features: Code intelligence with IntelliSense and symbol navigation, real-time diagnostics and linting, automatic code formatting, and background indexing for improved performance on large codebases.

How to use: Once installed, the language server activates automatically when you open C or C++ files. Claude will have access to enhanced code understanding, allowing you to ask questions like "What's wrong with this function?" or "Find all references to this struct." The plugin requires clangd to be installed on your system — use brew install llvm on macOS, apt install clangd on Ubuntu/Debian, or winget install LLVM.LLVM on Windows.

Other plugins

Frontend Design

Frontend design skill for UI/UX implementation

Superpowers

Core skills library for Claude Code: TDD, debugging, collaboration patterns, and proven techniques

Code Review

Automated code review for pull requests using multiple specialized agents with confidence-based scoring

Context7

Upstash Context7 MCP server for up-to-date documentation lookup. Connects to Context7's hosted remote MCP server (https://mcp.context7.com/mcp) — no local Node.js or npx required — to pull version-specific documentation and code examples directly from source repositories into your LLM context. Authenticate with Context7 when prompted.

Code Simplifier

Agent that simplifies and refines code for clarity, consistency, and maintainability while preserving functionality

Playwright

Browser automation and end-to-end testing MCP server by Microsoft. Enables Claude to interact with web pages, take screenshots, fill forms, click elements, and perform automated browser testing workflows.