Clarify

Query your CRM. Create records. Ask anything.

Add to Claude
(opens in new tab)

Connect Clarify and work with your CRM using natural language. Retrieve, create, and update records, analyze your pipeline, and generate insights—all through conversation.

Query deals, companies, people, and meetings without switching apps. Find and import new leads that match your ICP directly from the conversation. Create tasks, lists, and outbound sequences automatically.

Build and configure Clarify Agents from Claude to automate your entire GTM motion.

Your Clarify data is retrieved in real-time, and permissions are respected.

Stop clicking through interfaces. Just ask what you need.

Tools

  • get-current-user
  • get-schema
  • get-records
  • create-records
  • update-records
  • merge-records
  • query-data
  • add-comment
  • find-leads
  • import-leads
  • get-lists
  • create-list
  • update-list
  • create-campaign
  • get-campaign
  • list-campaigns
  • update-campaign
  • create-custom-object
  • update-custom-object
  • create-or-update-fields
  • delete-fields
  • create-or-update-agent
  • delete-agent
  • get-agents

Only use plugins from developers you trust. Anthropic does not control which tools developers make available and cannot verify that they will work as intended or that they won’t change.

View all plugins

HubSpot

Auto-connect

CRM context for every answer, insight, and action

By HubSpot

Add HubSpot in Claude (opens in new tab)

monday.com

Auto-connect

monday.com project management & CRM for projects, tasks, portfolios, boards, workflows, milestones, dependencies, forms, dashboards, cross-project portfolio status, and critical paths.

By monday.com

Add monday.com in Claude (opens in new tab)

Wispr Flow

Auto-connect

Your meetings, notes, and tasks from Wispr Flow — now native context for Claude.

By Wispr Flow

Add Wispr Flow in Claude (opens in new tab)

Apollo.io

Auto-connect

Find leads by hiring and funding signals, enrich contacts, and manage outreach sequences

By Apollo.io

Add Apollo.io in Claude (opens in new tab)

Google Calendar

Manage your schedule and coordinate meetings effortlessly

By Google

Add Google Calendar in Claude (opens in new tab)

Microsoft 365

Access SharePoint, OneDrive, Outlook, and Teams directly in Claude

By Anthropic

Add Microsoft 365 in Claude (opens in new tab)