Clarity AI

Simulate fund classifications under proposed SFDR 2.0

Add to Claude
(opens in new tab)

Assess how investment funds may be classified under the European Commission's proposed SFDR 2.0 framework — directly from Claude. Search funds by name, ISIN, or CUSIP and get simulated Article classifications based on Clarity AI's regulatory disclosure data and proprietary modelling of the November 2025 proposal. Ideal for ESG analysts, portfolio managers, and compliance teams preparing for the regulatory transition before final rules are published. This is a live tool that will evolve as we learn more from ongoing EU discussions and guidance.

Tools

  • search_securities
  • sfdr20_check
  • sfdr20_check_by_query
  • interpret_sfdr20_result

Only use plugins from developers you trust. Anthropic does not control which tools developers make available and cannot verify that they will work as intended or that they won’t change.

View all plugins

Intuit QuickBooks

Categorize bank transactions, reconcile accounts, send invoices, and run reports with QuickBooks in Claude.

Add Intuit QuickBooks in Claude (opens in new tab)

Intuit Accountant Suite

Beta

Categorize, reconcile, close and report on QuickBooks client books, built for accounting and bookkeeping firms.

Add Intuit Accountant Suite in Claude (opens in new tab)

Bigdata.com

Financial news, SEC filings, earnings call transcripts, fundamentals, sentiment, market data and stock research for AI, with every answer cited. The sources that move markets.

Add Bigdata.com in Claude (opens in new tab)

Intuit QuickBooks

Do your QuickBooks Online bookkeeping in Claude. New to QuickBooks? Create your company right in Claude and connect your bank to get started. Categorize and match transactions, reconcile accounts, and run reports like P&L, balance sheet, cash flow and A/R and A/P aging. Create and send invoices, estimates and payment links, and record bills, expenses and payments, always with a preview and your confirmation first. Switch between companies in one conversation.

Add Intuit QuickBooks in Claude (opens in new tab)

PitchBook Premium

PitchBook data, embedded in the way you work.

Add PitchBook Premium in Claude (opens in new tab)

Pennylane

Ask Claude about your Pennylane data: invoices, bank transactions, ledger, financial statements and VAT, read-only.

Add Pennylane in Claude (opens in new tab)