Clarity Insights Skills - Automations.app

17 advanced Microsoft Clarity (MSFT) Insights Agent Skills for behavioral metric contracts, heatmap confidence, click and scroll diagnosis, conversion maps, content and user intent, performance and script errors, funnel evidence, cohort mix, export limits, and consent-aware CRO decisions.

Add to Claude
(opens in new tab)

What’s included

  • clarity-cohort-mix-decompositionExplain changes in aggregate Clarity behavior rates by separating within-cohort rates from changes in device, source or page-template composition using compatible numerator and denominator.
  • clarity-consent-coverage-discontinuityIdentify whether a change in Clarity aggregate behavior trends plausibly reflects consent, masking, tracking or retention discontinuity rather than UX change; prescribe privacy-preserving measurement…
  • clarity-content-insight-depthInterpret Clarity article/content reading metrics, headline abandonment and browsing patterns from aggregate Content Insights to improve educational or editorial pages.
  • clarity-conversion-map-contractInterpret Microsoft Clarity e-commerce conversion maps and clicked-area outcome associations using exact displayed definitions, separate revenue denominators and guardrails against causal claims.
  • clarity-data-export-window-limitReview an authorized sanitized Microsoft Clarity Data Export API result or plan a secure bounded aggregate export contract; diagnose UTC rolling windows, three-dimension limit, quotas, row cap and mis…
  • clarity-element-area-disambiguationInterpret element-based Clarity click maps versus area maps for tap-target hierarchy, nonlink clicks, overlapping components and competing CTAs.
View all plugins

Supabase

Auto-connect

Manage databases, authentication, and storage

Add Supabase in Claude (opens in new tab)

Shopify

Build, manage, and analyze your Shopify store

Add Shopify in Claude (opens in new tab)

Vercel

Auto-connect

Analyze, debug, and manage projects and deployments

Add Vercel in Claude (opens in new tab)

HubSpot

Auto-connect

CRM context for every answer, insight, and action

Add HubSpot in Claude (opens in new tab)

Firecrawl

Search and extract web data

Add Firecrawl in Claude (opens in new tab)

Playwright

Browser automation and end-to-end testing MCP server by Microsoft. Enables Claude to interact with web pages, take screenshots, fill forms, click elements, and perform automated browser testing workflows.

Add Playwright in Claude (opens in new tab)