Clarivate IPOne CompuMark Trademarks

Trusted Trademark Intelligence from Clarivate CompuMark

Add to Claude
(opens in new tab)

Clarivate IPOne CompuMark Trademark MCP helps teams search, review, and validate trademarks faster across global trademark registers. It combines broad jurisdiction coverage with flexible search options for mark names, phonetic variations, applicants, classes, goods and services, and filing details. Users can quickly assess result volumes, retrieve record details, access goods text, and open full-text records—making the server a strong fit for brand clearance, watch support, and trademark research workflows.

Tools

  • ip-one___trademark-content
  • ip-one___trademark-count
  • ip-one___trademark-fulltext
  • ip-one___trademark-goods
  • ip-one___trademark-knockout-search
  • ip-one___trademark-search-field-names
  • ip-one___trademark-search-field-operators
  • ip-one___trademark-search-register-office-codes
  • ip-one___trademark-search

Only use plugins from developers you trust. Anthropic does not control which tools developers make available and cannot verify that they will work as intended or that they won’t change.

View all plugins

Vercel

Auto-connect

Analyze, debug, and manage projects and deployments

Add Vercel in Claude (opens in new tab)

Context7

Up-to-date docs for LLMs and AI code editors

Add Context7 in Claude (opens in new tab)

Stripe

Payment processing and financial infrastructure tools

Add Stripe in Claude (opens in new tab)

Legal

Speed up contract review, NDA triage, and compliance workflows for in-house legal teams. Draft legal briefs, organize precedent research, and manage institutional knowledge.

Add Legal in Claude (opens in new tab)

Legal Data Hunter

Search 23M+ legal docs in 160+ jurisdictions.

Add Legal Data Hunter in Claude (opens in new tab)

CourtListener

Legal research across millions of court records

Add CourtListener in Claude (opens in new tab)