Claude Academy

Search, read, and work through Claude Academy courses and tutorials

Add to Claude
(opens in new tab)

Claude Academy (academy.claude.com) is Anthropic’s free learning site for Claude. Its courses, lessons, tutorials, and use cases cover Claude, Claude Cowork, Claude Code, the Claude Developer Platform, and more.

Ask Claude to find a course on a topic, list what’s available for a product, or walk you through a tutorial. In apps that support it, the item appears as an interactive card you can read in place, images included. Picking a lesson on a course’s card usually opens it there. Most exercises run in the card in recent versions of the Claude desktop app, or of Chrome on a computer. Videos, quizzes, quick checks, and members-only lessons open outside the card. Other apps get the item’s text and link.

Claude uses 4 read-only tools. search_academy searches courses, lessons, tutorials, and use cases, with filters for kind and product. show_content shows one item, as a card where the app supports it. get_content returns one item’s text, or a course’s summary, objectives, and lesson list. Quizzes and members-only lessons don’t return their full text. list_content lists what’s published, with individual lessons only on request. Content is in English.

No account or sign-in is needed, and the connector doesn’t know who you are or see your conversation. It receives the search words, filters, or page path Claude sends, and the card requests the pages, images, and exercise code it needs. Server logs never record search text or who you are. Where search ranks by meaning, one of Anthropic’s service providers also processes the search words. What you type in an exercise isn’t saved, and the card doesn’t send it to the connector or to Claude. Learn more at academy.claude.com/help/mcp.

Tools

  • search_academy
  • get_content
  • list_content
  • show_content
View all plugins

Atlassian

Auto-connect

Search, read and update Jira, Confluence, Bitbucket, Loom and other Atlassian apps with your existing Atlassian permissions.

By Atlassian

Add Atlassian in Claude (opens in new tab)

Supabase

Auto-connect

Manage databases, authentication, and storage

By Supabase

Add Supabase in Claude (opens in new tab)

Vercel

Auto-connect

Analyze, debug, and manage projects and deployments

By Vercel

Add Vercel in Claude (opens in new tab)

Linear

Auto-connect

Manage issues, projects & team workflows in Linear

By Linear (Linear Orbit, Inc.)

Add Linear in Claude (opens in new tab)

Context7

Up-to-date docs for LLMs and AI code editors

By Context7

Add Context7 in Claude (opens in new tab)

Cloudflare

Build websites and applications, and manage your Cloudflare account

By Cloudflare

Add Cloudflare in Claude (opens in new tab)