Claude Code Setup

Analyze codebases and recommend tailored Claude Code automations such as hooks, skills, MCP servers, and subagents.

  • Install in
  • Plugin source View source
  • Installs 195,067

Claude Code Setup analyzes your codebase and recommends tailored Claude Code automations to supercharge your development workflow. It examines your project structure, dependencies, and patterns to suggest the most valuable integrations across five categories: MCP servers, skills, hooks, subagents, and slash commands.

The plugin operates in read-only mode, providing expert recommendations without modifying your files. It detects your project type by examining package.json, language files, and directory structure, then generates targeted suggestions based on your specific tech stack—for example, recommending Playwright MCP for React projects or security-reviewer subagents when it detects authentication code.

How to use: Invoke the automation recommender with prompts like "recommend automations for this project", "help me set up Claude Code", or "what hooks should I use?" The plugin will analyze your codebase and surface the top 1-2 highest-value recommendations per category. Ask for a specific type (e.g., "what MCP servers should I use?") to get expanded lists of 3-5 options.

Other plugins

Frontend Design

Frontend design skill for UI/UX implementation

Superpowers

Core skills library for Claude Code: TDD, debugging, collaboration patterns, and proven techniques

Code Review

Automated code review for pull requests using multiple specialized agents with confidence-based scoring

Context7

Upstash Context7 MCP server for up-to-date documentation lookup. Connects to Context7's hosted remote MCP server (https://mcp.context7.com/mcp) — no local Node.js or npx required — to pull version-specific documentation and code examples directly from source repositories into your LLM context. Authenticate with Context7 when prompted.

Code Simplifier

Agent that simplifies and refines code for clarity, consistency, and maintainability while preserving functionality

Playwright

Browser automation and end-to-end testing MCP server by Microsoft. Enables Claude to interact with web pages, take screenshots, fill forms, click elements, and perform automated browser testing workflows.