Claude for Financial Advisors

Ready-to-run workflows for financial advisors in Claude Cowork, drawing live data from the tools their firm already uses through third-party connectors. The plugin holds no client data, and the advisor approves any write back to an external system. Claude gathers, organizes, summarizes, compares and presents information, while the advisor exercises judgment, makes the recommendation and gives the advice. For financial professional use only; not investment, legal, or tax advice.

Add to Claude
(opens in new tab)

What’s included

  • alts-briefPrepare a meeting-ready alternative-investments brief for a client, household, IRA, trust, or named account before a review: pulls the alts book from the alts platforms, iCapital, Addepar and CAIS (po…
  • complianceWrite or review any client-facing message or material (emails, letters, newsletters, social posts, website copy, presentations, reports, proposals) to the SEC rules that govern investment advisers — t…
  • estate-and-tax-briefPrepare a meeting-ready estate and tax brief for a household: opens with what was discussed and actioned since the last meeting, in the CRM (Wealthbox/Redtail/Salesforce), pulls the estate plan from t…
  • onboardingWelcome and set up a new Claude for Financial Advisors user. Gets to know the advisor's firm, learns their day-to-day pain points and tech stack, walks them through connecting their tools, explains th…
  • portfolio-rebalance-reviewRun a portfolio review for a client or household — performance pulled from the connected portfolio platform (Orion Connect, Addepar or Envestnet/Tamarac), holdings and tax lots from the custodian (Sch…
  • post-meetingTurn a client meeting into next-best-action follow-up for a financial advisor — no drafting required. Given a meeting from the meeting-intelligence tool or the CRM (for example Zocks or Wealthbox), or…
  • pre-meetingPrepare a complete client review meeting prep document for a financial advisor, for whatever timeframe the review covers (quarterly, annual, ad hoc). Given a household name or email and a timeframe, p…
  • prospect-intakeStart a new prospect's intake, with or without their files in hand — a request naming a new prospect and attaching no documents is a normal starting point, because Step 1 searches the connected tools…

  • compliance-lookupCheck one thing against one connected system on behalf of the compliance skill — who a testimonial's author is to the firm (client status, relationships, conflicts), or whether a specific factual clai…
  • compliance-scanScan one piece of client-facing content against the Marketing Rule's seven general prohibitions and the specific content rules (performance, testimonials, third-party ratings, promissory language, fid…
  • holdings-sanityRun the seven data-sanity checks over one household's holdings and performance data before any drift or tax figure is computed from it — temporal, magnitude, aggregation, reconciliation, completeness,…
  • research-readSearch one connected research platform, an asset manager's published research (for example Capital Group), for the topics a skill hands it, and return each topic's findings as finished entries with th…
  • source-extractPull one system's data for one already-identified household and return it as a filled field schema. Dispatched once per source by a skill that needs several systems read at once — email, CRM, portfoli…
  • statement-extractRead one account statement, export, or screenshot and return its accounts and holdings as a normalized record, with every unreadable field marked rather than guessed and every computed figure marked a…
  • titling-compareCompare what a household's estate plan intends against how its accounts are actually titled and beneficiaried, row by row, and return a comparison table plus categorized mismatches. Reports unmatched…
View all plugins

Small Business

Pre-built small business workflows to help you run and grow your business. Supports a majority of the tools you already use. You approve every step that touches money or customers. Install and then ask Claude to help you get onboarded.

Add Small Business in Claude (opens in new tab)

HubSpot

Auto-connect

CRM context for every answer, insight, and action

Add HubSpot in Claude (opens in new tab)

monday.com

Auto-connect

monday.com project management & CRM for projects, tasks, portfolios, boards, workflows, milestones, dependencies, forms, dashboards, cross-project portfolio status, and critical paths.

Add monday.com in Claude (opens in new tab)

Stripe

Payment processing and financial infrastructure tools

Add Stripe in Claude (opens in new tab)

Google Drive

Search, read, and upload files instantly

Add Google Drive in Claude (opens in new tab)

Microsoft 365

Access SharePoint, OneDrive, Outlook, and Teams directly in Claude

Add Microsoft 365 in Claude (opens in new tab)