Claude for Manufacturing

The manufacturing plugin. Skills for the work a plant actually runs on: joining the exports and systems into one dataset, quoting make-to-order jobs from drawings, writing nonconformances and 8Ds, diagnosing breakdowns, and reporting the morning numbers. Works with Microsoft 365, Oracle NetSuite, Infor M3 and Autodesk Fusion once connected, connects anything else through custom-connector, and runs on scheduled file exports when a system has no connector at all. Install and then ask Claude to

Add to Claude
(opens in new tab)

What’s included

  • FusionSends data to another service

  • breakdown-diagnosisWhen a machine goes down, reads the sensor window before the failure, the asset's maintenance history including the free-text close-out notes technicians actually wrote, photos of what they can see, a…
  • breakdown-to-next-reportRuns the chain from a machine going down to the diagnosis landing in tomorrow's production report: reads the sensor window, the maintenance history and its free-text close-out notes, technician photog…
  • custom-connectorGets the plugin talking to a manufacturing system that has no vendor MCP, working down a seven-tier access ladder in order — vendor MCP, community MCP, a scoped API wrapper, a read-only database view,…
  • customer-inquiry-intakeReads a customer RFQ in whatever shape it arrived — a PDF drawing package, a 40-line spreadsheet, a portal export, a phone photo of a marked-up print, or a forwarded thread where the real requirement…
  • daily-production-reportProduces the morning production report: output against plan by line, cell and product; OEE with availability, performance and quality shown separately; the downtime log ranked both by minutes and by f…
  • data-consolidateJoins the plant's scheduled exports and connector data into one working dataset — ERP items (NetSuite or Infor M3), sales orders, production work orders, purchase orders, inventory, routings and close…
View all plugins

Small Business

Pre-built small business workflows to help you run and grow your business. Supports a majority of the tools you already use. You approve every step that touches money or customers. Install and then ask Claude to help you get onboarded.

Add Small Business in Claude (opens in new tab)

Supabase

Auto-connect

Manage databases, authentication, and storage

Add Supabase in Claude (opens in new tab)

Vercel

Auto-connect

Analyze, debug, and manage projects and deployments

Add Vercel in Claude (opens in new tab)

Notion

Auto-connect

Connect your Notion workspace to search, update, and power workflows across tools

Add Notion in Claude (opens in new tab)

Adobe

Design, combine, and edit with Adobe pro tools

Add Adobe in Claude (opens in new tab)

Cloudflare

Build websites and applications, and manage your Cloudflare account

Add Cloudflare in Claude (opens in new tab)