Claude for Microsoft 365 Install

Provision direct cloud access (Vertex AI, Bedrock, Azure AI Foundry, or LLM gateway) for the Claude Office add-in. Generates the customized add-in manifest, walks through Azure admin consent, and writes per-user config via Microsoft Graph extension attributes.

Add to Claude
(opens in new tab)

What’s included

  • /access-policiesBuild the access_policies value — the granular, IAM-shaped way to allow or deny add-in features
  • /bootstrapBuild the bootstrap endpoint — per-user MCP servers, skills, dynamic config
  • /consentAzure admin consent URLs — one-time tenant approval for Entra SSO and Outlook Graph access
  • /debugDiagnose deployment issues (stale config, connect failures, missing add-in)
  • /entra-app
  • /export-dataExport a copy of a user's add-in chat history, skills, MCP registrations, and settings before a machine is rebuilt
View all plugins

Supabase

Auto-connect

Manage databases, authentication, and storage

Add Supabase in Claude (opens in new tab)

Vercel

Auto-connect

Analyze, debug, and manage projects and deployments

Add Vercel in Claude (opens in new tab)

Cloudflare

Build websites and applications, and manage your Cloudflare account

Add Cloudflare in Claude (opens in new tab)

Small Business

Pre-built small business workflows to help you run and grow your business. Supports a majority of the tools you already use. You approve every step that touches money or customers. Install and then ask Claude to help you get onboarded.

Add Small Business in Claude (opens in new tab)

Netlify

Create, deploy, manage, and secure websites on Netlify.

Add Netlify in Claude (opens in new tab)

Datadog

Auto-connect

Debug and resolve issues using Datadog telemetry

Add Datadog in Claude (opens in new tab)