Claude Md Composer

Audit, compose, and refactor CLAUDE.md files using the 'recipe book, not filing cabinet' pattern — keep memory files scannable, token-lean, and organized across the 4-level hierarchy (enterprise → project → user → local).

Add to Claude
(opens in new tab)

What’s included

claude-md-composerAudit, compose, and refactor CLAUDE.md files so they stay under the token budget. Use when the user says "audit my CLAUDE.md", "my CLAUDE.md is too long", "compose a CLAUDE.md", "refactor CLAUDE.md",…Skill
View all plugins

Notion

Auto-connect

Connect your Notion workspace to search, update, and power workflows across tools

Add Notion in Claude (opens in new tab)

Granola

Auto-connect

The AI notepad for meetings, now in Claude. Ask about your notes, transcripts and meeting context.

Add Granola in Claude (opens in new tab)

Zoom for Claude

Auto-connect

Search, recap, and act on your Zoom meetings

Add Zoom for Claude in Claude (opens in new tab)

Wispr Flow

Auto-connect

Your meetings, notes, and tasks from Wispr Flow — now native context for Claude.

Add Wispr Flow in Claude (opens in new tab)

Your meeting notes, transcripts, and context – now part of every Claude conversation

Add Fathom – Your Meeting Intelligence Layer in Claude (opens in new tab)

Plaud

Search and extract insights from your Plaud recordings.

Add Plaud in Claude (opens in new tab)