CLAUDE.md Management

Tools to maintain and improve CLAUDE.md files - audit quality, capture session learnings, and keep project memory current.

  • Install in
  • Plugin source View source
  • Installs 287,247

Keep your project memory fresh and effective. This plugin provides tools to audit CLAUDE.md file quality and capture session learnings, ensuring Claude always has the context it needs to work efficiently in your codebase.

The claude-md-improver skill scans your repository for all CLAUDE.md files, evaluates them against quality criteria (commands, architecture, gotchas, conciseness), and generates a detailed quality report with scores and grades. It then proposes targeted additions based on gaps it discovers.

The /revise-claude-md command helps you capture learnings at the end of a session—bash commands discovered, code patterns followed, environment quirks encountered—and suggests updates to the appropriate CLAUDE.md or .claude.local.md file.

How to use:

Say "audit my CLAUDE.md files" or "check if my CLAUDE.md is up to date" to trigger the audit skill. Run /revise-claude-md after a productive session to capture new insights. The plugin will show you proposed changes as diffs and only apply them with your approval.

Other plugins

Frontend Design

Frontend design skill for UI/UX implementation

Superpowers

Core skills library for Claude Code: TDD, debugging, collaboration patterns, and proven techniques

Code Review

Automated code review for pull requests using multiple specialized agents with confidence-based scoring

Context7

Upstash Context7 MCP server for up-to-date documentation lookup. Connects to Context7's hosted remote MCP server (https://mcp.context7.com/mcp) — no local Node.js or npx required — to pull version-specific documentation and code examples directly from source repositories into your LLM context. Authenticate with Context7 when prompted.

Code Simplifier

Agent that simplifies and refines code for clarity, consistency, and maintainability while preserving functionality

Playwright

Browser automation and end-to-end testing MCP server by Microsoft. Enables Claude to interact with web pages, take screenshots, fill forms, click elements, and perform automated browser testing workflows.