Claude Motion to Mirage

Import a Claude Motion video into Mirage

Add to Claude
(opens in new tab)

Importing a Claude Motion video into Mirage to edit your videos further.

Tools

  • import-claude-motion-from-url

Only use plugins from developers you trust. Anthropic does not control which tools developers make available and cannot verify that they will work as intended or that they won’t change.

View all plugins

Canva

Auto-connect

Search, create, autofill, and export Canva designs

Add Canva in Claude (opens in new tab)

Figma

Auto-connect

Generate diagrams and better code from Figma context

Add Figma in Claude (opens in new tab)

Frontend Design

Frontend design skill for UI/UX implementation

Add Frontend Design in Claude (opens in new tab)

Adobe

Design, combine, and edit with Adobe pro tools

Add Adobe in Claude (opens in new tab)

Design

Accelerate design workflows — critique, design system management, UX writing, accessibility audits, research synthesis, and dev handoff. From exploration to pixel-perfect specs.

Add Design in Claude (opens in new tab)

vidIQ

Research and create for YouTube, Instagram & TikTok

Add vidIQ in Claude (opens in new tab)