Claude Opus 4.5 Migration
Anthropic verifiedMigrate your code and prompts from Sonnet 4.x and Opus 4.1 to Opus 4.5.
Other plugins
Frontend Design
Anthropic verifiedFrontend design skill for UI/UX implementation
Superpowers
Anthropic verifiedCore skills library for Claude Code: TDD, debugging, collaboration patterns, and proven techniques
Code Review
Anthropic verifiedAutomated code review for pull requests using multiple specialized agents with confidence-based scoring
Context7
Anthropic verifiedUpstash Context7 MCP server for up-to-date documentation lookup. Connects to Context7's hosted remote MCP server (https://mcp.context7.com/mcp) — no local Node.js or npx required — to pull version-specific documentation and code examples directly from source repositories into your LLM context. Authenticate with Context7 when prompted.
Code Simplifier
Anthropic verifiedAgent that simplifies and refines code for clarity, consistency, and maintainability while preserving functionality
Playwright
Anthropic verifiedBrowser automation and end-to-end testing MCP server by Microsoft. Enables Claude to interact with web pages, take screenshots, fill forms, click elements, and perform automated browser testing workflows.