Clawifi
Anthropic verifiedAgent-native internet gateway: search, fetch, scrape, crawl, map and extract web content through the hosted Clawifi API.
- Made by ReARC Labs Inc.
Other plugins
Frontend Design
Anthropic verifiedFrontend design skill for UI/UX implementation
Superpowers
Anthropic verifiedCore skills library for Claude Code: TDD, debugging, collaboration patterns, and proven techniques
Code Review
Anthropic verifiedAutomated code review for pull requests using multiple specialized agents with confidence-based scoring
Context7
Anthropic verifiedUpstash Context7 MCP server for up-to-date documentation lookup. Connects to Context7's hosted remote MCP server (https://mcp.context7.com/mcp) — no local Node.js or npx required — to pull version-specific documentation and code examples directly from source repositories into your LLM context. Authenticate with Context7 when prompted.
Code Simplifier
Anthropic verifiedAgent that simplifies and refines code for clarity, consistency, and maintainability while preserving functionality
Playwright
Anthropic verifiedBrowser automation and end-to-end testing MCP server by Microsoft. Enables Claude to interact with web pages, take screenshots, fill forms, click elements, and perform automated browser testing workflows.