Clay

Find prospects. Research accounts. Personalize outreach

Add to Claude
(opens in new tab)

Prospect with Clay inside Claude: run deep company and contact research without leaving your conversation. Use Clay's contact databases, enrichment providers, and AI agents to research target accounts, surface verified, enriched contact info, and draft personalized outreach—all in Claude. Ask things like "Find VP-level finance leaders at Okta who joined in the last 6 months," and Clay will return results directly in your chat.

Tools

  • find-and-enrich-contacts-at-company
  • find-and-enrich-list-of-contacts
  • find-and-enrich-company
  • add-contact-data-points
  • add-company-data-points
  • get-credits-available
  • get-existing-search

Only use plugins from developers you trust. Anthropic does not control which tools developers make available and cannot verify that they will work as intended or that they won’t change.

View all plugins

HubSpot

Auto-connect

CRM context for every answer, insight, and action

By HubSpot

Add HubSpot in Claude (opens in new tab)

Apollo.io

Auto-connect

Find leads by hiring and funding signals, enrich contacts, and manage outreach sequences

By Apollo.io

Add Apollo.io in Claude (opens in new tab)

Shopify

Build, manage, and analyze your Shopify store

By Shopify

Add Shopify in Claude (opens in new tab)

monday.com

Auto-connect

monday.com project management & CRM for projects, tasks, portfolios, boards, workflows, milestones, dependencies, forms, dashboards, cross-project portfolio status, and critical paths.

By monday.com

Add monday.com in Claude (opens in new tab)

Retiring January 2027. Send QuickBooks invoices, estimates, payment links; get reports, bills, customers, leads, payroll, benchmarks and loans. Move to Intuit QuickBooks to keep working in Claude.

By Intuit QuickBooks

Add [Retiring] Intuit QuickBooks in Claude (opens in new tab)

Salesforce - Beta

Sell, serve, and operate at scale with Salesforce.

By Salesforce

Add Salesforce - Beta in Claude (opens in new tab)