Clear Street Studio

Query your Clear Street Studio portfolio in Claude: holdings, positions, orders, trades, and P&L and more.

Add to Claude
(opens in new tab)

Clear Street Studio connects Claude to your Clear Street accounts, so you can ask questions about your portfolio and activity in plain language instead of pulling reports.

What you can do

- Holdings and P&L: view custodial holdings, real-time holdings and P&L summaries across your accounts.

- Positions, orders and trades: look up positions, orders and executions, including event contracts and digital asset orders.

- Account activity: search activity for an account or a legal entity over a date range.

- Securities lending: check locate orders, available inventory and the easy-to-borrow list.

- Reference data: list the accounts and entities you have access to.

Example prompts

- "What are my largest positions across all accounts today?"

- "Show me yesterday's filled orders in account ABC123."

- "Summarize P&L for my entity this month."

- "Is TSLA on the easy-to-borrow list, and what locates do I have open?"

Access and security

The connector is read-only. It can't place orders, move cash or change your accounts. You sign in with your existing Clear Street Studio login, and Claude only sees the accounts and data your Studio permissions allow. Every request is checked against your entitlements by Clear Street's own services.

Requirements

You need a Clear Street Studio login with AI connector access enabled. To turn it on, contact your Clear Street representative.

Tools

  • studio-public-api.create_regt_margin_simulation
  • studio-public-api.fetch_account_activity
  • studio-public-api.fetch_account_real_time_activity
  • studio-public-api.fetch_entity_activity
  • studio-public-api.fetch_entity_real_time_activity
  • studio-public-api.get_account
  • studio-public-api.get_account_pnl_summary
  • studio-public-api.get_digital_asset_order
  • studio-public-api.get_digital_asset_trade
  • studio-public-api.get_election
  • studio-public-api.get_election_withdrawal
  • studio-public-api.get_entity
  • studio-public-api.get_entity_pnl_summary
  • studio-public-api.get_event_contract_cash_balance
  • studio-public-api.get_event_contract_order
  • studio-public-api.get_event_contract_trade
  • studio-public-api.get_inventory
  • studio-public-api.get_locate_order
  • studio-public-api.get_market_maker_margin
  • studio-public-api.get_order
  • studio-public-api.get_portfolio_margin
  • studio-public-api.get_portfolio_margin_details
  • studio-public-api.get_position
  • studio-public-api.get_regt_margin

Only use plugins from developers you trust. Anthropic does not control which tools developers make available and cannot verify that they will work as intended or that they won’t change.

View all plugins

Notion

Auto-connect

Connect your Notion workspace to search, update, and power workflows across tools

Add Notion in Claude (opens in new tab)

Supabase

Auto-connect

Manage databases, authentication, and storage

Add Supabase in Claude (opens in new tab)

Small Business

Pre-built small business workflows to help you run and grow your business. Supports a majority of the tools you already use. You approve every step that touches money or customers. Install and then ask Claude to help you get onboarded.

Add Small Business in Claude (opens in new tab)

Cloudflare

Build websites and applications, and manage your Cloudflare account

Add Cloudflare in Claude (opens in new tab)

Airtable

Bring your structured data to Claude

Add Airtable in Claude (opens in new tab)

Lovable

Auto-connect

Build, iterate, inspect, and deploy Lovable apps

Add Lovable in Claude (opens in new tab)