Clear Street

Research and Analyze Stocks and Options.

Add to Claude
(opens in new tab)

Clear Street MCP lets you access your Clear Street account information such as balances, positions, orders, trades, and portfolio history along with real time market data and finance news. Use it to research opportunities, analyze portfolio performance, assess risk scenarios and evaluate sophisticated trading opportunities and hedging strategies.

Tools

  • get_account_balances
  • get_account_positions
  • get_all_instrument_events
  • get_clock
  • get_instrument_analyst_reporting
  • get_instrument_balance_sheets
  • get_instrument_by_id
  • get_instrument_cash_flow_statements
  • get_instrument_events
  • get_instrument_fundamentals
  • get_instrument_income_statements
  • get_instruments
  • get_market_data_daily_summary
  • get_market_data_snapshot
  • get_market_hours
  • get_news
  • get_option_contracts
  • get_order_by_id
  • get_orders
  • get_portfolio_history
  • list_accounts
  • screen_instruments
  • search_instruments

Only use plugins from developers you trust. Anthropic does not control which tools developers make available and cannot verify that they will work as intended or that they won’t change.

View all plugins

Stripe

Payment processing and financial infrastructure tools

By Stripe

Add Stripe in Claude (opens in new tab)

Retiring January 2027. Send QuickBooks invoices, estimates, payment links; get reports, bills, customers, leads, payroll, benchmarks and loans. Move to Intuit QuickBooks to keep working in Claude.

By Intuit QuickBooks

Add [Retiring] Intuit QuickBooks in Claude (opens in new tab)

Xero

Access your Xero financials from any conversation

By Xero Limited

Add Xero in Claude (opens in new tab)

Hostinger Connector

Manage your Hostinger services via Claude — deploy websites, launch eCommerce stores, configure domains and DNS, control VPS servers, run email marketing campaigns, and manage your subscriptions.

By Hostinger

Add Hostinger Connector in Claude (opens in new tab)

Interactive Brokers (IBKR)

Trade, invest, analyze, and manage global markets

By Interactive Brokers

Add Interactive Brokers (IBKR) in Claude (opens in new tab)

NetSuite

Connect Claude to NetSuite data for analysis & insights

By Oracle NetSuite

Add NetSuite in Claude (opens in new tab)