Clerq MCP

AI-powered patent retrieval and analysis capabilities

Add to Claude
(opens in new tab)

The Clerq MCP provides powerful semantic patent retrieval and analysis capabilities for your LLM driven workflows. Connecting to the Clerq MCP will dramatically improve patent research workflows by giving your LLMs access to Clerq's proprietary semantic patent search engine and retrieval capabilities. The MCP allows you to search for patents using natural language or patent numbers as queries. Clerq's patent corpus covers over 169M patents across over 60 patent jurisdictions.

Tools

  • find_similar_patents
  • get_patentability_triage
  • get_patents
  • natural_language_patent_search
  • start_patentability_triage

Only use plugins from developers you trust. Anthropic does not control which tools developers make available and cannot verify that they will work as intended or that they won’t change.

View all plugins

Arca FDA, Trials & PubMed

Free biomedical research and regulatory intelligence: FDA guidance, warning letters, drug labels, device approvals & scientific literature, with original-source citations. No account needed.

Add Arca FDA, Trials & PubMed in Claude (opens in new tab)

Clio

Research the law, analyze dockets and develop case strategy with Clio Library and Clio Docket, with citations back to the sources.

Add Clio in Claude (opens in new tab)

DocSend

Manage data rooms, track engagement, and move deals forward with Dropbox DocSend in Claude

Add DocSend in Claude (opens in new tab)

Airwallex

Manage global finances

Add Airwallex in Claude (opens in new tab)

Zoho Sign

Digital signature workflows for businesses

Add Zoho Sign in Claude (opens in new tab)

SpotDraft

Search, review, and manage contracts from your SpotDraft workspace, right inside Claude.

Add SpotDraft in Claude (opens in new tab)