ClickFunnels

Connect Claude to ClickFunnels to view, create, and update your funnels, contacts, courses, and store data.

Add to Claude
(opens in new tab)

Connect Claude to your ClickFunnels account to work with your business data conversationally. Ask Claude to look up contacts, review store orders, check funnel performance, update course content, manage form submissions, draft email campaigns, and more — across every major area of ClickFunnels, including funnels, contacts, courses, emails, store, forms, blogs, sites, and workflows.

The connector uses a discovery-based design: Claude first explores what's available in a category, then reads, creates, or updates records on your behalf. Every write action is performed through the ClickFunnels V2 API with your permissions.

Access and security: When connecting, you choose exactly which workspaces Claude can access and grant per-category read/write permissions. Access is scoped to those grants on every request — Claude can never reach workspaces you didn't authorize. Connections are made via OAuth; no passwords or API keys are shared with Claude.

Requirements: A ClickFunnels account with team admin access is required to connect.

Tools

  • create
  • current_workspace
  • describe_category
  • destroy
  • fetch
  • list
  • list_workspaces
  • read_action
  • switch_workspace
  • take_action
  • update

Only use plugins from developers you trust. Anthropic does not control which tools developers make available and cannot verify that they will work as intended or that they won’t change.

View all plugins

Shopify

Build, manage, and analyze your Shopify store

By Shopify

Add Shopify in Claude (opens in new tab)

HubSpot

Auto-connect

CRM context for every answer, insight, and action

By HubSpot

Add HubSpot in Claude (opens in new tab)

Gmail

Draft replies, summarize threads, & search your inbox

By Google

Add Gmail in Claude (opens in new tab)

Microsoft 365

Access SharePoint, OneDrive, Outlook, and Teams directly in Claude

By Anthropic

Add Microsoft 365 in Claude (opens in new tab)

Slack

Auto-connect

Send messages, create canvases, and fetch Slack data

By Slack

Add Slack in Claude (opens in new tab)

Firecrawl

Search and extract web data

By Firecrawl

Add Firecrawl in Claude (opens in new tab)