ClickHouse
ClickHouse Claude Code plugin: skills (ClickHouse best practices), rules and MCP.
Connect Claude to your ClickHouse Cloud databases. Browse organizations, services, databases, and table schemas. Run read-only SQL queries against your data and get instant analytical answers. Monitor service backups, review billing costs, and inspect ClickPipe configurations - all through natural conversation.