ClickHouse Best Practices

28 best practice rules for ClickHouse schema design, query optimization, and data ingestion — prioritized by impact

Add to Claude
(opens in new tab)
  • Developer tierVerified plugins come from developers whose identity Anthropic has verified. Learn more. Verified
  • Install in
  • Installs 840

28 best practice rules for ClickHouse schema design, query optimization, and data ingestion — prioritized by impact

What’s included

  • chdb-datastoreUse when the user has tabular data (pandas DataFrame, parquet, csv, Arrow, json) and wants to filter, group, aggregate, join, or speed up slow pandas. Provides chDB DataStore — same pandas API, ClickH…
  • chdb-sqlUse when the user wants to run SQL — especially analytical SQL — on local files (parquet/csv/json), URLs, S3 paths, or remote databases (Postgres, MySQL, MongoDB, ClickHouse Cloud, Iceberg, Delta Lake…
  • clickhouse-architecture-advisorMUST USE when designing ClickHouse architectures, selecting between ingestion or modeling patterns, or translating best practices into workload-specific system designs. Complements clickhouse-best-pra…
  • clickhouse-best-practicesMUST USE when reviewing ClickHouse schemas, queries, or configurations. Contains 31 rules that MUST be checked before providing recommendations. Always read relevant rule files and cite specific rules…
  • clickhouse-js-node-codingWrite idiomatic application code with the ClickHouse Node.js client (`@clickhouse/client`). Use this skill whenever a user is *building* against the Node.js client — configuring the client, pinging, i…
  • clickhouse-js-node-rowbinaryGenerate TypeScript/JavaScript code that reads/decodes AND writes/encodes ClickHouse RowBinary streams for the ClickHouse HTTP server. Use this skill whenever a user wants to parse or produce `RowBina…
View all plugins

Supabase

Auto-connect

Manage databases, authentication, and storage

Add Supabase in Claude (opens in new tab)

Cloudflare

Build websites and applications, and manage your Cloudflare account

Add Cloudflare in Claude (opens in new tab)

Superpowers

Core skills library for Claude Code: TDD, debugging, collaboration patterns, and proven techniques

Add Superpowers in Claude (opens in new tab)

Playwright

Browser automation and end-to-end testing MCP server by Microsoft. Enables Claude to interact with web pages, take screenshots, fill forms, click elements, and perform automated browser testing workflows.

Add Playwright in Claude (opens in new tab)

Lovable

Auto-connect

Build, iterate, inspect, and deploy Lovable apps

Add Lovable in Claude (opens in new tab)

Notion

Auto-connect

Connect your Notion workspace to search, update, and power workflows across tools

Add Notion in Claude (opens in new tab)