ClickHouse

Query and explore your ClickHouse Cloud data

Add to Claude
(opens in new tab)

Connect Claude to your ClickHouse Cloud databases. Browse organizations, services, databases, and table schemas. Run read-only SQL queries against your data and get instant analytical answers. Monitor service backups, review billing costs, and inspect ClickPipe configurations - all through natural conversation.

Tools

  • get_organizations
  • get_organization_details
  • get_services_list
  • get_service_details
  • get_organization_cost
  • run_select_query
  • list_databases
  • list_tables
  • list_service_backups
  • get_service_backup_details
  • get_service_backup_configuration
  • list_clickpipes
  • get_clickpipe

Only use plugins from developers you trust. Anthropic does not control which tools developers make available and cannot verify that they will work as intended or that they won’t change.

View all plugins

Supabase

Auto-connect

Manage databases, authentication, and storage

Add Supabase in Claude (opens in new tab)

Vercel

Auto-connect

Analyze, debug, and manage projects and deployments

Add Vercel in Claude (opens in new tab)

Cloudflare

Build websites and applications, and manage your Cloudflare account

Add Cloudflare in Claude (opens in new tab)

Netlify

Create, deploy, manage, and secure websites on Netlify.

Add Netlify in Claude (opens in new tab)

Lovable

Auto-connect

Build, iterate, inspect, and deploy Lovable apps

Add Lovable in Claude (opens in new tab)

Notion

Auto-connect

Connect your Notion workspace to search, update, and power workflows across tools

Add Notion in Claude (opens in new tab)