ClickUp

Project management & collaboration for teams & agents

Add to Claude
(opens in new tab)

The ClickUp connector enables secure, real-time interaction between AI agents like Claude and your ClickUp workspace. Unlock powerful AI-driven automation by connecting your favorite AI tools directly to ClickUp tasks, docs, Chat, and more.

Tools

  • clickup_search
  • clickup_get_workspace_hierarchy
  • clickup_create_task
  • clickup_get_task
  • clickup_update_task
  • clickup_get_task_comments
  • clickup_create_task_comment
  • clickup_attach_task_file
  • clickup_create_bulk_tasks
  • clickup_update_bulk_tasks
  • clickup_get_workspace_tasks
  • clickup_get_task_time_entries
  • clickup_start_time_tracking
  • clickup_stop_time_tracking
  • clickup_add_time_entry
  • clickup_get_current_time_entry
  • clickup_create_list
  • clickup_create_list_in_folder
  • clickup_get_list
  • clickup_update_list
  • clickup_create_folder
  • clickup_get_folder
  • clickup_update_folder
  • clickup_add_tag_to_task

Only use plugins from developers you trust. Anthropic does not control which tools developers make available and cannot verify that they will work as intended or that they won’t change.

View all plugins

Microsoft 365

Access SharePoint, OneDrive, Outlook, and Teams directly in Claude

By Anthropic

Add Microsoft 365 in Claude (opens in new tab)

Slack

Auto-connect

Send messages, create canvases, and fetch Slack data

By Slack

Add Slack in Claude (opens in new tab)

Atlassian

Auto-connect

Search, read and update Jira, Confluence, Bitbucket, Loom and other Atlassian apps with your existing Atlassian permissions.

By Atlassian

Add Atlassian in Claude (opens in new tab)

Linear

Auto-connect

Manage issues, projects & team workflows in Linear

By Linear (Linear Orbit, Inc.)

Add Linear in Claude (opens in new tab)

monday.com

Auto-connect

monday.com project management & CRM for projects, tasks, portfolios, boards, workflows, milestones, dependencies, forms, dashboards, cross-project portfolio status, and critical paths.

By monday.com

Add monday.com in Claude (opens in new tab)

Google Drive

Search, read, and upload files instantly

By Google

Add Google Drive in Claude (opens in new tab)