ClickUp

Search, create, and retrieve tasks and documents, add comments, and track time through natural language commands.

Add to Claude
(opens in new tab)

Search, create, and retrieve tasks and documents, add comments, and track time through natural language commands.

Tools

  • getTaskById
  • addComment
  • updateTask
  • createTask
  • searchTasks
  • searchSpaces
  • getListInfo
  • updateListInfo
  • getTimeEntries
  • createTimeEntry
  • readDocument
  • updateDocumentPage
  • createDocumentOrPage

Only use plugins from developers you trust. Anthropic does not control which tools developers make available and cannot verify that they will work as intended or that they won’t change.

View all plugins

Google Drive

Search, read, and upload files instantly

By Google

Add Google Drive in Claude (opens in new tab)

Gmail

Draft replies, summarize threads, & search your inbox

By Google

Add Gmail in Claude (opens in new tab)

Google Calendar

Manage your schedule and coordinate meetings effortlessly

By Google

Add Google Calendar in Claude (opens in new tab)

Microsoft 365

Access SharePoint, OneDrive, Outlook, and Teams directly in Claude

By Anthropic

Add Microsoft 365 in Claude (opens in new tab)

Canva

Auto-connect

Search, create, autofill, and export Canva designs

By Canva

Add Canva in Claude (opens in new tab)

Slack

Auto-connect

Send messages, create canvases, and fetch Slack data

By Slack

Add Slack in Claude (opens in new tab)