Clinical Trials

Access ClinicalTrials.gov data

Add to Claude
(opens in new tab)

The Clinical Trials Connector gives Claude access to ClinicalTrials.gov, the NIH/NLM registry of FDA-regulated clinical studies conducted worldwide.

Tools

  • get_trial_details
  • search_by_eligibility
  • analyze_endpoints
  • search_investigators
  • search_trials
  • search_by_sponsor
View all plugins

Vercel

Auto-connect

Analyze, debug, and manage projects and deployments

Add Vercel in Claude (opens in new tab)

PubMed

Search biomedical literature from PubMed

Add PubMed in Claude (opens in new tab)

Context7

Up-to-date docs for LLMs and AI code editors

Add Context7 in Claude (opens in new tab)

Stripe

Payment processing and financial infrastructure tools

Add Stripe in Claude (opens in new tab)

ChEMBL

Access the ChEMBL Database

Add ChEMBL in Claude (opens in new tab)

NPI Registry

Access US National Provider Identifier (NPI) Registry

Add NPI Registry in Claude (opens in new tab)