Clio

Research the law, analyze dockets and develop case strategy with Clio Library and Clio Docket, with citations back to the sources.

Add to Claude
(opens in new tab)

Bring Vincent's legal intelligence into Claude. Research the law, analyze dockets and develop case strategy with access to Clio Library and Clio Docket, with citations back to the underlying sources.

Research and reason. Search case law, legislation and commentary in Clio Library, and read the full text of any decision or statute. Hand harder questions to Vincent, Clio's legal AI agent. It plans its own research, reads the sources and returns a cited answer. Claude shows its progress and asks you before Vincent takes any step that needs your approval.

Analyze dockets. Review filings in US federal and state cases, build procedural timelines, and see how a judge or opposing counsel has handled similar matters.

Draft. Turn research into memos, letters, clauses and motions. Revise them in conversation and export them to Word or PDF.

Review documents at scale. Ask the same questions across a set of contracts or filings, and get a review table with one row per document and one column per question.

Check citations. Verify the authorities cited in a document you supply.

Work with your firm's records. Check a matter's status, parties and deadlines, find documents and notes, review tasks and the calendar, and log time in Clio Manage. Vincent asks before it creates or changes a record, and Claude puts that request to you.

Pick up where you left off. Continue earlier conversations instead of starting over.

Your matters and firm data stay securely governed in Clio. Claude reaches only what your Clio permissions allow. Requires Clio Work. Available features and jurisdictions depend on your plan.

Tools

  • attach_document
  • continue_conversation
  • export_document
  • get_authority_match
  • get_conversation_messages
  • get_conversation_metadata
  • get_file_status
  • get_legal_document
  • get_live_conversation
  • get_live_conversation_event
  • get_output_document
  • list_approval_keys
  • list_collections
  • list_conversation_history
  • list_output_documents
  • match_authority
  • read_review_table
  • respond_to_interruption
  • search_courts
  • search_legal_documents
  • show_cited_authorities
  • show_documents
  • start_research
  • stop_conversation

Only use plugins from developers you trust. Anthropic does not control which tools developers make available and cannot verify that they will work as intended or that they won’t change.

View all plugins

Wispr Flow

Auto-connect

Your meetings, notes, and tasks from Wispr Flow — now native context for Claude.

By Wispr Flow

Add Wispr Flow in Claude (opens in new tab)

Notion

Auto-connect

Connect your Notion workspace to search, update, and power workflows across tools

By Notion

Add Notion in Claude (opens in new tab)

Atlassian

Auto-connect

Search, read and update Jira, Confluence, Bitbucket, Loom and other Atlassian apps with your existing Atlassian permissions.

By Atlassian

Add Atlassian in Claude (opens in new tab)

HubSpot

Auto-connect

CRM context for every answer, insight, and action

By HubSpot

Add HubSpot in Claude (opens in new tab)

Linear

Auto-connect

Manage issues, projects & team workflows in Linear

By Linear (Linear Orbit, Inc.)

Add Linear in Claude (opens in new tab)

Granola

Auto-connect

The AI notepad for meetings, now in Claude. Ask about your notes, transcripts and meeting context.

By Granola

Add Granola in Claude (opens in new tab)