Close

Connect Claude to Close CRM to securely access and act on your sales data

Add to Claude
(opens in new tab)

The Close MCP server is a secure, standardized interface that lets Claude directly access and interact with your Close data. Core functionality with Claude:

• Connects Close to Claude via the Model Context Protocol so Claude can use Close as a trusted system of record.

• Read data (e.g., leads, contacts, opportunities, activities) based on your Close permissions.

• Optionally write data — you can allow only safe writes (e.g., create a lead) or full writes (e.g., edit/delete) during setup.

• Enables Claude to answer questions, summarize information, and perform actions in Close.

Tools

  • mcp.read
  • activity_search
  • fetch_contact
  • fetch_email_template
  • fetch_lead_smart_view
  • fetch_lead_status
  • fetch_lead
  • fetch_opportunity_status
  • fetch_opportunity
  • fetch_pipeline_and_opportunity_statuses
  • fetch_sms_template
  • find_email_templates
  • find_lead_smart_views
  • find_lead_statuses
  • find_opportunities
  • find_pipelines_and_opportunity_statuses
  • find_scheduling_links
  • find_sms_templates
  • find_workflows
  • lead_search
  • org_info
  • org_users
  • paginate_search
  • perform_search

Only use plugins from developers you trust. Anthropic does not control which tools developers make available and cannot verify that they will work as intended or that they won’t change.

View all plugins

HubSpot

Auto-connect

CRM context for every answer, insight, and action

By HubSpot

Add HubSpot in Claude (opens in new tab)

Apollo.io

Auto-connect

Find leads by hiring and funding signals, enrich contacts, and manage outreach sequences

By Apollo.io

Add Apollo.io in Claude (opens in new tab)

Shopify

Build, manage, and analyze your Shopify store

By Shopify

Add Shopify in Claude (opens in new tab)

monday.com

Auto-connect

monday.com project management & CRM for projects, tasks, portfolios, boards, workflows, milestones, dependencies, forms, dashboards, cross-project portfolio status, and critical paths.

By monday.com

Add monday.com in Claude (opens in new tab)

Retiring January 2027. Send QuickBooks invoices, estimates, payment links; get reports, bills, customers, leads, payroll, benchmarks and loans. Move to Intuit QuickBooks to keep working in Claude.

By Intuit QuickBooks

Add [Retiring] Intuit QuickBooks in Claude (opens in new tab)

Salesforce - Beta

Sell, serve, and operate at scale with Salesforce.

By Salesforce

Add Salesforce - Beta in Claude (opens in new tab)