Cloud SQL MySQL
Anthropic verifiedConnect and interact with a Cloud SQL for MySQL database and data.
- Install in
- Installs 517
Connect and interact with a Cloud SQL for MySQL database and data.
Other plugins
Frontend Design
Anthropic verifiedFrontend design skill for UI/UX implementation
Superpowers
Anthropic verifiedCore skills library for Claude Code: TDD, debugging, collaboration patterns, and proven techniques
Code Review
Anthropic verifiedAutomated code review for pull requests using multiple specialized agents with confidence-based scoring
Context7
Anthropic verifiedUpstash Context7 MCP server for up-to-date documentation lookup. Connects to Context7's hosted remote MCP server (https://mcp.context7.com/mcp) — no local Node.js or npx required — to pull version-specific documentation and code examples directly from source repositories into your LLM context. Authenticate with Context7 when prompted.
Code Simplifier
Anthropic verifiedAgent that simplifies and refines code for clarity, consistency, and maintainability while preserving functionality
Playwright
Anthropic verifiedBrowser automation and end-to-end testing MCP server by Microsoft. Enables Claude to interact with web pages, take screenshots, fill forms, click elements, and perform automated browser testing workflows.