Cloud SQL PostgreSQL
Anthropic verifiedCreate, connect, and interact with a Cloud SQL for PostgreSQL database and data.
- Install in
- Installs 2,520
Create, connect, and interact with a Cloud SQL for PostgreSQL database and data.
Other plugins
Frontend Design
Anthropic verifiedFrontend design skill for UI/UX implementation
Superpowers
Anthropic verifiedCore skills library for Claude Code: TDD, debugging, collaboration patterns, and proven techniques
Code Review
Anthropic verifiedAutomated code review for pull requests using multiple specialized agents with confidence-based scoring
Context7
Anthropic verifiedUpstash Context7 MCP server for up-to-date documentation lookup. Connects to Context7's hosted remote MCP server (https://mcp.context7.com/mcp) — no local Node.js or npx required — to pull version-specific documentation and code examples directly from source repositories into your LLM context. Authenticate with Context7 when prompted.
Code Simplifier
Anthropic verifiedAgent that simplifies and refines code for clarity, consistency, and maintainability while preserving functionality
Playwright
Anthropic verifiedBrowser automation and end-to-end testing MCP server by Microsoft. Enables Claude to interact with web pages, take screenshots, fill forms, click elements, and perform automated browser testing workflows.