Cloud SQL SQL Server
Anthropic verifiedConnect to Cloud SQL for SQL Server
- Install in
- Installs 406
Connect to Cloud SQL for SQL Server
Other plugins
Frontend Design
Anthropic verifiedFrontend design skill for UI/UX implementation
Superpowers
Anthropic verifiedCore skills library for Claude Code: TDD, debugging, collaboration patterns, and proven techniques
Code Review
Anthropic verifiedAutomated code review for pull requests using multiple specialized agents with confidence-based scoring
Context7
Anthropic verifiedUpstash Context7 MCP server for up-to-date documentation lookup. Connects to Context7's hosted remote MCP server (https://mcp.context7.com/mcp) — no local Node.js or npx required — to pull version-specific documentation and code examples directly from source repositories into your LLM context. Authenticate with Context7 when prompted.
Code Simplifier
Anthropic verifiedAgent that simplifies and refines code for clarity, consistency, and maintainability while preserving functionality
Playwright
Anthropic verifiedBrowser automation and end-to-end testing MCP server by Microsoft. Enables Claude to interact with web pages, take screenshots, fill forms, click elements, and perform automated browser testing workflows.