CloudBees Unify MCP Server

Connect AI agents to CloudBees Unify: feature flags, CI/CD, release orchestration, and security

Add to Claude
(opens in new tab)

CloudBees Unify is a DevSecOps platform for building, releasing, and securing software. This connector gives an AI agent direct access to it: inspect components and environments, run and troubleshoot workflows, manage feature flags and their targeting, orchestrate releases, and review security findings and policy results. Agents authenticate with the same sign-in used for the web interface, and tool access can be scoped per request so an agent receives only the tools relevant to its task.

Tools

  • actions_list
  • automation_approve_manual_gate
  • automation_jobs_list
  • automation_pending_tasks_list
  • automation_reject_manual_gate
  • automation_rerun
  • automation_stop
  • automation_trigger_by_branch
  • branches_list
  • controllers_data_get
  • controllers_list
  • endpoint_add
  • endpoint_list
  • extensions_list
  • flag_approval_requests_list
  • flag_configuration_conditions_set
  • flag_configuration_get
  • flag_custom_properties_add
  • flag_custom_properties_delete
  • flag_custom_properties_flag_usage_per_environment
  • flag_custom_properties_list
  • flag_custom_properties_target_group_usage
  • flag_serve_to_target_group
  • flag_target_groups_add

Only use plugins from developers you trust. Anthropic does not control which tools developers make available and cannot verify that they will work as intended or that they won’t change.

View all plugins

Supabase

Auto-connect

Manage databases, authentication, and storage

Add Supabase in Claude (opens in new tab)

Vercel

Auto-connect

Analyze, debug, and manage projects and deployments

Add Vercel in Claude (opens in new tab)

Netlify

Create, deploy, manage, and secure websites on Netlify.

Add Netlify in Claude (opens in new tab)

Atlassian

Auto-connect

Search, read and update Jira, Confluence, Bitbucket, Loom and other Atlassian apps with your existing Atlassian permissions.

Add Atlassian in Claude (opens in new tab)

Superpowers

Core skills library for Claude Code: TDD, debugging, collaboration patterns, and proven techniques

Add Superpowers in Claude (opens in new tab)

Linear

Auto-connect

Manage issues, projects & team workflows in Linear

Add Linear in Claude (opens in new tab)