Cloudflare

Build, test, and deploy applications on Cloudflare with platform guidance Skills and the Cloudflare MCP server.

  • Install in
  • Plugin sourceView source
  • Installs17,653

Skills for the Cloudflare developer platform: Workers, Durable Objects, Agents SDK, MCP servers, Wrangler CLI, and web performance.

Other plugins

Frontend Design

Frontend design skill for UI/UX implementation

Superpowers

Core skills library for Claude Code: TDD, debugging, collaboration patterns, and proven techniques

Code Review

Automated code review for pull requests using multiple specialized agents with confidence-based scoring

Context7

Upstash Context7 MCP server for up-to-date documentation lookup. Connects to Context7's hosted remote MCP server (https://mcp.context7.com/mcp) — no local Node.js or npx required — to pull version-specific documentation and code examples directly from source repositories into your LLM context. Authenticate with Context7 when prompted.

Code Simplifier

Agent that simplifies and refines code for clarity, consistency, and maintainability while preserving functionality

Playwright

Browser automation and end-to-end testing MCP server by Microsoft. Enables Claude to interact with web pages, take screenshots, fill forms, click elements, and perform automated browser testing workflows.