Cloudflare

Build websites and applications, and manage your Cloudflare account

Add to Claude
(opens in new tab)

Use the whole Cloudflare API from Claude. Search the API and docs, then read, create, update or delete resources in your Cloudflare accounts: Workers, DNS, R2, D1, KV, Zero Trust and more. Interactive apps draw a diagram of your Worker and let you query your D1 databases.

Tools

  • docs
  • search
  • execute
  • whoami
  • submit_feedback
  • workers_diagram
  • d1_studio
  • d1_raw

Only use plugins from developers you trust. Anthropic does not control which tools developers make available and cannot verify that they will work as intended or that they won’t change.

View all plugins

Supabase

Auto-connect

Manage databases, authentication, and storage

By Supabase

Add Supabase in Claude (opens in new tab)

Vercel

Auto-connect

Analyze, debug, and manage projects and deployments

By Vercel

Add Vercel in Claude (opens in new tab)

Datadog

Auto-connect

Debug and resolve issues using Datadog telemetry

By Datadog

Add Datadog in Claude (opens in new tab)

Netlify

Create, deploy, manage, and secure websites on Netlify.

By Netlify

Add Netlify in Claude (opens in new tab)

Lovable

Auto-connect

Build, iterate, inspect, and deploy Lovable apps

By Lovable

Add Lovable in Claude (opens in new tab)

Notion

Auto-connect

Connect your Notion workspace to search, update, and power workflows across tools

By Notion

Add Notion in Claude (opens in new tab)