Cloudglue

Analyze, search, and extract structured data from video collections using Cloudglue's video understanding platform.

Add to Claude
(opens in new tab)
  • Developer tierVerified plugins come from developers whose identity Anthropic has verified. Learn more. Verified
  • Made by Aviary Inc.

Analyze, search, and extract structured data from video collections using Cloudglue's video understanding platform.

Tools

  • list_collections
  • list_videos
  • describe_video
  • extract_video_entities
  • get_video_metadata
  • retrieve_summaries
  • search_video_moments
  • search_video_summaries
  • segment_video_camera_shots
  • segment_video_chapters

Only use plugins from developers you trust. Anthropic does not control which tools developers make available and cannot verify that they will work as intended or that they won’t change.

View all plugins

Google Drive

Search, read, and upload files instantly

By Google

Add Google Drive in Claude (opens in new tab)

Gmail

Draft replies, summarize threads, & search your inbox

By Google

Add Gmail in Claude (opens in new tab)

Google Calendar

Manage your schedule and coordinate meetings effortlessly

By Google

Add Google Calendar in Claude (opens in new tab)

Microsoft 365

Access SharePoint, OneDrive, Outlook, and Teams directly in Claude

By Anthropic

Add Microsoft 365 in Claude (opens in new tab)

Canva

Auto-connect

Search, create, autofill, and export Canva designs

By Canva

Add Canva in Claude (opens in new tab)

Slack

Auto-connect

Send messages, create canvases, and fetch Slack data

By Slack

Add Slack in Claude (opens in new tab)