Cloudinary

Use Cloudinary directly in Claude. Manage assets, apply transformations, optimize media, and more through natural conversation.

  • Install in
  • Plugin sourceView source
  • Installs2,462

Bring Cloudinary's full media management platform into Claude. This plugin connects five MCP servers covering asset management, environment configuration, structured metadata, AI-powered image and video analysis, and automated media workflows (Mediaflows). Upload, organize, and transform images and videos without leaving the conversation.

The plugin includes a transformations skill that builds and validates Cloudinary delivery URLs from natural language — supporting resize and crop modes, format and quality optimization, effects like background removal and generative fill, video trimming, overlays, and more. A documentation skill fetches live Cloudinary docs so responses are always accurate and backed by official references.

How to use: After installing, authorize via OAuth to connect your Cloudinary account (the Mediaflows server requires manual API key setup). Then ask Claude to perform tasks like:

  • "Upload this image to my Cloudinary account"
  • "Generate a transformation URL that crops to 400x300 with face detection and auto quality"
  • "Analyze this product photo and suggest optimizations"
  • "Remove the background from my hero image and replace it with a gradient"
  • "Show me the Cloudinary docs for video transcoding options"
  • "Set up a Mediaflow to auto-optimize images on upload"

Other plugins

Frontend Design

Frontend design skill for UI/UX implementation

Superpowers

Core skills library for Claude Code: TDD, debugging, collaboration patterns, and proven techniques

Code Review

Automated code review for pull requests using multiple specialized agents with confidence-based scoring

Context7

Upstash Context7 MCP server for up-to-date documentation lookup. Connects to Context7's hosted remote MCP server (https://mcp.context7.com/mcp) — no local Node.js or npx required — to pull version-specific documentation and code examples directly from source repositories into your LLM context. Authenticate with Context7 when prompted.

Code Simplifier

Agent that simplifies and refines code for clarity, consistency, and maintainability while preserving functionality

Playwright

Browser automation and end-to-end testing MCP server by Microsoft. Enables Claude to interact with web pages, take screenshots, fill forms, click elements, and perform automated browser testing workflows.