Cloudinary Asset Management

Cloudinary Asset Management MCP Server

Add to Claude
(opens in new tab)

A comprehensive MCP server for managing your Cloudinary assets. Upload, organize, search, and transform images, videos, and files with AI-powered tools.

Tools

  • upload-asset
  • asset-rename
  • generate-archive
  • download-asset-backup
  • delete-asset
  • list-images
  • list-videos
  • list-files
  • get-asset-details
  • asset-update
  • list-tags
  • delete-derived-assets
  • get-usage-details
  • create-asset-relations
  • delete-asset-relations
  • move-folder
  • create-folder
  • delete-folder
  • search-folders
  • search-assets
  • visual-search-assets
  • get-tx-reference
  • transform-asset

Only use plugins from developers you trust. Anthropic does not control which tools developers make available and cannot verify that they will work as intended or that they won’t change.

View all plugins

Google Drive

Search, read, and upload files instantly

By Google

Add Google Drive in Claude (opens in new tab)

Gmail

Draft replies, summarize threads, & search your inbox

By Google

Add Gmail in Claude (opens in new tab)

Google Calendar

Manage your schedule and coordinate meetings effortlessly

By Google

Add Google Calendar in Claude (opens in new tab)

Microsoft 365

Access SharePoint, OneDrive, Outlook, and Teams directly in Claude

By Anthropic

Add Microsoft 365 in Claude (opens in new tab)

Canva

Auto-connect

Search, create, autofill, and export Canva designs

By Canva

Add Canva in Claude (opens in new tab)

Slack

Auto-connect

Send messages, create canvases, and fetch Slack data

By Slack

Add Slack in Claude (opens in new tab)