Cloudinary

Manage, transform and deliver your images & videos

Add to Claude
(opens in new tab)

The Cloudinary MCP servers enable you to upload, manage, transform, and analyze your media assets.

Tools

  • upload-asset
  • asset-public_id-rename
  • download-asset
  • generate-archive
  • download-asset-backup
  • delete-asset
  • list-images
  • list-videos
  • list-files
  • get-asset-details
  • asset-update
  • list-tags
  • delete-derived-assets
  • get-usage-details
  • create-asset-relations
  • delete-asset-relations
  • move-folder
  • create-folder
  • delete-folder
  • search-folders
  • search-assets
  • visual-search-assets

Only use plugins from developers you trust. Anthropic does not control which tools developers make available and cannot verify that they will work as intended or that they won’t change.

View all plugins

Canva

Auto-connect

Search, create, autofill, and export Canva designs

By Canva

Add Canva in Claude (opens in new tab)

Figma

Auto-connect

Generate diagrams and better code from Figma context

By Figma

Add Figma in Claude (opens in new tab)

Frontend Design

Frontend design skill for UI/UX implementation

Skills · anthropics/claude-plugins-official

Add Frontend Design in Claude (opens in new tab)

vidIQ

Research and create for YouTube, Instagram & TikTok

By vidIQ

Add vidIQ in Claude (opens in new tab)

Adobe

Design, combine, and edit with Adobe pro tools

By Adobe Inc.

Add Adobe in Claude (opens in new tab)

Design

Accelerate design workflows — critique, design system management, UX writing, accessibility audits, research synthesis, and dev handoff. From exploration to pixel-perfect specs.

Skills · anthropics/knowledge-work-plugins

Add Design in Claude (opens in new tab)