Cloverleaf

Bring Cloverleaf's personality insights into Claude to understand how you and your colleagues work together, and get coaching grounded in real assessment data, not generic advice.

Add to Claude
(opens in new tab)

Cloverleaf turns the personality and strengths assessments your team has already taken including DISC, 16 Types, Enneagram, and Motivating Values, into coaching you can use in the moment, right inside Claude.

Connect your Cloverleaf account and ask about the people you work with: "How do I work best with Dana?", "Help me prep for my 1:1 with my manager," or "How should I give this feedback?" Claude looks up colleagues in your organization, pulls their assessment-based insights, and responds with specific, behavior-based guidance instead of generic advice.

Key features:

• Search your organization and open any colleague's personality and coaching profile

• See the relationship dynamics between two to four people for a specific situation. See where you align, where you may clash, and what each person needs as an interactive card

• Start an ongoing Cloverleaf coaching plan on a topic from your conversation, in one click

• Guidance grounded in validated assessment data, not stereotypes

Everything is permission-scoped: Claude only surfaces people and insights you're already allowed to see in Cloverleaf, and no conversation content is stored.

Requires a Cloverleaf account with completed assessments. Connecting takes seconds with a secure browser sign-in (OAuth) — no API keys to manage.

Tools

  • fetch
  • fetchUserPersonalityDynamicsPairs
  • renderCoachingFocus
  • renderRelationshipDynamics
  • search
  • startCoachingPlan

Only use plugins from developers you trust. Anthropic does not control which tools developers make available and cannot verify that they will work as intended or that they won’t change.

View all plugins

Gusto

Query and analyze your Gusto data

Add Gusto in Claude (opens in new tab)

Human Resources

Streamline people operations — recruiting, onboarding, performance reviews, compensation analysis, and policy guidance. Maintain compliance and keep your team running smoothly.

Add Human Resources in Claude (opens in new tab)

Ashby

Search, analyze, and act on your recruiting data

Add Ashby in Claude (opens in new tab)

Lattice

Lattice, wherever you work.

Add Lattice in Claude (opens in new tab)

BambooHR

Look up employees, check time off, run reports, and manage goals and hiring

Add BambooHR in Claude (opens in new tab)

Deel

Manage your global workforce, right in Claude.

Add Deel in Claude (opens in new tab)