Cloze MCP

Cloze Relationship Management

Add to Claude
(opens in new tab)

The Cloze MCP Server lets you securely access your Cloze data and take action. Whether you’re creating contacts, managing leads, prepping a listing, or launching a campaign - you can do it all via the Cloze MCP Server.

Tools

  • about_me
  • add_note
  • add_todo
  • full_content
  • person_add
  • person_change
  • person_count
  • person_find
  • person_find_steps
  • person_tags
  • person_views
  • project_add
  • project_change
  • project_count
  • project_find
  • project_find_steps
  • project_tags
  • project_views
  • save_draft
  • timeline

Only use plugins from developers you trust. Anthropic does not control which tools developers make available and cannot verify that they will work as intended or that they won’t change.

View all plugins

Shopify

Build, manage, and analyze your Shopify store

By Shopify

Add Shopify in Claude (opens in new tab)

HubSpot

Auto-connect

CRM context for every answer, insight, and action

By HubSpot

Add HubSpot in Claude (opens in new tab)

monday.com

Auto-connect

monday.com project management & CRM for projects, tasks, portfolios, boards, workflows, milestones, dependencies, forms, dashboards, cross-project portfolio status, and critical paths.

By monday.com

Add monday.com in Claude (opens in new tab)

Retiring January 2027. Send QuickBooks invoices, estimates, payment links; get reports, bills, customers, leads, payroll, benchmarks and loans. Move to Intuit QuickBooks to keep working in Claude.

By Intuit QuickBooks

Add [Retiring] Intuit QuickBooks in Claude (opens in new tab)

Apollo.io

Auto-connect

Find leads by hiring and funding signals, enrich contacts, and manage outreach sequences

By Apollo.io

Add Apollo.io in Claude (opens in new tab)

Hostinger Connector

Manage your Hostinger services via Claude — deploy websites, launch eCommerce stores, configure domains and DNS, control VPS servers, run email marketing campaigns, and manage your subscriptions.

By Hostinger

Add Hostinger Connector in Claude (opens in new tab)