Clutch.co

Find agencies, get quotes, and hire a trusted company for your next project

Add to Claude
(opens in new tab)

Clutch brings B2B service-provider discovery into Claude — helping you find, compare, and hire the right agencies and consultants with confidence. Access data on 430,000+ vetted companies across 150+ countries and 300K+ verified client reviews, spanning marketing, development, design, IT services, and more. Every profile is packed with detail: client reviews, verified ratings, pricing, services offered, and location.

Tools

  • get_service_provider_reviews
  • recommend_service_providers
  • send_message_to_provider
  • get_provider_info
  • instant_vendor_quotes

Only use plugins from developers you trust. Anthropic does not control which tools developers make available and cannot verify that they will work as intended or that they won’t change.

View all plugins

HubSpot

Auto-connect

CRM context for every answer, insight, and action

By HubSpot

Add HubSpot in Claude (opens in new tab)

Wispr Flow

Auto-connect

Your meetings, notes, and tasks from Wispr Flow — now native context for Claude.

By Wispr Flow

Add Wispr Flow in Claude (opens in new tab)

Notion

Auto-connect

Connect your Notion workspace to search, update, and power workflows across tools

By Notion

Add Notion in Claude (opens in new tab)

Atlassian

Auto-connect

Search, read and update Jira, Confluence, Bitbucket, Loom and other Atlassian apps with your existing Atlassian permissions.

By Atlassian

Add Atlassian in Claude (opens in new tab)

Linear

Auto-connect

Manage issues, projects & team workflows in Linear

By Linear (Linear Orbit, Inc.)

Add Linear in Claude (opens in new tab)

Granola

Auto-connect

The AI notepad for meetings, now in Claude. Ask about your notes, transcripts and meeting context.

By Granola

Add Granola in Claude (opens in new tab)