CMO Studio

Put apps online from Claude Code, Cursor or any AI agent: hosting (Node.js, Python, .NET, static), Postgres databases, file storage and transactional email in one place. The agent does the work over MCP, you approve the deletes.

Add to Claude
(opens in new tab)

What’s included

  • Cmo StudioConnects to studio.cmopartners.co

  • cmo-studioUse when the user wants to put an app, website or bot online or asks where to host it: deploying a Flask, Django, FastAPI, Node.js or Python project, running a Telegram bot 24/7, GDPR-ready hosting, m…
View all plugins

Small Business

Pre-built small business workflows to help you run and grow your business. Supports a majority of the tools you already use. You approve every step that touches money or customers. Install and then ask Claude to help you get onboarded.

Add Small Business in Claude (opens in new tab)

Microsoft 365

Access SharePoint, OneDrive, Outlook, and Teams directly in Claude

Add Microsoft 365 in Claude (opens in new tab)

Slack

Auto-connect

Send messages, create canvases, and fetch Slack data

Add Slack in Claude (opens in new tab)

Notion

Auto-connect

Connect your Notion workspace to search, update, and power workflows across tools

Add Notion in Claude (opens in new tab)

Supabase

Auto-connect

Manage databases, authentication, and storage

Add Supabase in Claude (opens in new tab)

ClickUp

Auto-connect

Project management & collaboration for teams & agents

Add ClickUp in Claude (opens in new tab)