CMS Coverage

Access the CMS Coverage Database

Add to Claude
(opens in new tab)

The CMS Coverage Connector gives Claude access to Medicare Part B coverage policies from the CMS Coverage Database, including National Coverage Determinations (NCDs) and Local Coverage Determinations (LCDs).

This server may return data governed by third-party license agreements, including those available here: https://api.coverage.cms.gov/v1/metadata/license-agreement/. By connecting to this server, you understand and agree to abide by any applicable agreements.

Tools

  • get_contractors
  • get_ncd
  • sad_exclusion_list
  • search_articles
  • search_lcds
  • search_nca_cals
  • search_ncds
  • whats_new_national
View all plugins

Vercel

Auto-connect

Analyze, debug, and manage projects and deployments

By Vercel

Add Vercel in Claude (opens in new tab)

PubMed

Search biomedical literature from PubMed

By Anthropic

Add PubMed in Claude (opens in new tab)

Context7

Up-to-date docs for LLMs and AI code editors

By Context7

Add Context7 in Claude (opens in new tab)

Stripe

Payment processing and financial infrastructure tools

By Stripe

Add Stripe in Claude (opens in new tab)

Microsoft Learn

Search trusted Microsoft docs to power your development

By Microsoft

Add Microsoft Learn in Claude (opens in new tab)

Clinical Trials

Access ClinicalTrials.gov data

By Anthropic

Add Clinical Trials in Claude (opens in new tab)