中央社新聞 CNA TAIWAN NEWS

把中央社可信新聞接進你的 AI|Taiwan CNA news, sourced answers

Add to Claude
(opens in new tab)

本連接器讓 Claude 直接查詢中央社自有資料庫,回答可追溯到原始新聞。

資料來自超過四百萬則新聞稿、超過四萬篇世界年鑑、超過三百萬張新聞照片,以及政府公告、事實查核等第三方公開資訊。

使用前需註冊訂閱方案。

This connector enables Claude to directly access CNA’s proprietary database, providing answers that can be traced back to original news articles. The data comes from more than four million news releases, over forty thousand world yearbook entries, more than three million news photos, as well as government bulletins, fact-checking reports, and other publicly available third-party information.

Requires an active account.

Tools

  • cna-news-latest-category
  • cna-news-latest-newslist
  • cna-news-qsearch
  • cna-news-single
  • cna-photo-search
  • cna-video-news-search
  • cna-newscast-search
  • cna-video-footage-search
  • cna-translation-lookup
  • cna-word-map
  • fact-check-guide
  • fact-check-publish
  • fact-check-review
  • o-info-search
  • render-brief
  • render-knowledge-graph
  • render-newspaper
  • render-timeline

Only use plugins from developers you trust. Anthropic does not control which tools developers make available and cannot verify that they will work as intended or that they won’t change.

View all plugins

Canva

Auto-connect

Search, create, autofill, and export Canva designs

By Canva

Add Canva in Claude (opens in new tab)

Figma

Auto-connect

Generate diagrams and better code from Figma context

By Figma

Add Figma in Claude (opens in new tab)

vidIQ

Research and create for YouTube, Instagram & TikTok

By vidIQ

Add vidIQ in Claude (opens in new tab)

PubMed

Search biomedical literature from PubMed

By Anthropic

Add PubMed in Claude (opens in new tab)

Firecrawl

Search and extract web data

By Firecrawl

Add Firecrawl in Claude (opens in new tab)

Adobe

Design, combine, and edit with Adobe pro tools

By Adobe Inc.

Add Adobe in Claude (opens in new tab)