Cobrief

Search European procurement data and manage your tender pipeline.

Add to Claude
(opens in new tab)

What’s included

CobriefConnects to mcp.cobrief.comConnector
View all plugins

Small Business

Pre-built small business workflows to help you run and grow your business. Supports a majority of the tools you already use. You approve every step that touches money or customers. Install and then ask Claude to help you get onboarded.

Add Small Business in Claude (opens in new tab)

Atlassian

Auto-connect

Search, read and update Jira, Confluence, Bitbucket, Loom and other Atlassian apps with your existing Atlassian permissions.

Add Atlassian in Claude (opens in new tab)

HubSpot

Auto-connect

CRM context for every answer, insight, and action

Add HubSpot in Claude (opens in new tab)

Linear

Auto-connect

Manage issues, projects & team workflows in Linear

Add Linear in Claude (opens in new tab)

Asana

Auto-connect

Connect to Asana to coordinate tasks, projects, and goals

Add Asana in Claude (opens in new tab)

ClickUp

Auto-connect

Project management & collaboration for teams & agents

Add ClickUp in Claude (opens in new tab)