CockroachDB

CockroachDB plugin for Claude Code — explore schemas, write SQL, debug queries, manage clusters

Connect Claude Code directly to your CockroachDB clusters for hands-on database work. This plugin provides three core MCP tools — execute SQL, list schemas, and list tables — letting you explore database structure, run queries, and manage data without leaving your coding session. It includes a specialized DBA agent with deep knowledge of CockroachDB distributed SQL internals for diagnosing performance issues, reviewing schema designs, analyzing query plans, and planning multi-region deployments.

The plugin ships with 22+ structured skills across 9 operational domains: onboarding and migrations (MOLT fetch, replicator, and verify), observability and diagnostics (range distribution analysis, statement and transaction fingerprint profiling, live SQL activity triage), operations and lifecycle (cluster provisioning, maintenance, upgrades, health reviews), and security and governance (audit logging, TLS certificates, SSO/SCIM, CMEK encryption, compliance documentation). Built-in safety hooks validate SQL before execution and check SQL files after edits to prevent destructive operations and catch anti-patterns.

How to use: Install with claude plugin install cockroachdb, then set your connection environment variables (COCKROACHDB_HOST, COCKROACHDB_PORT, COCKROACHDB_USER, COCKROACHDB_PASSWORD, COCKROACHDB_DATABASE). Try prompts like: "List all tables in my database and describe their schemas", "Write an optimized query to find the top 10 customers by order volume", "Analyze the EXPLAIN plan for this slow query and suggest indexes", "Review my schema for write hotspot risks", or "Help me plan a multi-region deployment for this cluster". Use the DBA agent for autonomous deep-dive diagnostics with prompts like "Diagnose why this query is slow" or "Check my cluster health and recommend improvements".

Other plugins

Frontend Design

Frontend design skill for UI/UX implementation

Superpowers

Core skills library for Claude Code: TDD, debugging, collaboration patterns, and proven techniques

Code Review

Automated code review for pull requests using multiple specialized agents with confidence-based scoring

Context7

Upstash Context7 MCP server for up-to-date documentation lookup. Connects to Context7's hosted remote MCP server (https://mcp.context7.com/mcp) — no local Node.js or npx required — to pull version-specific documentation and code examples directly from source repositories into your LLM context. Authenticate with Context7 when prompted.

Code Simplifier

Agent that simplifies and refines code for clarity, consistency, and maintainability while preserving functionality

Playwright

Browser automation and end-to-end testing MCP server by Microsoft. Enables Claude to interact with web pages, take screenshots, fill forms, click elements, and perform automated browser testing workflows.