CoCounsel Legal

CoCounsel Legal delivers comprehensive Westlaw Deep Research reports with inline, linked citations to Westlaw and Practical Law sources.

Add to Claude
(opens in new tab)

What’s included

  • cocounsel-legal:deep-researchUse this skill whenever a user specifically requests legal research or Westlaw Deep Research, asks for CoCounsel Legal or cocounsel legal support, or asks a question that requires explaining, analyzin…
View all plugins

Vercel

Auto-connect

Analyze, debug, and manage projects and deployments

Add Vercel in Claude (opens in new tab)

Context7

Up-to-date docs for LLMs and AI code editors

Add Context7 in Claude (opens in new tab)

Small Business

Pre-built small business workflows to help you run and grow your business. Supports a majority of the tools you already use. You approve every step that touches money or customers. Install and then ask Claude to help you get onboarded.

Add Small Business in Claude (opens in new tab)

Stripe

Payment processing and financial infrastructure tools

Add Stripe in Claude (opens in new tab)

IP Legal

Runs first-pass trademark clearance and freedom-to-operate triage, screens invention disclosures for initial patentability, drafts and triages cease-and-desist letters and DMCA takedowns (send and respond), checks open source compliance, reviews IP clauses, and tracks registrations and renewal deadlines.

Add IP Legal in Claude (opens in new tab)

Litigation Legal

Manages the litigation portfolio — matters, deadlines, holds, demands, outside counsel — and does the work: claim charts (patent and civil), chronologies, depo prep, privilege logs, brief drafting. Adapts to how you work litigation: in-house, firm, or solo.

Add Litigation Legal in Claude (opens in new tab)