CoCounsel Legal

Thomson Reuters CoCounsel Legal, in Claude

Add to Claude
(opens in new tab)

CoCounsel Legal delivers fiduciary-grade agentic AI, built on the authority of Westlaw and the guidance of Practical Law.

To use the CoCounsel Legal connector, you need a CoCounsel Legal license, to have switched to the next generation of CoCounsel, and a Thomson Reuters Account.

The connector is offered as a pilot and may be modified, suspended, or withdrawn at any time, in whole or in part, without notice.

Connector use is governed by your organization’s agreement with Thomson Reuters for CoCounsel Legal (”Agreement”), and the terms on this page (“Usage Terms”). Thomson Reuters content, and any output containing it, that you access through the connector remains Thomson Reuters content and stays subject to the Agreement and Usage Terms; connecting through the connector does not give you any additional rights to Thomson Reuters content it, and you may use it only for your organization’s ordinary internal business purposes.

You must not, whether directly or through any tool, agent, model, or interface (including a model context protocol (MCP) connection): (i) provide or make Thomson Reuters content available to another Professional AI Tool (meaning a third-party application or service whose primary purpose is to perform legal, audit, tax, compliance, or accounting research, analysis, drafting, summarization, automation, or similar tasks using artificial intelligence); or (ii) use Thomson Reuters content to train, fine-tune, or improve any AI or machine-learning model, or as a knowledge base, index, embeddings store, or retrieval or inference source for any AI system (including for retrieval-augmented generation).

You are responsible for configuring your connected environment so that Thomson Reuters content is not routed or exposed to any such tool, including by not relying on any “always allow” or “auto-approve” setting that would permit it.

By installing, enabling, or using the connector, you accept these terms for your organization; if not, do not use it.

Tools

  • start_cocounsel_chat
  • ask_cocounsel
  • upload_file
  • list_cocounsel_files
  • get_cocounsel_output

Only use plugins from developers you trust. Anthropic does not control which tools developers make available and cannot verify that they will work as intended or that they won’t change.

View all plugins

Google Drive

Search, read, and upload files instantly

Add Google Drive in Claude (opens in new tab)

Microsoft 365

Access SharePoint, OneDrive, Outlook, and Teams directly in Claude

Add Microsoft 365 in Claude (opens in new tab)

Slack

Auto-connect

Send messages, create canvases, and fetch Slack data

Add Slack in Claude (opens in new tab)

Notion

Auto-connect

Connect your Notion workspace to search, update, and power workflows across tools

Add Notion in Claude (opens in new tab)

Atlassian

Auto-connect

Search, read and update Jira, Confluence, Bitbucket, Loom and other Atlassian apps with your existing Atlassian permissions.

Add Atlassian in Claude (opens in new tab)

Vercel

Auto-connect

Analyze, debug, and manage projects and deployments

Add Vercel in Claude (opens in new tab)