Codacy

Codacy skills for Claude Code: query issues, enrich code reviews, and configure Codacy for your project.

Add to Claude
(opens in new tab)

What’s included

  • codacy-analysis-cliUses the Codacy Analysis CLI to run local static analysis on repositories or specific files. Handles installation, initialization, dependency management, dry-runs, and analysis with JSON output. Use w…
  • codacy-cloud-cliUses the Codacy Cloud CLI to query repositories, issues, security findings, pull requests, tools, and patterns on Codacy Cloud. Use whenever the user mentions Codacy, asks about code quality metrics,…
  • codacy-code-reviewEnriches pull request code reviews with Codacy data — quality issues, security findings, coverage, and duplication. Use whenever the user asks to review a PR, check what a pull request introduced, ver…
  • configure-codacyTailors Codacy configuration to a project by discovering its stack, enabling the right tools and patterns, running analysis, and intelligently reducing noise — disabling irrelevant or noisy patterns,…
  • configure-codacy-cloudTunes an existing Codacy Cloud repository's configuration directly on the cloud, without local analysis, by importing the current config, suggesting higher-signal tools and patterns, reanalyzing, and…
  • setup-coverageSets up test coverage reporting in a repository and configures upload to Codacy. Detects testing frameworks, CI/CD pipelines, and coverage gaps, then adds the missing pieces to generate and upload cov…
View all plugins

Supabase

Auto-connect

Manage databases, authentication, and storage

Add Supabase in Claude (opens in new tab)

Superpowers

Core skills library for Claude Code: TDD, debugging, collaboration patterns, and proven techniques

Add Superpowers in Claude (opens in new tab)

Vercel

Auto-connect

Analyze, debug, and manage projects and deployments

Add Vercel in Claude (opens in new tab)

Cloudflare

Build websites and applications, and manage your Cloudflare account

Add Cloudflare in Claude (opens in new tab)

Playwright

Browser automation and end-to-end testing MCP server by Microsoft. Enables Claude to interact with web pages, take screenshots, fill forms, click elements, and perform automated browser testing workflows.

Add Playwright in Claude (opens in new tab)

Datadog

Auto-connect

Debug and resolve issues using Datadog telemetry

Add Datadog in Claude (opens in new tab)