Code Modernization

Guided modernization for any legacy codebase: start with /modernize, get an assessment, an interactive map, the business rules mined from the code, and a plan you approve, then an upgrade, a rewrite or a rebuild with independent proof that the new code behaves like the old. Includes security hardening, a one-page report, specialist agents, and an optional live progress pane (early access).

  • Install in
  • Plugin source View source
  • Installs 5,860

Modernize legacy codebases (COBOL, legacy Java/C++, monolith web apps) with a structured assess / map / extract-rules / reimagine / transform / harden workflow and specialist review agents

Other plugins

Frontend Design

Frontend design skill for UI/UX implementation

Superpowers

Core skills library for Claude Code: TDD, debugging, collaboration patterns, and proven techniques

Code Review

Automated code review for pull requests using multiple specialized agents with confidence-based scoring

Context7

Upstash Context7 MCP server for up-to-date documentation lookup. Connects to Context7's hosted remote MCP server (https://mcp.context7.com/mcp) — no local Node.js or npx required — to pull version-specific documentation and code examples directly from source repositories into your LLM context. Authenticate with Context7 when prompted.

Code Simplifier

Agent that simplifies and refines code for clarity, consistency, and maintainability while preserving functionality

Playwright

Browser automation and end-to-end testing MCP server by Microsoft. Enables Claude to interact with web pages, take screenshots, fill forms, click elements, and perform automated browser testing workflows.