Code Review

Automated code review for pull requests using multiple specialized agents with confidence-based scoring

  • Install in
  • Plugin source View source
  • Installs 438,525

Automates pull request code review using multiple specialized agents working in parallel. Five independent reviewers analyze your changes from different angles: CLAUDE.md compliance checking, bug detection, git history context analysis, previous PR comment review, and code comment verification. Each finding is scored on a 0-100 confidence scale, and only high-confidence issues (default threshold: 80) are posted as comments, dramatically reducing false positives and review noise.

The plugin intelligently filters out PRs that don't need review—closed, draft, automated, or already-reviewed pull requests are automatically skipped. Comments include direct GitHub links with full SHA hashes and line number ranges for easy navigation to the exact code in question.

How to use: Run /code-review on any PR branch to launch the full automated review. The system will analyze your changes, score potential issues, and post actionable feedback directly to GitHub. You can customize the confidence threshold or focus areas (security, performance, accessibility) by editing the command configuration.

Other plugins

Frontend Design

Frontend design skill for UI/UX implementation

Superpowers

Core skills library for Claude Code: TDD, debugging, collaboration patterns, and proven techniques

Context7

Upstash Context7 MCP server for up-to-date documentation lookup. Connects to Context7's hosted remote MCP server (https://mcp.context7.com/mcp) — no local Node.js or npx required — to pull version-specific documentation and code examples directly from source repositories into your LLM context. Authenticate with Context7 when prompted.

Code Simplifier

Agent that simplifies and refines code for clarity, consistency, and maintainability while preserving functionality

Playwright

Browser automation and end-to-end testing MCP server by Microsoft. Enables Claude to interact with web pages, take screenshots, fill forms, click elements, and perform automated browser testing workflows.

GitHub

Official GitHub MCP server for repository management. Create issues, manage pull requests, review code, search repositories, and interact with GitHub's full API directly from Claude Code.