CodeRabbit

AI-powered code review in Claude Code, powered by CodeRabbit

  • Install in
  • Plugin sourceView source
  • Installs32,361

CodeRabbit brings AI-powered code review directly into Claude Code. It provides external validation using a specialized AI architecture and 40+ integrated static analyzers, offering a different perspective that catches bugs, security vulnerabilities, logic errors, and edge cases. The plugin performs context-aware analysis via AST parsing and codegraph relationships, and automatically incorporates your CLAUDE.md and project coding guidelines into reviews.

Reviews are organized by severity level: Critical findings (security issues and bugs), Suggestions (code improvements), and Positive feedback (code strengths). The plugin can automatically apply recommended fixes when code generation instructions are available.

How to use: Run /coderabbit:review to review your code changes. You can also ask naturally: "Review my code", "Check for security issues", or "What's wrong with my changes?" The review command supports different scopes—review all changes, only committed changes, only uncommitted changes, or compare against a specific branch like main.

Prerequisites: Requires installing and authenticating the CodeRabbit CLI before use. The plugin is free to use and works within any Git repository.

Other plugins

Frontend Design

Frontend design skill for UI/UX implementation

Superpowers

Core skills library for Claude Code: TDD, debugging, collaboration patterns, and proven techniques

Code Review

Automated code review for pull requests using multiple specialized agents with confidence-based scoring

Context7

Upstash Context7 MCP server for up-to-date documentation lookup. Connects to Context7's hosted remote MCP server (https://mcp.context7.com/mcp) — no local Node.js or npx required — to pull version-specific documentation and code examples directly from source repositories into your LLM context. Authenticate with Context7 when prompted.

Code Simplifier

Agent that simplifies and refines code for clarity, consistency, and maintainability while preserving functionality

Playwright

Browser automation and end-to-end testing MCP server by Microsoft. Enables Claude to interact with web pages, take screenshots, fill forms, click elements, and perform automated browser testing workflows.