Codesign

CoDesign gives AI agents like Claude Code, Codex and PI a real design engine for genuine, editable designs, not flat images. Bring in what you have: InDesign, Photoshop, PowerPoint and PDF files stay editable. Exports print PDFs (CMYK, bleed) and videos. Every design opens in a built-in editor for manual fixes. Runs on your machine, no account.

Add to Claude
(opens in new tab)

What’s included

  • CodesignRuns on your computer

  • animateUse when an existing CoDesign design should move — "animate this", "make it move", "turn this post/poster/carousel into a video", "motion version", "make a loop of this". Turns a still single- or mult…
  • apiAuthoritative TypeScript signatures for the CE.SDK CreativeEngine. Use this skill whenever you need the exact signature, parameter types, or return type of an `engine.*` method — especially before cal…
  • brandUse when applying a brand kit / brand style to an existing CoDesign / CE.SDK design — a rules-governed restyle (recolor + refont + logo + treatment by role), not a free-form style change; when a resty…
  • createUse when the user asks to create / generate / make a NEW design from a prompt — a deck or slides, poster, flyer, social post, business card, a video (animated post, reel, clip with music or voiceover)…
  • formatsCanvas-format reference for CoDesign designs — one file per screen/print format (ig-post, ig-square, ig-story, tiktok, yt-shorts, widescreen, linkedin-post, x-post, youtube-thumbnail, deck, poster, fl…
  • guideLook up CE.SDK Node.js reference docs, guides, and configuration pages — prose explanations, recipes, and concept docs for everything the engine can do (text, fills, colors, export, video, templates,…
View all plugins

Adobe

Design, combine, and edit with Adobe pro tools

Add Adobe in Claude (opens in new tab)

Canva

Auto-connect

Search, create, autofill, and export Canva designs

Add Canva in Claude (opens in new tab)

Figma

Auto-connect

Generate diagrams and better code from Figma context

Add Figma in Claude (opens in new tab)

Frontend Design

Frontend design skill for UI/UX implementation

Add Frontend Design in Claude (opens in new tab)

Design

Accelerate design workflows — critique, design system management, UX writing, accessibility audits, research synthesis, and dev handoff. From exploration to pixel-perfect specs.

Add Design in Claude (opens in new tab)

Small Business

Pre-built small business workflows to help you run and grow your business. Supports a majority of the tools you already use. You approve every step that touches money or customers. Install and then ask Claude to help you get onboarded.

Add Small Business in Claude (opens in new tab)