Codetenet

A comprehensive, language-agnostic software engineering skill that guides AI coding agents through architecture, implementation, debugging, refactoring, security, performance, testing, and code reviews using established engineering principles and laws.

Add to Claude
(opens in new tab)
  • Developer tierVerified plugins come from developers whose identity Anthropic has verified. Learn more. Verified
  • Made by Kasadara Technology Solutions
  • Categories Engineering, Code

What’s included

software-engineeringReview or improve software engineering decisions and code quality using established principles and laws. Use when the user requests architecture evaluation, implementation planning, code review, debug…Skill
View all plugins

Superpowers

Core skills library for Claude Code: TDD, debugging, collaboration patterns, and proven techniques

Add Superpowers in Claude (opens in new tab)

Supabase

Auto-connect

Manage databases, authentication, and storage

Add Supabase in Claude (opens in new tab)

Cloudflare

Build websites and applications, and manage your Cloudflare account

Add Cloudflare in Claude (opens in new tab)

Playwright

Browser automation and end-to-end testing MCP server by Microsoft. Enables Claude to interact with web pages, take screenshots, fill forms, click elements, and perform automated browser testing workflows.

Add Playwright in Claude (opens in new tab)

Atlassian

Auto-connect

Search, read and update Jira, Confluence, Bitbucket, Loom and other Atlassian apps with your existing Atlassian permissions.

Add Atlassian in Claude (opens in new tab)

Figma

Auto-connect

Generate diagrams and better code from Figma context

Add Figma in Claude (opens in new tab)