CodeWords

Build AI agents and automations by chatting

Add to Claude
(opens in new tab)

CodeWords lets you build, deploy, and run automation workflows and websites

directly from conversation. Describe what you want to automate or build,

and CodeWords handles the rest - writing the code, connecting your services,

deploying to the cloud, and scheduling runs. Build full-stack web apps

deployed to your own URL, or backend automations that connect to Slack,

Gmail, Notion, and hundreds of other services.

Tools

  • consult_docs
  • search_templates
  • edit_service
  • deploy_service
  • validate_service
  • run_code
  • get_workflow_requests
  • get_workflow_logs
  • get_workflow_output
  • cancel_workflow
  • list_user_secrets
  • get_user_secret
  • set_user_secret
  • delete_user_secret
  • run_workflow
  • view_service_code
  • list_service_implementations
  • set_active_implementation
  • list_user_services
  • todo_write

Only use plugins from developers you trust. Anthropic does not control which tools developers make available and cannot verify that they will work as intended or that they won’t change.

View all plugins

Lovable

Auto-connect

Build, iterate, inspect, and deploy Lovable apps

By Lovable

Add Lovable in Claude (opens in new tab)

Supabase

Auto-connect

Manage databases, authentication, and storage

By Supabase

Add Supabase in Claude (opens in new tab)

Netlify

Create, deploy, manage, and secure websites on Netlify.

By Netlify

Add Netlify in Claude (opens in new tab)

Figma

Auto-connect

Generate diagrams and better code from Figma context

By Figma

Add Figma in Claude (opens in new tab)

Shopify

Build, manage, and analyze your Shopify store

By Shopify

Add Shopify in Claude (opens in new tab)

ElevenLabs

Manage your ElevenAgents voice agents in your chat

By ElevenLabs

Add ElevenLabs in Claude (opens in new tab)