CodSpeed

CodSpeed is the all-in-one performance testing toolkit. Dive into benchmarking results, flamegraphs, and performance ...

  • Install in
  • Made by CodSpeed
  • Installs 902

CodSpeed is the all-in-one performance testing toolkit. Dive into benchmarking results, flamegraphs, and performance comparisons — give Claude granular profiling context to pinpoint bottlenecks and autonomously iterate on performance via the CodSpeed MCP server.

View all plugins

Google Drive

Search, read, and upload files instantly

Add Google Drive in Claude (opens in new tab)

Gmail

Draft replies, summarize threads, & search your inbox

Add Gmail in Claude (opens in new tab)

Google Calendar

Manage your schedule and coordinate meetings effortlessly

Add Google Calendar in Claude (opens in new tab)

Microsoft 365

Access SharePoint, OneDrive, Outlook, and Teams directly in Claude

Add Microsoft 365 in Claude (opens in new tab)

Canva

Auto-connect

Search, create, autofill, and export Canva designs

Add Canva in Claude (opens in new tab)

Slack

Auto-connect

Send messages, create canvases, and fetch Slack data

Add Slack in Claude (opens in new tab)