Coefficient SuperAgent

The data agent built for everyone. Ask about your company's data and get answers the way your data team would give them, with the lineage to prove it.

Add to Claude
(opens in new tab)

Coefficient SuperAgent is the data agent built for everyone. It answers questions about your company's business data, such as pipeline, revenue and customers, from the systems your company already uses. It shows the results as charts, dashboards and data tables right in Claude.

Make your company fluent in numbers. Ask a question in plain language, such as "What was new pipeline by region last quarter?", and SuperAgent answers it the way your data team would.

Your business context in every answer. SuperAgent learns your systems, metrics, business rules and fiscal calendar. Your data team can review and certify that context, so every answer reflects how your business actually operates.

Analysis you can trust. For every answer, SuperAgent shows which source data it queried and which filters and calculations it applied. Open the rows behind an answer in a sortable, searchable data table and check the numbers yourself.

Charts and dashboards in the chat. See charts in Claude, and open your dashboards with working filters. Run your team's Playbooks for work you repeat. Share an answer or chart in Slack or by email; Claude asks you to confirm first.

Enterprise ready. SuperAgent connects only to the systems your admin approves, such as Salesforce, HubSpot, NetSuite, QuickBooks, Snowflake, Databricks and Tableau. It enforces source-level access for every user and keeps an audit log of every question and answer. SOC 2 Type II.

To get started, sign in with your work account. Your workspace needs at least one connected data source, and SuperAgent can give you the link to connect one.

Tools

  • coeff_connect_data_source
  • coeff_describe_data_source
  • coeff_fetch
  • coeff_find_send_targets
  • coeff_get_playbook
  • coeff_get_task
  • coeff_list_conversations
  • coeff_list_dashboards
  • coeff_list_data_sources
  • coeff_list_playbooks
  • coeff_list_tasks
  • coeff_open_dashboard
  • coeff_poll
  • coeff_query
  • coeff_respond
  • coeff_run_playbook
  • coeff_run_task
  • coeff_send
  • coeff_show_chart
  • coeff_show_data_table

Only use plugins from developers you trust. Anthropic does not control which tools developers make available and cannot verify that they will work as intended or that they won’t change.

View all plugins

Notion

Auto-connect

Connect your Notion workspace to search, update, and power workflows across tools

Add Notion in Claude (opens in new tab)

HubSpot

Auto-connect

CRM context for every answer, insight, and action

Add HubSpot in Claude (opens in new tab)

Small Business

Pre-built small business workflows to help you run and grow your business. Supports a majority of the tools you already use. You approve every step that touches money or customers. Install and then ask Claude to help you get onboarded.

Add Small Business in Claude (opens in new tab)

Wispr Flow

Auto-connect

Your meetings, notes, and tasks from Wispr Flow — now native context for Claude.

Add Wispr Flow in Claude (opens in new tab)

Atlassian

Auto-connect

Search, read and update Jira, Confluence, Bitbucket, Loom and other Atlassian apps with your existing Atlassian permissions.

Add Atlassian in Claude (opens in new tab)

Supabase

Auto-connect

Manage databases, authentication, and storage

Add Supabase in Claude (opens in new tab)