Cognee Memory

Cognee knowledge graph memory for Claude Code — session-aware storage, auto-routing recall, and persistent learning across sessions. Supports local mode and Cognee Cloud.

Add to Claude
(opens in new tab)

What’s included

  • cognee-codeIndex a code repository into Cognee's code graph and query it deterministically (callers, impact analysis, paths, endpoints). Use for structural code questions, "index this repo", and checking what a…
  • cognee-digestA multi-day digest of the user's own coding-agent sessions — sessions per day and project, most-edited files, and every lesson Cognee distilled into the knowledge graph in that window. Use only when t…
  • cognee-forgetForget data stored in Cognee memory. Use when the user asks to forget, delete, or remove something from memory (e.g. "forget what we talked about tennis", "delete that from memory"). Finds the documen…
  • cognee-rememberStore data permanently in the Cognee knowledge graph. Accepts a data category (user, project, or agent) to tag the data with the correct node_set for filtered retrieval.
  • cognee-searchSearch Cognee memory. Session memory is automatically searched on every prompt via hooks. Use this skill explicitly for permanent knowledge graph search, filtered category search, or when you need mor…
  • cognee-standupA standup or status update built from the coding-agent sessions Cognee recorded — prompts, tool calls, edited files, what was left open — per project. Use only when the user explicitly asks for a stan…

  • cognee-recallSearches Cognee memory (the permanent knowledge graph, and an indexed repository's code graph) to retrieve relevant context. Can filter by data category (user, project, agent). Memory is auto-recalled…

  • PostToolUseRuns after a tool call
  • PreCompactRuns before a conversation is compacted
  • PreToolUseRuns before a tool call
  • SessionEndRuns when a session ends
  • SessionStartRuns when a session starts
  • StopRuns when Claude finishes responding
  • StopFailure
  • UserPromptSubmitRuns when a prompt is submitted
View all plugins

Superpowers

Core skills library for Claude Code: TDD, debugging, collaboration patterns, and proven techniques

Add Superpowers in Claude (opens in new tab)

Supabase

Auto-connect

Manage databases, authentication, and storage

Add Supabase in Claude (opens in new tab)

Cloudflare

Build websites and applications, and manage your Cloudflare account

Add Cloudflare in Claude (opens in new tab)

Playwright

Browser automation and end-to-end testing MCP server by Microsoft. Enables Claude to interact with web pages, take screenshots, fill forms, click elements, and perform automated browser testing workflows.

Add Playwright in Claude (opens in new tab)

Notion

Auto-connect

Connect your Notion workspace to search, update, and power workflows across tools

Add Notion in Claude (opens in new tab)

Atlassian

Auto-connect

Search, read and update Jira, Confluence, Bitbucket, Loom and other Atlassian apps with your existing Atlassian permissions.

Add Atlassian in Claude (opens in new tab)