Cognito Forms

Create forms, analyze submissions, and download files

Add to Claude
(opens in new tab)

Create forms and manage your data without leaving Claude. Describe the form you need and build it instantly, then query submissions, pull files and documents, and make entry changes as responses come in. Whether you're setting up a new intake form, checking on pending applications, or retrieving a signed document, your form data is right there when you need it.

Available on Pro, Team, and Enterprise plans. Setting up the connector requires Administrator access in your Cognito Forms organization.

Tools

  • get_document
  • get_entry
  • get_entry_views
  • get_file
  • get_form_schema
  • get_forms
  • manage_entry
  • provide_mcp_server_feedback
  • set_form_availability
  • get_entries_in_view

Only use plugins from developers you trust. Anthropic does not control which tools developers make available and cannot verify that they will work as intended or that they won’t change.

View all plugins

Google Drive

Search, read, and upload files instantly

By Google

Add Google Drive in Claude (opens in new tab)

Microsoft 365

Access SharePoint, OneDrive, Outlook, and Teams directly in Claude

By Anthropic

Add Microsoft 365 in Claude (opens in new tab)

Slack

Auto-connect

Send messages, create canvases, and fetch Slack data

By Slack

Add Slack in Claude (opens in new tab)

Notion

Auto-connect

Connect your Notion workspace to search, update, and power workflows across tools

By Notion

Add Notion in Claude (opens in new tab)

Atlassian

Auto-connect

Search, read and update Jira, Confluence, Bitbucket, Loom and other Atlassian apps with your existing Atlassian permissions.

By Atlassian

Add Atlassian in Claude (opens in new tab)

Linear

Auto-connect

Manage issues, projects & team workflows in Linear

By Linear (Linear Orbit, Inc.)

Add Linear in Claude (opens in new tab)