Coinbase

View Coinbase balances, orders and market data

Add to Claude
(opens in new tab)

The Coinbase connector lets you view your Coinbase account in Claude. You can check balances, portfolios, past orders, and fees, and look up products and market prices. Access is read-only; to preview or place trades, use the Coinbase app.

Tools

  • coinbase_agent_controls_get
  • coinbase_balance
  • coinbase_fees
  • coinbase_orders_fills
  • coinbase_orders_get
  • coinbase_orders_list
  • coinbase_portfolios_get
  • coinbase_portfolios_list
  • coinbase_products_best_bid_ask
  • coinbase_products_book
  • coinbase_products_candles
  • coinbase_products_get
  • coinbase_products_list
  • coinbase_products_ticker

Only use plugins from developers you trust. Anthropic does not control which tools developers make available and cannot verify that they will work as intended or that they won’t change.

View all plugins

Google Drive

Search, read, and upload files instantly

Add Google Drive in Claude (opens in new tab)

Gmail

Draft replies, summarize threads, & search your inbox

Add Gmail in Claude (opens in new tab)

Google Calendar

Manage your schedule and coordinate meetings effortlessly

Add Google Calendar in Claude (opens in new tab)

Microsoft 365

Access SharePoint, OneDrive, Outlook, and Teams directly in Claude

Add Microsoft 365 in Claude (opens in new tab)

Canva

Auto-connect

Search, create, autofill, and export Canva designs

Add Canva in Claude (opens in new tab)

Slack

Auto-connect

Send messages, create canvases, and fetch Slack data

Add Slack in Claude (opens in new tab)