Coinbase

Read-only Coinbase MCP access to market data, authorized balances and holdings, and order history.

Add to Claude
(opens in new tab)

What’s included

  • coinbaseFind the right Coinbase product and load its workflows. Start here for Coinbase setup, product selection, or requests that could use more than one product. Product-specific skills handle connections,…
  • coinbase-mcpConnect hosted Coinbase MCP through native OAuth, verify access, and use the tools exposed by the selected client for market data, portfolios, orders, and other supported workflows. Use for MCP authen…
View all plugins

Small Business

Pre-built small business workflows to help you run and grow your business. Supports a majority of the tools you already use. You approve every step that touches money or customers. Install and then ask Claude to help you get onboarded.

Add Small Business in Claude (opens in new tab)

Stripe

Payment processing and financial infrastructure tools

Add Stripe in Claude (opens in new tab)

Retiring January 2027. Send QuickBooks invoices, estimates, payment links; get reports, bills, customers, leads, payroll, benchmarks and loans. Move to Intuit QuickBooks to keep working in Claude.

Add [Retiring] Intuit QuickBooks in Claude (opens in new tab)

Equibles

Stock research on live market data: prices, options, financials, filings with line citations, earnings calls, 13F and insider ownership, screens and valuations, every figure dated and sourced.

Add Equibles in Claude (opens in new tab)

LSEG

Price bonds, analyze yield curves, evaluate FX carry trades, value options, and build macro dashboards using LSEG financial data and analytics.

Add LSEG in Claude (opens in new tab)

Interactive Brokers (IBKR)

Trade, invest, analyze, and manage global markets

Add Interactive Brokers (IBKR) in Claude (opens in new tab)