CoinDesk

Access Live & Historical Crypto Data, Indices

Add to Claude
(opens in new tab)

The CoinDesk Data & Indices Connector provides real-time and historical digital asset market data powered by institutional-grade infrastructure. Access regulated indices, benchmarks, spot prices, futures, and options data across leading exchanges — including funding rates, open interest, orderbook depth, and trade history. Built for traders, analysts, and researchers who need comprehensive, cross-market digital asset intelligence through natural language.

Tools

  • fetch_spot_instruments
  • fetch_spot_tick
  • fetch_spot_ohlcv
  • fetch_spot_orderbook
  • fetch_spot_trades
  • fetch_spot_toplist
  • fetch_index_tick
  • fetch_index_ohlcv
  • fetch_futures_instruments
  • fetch_futures_tick
  • fetch_futures_ohlcv
  • fetch_futures_oi_tick
  • fetch_futures_oi_ohlcv
  • fetch_futures_fr_tick
  • fetch_futures_fr_ohlcv
  • fetch_futures_orderbook
  • fetch_futures_trades
  • fetch_options_instruments
  • fetch_options_tick
  • fetch_options_ohlcv
  • fetch_options_oi_tick
  • fetch_options_oi_ohlcv
  • fetch_options_orderbook
  • fetch_news

Only use plugins from developers you trust. Anthropic does not control which tools developers make available and cannot verify that they will work as intended or that they won’t change.

View all plugins

Intuit QuickBooks

Categorize bank transactions, reconcile accounts, send invoices, and run reports with QuickBooks in Claude.

By Intuit QuickBooks

Add Intuit QuickBooks in Claude (opens in new tab)

Intuit Accountant Suite

Beta

Categorize, reconcile, close and report on QuickBooks client books, built for accounting and bookkeeping firms.

By Intuit QuickBooks

Add Intuit Accountant Suite in Claude (opens in new tab)

Bigdata.com

Financial news, SEC filings, earnings call transcripts, fundamentals, sentiment, market data and stock research for AI, with every answer cited. The sources that move markets.

By RavenPack

Add Bigdata.com in Claude (opens in new tab)

PitchBook Premium

PitchBook data, embedded in the way you work.

By PitchBook

Add PitchBook Premium in Claude (opens in new tab)

Pennylane

Ask Claude about your Pennylane data: invoices, bank transactions, ledger, financial statements and VAT, read-only.

By Pennylane

Add Pennylane in Claude (opens in new tab)

AnythingMCP

Connect Claude to SAP, weclapp, DATEV, Odoo, Etsy, Shopware, Billbee, Sendcloud, Deutsche Bahn, Telegram, Bundesbank & 180+ business APIs — or turn any REST, SOAP, GraphQL or SQL API into MCP tools.

By helpcode.ai

Add AnythingMCP in Claude (opens in new tab)