CoinGecko

Live crypto prices, charts, trends, and sector rankings, powered by CoinGecko.

Add to Claude
(opens in new tab)

CoinGecko connector brings live crypto market data into Claude. Get real-time prices, market cap, trading volume, and rank for 20,000+ coins, then chart price history over any date range or look up what a coin traded at on a specific past day. Track the overall market with a global snapshot, see which sectors and narratives like DeFi are leading, and spot today’s trending coins and top gainers and losers. Compare 2–4 coins side by side on price, market cap, FDV, and performance, pull project fundamentals, and catch up on crypto news globally or for a single coin.

Tools

  • compare-coins
  • get-categories
  • get-coin-history
  • get-coin-info
  • get-coin-market-chart
  • get-coin-markets
  • get-crypto-news
  • get-global-market
  • get-top-gainers-losers
  • get-trending
  • search-coingecko
  • send_feedback

Only use plugins from developers you trust. Anthropic does not control which tools developers make available and cannot verify that they will work as intended or that they won’t change.

View all plugins

Interactive Brokers (IBKR)

Trade, invest, analyze, and manage global markets

By Interactive Brokers

Add Interactive Brokers (IBKR) in Claude (opens in new tab)

Era Context

Manage your personal finances using Claude

By Tinwell Labs Inc, DBA Era

Add Era Context in Claude (opens in new tab)

Crypto.com

Real time prices, orders, charts, and more for crypto

By Crypto.com

Add Crypto.com in Claude (opens in new tab)

PocketSmith Complete Access

Search and categorise transactions, track your budgets and analyse spending trends, forecast your net worth and monitor your cashflow! Work with your live PocketSmith data in plain language.

By PocketSmith Ltd

Add PocketSmith Complete Access in Claude (opens in new tab)

Intuit Credit Karma

Credit score factors & insights

By Intuit Credit Karma

Add Intuit Credit Karma in Claude (opens in new tab)

Webull

Your Global Multi-Asset Trading & Analysis Powerhouse

By Webull

Add Webull in Claude (opens in new tab)