CoinMarketCap

Real-time crypto market and on-chain data analysis

Add to Claude
(opens in new tab)

CoinMarketCap MCP provides professional tools for comprehensive cryptocurrency market analysis. Access real-time price quotes, global market metrics including Fear and Greed Index, and BTC/ETH dominance data. Perform technical analysis with moving averages, MACD, RSI, and Fibonacci levels. Stay informed with the latest crypto news, trending narratives, and upcoming macro events. Explore on-chain metrics including address distribution, whale tracking, and transaction fees. Monitor derivatives data such as open interest, funding rates, and liquidation volumes. Powered by CoinMarketCap, the world's most-referenced cryptocurrency data platform.

Tools

  • execute_skill
  • find_skill
  • get_crypto_info
  • get_crypto_latest_news
  • get_crypto_marketcap_technical_analysis
  • get_crypto_metrics
  • get_crypto_quotes_latest
  • get_crypto_technical_analysis
  • get_global_crypto_derivatives_metrics
  • get_global_metrics_latest
  • get_upcoming_macro_events
  • search_crypto_info
  • search_cryptos
  • trending_crypto_narratives
  • daily_market_overview
  • us_equity_upcoming_event_calendar
  • perp_contract_analysis
  • btc_deep_analysis
  • altcoin_deep_analysis
  • altcoin_price_move_attribution
  • majors_deep_analysis
  • btc_price_move_attribution

Only use plugins from developers you trust. Anthropic does not control which tools developers make available and cannot verify that they will work as intended or that they won’t change.

View all plugins

Intuit QuickBooks

Categorize bank transactions, reconcile accounts, send invoices, and run reports with QuickBooks in Claude.

By Intuit QuickBooks

Add Intuit QuickBooks in Claude (opens in new tab)

Intuit Accountant Suite

Beta

Categorize, reconcile, close and report on QuickBooks client books, built for accounting and bookkeeping firms.

By Intuit QuickBooks

Add Intuit Accountant Suite in Claude (opens in new tab)

Polywhaler

Whale trades, trade scores and Smart Money rankings for Polymarket and Kalshi, so Claude can research prediction market flow for you.

By Polywhaler

Add Polywhaler in Claude (opens in new tab)

Pennylane

Ask Claude about your Pennylane data: invoices, bank transactions, ledger, financial statements and VAT, read-only.

By Pennylane

Add Pennylane in Claude (opens in new tab)

AnythingMCP

Connect Claude to SAP, weclapp, DATEV, Odoo, Etsy, Shopware, Billbee, Sendcloud, Deutsche Bahn, Telegram, Bundesbank & 180+ business APIs — or turn any REST, SOAP, GraphQL or SQL API into MCP tools.

By helpcode.ai

Add AnythingMCP in Claude (opens in new tab)

Gemini

Connect AI assistants to live crypto markets, prediction markets, your trading accounts, all through our secure read-only plugin

By Gemini Space Station, LLC

Add Gemini in Claude (opens in new tab)