Coinversa Pulse

Live crypto, stock, gold & oil trading data from Hyperliquid: see what the best traders and whales are doing on Bitcoin, ETH, the S&P 500 and more

Add to Claude
(opens in new tab)

See what the best traders are doing right now, across Bitcoin, Ethereum, Solana and hundreds of crypto markets, plus stocks (S&P 500, Tesla, Nvidia, Apple), gold and oil, all traded on Hyperliquid.

Ask Claude questions like:

- Are the best traders long or short Bitcoin right now?

- Where are the big liquidation clusters on ETH?

- What are top traders and whales doing on the S&P 500?

- Is gold crowded? Is open interest building into this move?

- Profile any wallet: PnL, win rate, biggest wins and losses, drawdown.

- Who are the most profitable traders this month?

Coinversa Pulse tracks every Hyperliquid wallet and groups traders by track record, from smart money and whales to "exit liquidity", so you can see who is positioned where, not just the price. It covers live positions, liquidations, open interest, funding, order-book depth, full trading history with PnL, and HIP-4 prediction and outcome markets.

For builders: the same data is available over a REST API and live WebSocket streams, plus builder-DEX revenue and user analytics.

Over 100 tools, all read-only: Coinversa never places trades, never touches funds and never asks for wallet keys. Market data and analytics only, not investment advice.

Requires a free Coinversa account: sign in when you connect. New accounts get a 14-day Pro trial.

Tools

  • builder_cohorts
  • builder_fills
  • builder_journey
  • builder_leaderboard
  • builder_lifecycle
  • builder_orders
  • builder_overlap
  • builder_profile
  • builder_retention
  • builder_traders
  • hip4_cross_product_overlap
  • hip4_daily_volume
  • hip4_most_active
  • hip4_outcome
  • hip4_outcome_recent_trades
  • hip4_outcome_summary
  • hip4_outcomes
  • hip4_perp_position_context
  • hip4_questions
  • hip4_recent_settlements
  • hip4_top_traders
  • hip4_trader_outcomes
  • list_asset
  • list_assets

Only use plugins from developers you trust. Anthropic does not control which tools developers make available and cannot verify that they will work as intended or that they won’t change.

View all plugins

Supabase

Auto-connect

Manage databases, authentication, and storage

Add Supabase in Claude (opens in new tab)

Cloudflare

Build websites and applications, and manage your Cloudflare account

Add Cloudflare in Claude (opens in new tab)

Notion

Auto-connect

Connect your Notion workspace to search, update, and power workflows across tools

Add Notion in Claude (opens in new tab)

Atlassian

Auto-connect

Search, read and update Jira, Confluence, Bitbucket, Loom and other Atlassian apps with your existing Atlassian permissions.

Add Atlassian in Claude (opens in new tab)

Superpowers

Core skills library for Claude Code: TDD, debugging, collaboration patterns, and proven techniques

Add Superpowers in Claude (opens in new tab)

Vercel

Auto-connect

Analyze, debug, and manage projects and deployments

Add Vercel in Claude (opens in new tab)