Colibird

Skills that help Claude Code read your Mail, Calendar, Teams, OneDrive, files and Office documents on your Mac or Windows PC through Colibird's LMCP connector, and draft replies for you to send. Requires the LMCP app.

Other plugins

Frontend Design

Frontend design skill for UI/UX implementation

Superpowers

Core skills library for Claude Code: TDD, debugging, collaboration patterns, and proven techniques

Code Review

Automated code review for pull requests using multiple specialized agents with confidence-based scoring

Context7

Upstash Context7 MCP server for up-to-date documentation lookup. Connects to Context7's hosted remote MCP server (https://mcp.context7.com/mcp) — no local Node.js or npx required — to pull version-specific documentation and code examples directly from source repositories into your LLM context. Authenticate with Context7 when prompted.

Code Simplifier

Agent that simplifies and refines code for clarity, consistency, and maintainability while preserving functionality

Playwright

Browser automation and end-to-end testing MCP server by Microsoft. Enables Claude to interact with web pages, take screenshots, fill forms, click elements, and perform automated browser testing workflows.