Collibra

Context and control for AI.

Add to Claude
(opens in new tab)

Collibra's MCP server connects AI assistants to your enterprise data intelligence platform. Discover and search data assets and business glossary terms using natural language, explore upstream and downstream technical lineage, retrieve semantic context for tables and columns, and manage data classifications. Create, edit, and enrich assets of any type, work with data contracts, and trace business terms back to their underlying physical data. Governance-aware and built for data stewards, analysts, and engineers alike.

Tools

  • add_data_classification_match
  • create_assessment
  • create_asset
  • discover_business_glossary
  • discover_data_assets
  • edit_assessment
  • edit_asset
  • get_assessment
  • get_asset_details
  • get_business_term_data
  • get_column_semantics
  • get_lineage_downstream
  • get_lineage_entity
  • get_lineage_transformation
  • get_lineage_upstream
  • get_measure_data
  • get_table_semantics
  • init_data_contract
  • list_asset_types
  • list_data_contract
  • prepare_create_asset
  • pull_data_contract_manifest
  • push_data_contract_manifest
  • remove_data_classification_match

Only use plugins from developers you trust. Anthropic does not control which tools developers make available and cannot verify that they will work as intended or that they won’t change.

View all plugins

Google Cloud BigQuery

BigQuery: Advanced analytical insights for agents

By Google

Add Google Cloud BigQuery in Claude (opens in new tab)

Notion

Auto-connect

Connect your Notion workspace to search, update, and power workflows across tools

By Notion

Add Notion in Claude (opens in new tab)

Supabase

Auto-connect

Manage databases, authentication, and storage

By Supabase

Add Supabase in Claude (opens in new tab)

Airtable

Bring your structured data to Claude

By Airtable

Add Airtable in Claude (opens in new tab)

Cloudflare

Build websites and applications, and manage your Cloudflare account

By Cloudflare

Add Cloudflare in Claude (opens in new tab)

Lovable

Auto-connect

Build, iterate, inspect, and deploy Lovable apps

By Lovable

Add Lovable in Claude (opens in new tab)