Color Palette Generator

Get up to eight colors that fit together, from one color or an idea. Claude says what each one is for and shows them with their hex codes on a house, in a room, on a website, a brand sheet or a wedding invitation.

Add to Claude
(opens in new tab)
  • Developer tierVerified plugins come from developers whose identity Anthropic has verified. Learn more. Verified
  • Made by Pagespool

What’s included

  • Pagespool for pastelConnects to api.pagespool.com

  • color-palette-generatorUse when someone asks which colors go together or what color something should be, such as what goes with a green sofa or with navy blue at a wedding, what color to paint the walls, the front door, the…
View all plugins

Canva

Auto-connect

Search, create, autofill, and export Canva designs

Add Canva in Claude (opens in new tab)

Figma

Auto-connect

Generate diagrams and better code from Figma context

Add Figma in Claude (opens in new tab)

Frontend Design

Frontend design skill for UI/UX implementation

Add Frontend Design in Claude (opens in new tab)

vidIQ

Research and create for YouTube, Instagram & TikTok

Add vidIQ in Claude (opens in new tab)

Adobe

Design, combine, and edit with Adobe pro tools

Add Adobe in Claude (opens in new tab)

Design

Accelerate design workflows — critique, design system management, UX writing, accessibility audits, research synthesis, and dev handoff. From exploration to pixel-perfect specs.

Add Design in Claude (opens in new tab)