Colorize Photos

Black and white photos from your MegaScenes library brought back to color: family photos, old portraits, weddings and places, with the same composition and the same people.

Add to Claude
(opens in new tab)

What’s included

  • Megascenes Colorize PhotosConnects to megascenes.com

  • colorize-photosUse whenever the person asks for a colorized photo, or for things like colorize old photos, colorize black and white photos or photo colorizer. Delivers it as a finished file with Colorize Photos by M…
View all plugins

Canva

Auto-connect

Search, create, autofill, and export Canva designs

Add Canva in Claude (opens in new tab)

Figma

Auto-connect

Generate diagrams and better code from Figma context

Add Figma in Claude (opens in new tab)

Frontend Design

Frontend design skill for UI/UX implementation

Add Frontend Design in Claude (opens in new tab)

vidIQ

Research and create for YouTube, Instagram & TikTok

Add vidIQ in Claude (opens in new tab)

Adobe

Design, combine, and edit with Adobe pro tools

Add Adobe in Claude (opens in new tab)

Design

Accelerate design workflows — critique, design system management, UX writing, accessibility audits, research synthesis, and dev handoff. From exploration to pixel-perfect specs.

Add Design in Claude (opens in new tab)