Commerce Layer Metrics

Commerce Layer Metrics MCP server

Add to Claude
(opens in new tab)

The Metrics Local MCP Server exposes a set of tools to interact with Commerce Layer [Metrics API](https://docs.commercelayer.io/metrics) and enables you to extract almost any kind of data information from your organization order, return, or cart history.

Tools

  • orders-breakdown
  • orders-date-breakdown
  • orders-search
  • orders-stats
  • carts-breakdown
  • carts-date-breakdown
  • carts-search
  • carts-stats
  • returns-breakdown
  • returns-date-breakdown
  • returns-search
  • returns-stats
  • fbt
  • best-selling-products-by-market
  • customers_that_bought_a_specific_product
  • frequently-bought-together-products
  • last-carts-with-a-specific-product-from-a-specific-market
  • latest-archived-orders
  • latest-placed-orders-from-customers-with-specific-email-domains
  • number-of-products-per-order-by-country
  • orders-associated-with-a-specific-promotion
  • orders-by-bundle
  • orders-by-currency
  • orders-by-day

Only use plugins from developers you trust. Anthropic does not control which tools developers make available and cannot verify that they will work as intended or that they won’t change.

View all plugins

Google Drive

Search, read, and upload files instantly

By Google

Add Google Drive in Claude (opens in new tab)

Gmail

Draft replies, summarize threads, & search your inbox

By Google

Add Gmail in Claude (opens in new tab)

Google Calendar

Manage your schedule and coordinate meetings effortlessly

By Google

Add Google Calendar in Claude (opens in new tab)

Microsoft 365

Access SharePoint, OneDrive, Outlook, and Teams directly in Claude

By Anthropic

Add Microsoft 365 in Claude (opens in new tab)

Canva

Auto-connect

Search, create, autofill, and export Canva designs

By Canva

Add Canva in Claude (opens in new tab)

Slack

Auto-connect

Send messages, create canvases, and fetch Slack data

By Slack

Add Slack in Claude (opens in new tab)