Commercial Legal

Reviews vendor agreements, NDAs, and SaaS subscriptions against your sales-side or purchasing-side playbook, tracks renewals and cancel-by deadlines before they're missed, routes escalations to the right approver, and translates reviews into summaries business stakeholders will actually read.

Add to Claude
(opens in new tab)

What’s included

  • amendment-historyTrace how a contract has changed across its base agreement and all amendments — either a summary of all changes over time, or a provision trace for a specific clause. Use when the user says "what chan…
  • cold-start-interviewRun the cold-start interview to learn your commercial contracts practice and write your team practice profile. Use on first use of the plugin, when `~/.claude/plugins/config/claude-for-legal/commercia…
  • customizeGuided customization of your commercial contracts practice profile — change one thing without re-running the whole cold-start interview. Adjust risk posture, escalation contacts, playbook positions, N…
  • escalation-flaggerRoute a contract issue to the right approver per the escalation matrix in `~/.claude/plugins/config/claude-for-legal/commercial-legal/CLAUDE.md`, and draft the ask. Use when the user says "who needs t…
  • matter-workspaceManage matter workspaces — new, list, switch, close, or detach (practice-level). Use when a multi-client practitioner needs to create a matter, switch the active matter, list matters, archive a matter…
  • nda-reviewReference: fast triage of inbound NDAs into GREEN / YELLOW / RED so the team only spends lawyer time on the ones that need it. Built for sales and BD to self-serve before pinging legal. Loaded by /com…

  • deal-debriefWeekly agent that surfaces recently signed agreements containing playbook deviations and prompts the attorney to log context while memory is fresh. Runs weekly by default (Monday morning). Also runs o…
  • playbook-monitorData-triggered agent that watches the deviation log and proposes playbook updates when a clause position has been deviated from enough times to suggest the playbook is out of step with practice. Defau…
  • renewal-watcherScheduled agent that checks the renewal register and posts what's coming up. Runs weekly by default. Posts to the channel named in `~/.claude/plugins/config/claude-for-legal/commercial-legal/CLAUDE.md…
View all plugins

Atlassian

Auto-connect

Search, read and update Jira, Confluence, Bitbucket, Loom and other Atlassian apps with your existing Atlassian permissions.

Add Atlassian in Claude (opens in new tab)

Linear

Auto-connect

Manage issues, projects & team workflows in Linear

Add Linear in Claude (opens in new tab)

ClickUp

Auto-connect

Project management & collaboration for teams & agents

Add ClickUp in Claude (opens in new tab)

monday.com

Auto-connect

monday.com project management & CRM for projects, tasks, portfolios, boards, workflows, milestones, dependencies, forms, dashboards, cross-project portfolio status, and critical paths.

Add monday.com in Claude (opens in new tab)

Small Business

Pre-built small business workflows to help you run and grow your business. Supports a majority of the tools you already use. You approve every step that touches money or customers. Install and then ask Claude to help you get onboarded.

Add Small Business in Claude (opens in new tab)

Google Drive

Search, read, and upload files instantly

Add Google Drive in Claude (opens in new tab)