Commit Commands

Streamline your git workflow with simple commands for committing, pushing, and creating pull requests

  • Install in
  • Plugin source View source
  • Installs 171,244

Streamline your git workflow with intelligent commands for committing, pushing, and creating pull requests. This plugin automates common git operations with AI-powered commit message generation that matches your repository's existing style conventions.

Key features include automatic analysis of staged and unstaged changes, smart commit message generation based on recent commit history, comprehensive PR descriptions with summaries and test plan checklists, and protection against accidentally committing sensitive files like .env.

How to use: Type /commit to automatically stage changes and create a commit with an AI-generated message. Use /commit-push-pr for a complete workflow that commits, pushes to a feature branch, and creates a pull request in one step. Run /clean_gone to remove local branches that have been deleted from the remote repository.

Requirements: Git must be installed and configured. For PR creation, the GitHub CLI (gh) must be authenticated. Your repository needs a remote origin configured.

Other plugins

Frontend Design

Frontend design skill for UI/UX implementation

Superpowers

Core skills library for Claude Code: TDD, debugging, collaboration patterns, and proven techniques

Code Review

Automated code review for pull requests using multiple specialized agents with confidence-based scoring

Context7

Upstash Context7 MCP server for up-to-date documentation lookup. Connects to Context7's hosted remote MCP server (https://mcp.context7.com/mcp) — no local Node.js or npx required — to pull version-specific documentation and code examples directly from source repositories into your LLM context. Authenticate with Context7 when prompted.

Code Simplifier

Agent that simplifies and refines code for clarity, consistency, and maintainability while preserving functionality

Playwright

Browser automation and end-to-end testing MCP server by Microsoft. Enables Claude to interact with web pages, take screenshots, fill forms, click elements, and perform automated browser testing workflows.