Common Room

Turn Common Room into your GTM copilot. Research accounts and contacts, prep for calls with attendee profiles and talking points, and draft personalized outreach across email, LinkedIn, and phone.

Add to Claude
(opens in new tab)

Turn Common Room into your GTM copilot. Research accounts and contacts, prep for calls with attendee profiles and talking points, and draft personalized outreach across email, LinkedIn, and phone. Build targeted prospect lists, generate weekly briefings for every upcoming call, and create strategic account plans — all grounded in real signal data from product usage, engagement and intent signals, so every output reflects what's actually happening in your accounts.

Call Prep:
Pull together a company snapshot, attendee profiles, recent signals, and talking points before any meeting.

Account & Contact Research:
Look up any account or contact and get a clear picture — buying signals, activity history, scores, CRM data, and enrichment from RoomieAI and Spark.

Compose Outreach:
Draft emails, call scripts, and LinkedIn messages grounded in a contact's real activity and signals.

Prospecting:
Build prospect lists by industry, size, location, or signal activity — find net-new companies or surface warm contacts in existing accounts.

Weekly Prep Brief:
Generate a briefing covering every external call in the next seven days — company context, attendee profiles, signal highlights, and recommended objectives.

Other plugins

Frontend Design

Frontend design skill for UI/UX implementation

Superpowers

Core skills library for Claude Code: TDD, debugging, collaboration patterns, and proven techniques

Code Review

Automated code review for pull requests using multiple specialized agents with confidence-based scoring

Context7

Upstash Context7 MCP server for up-to-date documentation lookup. Connects to Context7's hosted remote MCP server (https://mcp.context7.com/mcp) — no local Node.js or npx required — to pull version-specific documentation and code examples directly from source repositories into your LLM context. Authenticate with Context7 when prompted.

Code Simplifier

Agent that simplifies and refines code for clarity, consistency, and maintainability while preserving functionality

Playwright

Browser automation and end-to-end testing MCP server by Microsoft. Enables Claude to interact with web pages, take screenshots, fill forms, click elements, and perform automated browser testing workflows.