Common Room

Your GTM Copilot

Add to Claude
(opens in new tab)

Embed complete buyer intelligence directly within Claude, and act on it. Research accounts and contacts, surface buying signals, and browse activity history - all through natural language. Build prospect lists of net-new companies by industry, size, tech stack, or location. Filter and sort contacts by segment, role, lead score, or website visits. Enroll contacts in sequences or campaigns, add them to call lists, or export them to your CRM, then check the result for every contact. Report on your team's activity and tie it to pipeline. Every result is grounded in real context, real prioritization, and real revenue opportunity directly from your CRM fields, scores, enrichment, and signals - so you always know what's actually happening in your accounts.

Tools

  • commonroom_get_catalog
  • commonroom_list_objects
  • commonroom_create_object
  • commonroom_update_object
  • commonroom_submit_feedback
  • commonroom_create_segment
  • commonroom_update_segment
  • commonroom_list_action_destinations
  • commonroom_get_message_drafts
  • commonroom_enroll_in_sequence
  • commonroom_push_contacts
  • commonroom_list_action_logs
  • commonroom_list_workflows
  • commonroom_query_analytics

Only use plugins from developers you trust. Anthropic does not control which tools developers make available and cannot verify that they will work as intended or that they won’t change.

View all plugins

HubSpot

Auto-connect

CRM context for every answer, insight, and action

By HubSpot

Add HubSpot in Claude (opens in new tab)

Shopify

Build, manage, and analyze your Shopify store

By Shopify

Add Shopify in Claude (opens in new tab)

monday.com

Auto-connect

monday.com project management & CRM for projects, tasks, portfolios, boards, workflows, milestones, dependencies, forms, dashboards, cross-project portfolio status, and critical paths.

By monday.com

Add monday.com in Claude (opens in new tab)

Small Business

Pre-built small business workflows to help you run and grow your business. Supports a majority of the tools you already use. You approve every step that touches money or customers. Install and then ask Claude to help you get onboarded.

Skills · anthropics/knowledge-work-plugins

Add Small Business in Claude (opens in new tab)

Retiring January 2027. Send QuickBooks invoices, estimates, payment links; get reports, bills, customers, leads, payroll, benchmarks and loans. Move to Intuit QuickBooks to keep working in Claude.

By Intuit QuickBooks

Add [Retiring] Intuit QuickBooks in Claude (opens in new tab)

Apollo.io

Auto-connect

Find leads by hiring and funding signals, enrich contacts, and manage outreach sequences

By Apollo.io

Add Apollo.io in Claude (opens in new tab)