Community Funding NZ

Search 380+ New Zealand community grant funders, with deadlines, priorities and application questions, so your AI can find funders and draft applications.

Add to Claude
(opens in new tab)

Community Funding NZ, by All Too Human, gives your AI direct access to a free database of more than 380 New Zealand community grant funders: councils, community trusts, gaming trusts, foundations and government programmes.

For each funder it knows what they fund, where, who is eligible, typical amounts, the funder's own priorities and preferred language, common mistakes that get applications declined, required documents, and in many cases the actual application form questions. Funding rounds with opening and closing dates are included where we have them.

Three built-in prompts guide the common jobs: find funders for a project, prepare an application by working through the funder's own questions, and draft the application in the funder's language. Or just ask in plain English and let your AI call the tools it needs.

Feedback tools let you report how an application went, suggest a funder we are missing, or flag a detail that is wrong. Everything submitted is reviewed by a person before it changes anything.

There is no login and no cost. The data is kept fresh by our own crawler and reviewed by All Too Human, a small technology company in Motueka, Te Tauihu, that builds tools for iwi, community groups and local businesses. Deadlines and criteria can change, so always confirm on the funder's own website before applying.

Tools

  • flag_funder_detail
  • get_funder
  • list_filters
  • report_outcome
  • rounds_closing_soon
  • rounds_opening_soon
  • search_funders
  • suggest_funder

Only use plugins from developers you trust. Anthropic does not control which tools developers make available and cannot verify that they will work as intended or that they won’t change.

View all plugins

Notion

Auto-connect

Connect your Notion workspace to search, update, and power workflows across tools

Add Notion in Claude (opens in new tab)

Small Business

Pre-built small business workflows to help you run and grow your business. Supports a majority of the tools you already use. You approve every step that touches money or customers. Install and then ask Claude to help you get onboarded.

Add Small Business in Claude (opens in new tab)

Wispr Flow

Auto-connect

Your meetings, notes, and tasks from Wispr Flow — now native context for Claude.

Add Wispr Flow in Claude (opens in new tab)

Atlassian

Auto-connect

Search, read and update Jira, Confluence, Bitbucket, Loom and other Atlassian apps with your existing Atlassian permissions.

Add Atlassian in Claude (opens in new tab)

Supabase

Auto-connect

Manage databases, authentication, and storage

Add Supabase in Claude (opens in new tab)

HubSpot

Auto-connect

CRM context for every answer, insight, and action

Add HubSpot in Claude (opens in new tab)