LMTY Skills

AI skills for company and market research: research any company, track how your market and competitors are moving, prepare for competitive deals, and see what people say about you in public. Open source. Connect LMTY for public company profiles, your tracked competitors, and market history.

Other plugins

Frontend Design

Frontend design skill for UI/UX implementation

Superpowers

Core skills library for Claude Code: TDD, debugging, collaboration patterns, and proven techniques

Code Review

Automated code review for pull requests using multiple specialized agents with confidence-based scoring

Context7

Upstash Context7 MCP server for up-to-date documentation lookup. Connects to Context7's hosted remote MCP server (https://mcp.context7.com/mcp) — no local Node.js or npx required — to pull version-specific documentation and code examples directly from source repositories into your LLM context. Authenticate with Context7 when prompted.

Code Simplifier

Agent that simplifies and refines code for clarity, consistency, and maintainability while preserving functionality

Playwright

Browser automation and end-to-end testing MCP server by Microsoft. Enables Claude to interact with web pages, take screenshots, fill forms, click elements, and perform automated browser testing workflows.