Competitor Shop Tracker for Etsy

Track competitor shops on Etsy: save shops to follow, see their public sales, reviews and listing counts, look at their most viewed listings, and find tags your own listing does not use yet.

Add to Claude
(opens in new tab)

What’s included

  • MakeboxConnects to mcp.makebox.ai

  • compare-etsy-shopsCompare an Etsy shop with one or more competitors by public figures, most viewed listings, prices and categories. Use when a seller asks to analyze a shop, compare shops, find competitors in their nic…
  • compare-pricesCompare the seller's price with the prices of top Etsy listings for the same kind of product. Use when a seller asks what others charge, whether their price is too high or too low, or wants a price ra…
  • find-tag-gapsFind tags that top Etsy listings share and the seller's own listing does not use. Use when a seller asks what tags competitors use, which tags are missing, or wants to compare tags with top listings f…
  • follow-competitor-shopsSave Etsy shops to follow, show the followed shops with their latest public figures, or stop following one. Use when a seller wants to track, monitor or watch a competitor shop, or asks what changed a…
  • study-one-listingLook closely at one public Etsy listing: title, tags, price, details and options, and say what the seller can learn without copying. Use when a seller sends a competitor's listing link or asks why a l…
  • top-shops-in-categoryShow the leading Etsy shops of a category by sales, reviews or listings. Use when a seller asks who sells most in a category, wants top Etsy shops or best sellers in a niche, or looks for shops to fol…
View all plugins

Shopify

Build, manage, and analyze your Shopify store

Add Shopify in Claude (opens in new tab)

HubSpot

Auto-connect

CRM context for every answer, insight, and action

Add HubSpot in Claude (opens in new tab)

monday.com

Auto-connect

monday.com project management & CRM for projects, tasks, portfolios, boards, workflows, milestones, dependencies, forms, dashboards, cross-project portfolio status, and critical paths.

Add monday.com in Claude (opens in new tab)

Small Business

Pre-built small business workflows to help you run and grow your business. Supports a majority of the tools you already use. You approve every step that touches money or customers. Install and then ask Claude to help you get onboarded.

Add Small Business in Claude (opens in new tab)

Google Drive

Search, read, and upload files instantly

Add Google Drive in Claude (opens in new tab)

Microsoft 365

Access SharePoint, OneDrive, Outlook, and Teams directly in Claude

Add Microsoft 365 in Claude (opens in new tab)