Concentriq LS

Search, annotate, and get insights on your pathology images.

Add to Claude
(opens in new tab)

Connect Claude to Concentriq LS to search repositories, folders, and cases, view images, create annotations, and read AI analysis results. It respects your existing Concentriq permissions, and Claude only works with images you already have access to.

Tools

  • create_annotations
  • delete_annotations
  • estimate_embeddings_job
  • get_annotation
  • get_associated_image
  • get_embeddings_job_status
  • get_folder
  • get_ias_analysis
  • get_image_embedding_details
  • get_image_metadata
  • get_image_region
  • get_image_set
  • get_image_set_group
  • get_search_status
  • get_user_guide_url
  • get_user_notification_settings
  • get_viewer_urls
  • list_annotations
  • list_embeddings_models
  • list_folders
  • list_ias_analyses
  • list_image_set_groups
  • list_image_sets
  • list_images

Only use plugins from developers you trust. Anthropic does not control which tools developers make available and cannot verify that they will work as intended or that they won’t change.

View all plugins

PubMed

Search biomedical literature from PubMed

By Anthropic

Add PubMed in Claude (opens in new tab)

athletedata

Connect Garmin, WHOOP, Oura, Apple Health and 40+ apps so Claude can analyse your training, sleep and HRV and send workouts straight to your watch.

By HealthspanOS AG

Add athletedata in Claude (opens in new tab)

OpenAlex

Search 250M+ research papers, citations and authors

By OurResearch

Add OpenAlex in Claude (opens in new tab)

Hevy

Hevy is a mobile app for tracking gym workouts. Analyse your workouts, build programs and save them to Hevy.

By Hevy Studios S.L.

Add Hevy in Claude (opens in new tab)

LatchBio

Analyze data and launch bioinformatics workflows

By LatchBio

Add LatchBio in Claude (opens in new tab)

Arca FDA, Trials & PubMed

Free biomedical research and regulatory intelligence: FDA guidance, warning letters, drug labels, device approvals & scientific literature, with original-source citations. No account needed.

By Arca

Add Arca FDA, Trials & PubMed in Claude (opens in new tab)