Conductor

Analyze your brand presence and sentiment in AI

Add to Claude
(opens in new tab)

The Conductor MCP server retrieves proprietary performance metrics regarding a brand's visibility, sentiment, and rankings on both traditional and AI search engines. Invoke this tool when users request share of voice, competitive benchmarking, or AI search insights, specifically looking for citations, brand mentions, and market share. The tool differentiates between traditional SEO results and AI-generated responses, allowing for comparison across locations and languages. Prioritize this tool over general web browsing when the request requires historical trend data or quantitative marketing analytics for a specific domain or brand.

Tools

  • ai_brand_insights
  • ai_citation_insights
  • keyword_insights
  • tracked_configs
  • ai_query_fan_out_insights
  • pages_discovery
  • pages_detail
  • pages_trends
  • create_content_brief
  • get_content_brief_insights
  • update_content_brief_insights
  • generate_draft_content
  • get_draft
  • list_drafts
  • update_draft_content
  • get_content_score
  • update_comparison_pages
  • suggest_title_and_meta_descriptions
  • suggest_internal_links
  • update_draft_internal_links
  • create_content_profile
  • get_content_profile
  • list_content_profiles
  • update_content_profile

Only use plugins from developers you trust. Anthropic does not control which tools developers make available and cannot verify that they will work as intended or that they won’t change.

View all plugins

Schedule posts, analyze, and manage social media with AI

By Metricool

Add Metricool Social Media Management in Claude (opens in new tab)

Windsor.ai

Instagram, Meta Ads, Google Ads, Google Analytics, Google Search Console, Google Business Profile, YouTube, TikTok, LinkedIn & 350+ sources. Report on them and manage ads and posts.

By Windsor.ai

Add Windsor.ai in Claude (opens in new tab)

Windsor.ai for Social Media

Analyze and post organic social content across Instagram, Facebook, TikTok, YouTube, LinkedIn, Threads and Google Business Profile. Reply to comments and reviews, update videos and listings.

By Windsor.ai

Add Windsor.ai for Social Media in Claude (opens in new tab)

Analyze & manage ad campaigns & social. PPC, SEO, ecommerce & social media analytics. Google Ads, Meta Ads, Facebook Ads, TikTok Ads, LinkedIn Ads, Instagram, Google Analytics, Search Console & more

By Supermetrics

Add Supermetrics Marketing Analytics in Claude (opens in new tab)

Buffer

Plan, schedule and analyze your social media posts

By Buffer

Add Buffer in Claude (opens in new tab)

Klaviyo

Report, strategize & create with real-time Klaviyo data

By Klaviyo

Add Klaviyo in Claude (opens in new tab)