Confidence

Access Confidence feature flags, experiments, and migration tools directly from Claude Code.

Manage Spotify Confidence feature flags, experiments, and A/B testing directly from your editor. The plugin connects to the Confidence platform via MCP servers, giving you tools to create, list, update, resolve, target, and archive feature flags — plus search Confidence documentation and SDK integration guides without leaving your workflow.

Migrate feature flags from other platforms with dedicated migration skills for PostHog, Eppo, Statsig, and Optimizely. Each migration follows a three-step workflow: plan flags, plan code changes, then execute — so you can review every step before committing. The plugin also provides guided onboarding for new Confidence accounts, including user invitations, SDK client setup, and data warehouse configuration for Snowflake, BigQuery, Databricks, and Redshift.

How to use: Ask Claude to work with your feature flags naturally — "create a feature flag for the new checkout flow", "list all active flags", or "resolve flag values for user segment X". For migrations, use slash commands like /confidence:migrate-posthog, /confidence:migrate-statsig, /confidence:migrate-eppo, or /confidence:migrate-optimizely. To set up a new Confidence account, run /confidence:onboard-confidence and follow the setup wizard.

Other plugins

Frontend Design

Frontend design skill for UI/UX implementation

Superpowers

Core skills library for Claude Code: TDD, debugging, collaboration patterns, and proven techniques

Code Review

Automated code review for pull requests using multiple specialized agents with confidence-based scoring

Context7

Upstash Context7 MCP server for up-to-date documentation lookup. Connects to Context7's hosted remote MCP server (https://mcp.context7.com/mcp) — no local Node.js or npx required — to pull version-specific documentation and code examples directly from source repositories into your LLM context. Authenticate with Context7 when prompted.

Code Simplifier

Agent that simplifies and refines code for clarity, consistency, and maintainability while preserving functionality

Playwright

Browser automation and end-to-end testing MCP server by Microsoft. Enables Claude to interact with web pages, take screenshots, fill forms, click elements, and perform automated browser testing workflows.