Confident AI Client

Skills for managing Confident AI organizations, projects, members, roles, governance policies, and API keys programmatically with the Confident AI Admin SDK (confidentai).

Other plugins

Frontend Design

Frontend design skill for UI/UX implementation

Superpowers

Core skills library for Claude Code: TDD, debugging, collaboration patterns, and proven techniques

Code Review

Automated code review for pull requests using multiple specialized agents with confidence-based scoring

Context7

Upstash Context7 MCP server for up-to-date documentation lookup. Connects to Context7's hosted remote MCP server (https://mcp.context7.com/mcp) — no local Node.js or npx required — to pull version-specific documentation and code examples directly from source repositories into your LLM context. Authenticate with Context7 when prompted.

Code Simplifier

Agent that simplifies and refines code for clarity, consistency, and maintainability while preserving functionality

Playwright

Browser automation and end-to-end testing MCP server by Microsoft. Enables Claude to interact with web pages, take screenshots, fill forms, click elements, and perform automated browser testing workflows.