Configure Memory

Portable memory you own, across your AI assistants

Add to Claude
(opens in new tab)

Configure is one memory that goes with you between AI assistants. Bring your memories and preferences over from ChatGPT and other assistants, and Claude knows how you like to work from your first conversation.

Ask Claude what's in your Configure profile and it shows you. When you want help that depends on something you saved, Claude can search for it. Tell Claude to remember something, or a few things at once, and it saves them. Change your mind, and Claude can delete a memory it saved.

Configure only gets what those actions send: the facts you ask Claude to save, the words it searches for, and the memories you ask it to delete. It never receives your conversations or Claude's own memory. Memories from other assistants come in when you set up your account on configure.dev, not through Claude.

You can see, edit or delete anything in your profile, or disconnect Claude, at configure.dev. Keep passwords, payment and health details, government IDs and other people's private information out of it.

Tools

  • configure_profile_read
  • configure_profile_search
  • configure_profile_remember
  • configure_profile_remember_many
  • configure_profile_forget

Only use plugins from developers you trust. Anthropic does not control which tools developers make available and cannot verify that they will work as intended or that they won’t change.

View all plugins

Wispr Flow

Auto-connect

Your meetings, notes, and tasks from Wispr Flow — now native context for Claude.

By Wispr Flow

Add Wispr Flow in Claude (opens in new tab)

Notion

Auto-connect

Connect your Notion workspace to search, update, and power workflows across tools

By Notion

Add Notion in Claude (opens in new tab)

Atlassian

Auto-connect

Search, read and update Jira, Confluence, Bitbucket, Loom and other Atlassian apps with your existing Atlassian permissions.

By Atlassian

Add Atlassian in Claude (opens in new tab)

HubSpot

Auto-connect

CRM context for every answer, insight, and action

By HubSpot

Add HubSpot in Claude (opens in new tab)

Linear

Auto-connect

Manage issues, projects & team workflows in Linear

By Linear (Linear Orbit, Inc.)

Add Linear in Claude (opens in new tab)

Granola

Auto-connect

The AI notepad for meetings, now in Claude. Ask about your notes, transcripts and meeting context.

By Granola

Add Granola in Claude (opens in new tab)