Conquest MCP Server

Conquest’s verifiable AI financial advice engine in Claude — create plans, review client goals, and apply SAM strategies right where you work.

Add to Claude
(opens in new tab)

Connect Conquest to Claude. You can pull up a client’s plan, check progress toward their goals, and explore strategies from Strategic Advice Manager® (SAM) without context switching. SAM, Conquest’s AI expert system, does the math, so every number stays explainable and auditable. The result is faster meeting prep, more robust plans, and deeper client conversations.

Tools

  • apply_strategy
  • create_plan
  • get_conquest_context
  • get_plan_authoring_context
  • get_plan_authoring_current_data
  • get_plan_authoring_entity_instructions
  • get_plan_data
  • get_plan_goals
  • get_plan_insights
  • get_plan_kpis
  • get_plan_portfolios
  • get_plan_projected_values
  • get_plan_strategies
  • get_service_health
  • get_strategy_annotations
  • get_strategy_suggestions
  • list_plans
  • search_plans
  • set_strategy_enabled
  • update_plan
  • update_strategy_settings

Only use plugins from developers you trust. Anthropic does not control which tools developers make available and cannot verify that they will work as intended or that they won’t change.

View all plugins

Intuit QuickBooks

Categorize bank transactions, reconcile accounts, send invoices, and run reports with QuickBooks in Claude.

By Intuit QuickBooks

Add Intuit QuickBooks in Claude (opens in new tab)

Intuit Accountant Suite

Beta

Categorize, reconcile, close and report on QuickBooks client books, built for accounting and bookkeeping firms.

By Intuit QuickBooks

Add Intuit Accountant Suite in Claude (opens in new tab)

Pennylane

Ask Claude about your Pennylane data: invoices, bank transactions, ledger, financial statements and VAT, read-only.

By Pennylane

Add Pennylane in Claude (opens in new tab)

AnythingMCP

Connect Claude to SAP, weclapp, DATEV, Odoo, Etsy, Shopware, Billbee, Sendcloud, Deutsche Bahn, Telegram, Bundesbank & 180+ business APIs — or turn any REST, SOAP, GraphQL or SQL API into MCP tools.

By helpcode.ai

Add AnythingMCP in Claude (opens in new tab)

Gemini

Connect AI assistants to live crypto markets, prediction markets, your trading accounts, all through our secure read-only plugin

By Gemini Space Station, LLC

Add Gemini in Claude (opens in new tab)

etoro

etoro. Where Our Collective Intelligence Meets Your Claude

By etoro

Add etoro in Claude (opens in new tab)