Consensus

Consensus MCP server for AI-powered search across peer-reviewed scientific research papers

Add to Claude
(opens in new tab)

What’s included

View all plugins

Consensus

Explore scientific research

Add Consensus in Claude (opens in new tab)

Superpowers

Core skills library for Claude Code: TDD, debugging, collaboration patterns, and proven techniques

Add Superpowers in Claude (opens in new tab)

ElevenLabs

Manage your ElevenAgents voice agents in your chat

Add ElevenLabs in Claude (opens in new tab)

PubMed

Search biomedical literature from PubMed

Add PubMed in Claude (opens in new tab)

Firecrawl

Search and extract web data

Add Firecrawl in Claude (opens in new tab)

monday.com

Auto-connect

monday.com project management & CRM for projects, tasks, portfolios, boards, workflows, milestones, dependencies, forms, dashboards, cross-project portfolio status, and critical paths.

Add monday.com in Claude (opens in new tab)