Consensus

Explore scientific research

Add to Claude
(opens in new tab)

Consensus connects Claude to peer-reviewed scientific literature. Ask a research question in plain language and Consensus searches more than 400 million academic papers from Semantic Scholar, OpenAlex, and PubMed, then returns the most relevant studies so answers can cite the research behind them.

Use Consensus to:

- Find studies on scientific, medical, health, and social-science questions

- Narrow results by publication year, study design (such as randomized controlled trials, meta-analyses, and systematic reviews), human studies, or field of study

- Review paper details such as authors, journal, year, citation count, abstract, and DOI when available

- Ground summaries, literature reviews, and evidence tables in citable sources, with a link to each paper on consensus.app

Consensus is built for students, researchers, clinicians, educators, and anyone who wants answers grounded in published research.

Tools

  • search
  • create_thread
  • add_to_thread
  • get_thread
  • find_threads
  • get_full_text
  • get_references
  • get_citations

Only use plugins from developers you trust. Anthropic does not control which tools developers make available and cannot verify that they will work as intended or that they won’t change.

View all plugins

PubMed

Search biomedical literature from PubMed

By Anthropic

Add PubMed in Claude (opens in new tab)

Firecrawl

Search and extract web data

By Firecrawl

Add Firecrawl in Claude (opens in new tab)

SciSpace

Search 280M+ research papers for literature reviews, then build evidence tables with AI columns for methods, results, limitations and datasets

By SciSpace

Add SciSpace in Claude (opens in new tab)

alphaXiv

Fast search and full-text access over arXiv pre-prints

By alphaXiv

Add alphaXiv in Claude (opens in new tab)

Scite

Evidence-based answers grounded in research

By Scite

Add Scite in Claude (opens in new tab)

Wiley Scholar Gateway

Enhance responses with scholarly research and citations

By John Wiley & Sons Inc.

Add Wiley Scholar Gateway in Claude (opens in new tab)