Constant Contact

Chat.Preview.Send.

Add to Claude
(opens in new tab)

Go from email idea to a polished, ready-to-send campaign with the Constant Contact app. Describe the email you want, and the Constant Contact app will generate the HTML and render a live preview. Not quite right? Give feedback in chat, make edits, and preview again until it's exactly what you want. When you're ready to send, connect or create a Constant Contact account to import your email and reach your audience.

Tools

  • check_campaign_schedule_readiness
  • get_campaign_html_preview
  • public_render_subject_line_score
  • getPhysicalAddress
  • putPhysicalAddress
  • addPhysicalAddress
  • retrieveEmailAddresses
  • addAccountEmailAddress
  • createList
  • putList
  • bulkImportContactsJSON
  • createEmailCampaignUsingPOST
  • renameEmailCampaignUsingPATCH
  • updateEmailCampaignActivityUsingPUT

Only use plugins from developers you trust. Anthropic does not control which tools developers make available and cannot verify that they will work as intended or that they won’t change.

View all plugins

Gmail

Draft replies, summarize threads, & search your inbox

By Google

Add Gmail in Claude (opens in new tab)

Microsoft 365

Access SharePoint, OneDrive, Outlook, and Teams directly in Claude

By Anthropic

Add Microsoft 365 in Claude (opens in new tab)

Slack

Auto-connect

Send messages, create canvases, and fetch Slack data

By Slack

Add Slack in Claude (opens in new tab)

Shopify

Build, manage, and analyze your Shopify store

By Shopify

Add Shopify in Claude (opens in new tab)

HubSpot

Auto-connect

CRM context for every answer, insight, and action

By HubSpot

Add HubSpot in Claude (opens in new tab)

Schedule posts, analyze, and manage social media with AI

By Metricool

Add Metricool Social Media Management in Claude (opens in new tab)