Contact Manager for GoHighLevel

Keep your GoHighLevel contacts clean and easy to use from the chat: find people and segments, see one full contact card, spot duplicates and empty fields, add new contacts, and change tags or fields for many people safely. You get all MakeBox tools for GoHighLevel, not only contacts: more than 700 actions for conversations, calendars, deals, workflows, invoices, emails, social posts, AI agents and more. One MakeBox plan covers all the tools and all MakeBox plugins for GoHighLevel.

Add to Claude
(opens in new tab)
  • Developer tierVerified plugins come from developers whose identity Anthropic has verified. Learn more. Verified
  • Made by MakeBox AI

What’s included

  • Makebox GhlConnects to mcp.makebox.ai

  • add-contactsAdd one new GoHighLevel contact or a small pasted list, for example from a business card, an email or notes, after checking for people who already exist. Use when someone says add, create or save a co…
  • change-many-contactsAdd or remove tags and change fields such as owner, city or source for one or many GoHighLevel contacts, with old and new values shown first, after approval. Use when someone wants to tag or untag peo…
  • contact-cardShow everything about one GoHighLevel contact on one page - details, tags, owner, notes, tasks, visits, deals and last message - and add a note after approval. Use when someone asks for everything abo…
  • fill-empty-fieldsFind GoHighLevel contacts with missing or broken data - no email, phone, name, city or owner - and fill in values the person gives, after approval. Use when someone asks who has no email or phone, how…
  • find-contactsSearch GoHighLevel contacts by name, phone, email, tag, city, source, owner, date or your own fields, and build segments with a count. Use when someone asks who or which contacts match something, want…
  • find-duplicatesFind duplicate GoHighLevel contacts, explain why they look like the same person, suggest which one to keep, and tag the others after approval. Use when someone asks about duplicates, doubles, the same…
  • more-gohighlevel-toolsRead or change any other part of GoHighLevel than contacts, and show everything MakeBox can do there. Use when no other installed skill fits, always before the first tool call, also for a short comple…
View all plugins

HubSpot

Auto-connect

CRM context for every answer, insight, and action

Add HubSpot in Claude (opens in new tab)

Shopify

Build, manage, and analyze your Shopify store

Add Shopify in Claude (opens in new tab)

monday.com

Auto-connect

monday.com project management & CRM for projects, tasks, portfolios, boards, workflows, milestones, dependencies, forms, dashboards, cross-project portfolio status, and critical paths.

Add monday.com in Claude (opens in new tab)

Small Business

Pre-built small business workflows to help you run and grow your business. Supports a majority of the tools you already use. You approve every step that touches money or customers. Install and then ask Claude to help you get onboarded.

Add Small Business in Claude (opens in new tab)

Apollo.io

Auto-connect

Find leads by hiring and funding signals, enrich contacts, and manage outreach sequences

Add Apollo.io in Claude (opens in new tab)

Salesforce - Beta

Sell, serve, and operate at scale with Salesforce.

Add Salesforce - Beta in Claude (opens in new tab)