Content Studio

Content studio for managing thought leadership content with a visual editor, Claude Code skills, and utility scripts.

Add to Claude
(opens in new tab)

What’s included

  • analyze-performanceAnalyze engagement patterns across published posts to identify what works. Use when asked to review performance, find successful patterns, or optimize future content.
  • brainstorm-linkedinGenerate LinkedIn post ideas from external sources (files, URLs, research). Use when the user provides source material (PDFs, URLs, articles) to brainstorm topics. NOT for writing or developing drafts…
  • brainstorm-opinionGenerate opinion piece ideas from recent LinkedIn posts (last 30 days). Use when asked to find opinion topics, brainstorm article ideas, or cross-pollinate content between LinkedIn and opinion pieces.…
  • content-studioEntry point for the TechWolf content-studio plugin. Use to understand the workflow, pick the right content skill, or start setup for a new author/repository.
  • setup-content-studioSet up a new content studio for a person. Copies the plugin template, adapts it to the person's voice, themes, and content types through interactive discovery. Use when asked to create a content studi…
  • write-blog-postWrite or develop a blog post. Use for blog content - writing, drafting, developing ideas into drafts, or editing. Longer-form than LinkedIn (800-1200 words) with section structure.
  • write-linkedin-postWrite or develop a LinkedIn post. Use ALWAYS for LinkedIn content - writing, drafting, developing ideas into drafts, or editing.
  • write-opinionWrite or develop an opinion piece (opiniestuk/op-ed). Use when asked to write opinion articles, newspaper pieces, or similar long-form opinion content.
View all plugins

Gmail

Draft replies, summarize threads, & search your inbox

Add Gmail in Claude (opens in new tab)

Microsoft 365

Access SharePoint, OneDrive, Outlook, and Teams directly in Claude

Add Microsoft 365 in Claude (opens in new tab)

Slack

Auto-connect

Send messages, create canvases, and fetch Slack data

Add Slack in Claude (opens in new tab)

Notion

Auto-connect

Connect your Notion workspace to search, update, and power workflows across tools

Add Notion in Claude (opens in new tab)

PubMed

Search biomedical literature from PubMed

Add PubMed in Claude (opens in new tab)

Granola

Auto-connect

The AI notepad for meetings, now in Claude. Ask about your notes, transcripts and meeting context.

Add Granola in Claude (opens in new tab)