Content Writer Skills - Automations.app

16 practical content writing Agent Skills for research briefs, article outlines, original blog drafts, tutorials, product and landing copy, case studies, evidence checks, substantive editing, SEO rewrites, repurposing, editorial calendars, accessibility, localization and content updates.

Add to Claude
(opens in new tab)

What’s included

  • content-accessibility-reviewReview written and visual content for accessible wording, headings, descriptive links, equivalent text and understandable instructions without claiming formal compliance.
  • content-brief-builderTurn a content request into a useful editorial brief with audience, objective, constraints, source needs, conversion intent and measurable acceptance criteria.
  • content-case-study-writerDraft evidence-backed customer stories with permission-aware quotes, before/after scope, attribution and transparent limitations.
  • content-editorial-calendarBuild a useful, sustainable editorial calendar with content roles, audience needs, dependencies, review owners and measurement checkpoints.
  • content-editorial-revisionRevise existing drafts for argument, structure, clarity, tone and precision without silently changing factual meaning, author intent or approved legal wording.
  • content-fact-checkAudit claims, citations, calculations, quotations and scope in a draft; flag unsupported assertions without inventing missing evidence or silently approving publication.
View all plugins

Google Drive

Search, read, and upload files instantly

Add Google Drive in Claude (opens in new tab)

Microsoft 365

Access SharePoint, OneDrive, Outlook, and Teams directly in Claude

Add Microsoft 365 in Claude (opens in new tab)

Slack

Auto-connect

Send messages, create canvases, and fetch Slack data

Add Slack in Claude (opens in new tab)

Notion

Auto-connect

Connect your Notion workspace to search, update, and power workflows across tools

Add Notion in Claude (opens in new tab)

Atlassian

Auto-connect

Search, read and update Jira, Confluence, Bitbucket, Loom and other Atlassian apps with your existing Atlassian permissions.

Add Atlassian in Claude (opens in new tab)

Vercel

Auto-connect

Analyze, debug, and manage projects and deployments

Add Vercel in Claude (opens in new tab)