Contenta Converter

Contenta Converter on your Windows PC from your AI agent: batch image conversion, resizing, effects, metadata, PDF albums and slideshows for 100+ image formats. Runs locally on your files.

Add to Claude
(opens in new tab)

What’s included

  • Contenta ConverterRuns on your computer

  • contenta-image-processingConvert, resize, watermark and tag images with the Contenta Converter CLI (contenta). Use when the user asks to convert image formats (including camera RAW, HEIC, AVIF, JPEG XL, PSD, PDF), resize phot…
View all plugins

Adobe

Design, combine, and edit with Adobe pro tools

Add Adobe in Claude (opens in new tab)

Small Business

Pre-built small business workflows to help you run and grow your business. Supports a majority of the tools you already use. You approve every step that touches money or customers. Install and then ask Claude to help you get onboarded.

Add Small Business in Claude (opens in new tab)

Miro

Access and create new content on Miro boards

Add Miro in Claude (opens in new tab)

Google Drive

Search, read, and upload files instantly

Add Google Drive in Claude (opens in new tab)

Microsoft 365

Access SharePoint, OneDrive, Outlook, and Teams directly in Claude

Add Microsoft 365 in Claude (opens in new tab)

Canva

Auto-connect

Search, create, autofill, and export Canva designs

Add Canva in Claude (opens in new tab)