Contentful MCP

Manage your content from Claude.

Add to Claude
(opens in new tab)

## About the Contentful Remote MCP App

The Remote MCP App makes your Contentful spaces accessible to AI agents, enabling them to perform content management operations. Once installed, the app gives space admins a simple dashboard to control exactly which Contentful tools are available to AI clients, like enabling read-only access for marketing teams auditing content, or unlocking write tools for developers building agentic workflows. Each space gets its own configuration.

## Features

### Per-Space MCP Permissions

Configure which tools are exposed to AI clients on an environment-by-environment basis, scoping access to only what each team or workflow needs.

### Granular Tool Control

Toggle individual tools on or off — restrict to read-only content queries, or enable write operations for agentic content pipelines.

### Admin Dashboard

A simple, purpose-built UI for space administrators to review and update tool permissions without touching code.

## Requirements

This app must be installed in a Contentful environment before the Remote MCP server can be used within that environment.

Tools

  • append_entry_field
  • archive_asset
  • archive_entry
  • create_ai_action
  • create_concept
  • create_concept_scheme
  • create_content_type
  • create_entry
  • create_environment
  • create_locale
  • create_tag
  • create_upload_session
  • delete_ai_action
  • delete_asset
  • delete_concept
  • delete_concept_scheme
  • delete_content_type
  • delete_content_type_field
  • delete_entry
  • delete_environment
  • delete_locale
  • disable_content_type_field
  • get_ai_action
  • get_ai_action_invocation

Only use plugins from developers you trust. Anthropic does not control which tools developers make available and cannot verify that they will work as intended or that they won’t change.

View all plugins

Canva

Auto-connect

Search, create, autofill, and export Canva designs

Add Canva in Claude (opens in new tab)

Figma

Auto-connect

Generate diagrams and better code from Figma context

Add Figma in Claude (opens in new tab)

Frontend Design

Frontend design skill for UI/UX implementation

Add Frontend Design in Claude (opens in new tab)

vidIQ

Research and create for YouTube, Instagram & TikTok

Add vidIQ in Claude (opens in new tab)

Adobe

Design, combine, and edit with Adobe pro tools

Add Adobe in Claude (opens in new tab)

Design

Accelerate design workflows — critique, design system management, UX writing, accessibility audits, research synthesis, and dev handoff. From exploration to pixel-perfect specs.

Add Design in Claude (opens in new tab)