Contentsquare

Experience analytics platform for digital businesses

Add to Claude
(opens in new tab)

Quickly understand everything your users are doing and why, directly from Claude. Contentsquare automatically captures every user action and analyzes it retroactively, no tagging needed. Ask Claude natural language questions about your analytics.

Tools

  • submitMcpFeedback
  • computeSiteMetrics
  • getTopErrorsBySessionsWithErrors
  • getTopErrorsByImpactOnGoal
  • getTopErrorsByMissedOpportunity
  • getTopPageGroupsByLostConversions
  • getTopPagesBySessionsWithErrors
  • computeFunnel
  • computeImpact
  • computeJourney
  • computePageComparison
  • computePageGroupMetrics
  • getPageGroupsForMapping
  • list-projects
  • searchMappings
  • searchGoals
  • searchSegments
  • recommendMappings
  • recommendGoals
  • recommendPageGroups
  • recommendSegments

Only use plugins from developers you trust. Anthropic does not control which tools developers make available and cannot verify that they will work as intended or that they won’t change.

View all plugins

Supabase

Auto-connect

Manage databases, authentication, and storage

By Supabase

Add Supabase in Claude (opens in new tab)

Vercel

Auto-connect

Analyze, debug, and manage projects and deployments

By Vercel

Add Vercel in Claude (opens in new tab)

Datadog

Auto-connect

Debug and resolve issues using Datadog telemetry

By Datadog

Add Datadog in Claude (opens in new tab)

Sentry

Search, query, and debug errors intelligently

By Sentry.io

Add Sentry in Claude (opens in new tab)

PostHog

Auto-connect

Query, analyze, and manage your PostHog insights

By PostHog

Add PostHog in Claude (opens in new tab)

Hostinger Connector

Manage your Hostinger services via Claude — deploy websites, launch eCommerce stores, configure domains and DNS, control VPS servers, run email marketing campaigns, and manage your subscriptions.

By Hostinger

Add Hostinger Connector in Claude (opens in new tab)