Context7

Upstash Context7 MCP server for up-to-date documentation lookup. Connects to Context7's hosted remote MCP server (https://mcp.context7.com/mcp) — no local Node.js or npx required — to pull version-specific documentation and code examples directly from source repositories into your LLM context. Authenticate with Context7 when prompted.

  • Install in
  • Plugin source View source
  • Installs 417,801

Context7 is an MCP server that delivers up-to-date, version-specific documentation and code examples directly into your prompts. It solves a common problem with LLMs: outdated training data leading to hallucinated APIs and deprecated code patterns. Instead of relying on stale information, Context7 pulls current documentation straight from source repositories.

The plugin provides two main tools: resolve-library-id for matching library names to Context7-compatible identifiers, and query-docs for retrieving documentation for specific libraries. You can even target specific versions by mentioning them in your prompt.

How to use: Simply add "use context7" to any prompt where you need current documentation. For example: "Create a Next.js middleware that checks for a valid JWT in cookies. use context7" or "Configure a Cloudflare Worker script to cache JSON API responses. use context7". You can also specify exact libraries with "use library /supabase/supabase for API and docs".

Other plugins

Frontend Design

Frontend design skill for UI/UX implementation

Superpowers

Core skills library for Claude Code: TDD, debugging, collaboration patterns, and proven techniques

Code Review

Automated code review for pull requests using multiple specialized agents with confidence-based scoring

Code Simplifier

Agent that simplifies and refines code for clarity, consistency, and maintainability while preserving functionality

Playwright

Browser automation and end-to-end testing MCP server by Microsoft. Enables Claude to interact with web pages, take screenshots, fill forms, click elements, and perform automated browser testing workflows.

GitHub

Official GitHub MCP server for repository management. Create issues, manage pull requests, review code, search repositories, and interact with GitHub's full API directly from Claude Code.