Context7

Up-to-date docs for LLMs and AI code editors

Add to Claude
(opens in new tab)

Context7 fetches up-to-date code examples and documentation right into your LLM's context. No tab-switching, no hallucinated APIs that don't exist, no outdated code generation.

Tools

  • resolve-library-id
  • query-docs

Only use plugins from developers you trust. Anthropic does not control which tools developers make available and cannot verify that they will work as intended or that they won’t change.

View all plugins

Vercel

Auto-connect

Analyze, debug, and manage projects and deployments

By Vercel

Add Vercel in Claude (opens in new tab)

Microsoft Learn

Search trusted Microsoft docs to power your development

By Microsoft

Add Microsoft Learn in Claude (opens in new tab)

Atlassian

Auto-connect

Search, read and update Jira, Confluence, Bitbucket, Loom and other Atlassian apps with your existing Atlassian permissions.

By Atlassian

Add Atlassian in Claude (opens in new tab)

Supabase

Auto-connect

Manage databases, authentication, and storage

By Supabase

Add Supabase in Claude (opens in new tab)

Linear

Auto-connect

Manage issues, projects & team workflows in Linear

By Linear (Linear Orbit, Inc.)

Add Linear in Claude (opens in new tab)

Cloudflare

Build websites and applications, and manage your Cloudflare account

By Cloudflare

Add Cloudflare in Claude (opens in new tab)