Contract-Factory — Sociétés & SIREN

Infos officielles des entreprises françaises (RNE)

Add to Claude
(opens in new tab)

Consultez gratuitement les données officielles des entreprises françaises, issues du Registre National des Entreprises (RNE). Recherchez une société par nom ou par SIREN, obtenez sa fiche complète (dénomination, forme juridique, capital social, siège, code APE/NAF, dirigeants, état actif/radié), listez ses établissements et leurs SIRET, retrouvez toutes les sociétés dirigées par une personne, et vérifiez si un nom d'entreprise est déjà pris avant d'immatriculer. Aucune inscription, aucun compte requis. Données proposées par Contract-Factory, plateforme française de création et de gestion de sociétés.

EN — Look up official data on French companies for free, sourced from the National Business Register (RNE). Search a company by name or SIREN, get its full profile (legal name, legal form, share capital, registered office, APE/NAF activity code, directors, active/struck-off status), list its establishments and SIRET numbers, find every company a person manages, and check whether a company name is already taken before incorporating. No sign-up, no account required. Provided by Contract-Factory, a French company-formation platform.

Tools

  • check_name_availability
  • get_company
  • get_dirigeant_companies
  • get_etablissements
  • search_company

Only use plugins from developers you trust. Anthropic does not control which tools developers make available and cannot verify that they will work as intended or that they won’t change.

View all plugins

Vercel

Auto-connect

Analyze, debug, and manage projects and deployments

By Vercel

Add Vercel in Claude (opens in new tab)

Context7

Up-to-date docs for LLMs and AI code editors

By Context7

Add Context7 in Claude (opens in new tab)

Stripe

Payment processing and financial infrastructure tools

By Stripe

Add Stripe in Claude (opens in new tab)

Microsoft Learn

Search trusted Microsoft docs to power your development

By Microsoft

Add Microsoft Learn in Claude (opens in new tab)

Marketing

Create content, plan campaigns, and analyze performance across marketing channels. Maintain brand voice consistency, track competitors, and report on what's working.

Skills · anthropics/knowledge-work-plugins

Add Marketing in Claude (opens in new tab)

Exa

Auto-connect

Web Search + Code Docs Search

By Exa

Add Exa in Claude (opens in new tab)