Control Chrome

Control Google Chrome browser tabs, windows, and navigation

Add to Claude
(opens in new tab)

This extension allows Claude to interact with Google Chrome browser, enabling tab management, navigation, page content reading, and browser automation. It uses Chrome's AppleScript API to control the browser programmatically.

This extension is not affiliated with or endorsed by Google.

Tools

  • open_url
  • get_current_tab
  • list_tabs
  • close_tab
  • switch_to_tab
  • reload_tab
  • go_back
  • go_forward
  • execute_javascript
  • get_page_content

Only use plugins from developers you trust. Anthropic does not control which tools developers make available and cannot verify that they will work as intended or that they won’t change.

View all plugins

Google Drive

Search, read, and upload files instantly

By Google

Add Google Drive in Claude (opens in new tab)

Gmail

Draft replies, summarize threads, & search your inbox

By Google

Add Gmail in Claude (opens in new tab)

Google Calendar

Manage your schedule and coordinate meetings effortlessly

By Google

Add Google Calendar in Claude (opens in new tab)

Microsoft 365

Access SharePoint, OneDrive, Outlook, and Teams directly in Claude

By Anthropic

Add Microsoft 365 in Claude (opens in new tab)

Canva

Auto-connect

Search, create, autofill, and export Canva designs

By Canva

Add Canva in Claude (opens in new tab)

Slack

Auto-connect

Send messages, create canvases, and fetch Slack data

By Slack

Add Slack in Claude (opens in new tab)