Control your Mac

Execute AppleScript to automate tasks on macOS.

Add to Claude
(opens in new tab)

This tool allows you to execute AppleScript commands using `osascript`, enabling automation of tasks on macOS systems. Try asking Claude to do things on your Mac, like controlling applications or changing system settings.

Tools

  • osascript

Only use plugins from developers you trust. Anthropic does not control which tools developers make available and cannot verify that they will work as intended or that they won’t change.

View all plugins

Google Drive

Search, read, and upload files instantly

By Google

Add Google Drive in Claude (opens in new tab)

Gmail

Draft replies, summarize threads, & search your inbox

By Google

Add Gmail in Claude (opens in new tab)

Google Calendar

Manage your schedule and coordinate meetings effortlessly

By Google

Add Google Calendar in Claude (opens in new tab)

Microsoft 365

Access SharePoint, OneDrive, Outlook, and Teams directly in Claude

By Anthropic

Add Microsoft 365 in Claude (opens in new tab)

Canva

Auto-connect

Search, create, autofill, and export Canva designs

By Canva

Add Canva in Claude (opens in new tab)

Slack

Auto-connect

Send messages, create canvases, and fetch Slack data

By Slack

Add Slack in Claude (opens in new tab)