Control Plane

Deploy, scale, and debug cloud apps from one platform

Add to Claude
(opens in new tab)

Control Plane runs containerized apps across AWS, GCP, Azure, Oracle Cloud, and your own hardware as one platform. Describe an app and Claude writes, builds, and deploys it to a live HTTPS URL, or builds one from your GitHub or GitLab repository. For an app that keeps records, files, or sign-ins, it plans the database, storage, and sign-in with you before writing any code. Give an app a custom domain, add PostgreSQL, MySQL, MariaDB, MongoDB, or Redis, and let it autoscale. Diagnose failures from logs, events, metrics, and traces, then restart, roll back, or promote a workload, and compare used against reserved CPU and memory to find the over-provisioned workloads inflating your cloud bill. Workloads reach AWS, GCP, and Azure through your registered cloud accounts without stored keys, and you can install services from the Template Catalog and export your setup to Terraform. The connector acts only on the organizations you grant when you connect, and secret values are generated by Control Plane or entered by you in the Control Plane Console, never in the chat.

Tools

  • add_database
  • allow_workload_access
  • browse_templates
  • build_image
  • create_app_files_upload_link
  • create_domain
  • create_gvc
  • create_identity
  • create_policy
  • create_secret
  • create_workload
  • delete_resource
  • deploy_app
  • deploy_sandbox
  • diagnose_workload
  • export_terraform
  • get_app_files
  • get_command
  • get_cpln_skill
  • get_image_build
  • get_installed_template
  • get_pricing
  • get_repository_files
  • get_resource

Only use plugins from developers you trust. Anthropic does not control which tools developers make available and cannot verify that they will work as intended or that they won’t change.

View all plugins

Supabase

Auto-connect

Manage databases, authentication, and storage

By Supabase

Add Supabase in Claude (opens in new tab)

Vercel

Auto-connect

Analyze, debug, and manage projects and deployments

By Vercel

Add Vercel in Claude (opens in new tab)

Datadog

Auto-connect

Debug and resolve issues using Datadog telemetry

By Datadog

Add Datadog in Claude (opens in new tab)

Netlify

Create, deploy, manage, and secure websites on Netlify.

By Netlify

Add Netlify in Claude (opens in new tab)

Cloudflare

Build websites and applications, and manage your Cloudflare account

By Cloudflare

Add Cloudflare in Claude (opens in new tab)

Sentry

Search, query, and debug errors intelligently

By Sentry.io

Add Sentry in Claude (opens in new tab)