Conversations & SMS for GoHighLevel

Open any GoHighLevel conversation in the chat: get a summary of the whole thread, answer by SMS, email or another channel, leave a comment for your team, use saved templates, schedule messages and export a period. You get all MakeBox tools for GoHighLevel, not only conversations: more than 700 actions for contacts, calendars, deals, workflows, invoices, emails, social posts, AI agents and more. One MakeBox plan covers all the tools and all MakeBox plugins for GoHighLevel.

Add to Claude
(opens in new tab)

What’s included

  • Makebox GhlConnects to mcp.makebox.ai

  • comment-for-teamAdd an internal comment to a GoHighLevel conversation that only the team sees, with a mention of a colleague if wanted. Use when someone says tell the team, add an internal comment, tag or mention a c…
  • export-messagesRead all GoHighLevel messages of a period and turn them into a table, numbers and topics for review. Use when someone asks to export or download messages, SMS or emails, how many texts were sent or re…
  • more-gohighlevel-toolsRead or change any other part of GoHighLevel than conversations, and show everything MakeBox can do there. Use when no other installed skill fits, always before the first tool call, also for a short c…
  • reply-in-conversationWrite an answer inside one GoHighLevel conversation by SMS, email, WhatsApp, Instagram, Facebook or live chat, using the whole thread, and send it after approval. Use when someone wants to answer one…
  • schedule-messageSchedule one GoHighLevel SMS or email for a later date and time, show which scheduled messages wait for a person, and cancel them, after approval. Use when someone says send this tomorrow, on Monday o…
  • summarize-conversationSummarize a whole GoHighLevel conversation with a customer across SMS, email, chat and calls - what they want, what was promised, what is open. Use when someone asks to catch up on a message thread, f…
  • tidy-inboxMark GoHighLevel conversations as read or unread and star or unstar them, one or many, after approval, without hiding messages that still need an answer. Use when someone says mark as read, show, clea…
  • use-message-templatesFind a saved GoHighLevel SMS or email template, fill it with the details of one customer, show the result and send it after approval. Use when someone asks which SMS templates or snippets they have, o…
View all plugins

HubSpot

Auto-connect

CRM context for every answer, insight, and action

Add HubSpot in Claude (opens in new tab)

Small Business

Pre-built small business workflows to help you run and grow your business. Supports a majority of the tools you already use. You approve every step that touches money or customers. Install and then ask Claude to help you get onboarded.

Add Small Business in Claude (opens in new tab)

ClickUp

Auto-connect

Project management & collaboration for teams & agents

Add ClickUp in Claude (opens in new tab)

monday.com

Auto-connect

monday.com project management & CRM for projects, tasks, portfolios, boards, workflows, milestones, dependencies, forms, dashboards, cross-project portfolio status, and critical paths.

Add monday.com in Claude (opens in new tab)

Gmail

Draft replies, summarize threads, & search your inbox

Add Gmail in Claude (opens in new tab)

Microsoft 365

Access SharePoint, OneDrive, Outlook, and Teams directly in Claude

Add Microsoft 365 in Claude (opens in new tab)