Convertfile

Convert a picture, a sound or a text file, and learn how any conversion goes in the Convertfile app.

Add to Claude
(opens in new tab)
  • Developer tierVerified plugins come from developers whose identity Anthropic has verified. Learn more. Verified
  • Made by system operator

What’s included

  • ConvertfileConnects to mcp.convertfile.io

  • convertfile-conversionsConvert a picture, a sound or a text file with Convertfile, and answer what a file format is and how a conversion goes: what it keeps and loses, the settings and whether it is free. Use when the perso…
View all plugins

Google Drive

Search, read, and upload files instantly

Add Google Drive in Claude (opens in new tab)

Microsoft 365

Access SharePoint, OneDrive, Outlook, and Teams directly in Claude

Add Microsoft 365 in Claude (opens in new tab)

Slack

Auto-connect

Send messages, create canvases, and fetch Slack data

Add Slack in Claude (opens in new tab)

Notion

Auto-connect

Connect your Notion workspace to search, update, and power workflows across tools

Add Notion in Claude (opens in new tab)

Atlassian

Auto-connect

Search, read and update Jira, Confluence, Bitbucket, Loom and other Atlassian apps with your existing Atlassian permissions.

Add Atlassian in Claude (opens in new tab)

Linear

Auto-connect

Manage issues, projects & team workflows in Linear

Add Linear in Claude (opens in new tab)