Convex

Official Convex plugin for Claude Code with bundled Convex skills, the convex-expert subagent for code-writing, a run...

  • Install in
  • Made by Convex
  • Plugin source View source
  • Installs 1,365

Official Convex plugin for Claude Code with bundled Convex skills, the convex-expert subagent for code-writing, a runtime-error monitor, and MCP access for backend development, schema design, real-time features, auth, file storage, scheduled jobs, and AI agents.

Other plugins

Frontend Design

Frontend design skill for UI/UX implementation

Superpowers

Core skills library for Claude Code: TDD, debugging, collaboration patterns, and proven techniques

Code Review

Automated code review for pull requests using multiple specialized agents with confidence-based scoring

Context7

Upstash Context7 MCP server for up-to-date documentation lookup. Connects to Context7's hosted remote MCP server (https://mcp.context7.com/mcp) — no local Node.js or npx required — to pull version-specific documentation and code examples directly from source repositories into your LLM context. Authenticate with Context7 when prompted.

Code Simplifier

Agent that simplifies and refines code for clarity, consistency, and maintainability while preserving functionality

Playwright

Browser automation and end-to-end testing MCP server by Microsoft. Enables Claude to interact with web pages, take screenshots, fill forms, click elements, and perform automated browser testing workflows.