Convex Backend

Convex backend skill for building reactive, type-safe, production-grade backends. Helps Claude design schemas, server...

  • Install in
  • Made by Convex
  • Installs 208

Convex backend skill for building reactive, type-safe, production-grade backends. Helps Claude design schemas, server functions, auth, file storage, scheduled jobs, and real-time multiplayer features on Convex.

View all plugins

Google Drive

Search, read, and upload files instantly

Add Google Drive in Claude (opens in new tab)

Gmail

Draft replies, summarize threads, & search your inbox

Add Gmail in Claude (opens in new tab)

Google Calendar

Manage your schedule and coordinate meetings effortlessly

Add Google Calendar in Claude (opens in new tab)

Microsoft 365

Access SharePoint, OneDrive, Outlook, and Teams directly in Claude

Add Microsoft 365 in Claude (opens in new tab)

Canva

Auto-connect

Search, create, autofill, and export Canva designs

Add Canva in Claude (opens in new tab)

Slack

Auto-connect

Send messages, create canvases, and fetch Slack data

Add Slack in Claude (opens in new tab)