Conviso MCP Server

Read and write Conviso Platform data (companies, projects, issues, assets, tickets, requirements, applications, scans, supply chain, AI-pentest, threat modeling) from MCP clients.

Add to Claude
(opens in new tab)

This MCP server exposes the Conviso Platform to MCP clients. It provides read tools for companies, projects, issues, assets, tickets, requirements, applications, scan histories, SBOM/supply-chain components, AI-pentest artifacts/executions and threat-model artifacts, plus write tools: a generic allowlisted mutation engine (list/describe/execute) and curated shortcuts for the most common writes (change issue status, create vulnerabilities/projects/assets/tickets, run DAST, trigger AI-pentest).

Tools

  • get_companies
  • get_company_info
  • get_issue
  • get_issues
  • get_top_vulnerabilities
  • get_projects
  • get_project
  • get_project_types
  • get_project_statuses
  • get_asset
  • get_assets
  • create_project_url
  • create_issue_url
  • get_mttr_over_time
  • get_overall_risk_score_history
  • get_today_date
  • get_tickets
  • get_ticket
  • get_requirements
  • get_requirement
  • get_project_requirements
  • get_applications
  • get_application
  • get_scan_histories

Only use plugins from developers you trust. Anthropic does not control which tools developers make available and cannot verify that they will work as intended or that they won’t change.

View all plugins

Google Drive

Search, read, and upload files instantly

By Google

Add Google Drive in Claude (opens in new tab)

Gmail

Draft replies, summarize threads, & search your inbox

By Google

Add Gmail in Claude (opens in new tab)

Google Calendar

Manage your schedule and coordinate meetings effortlessly

By Google

Add Google Calendar in Claude (opens in new tab)

Microsoft 365

Access SharePoint, OneDrive, Outlook, and Teams directly in Claude

By Anthropic

Add Microsoft 365 in Claude (opens in new tab)

Canva

Auto-connect

Search, create, autofill, and export Canva designs

By Canva

Add Canva in Claude (opens in new tab)

Slack

Auto-connect

Send messages, create canvases, and fetch Slack data

By Slack

Add Slack in Claude (opens in new tab)