Copilot Money

Your money, organized.

Add to Claude
(opens in new tab)

Copilot Money is a personal finance app for tracking spending, budgets, investments, and net worth in one place. We believe people should be able to see their own financial data wherever they choose, and this connector makes that seamless.

Once connected, you can ask questions and get answers pulled from your own Copilot Money data: how much you spent on dining last month, which subscriptions renewed this week, how you're tracking against your budget, or how your net worth is trending.

The connector is currently read-only. It can view your Copilot Money data but cannot change transactions, categories, or budgets.

Sign-in uses OAuth, the same secure login standard used by our data aggregators, so your Copilot credentials are never shared with the AI tool. Before connecting, we recommend reviewing the AI tool's privacy policy to understand how your data may be used.

The connector is included with your Copilot Money subscription at no extra cost.

Tools

  • get-account-balance-history
  • get-account-performance
  • get-accounts
  • get-categories
  • get-categories-aggregated-key-metrics
  • get-categories-monthly-spent
  • get-category-key-metrics
  • get-category-monthly-spent
  • get-goals
  • get-investment-aggregated-holdings
  • get-investment-allocation
  • get-investment-balance-history
  • get-investment-benchmark-performance
  • get-investment-benchmarks
  • get-investment-holding-price-history
  • get-investment-holdings
  • get-investment-performance
  • get-investment-top-movers
  • get-monthly-income
  • get-networth-history
  • get-recurring-aggregated-key-metrics
  • get-recurring-key-metrics
  • get-recurring-payments
  • get-recurrings

Only use plugins from developers you trust. Anthropic does not control which tools developers make available and cannot verify that they will work as intended or that they won’t change.

View all plugins

Notion

Auto-connect

Connect your Notion workspace to search, update, and power workflows across tools

By Notion

Add Notion in Claude (opens in new tab)

Wispr Flow

Auto-connect

Your meetings, notes, and tasks from Wispr Flow — now native context for Claude.

By Wispr Flow

Add Wispr Flow in Claude (opens in new tab)

Google Cloud BigQuery

BigQuery: Advanced analytical insights for agents

By Google

Add Google Cloud BigQuery in Claude (opens in new tab)

Atlassian

Auto-connect

Search, read and update Jira, Confluence, Bitbucket, Loom and other Atlassian apps with your existing Atlassian permissions.

By Atlassian

Add Atlassian in Claude (opens in new tab)

Supabase

Auto-connect

Manage databases, authentication, and storage

By Supabase

Add Supabase in Claude (opens in new tab)

HubSpot

Auto-connect

CRM context for every answer, insight, and action

By HubSpot

Add HubSpot in Claude (opens in new tab)