Cora

Query all your customer data. Prep for every meeting. Run agents that do the work.

Add to Claude
(opens in new tab)

Connect Cora and bring your entire customer operation into Claude. Cora's Account Brain holds persistent memory across your CRM, support tickets, product usage, calls, and Slack, so every query is grounded in the whole customer relationship rather than one system's view of it.

Ask which accounts are at risk this quarter and what to do about them. Generate QBR summaries, prep docs, account briefs, and dashboards from live data. Update your CRM, send email and Slack, and assign tasks.

Then automate it. Build and schedule Cora agents that watch for signals and run the work themselves.

Tools

  • activate_skill
  • call_tool
  • list_custom_skills
  • load_custom_skill
  • search_tools
  • whoami

Only use plugins from developers you trust. Anthropic does not control which tools developers make available and cannot verify that they will work as intended or that they won’t change.

View all plugins

monday.com

Auto-connect

monday.com project management & CRM for projects, tasks, portfolios, boards, workflows, milestones, dependencies, forms, dashboards, cross-project portfolio status, and critical paths.

By monday.com

Add monday.com in Claude (opens in new tab)

HubSpot

Auto-connect

CRM context for every answer, insight, and action

By HubSpot

Add HubSpot in Claude (opens in new tab)

ClickUp

Auto-connect

Project management & collaboration for teams & agents

By ClickUp

Add ClickUp in Claude (opens in new tab)

Gmail

Draft replies, summarize threads, & search your inbox

By Google

Add Gmail in Claude (opens in new tab)

Microsoft 365

Access SharePoint, OneDrive, Outlook, and Teams directly in Claude

By Anthropic

Add Microsoft 365 in Claude (opens in new tab)

Slack

Auto-connect

Send messages, create canvases, and fetch Slack data

By Slack

Add Slack in Claude (opens in new tab)