Coralogix

Explore and debug your Coralogix observability data

Add to Claude
(opens in new tab)

Bring Coralogix into your AI workflow. Enable Claude to work with your logs, metrics, and traces so you can explore and debug issues through natural language - run queries, inspect incidents and alert details, and ground answers in the data your team already relies on. Spend less time jumping between tools and more time understanding what your telemetry is telling you.

Tools

  • get_alert_event_details_v1
  • read_dataprime_intro_docs_v1
  • get_logs_v1
  • get_traces_v1
  • get_schemas_v1
  • list_incidents_v1
  • get_incident_details_v1
  • metrics__list_v1
  • metrics__metric_details_v1
  • metrics__range_query_v1
  • read_metrics_guidelines_v1
  • read_rum_log_intro_docs_v1
  • read_rum_sdk_docs_v1
  • get_datetime
  • manage_alerts
  • manage_parsing_rules

Only use plugins from developers you trust. Anthropic does not control which tools developers make available and cannot verify that they will work as intended or that they won’t change.

View all plugins

Supabase

Auto-connect

Manage databases, authentication, and storage

By Supabase

Add Supabase in Claude (opens in new tab)

Vercel

Auto-connect

Analyze, debug, and manage projects and deployments

By Vercel

Add Vercel in Claude (opens in new tab)

Datadog

Auto-connect

Debug and resolve issues using Datadog telemetry

By Datadog

Add Datadog in Claude (opens in new tab)

Sentry

Search, query, and debug errors intelligently

By Sentry.io

Add Sentry in Claude (opens in new tab)

Atlassian

Auto-connect

Search, read and update Jira, Confluence, Bitbucket, Loom and other Atlassian apps with your existing Atlassian permissions.

By Atlassian

Add Atlassian in Claude (opens in new tab)

Linear

Auto-connect

Manage issues, projects & team workflows in Linear

By Linear (Linear Orbit, Inc.)

Add Linear in Claude (opens in new tab)