Corporate Legal

Runs M&A diligence at scale with cited tabular review, builds disclosure schedules and closing checklists, drafts board consents and minutes in house format, and tracks entity compliance deadlines across jurisdictions.

Add to Claude
(opens in new tab)

What’s included

  • ai-tool-handoffDetects when Luminance, Kira, or a similar bulk-review tool is in use, hands off the high-volume clause extraction to it, and QAs its output per the trust level in `~/.claude/plugins/config/claude-for…
  • board-minutesDrafts board or committee meeting minutes in your house format. Auto-detects upcoming board and committee meetings from your calendar, asks for the agenda and any slides or pre-read materials, and pro…
  • closing-checklistWhat's blocking close — maintain the closing checklist with status, critical path, and days to close. Self-updating: ingests new items from diligence findings and schedule builds, tracks status, surfa…
  • cold-start-interviewHouse cold-start interview (request list + prior memo), or --new-deal for deal-specific context. Modular: identifies which practice areas apply (M&A, Board & Secretary, Public Company, Entity Manageme…
  • customizeGuided customization of your corporate practice profile — change one thing without re-running the whole cold-start interview. Adjust risk posture, escalation contacts, active modules (M&A / Board / Pu…
  • deal-team-summaryAggregate diligence findings into a deal team briefing at the right altitude for the audience — exec summary for leadership, working summary for the team. Use when user says "brief the deal team", "wh…

  • dataroom-watcherMonitors the VDR for new document uploads and posts closing checklist status on schedule. Flags new uploads that match high-priority categories. Trigger: "what's new in the data room", "VDR updates",…
View all plugins

Atlassian

Auto-connect

Search, read and update Jira, Confluence, Bitbucket, Loom and other Atlassian apps with your existing Atlassian permissions.

Add Atlassian in Claude (opens in new tab)

Linear

Auto-connect

Manage issues, projects & team workflows in Linear

Add Linear in Claude (opens in new tab)

ClickUp

Auto-connect

Project management & collaboration for teams & agents

Add ClickUp in Claude (opens in new tab)

monday.com

Auto-connect

monday.com project management & CRM for projects, tasks, portfolios, boards, workflows, milestones, dependencies, forms, dashboards, cross-project portfolio status, and critical paths.

Add monday.com in Claude (opens in new tab)

Small Business

Pre-built small business workflows to help you run and grow your business. Supports a majority of the tools you already use. You approve every step that touches money or customers. Install and then ask Claude to help you get onboarded.

Add Small Business in Claude (opens in new tab)

Google Drive

Search, read, and upload files instantly

Add Google Drive in Claude (opens in new tab)