CorralData

Connect Claude to CorralData so it can query your data, build dashboards, and manage boards and data apps without leaving the conversation.

Add to Claude
(opens in new tab)

CorralData is a HIPAA-compliant AI analytics platform that unifies 600+ data sources — EMRs, CRMs, ad platforms, POS, and billing systems — into a single source of truth. This connector lets Claude read and write CorralData boards, datasets, and widgets: run and validate SQL, build and update dashboards and data apps, and manage filters and schemas, all through natural language via AskCorral.

Tools

  • execute_sql
  • get_query_context
  • search_tables
  • list_tables
  • list_schemas
  • describe_table
  • describe_tables
  • get_relationships
  • get_column_values
  • lint_sql
  • validate_widget_query
  • list_boards
  • get_board
  • create_board
  • update_board
  • duplicate_board
  • list_widgets
  • get_widget
  • create_widget
  • update_widget
  • bulk_update_widgets
  • list_board_filters
  • get_board_filter
  • create_board_filter

Only use plugins from developers you trust. Anthropic does not control which tools developers make available and cannot verify that they will work as intended or that they won’t change.

View all plugins

Google Cloud BigQuery

BigQuery: Advanced analytical insights for agents

By Google

Add Google Cloud BigQuery in Claude (opens in new tab)

Notion

Auto-connect

Connect your Notion workspace to search, update, and power workflows across tools

By Notion

Add Notion in Claude (opens in new tab)

Supabase

Auto-connect

Manage databases, authentication, and storage

By Supabase

Add Supabase in Claude (opens in new tab)

PubMed

Search biomedical literature from PubMed

By Anthropic

Add PubMed in Claude (opens in new tab)

Airtable

Bring your structured data to Claude

By Airtable

Add Airtable in Claude (opens in new tab)

Cloudflare

Build websites and applications, and manage your Cloudflare account

By Cloudflare

Add Cloudflare in Claude (opens in new tab)