Cortellis
Anthropic verifiedCortellis Regulatory Intelligence MCP server by Clarivate for global drug regulatory data and intelligence
- Plugin sourceView source
Other plugins
Frontend Design
Anthropic verifiedFrontend design skill for UI/UX implementation
Superpowers
Anthropic verifiedCore skills library for Claude Code: TDD, debugging, collaboration patterns, and proven techniques
Code Review
Anthropic verifiedAutomated code review for pull requests using multiple specialized agents with confidence-based scoring
Context7
Anthropic verifiedUpstash Context7 MCP server for up-to-date documentation lookup. Connects to Context7's hosted remote MCP server (https://mcp.context7.com/mcp) — no local Node.js or npx required — to pull version-specific documentation and code examples directly from source repositories into your LLM context. Authenticate with Context7 when prompted.
Code Simplifier
Anthropic verifiedAgent that simplifies and refines code for clarity, consistency, and maintainability while preserving functionality
Playwright
Anthropic verifiedBrowser automation and end-to-end testing MCP server by Microsoft. Enables Claude to interact with web pages, take screenshots, fill forms, click elements, and perform automated browser testing workflows.