Cortex AppSec (Palo Alto Networks)

Shift security left in Claude Code with real-time SAST guardrails and supply chain package risk enrichment powered by Cortex AppSec.

Add to Claude
(opens in new tab)

What’s included

  • Cortex AppsecSends data to another service

  • PostToolUseRuns after a tool call
  • PreToolUseRuns before a tool call
View all plugins

Superpowers

Core skills library for Claude Code: TDD, debugging, collaboration patterns, and proven techniques

Add Superpowers in Claude (opens in new tab)

Supabase

Auto-connect

Manage databases, authentication, and storage

Add Supabase in Claude (opens in new tab)

Cloudflare

Build websites and applications, and manage your Cloudflare account

Add Cloudflare in Claude (opens in new tab)

Playwright

Browser automation and end-to-end testing MCP server by Microsoft. Enables Claude to interact with web pages, take screenshots, fill forms, click elements, and perform automated browser testing workflows.

Add Playwright in Claude (opens in new tab)

Atlassian

Auto-connect

Search, read and update Jira, Confluence, Bitbucket, Loom and other Atlassian apps with your existing Atlassian permissions.

Add Atlassian in Claude (opens in new tab)

Figma

Auto-connect

Generate diagrams and better code from Figma context

Add Figma in Claude (opens in new tab)