CoSens

CoSens Memory and RSI: recall and save durable context, upload documents, and reuse Recipes learned from completed work.

Add to Claude
(opens in new tab)

What’s included

  • CosensConnects to rsi.cosens.ai

  • documentUpload authorized long files and documents to cosens with document_upload so they become searchable memory.
  • recallRetrieve durable project, user, and decision context from cosens before substantial work.
  • rememberSave short, confirmed-durable preferences, decisions, conventions, and summaries to cosens with memory_write.
  • workflowUse the CoSens RSI tools to reuse Recipes before a task and learn reusable methods.

  • PreCompactRuns before a conversation is compacted
  • PreToolUseRuns before a tool call
  • SessionStartRuns when a session starts
  • StopRuns when Claude finishes responding
  • UserPromptSubmitRuns when a prompt is submitted
View all plugins

Notion

Auto-connect

Connect your Notion workspace to search, update, and power workflows across tools

Add Notion in Claude (opens in new tab)

Zoom for Claude

Auto-connect

Search, recap, and act on your Zoom meetings

Add Zoom for Claude in Claude (opens in new tab)

Google Drive

Search, read, and upload files instantly

Add Google Drive in Claude (opens in new tab)

Microsoft 365

Access SharePoint, OneDrive, Outlook, and Teams directly in Claude

Add Microsoft 365 in Claude (opens in new tab)

Slack

Auto-connect

Send messages, create canvases, and fetch Slack data

Add Slack in Claude (opens in new tab)

Atlassian

Auto-connect

Search, read and update Jira, Confluence, Bitbucket, Loom and other Atlassian apps with your existing Atlassian permissions.

Add Atlassian in Claude (opens in new tab)