Cotality

Access Cotality’s property and location intelligence

Add to Claude
(opens in new tab)

Cotality's MCP server gives access to property data and analytics across real estate, mortgage, Insurance, lending, appraisal, and so many more workflows. Available intelligence continues to expand.

There is a lot you can accomplish with Cotality’s MCP server. Look up ownership and property characteristics for specific addresses, pull climate risk scores for a portfolio, check home price trends and forecasts for a given market — all here in Claude.

Contact support or Sales team for access.

Tools

  • at-get_property_analytics
  • at-get_property_climate_risk
  • at-get_property_roof_age
  • clip-find_property_by_address
  • clip-find_property_by_clip
  • hazard-get_building_data
  • hazard-get_crime_risk
  • hazard-get_earthquake_risk
  • hazard-get_fire_risk
  • hazard-get_flood_risk
  • hazard-get_geocode
  • hazard-get_hail_risk
  • hazard-get_lightning_risk
  • hazard-get_wind_risk
  • pd-get_property_characteristics
  • pr-get_home_price_index
  • pr-get_home_price_index_forecast
  • pr-get_listing_trends
  • pr-get_market_trends
  • pr-get_rental_trends
  • pv-get_property_value

Only use plugins from developers you trust. Anthropic does not control which tools developers make available and cannot verify that they will work as intended or that they won’t change.

View all plugins

AppFolio Realm-X

Operate your portfolio directly from Claude

By AppFolio, Inc.

Add AppFolio Realm-X in Claude (opens in new tab)

Yardi Virtuoso

Real-time Yardi data & insights

By Yardi

Add Yardi Virtuoso in Claude (opens in new tab)

Yardi Matrix

Real estate market intelligence from Yardi Matrix

By Yardi Systems Inc

Add Yardi Matrix in Claude (opens in new tab)

Yardi Deal Manager

Surface commercial leasing pipeline insights from Yardi Deal Manager

By Yardi

Add Yardi Deal Manager in Claude (opens in new tab)

Google Drive

Search, read, and upload files instantly

By Google

Add Google Drive in Claude (opens in new tab)

Gmail

Draft replies, summarize threads, & search your inbox

By Google

Add Gmail in Claude (opens in new tab)