Coteach

Create classroom-ready K-12 math diagrams in Claude

Add to Claude
(opens in new tab)

Coteach helps K-12 math educators create classroom-ready diagrams directly in Claude. Describe the visual you need in plain language, and Coteach generates up to four separate math diagrams. It is useful for lesson planning, worksheets, practice problems, and visual scaffolds such as number lines, tape diagrams, arrays, area models, coordinate planes, and fraction models.

Tools

  • CreateDiagrams

Only use plugins from developers you trust. Anthropic does not control which tools developers make available and cannot verify that they will work as intended or that they won’t change.

View all plugins

Canva

Auto-connect

Search, create, autofill, and export Canva designs

By Canva

Add Canva in Claude (opens in new tab)

Figma

Auto-connect

Generate diagrams and better code from Figma context

By Figma

Add Figma in Claude (opens in new tab)

vidIQ

Research and create for YouTube, Instagram & TikTok

By vidIQ

Add vidIQ in Claude (opens in new tab)

Adobe

Design, combine, and edit with Adobe pro tools

By Adobe Inc.

Add Adobe in Claude (opens in new tab)

Miro

Access and create new content on Miro boards

By Miro

Add Miro in Claude (opens in new tab)

HyperFrames by HeyGen

Edit videos, build motion effects, hooks and captions with Claude.

By HeyGen Technologies

Add HyperFrames by HeyGen in Claude (opens in new tab)