Cottages

Discover UK holiday cottages

Add to Claude
(opens in new tab)

Find cottages in the UK!

Tell us what you're looking for in your own words and let us show you what's available from over 18,000 quality-checked cottages across the UK. Need more information or want to check other options? Ask away! With clear pricing, verified reviews. We'll help find the right cottage for you across coast and countryside, from romantic hideaways to big family stays.

Discover real availability, compare favourites, and book with confidence, all in one easy place.

Tools

  • search-cottages
  • send_feedback

Only use plugins from developers you trust. Anthropic does not control which tools developers make available and cannot verify that they will work as intended or that they won’t change.

View all plugins

Booking.com

Find hotels, homes and more

By Booking BV

Add Booking.com in Claude (opens in new tab)

Expedia

Plan travel: search flights and hotels with real-time prices and maps

By Expedia Group

Add Expedia in Claude (opens in new tab)

Kiwi.com

Search flights in Claude

By Kiwi.com

Add Kiwi.com in Claude (opens in new tab)

AccuWeather®

Hyper-local forecasts & alerts

By AccuWeather Inc.

Add AccuWeather® in Claude (opens in new tab)

lastminute.com

Search, compare and book flights, dynamic packages (flight + hotel) and hotels across global airlines and hotel suppliers.

By lastminute.com

Add lastminute.com in Claude (opens in new tab)

SlickTrip

Search flights, hotels and seats, then get alerted the moment a price drops.

By SlickTrip

Add SlickTrip in Claude (opens in new tab)