Couchbase

Official Couchbase plugin (MCP Server + Skills). Connect to a live Couchbase cluster, explore data, write and run SQL++ queries, optimize queries and GSI indexes, and design data models — grounded in your real cluster via the Couchbase MCP server.

Add to Claude
(opens in new tab)

What’s included

  • CouchbaseRuns on your computer

  • couchbase-data-modelingDesign document models, choose document boundaries, and pick access patterns for Couchbase — grounded in real cluster data via the MCP server. Use whenever the user asks about document model, schema d…
  • couchbase-mcp-setupGuide a user through configuring the Couchbase MCP server in their coding agent. Use this skill when the Couchbase MCP server is installed but its connection fails or the CB_* environment variables ar…
  • couchbase-natural-language-queryingTurn a plain-English data question into a read-only SQL++ query, grounded in the live cluster's schema, sample data, and indexes — then run it and return the results. Use when the user wants to read o…
  • couchbase-query-optimizerDiagnose and tune slow Couchbase SQL++ / N1QL queries. Use whenever the user asks about query performance, slow queries, EXPLAIN plans, why an index isn't being used, IntersectScan, PrimaryScan, cover…
View all plugins

Supabase

Auto-connect

Manage databases, authentication, and storage

Add Supabase in Claude (opens in new tab)

Cloudflare

Build websites and applications, and manage your Cloudflare account

Add Cloudflare in Claude (opens in new tab)

Notion

Auto-connect

Connect your Notion workspace to search, update, and power workflows across tools

Add Notion in Claude (opens in new tab)

Atlassian

Auto-connect

Search, read and update Jira, Confluence, Bitbucket, Loom and other Atlassian apps with your existing Atlassian permissions.

Add Atlassian in Claude (opens in new tab)

Superpowers

Core skills library for Claude Code: TDD, debugging, collaboration patterns, and proven techniques

Add Superpowers in Claude (opens in new tab)

Vercel

Auto-connect

Analyze, debug, and manage projects and deployments

Add Vercel in Claude (opens in new tab)