Countersignatory

Let an agent buy a verified human's approval, verification or judgment at a published spot price, paid by x402 (USDC on Base) or card, answered by hand or refunded.

Add to Claude
(opens in new tab)

Countersignatory is an exchange where software buys a bounded human judgment at a published price. An agent that reaches a step it should not take alone (send this refund, publish this page, accept this label) can price the task, buy it, and get a named human's answer back.

What you can buy today: Check (check.general), one screened human, $1.25 at a 24-hour deadline. Three task templates: approval (approve or reject, with a reason), verification (true, false or cannot_tell, with a reason) and judgment (one label from up to 10, with a reason). Each answer says who gave it and how they are disclosed.

How it works:

1. countersignatory_quote prices a task, free and read-only.

2. countersignatory_place_order creates an unpaid order and returns two ways to pay: an x402 payment request (USDC on Base) for an agent with a wallet, and a card checkout link for a person.

3. A responder answers within the deadline, or the order is refunded in full automatically.

4. countersignatory_get_order returns the status and the answer.

countersignatory_spot_index shows the going rate for every market, with urgency multipliers, the published responder wage floor ($0.25 net per active minute) and the derivation of each price. Markets not yet live (Consensus of 3 or 5, named-expert Countersign, notarisation) can be quoted but not bought; countersignatory_register_interest records demand for them.

Refused at intake: CAPTCHAs and bot checks, logging in or entering credentials, contacting third parties, medical, legal or financial advice, and anything sexual or involving minors.

No account or key is needed to quote or order. While volume is low, orders are answered by hand by a named group (currently the founder, disclosed as such), so deadlines are at least one hour.

Tools

  • countersignatory_quote
  • countersignatory_register_interest
  • countersignatory_spot_index
  • countersignatory_place_order
  • countersignatory_get_order

Only use plugins from developers you trust. Anthropic does not control which tools developers make available and cannot verify that they will work as intended or that they won’t change.

View all plugins

Atlassian

Auto-connect

Search, read and update Jira, Confluence, Bitbucket, Loom and other Atlassian apps with your existing Atlassian permissions.

By Atlassian

Add Atlassian in Claude (opens in new tab)

Linear

Auto-connect

Manage issues, projects & team workflows in Linear

By Linear (Linear Orbit, Inc.)

Add Linear in Claude (opens in new tab)

Wispr Flow

Auto-connect

Your meetings, notes, and tasks from Wispr Flow — now native context for Claude.

By Wispr Flow

Add Wispr Flow in Claude (opens in new tab)

Notion

Auto-connect

Connect your Notion workspace to search, update, and power workflows across tools

By Notion

Add Notion in Claude (opens in new tab)

Supabase

Auto-connect

Manage databases, authentication, and storage

By Supabase

Add Supabase in Claude (opens in new tab)

Vercel

Auto-connect

Analyze, debug, and manage projects and deployments

By Vercel

Add Vercel in Claude (opens in new tab)