Coupler.io

Access business data from hundreds of sources

Add to Claude
(opens in new tab)

Analyze multi-channel marketing, financial, sales, e-commerce, and other business data within Claude by connecting to your Coupler.io data flows — query marketing, sales, and finance metrics from hundreds of sources. Fetch and transform raw data from platforms like Google Ads, Facebook, HubSpot, and Salesforce into actionable intelligence for smarter, faster decision-making with accurate, up-to-date business information.

Tools

  • get-data
  • get-schema
  • list-dataflows
  • get-dataflow

Only use plugins from developers you trust. Anthropic does not control which tools developers make available and cannot verify that they will work as intended or that they won’t change.

View all plugins

Supabase

Auto-connect

Manage databases, authentication, and storage

By Supabase

Add Supabase in Claude (opens in new tab)

Vercel

Auto-connect

Analyze, debug, and manage projects and deployments

By Vercel

Add Vercel in Claude (opens in new tab)

Zapier

Automate workflows across 10k+ apps. Run one-off actions or build automations with triggers and actions for Facebook Lead Ads, Typeform, LinkedIn, Instagram, YouTube, Google Ads, Telegram, webhooks.

By Zapier

Add Zapier in Claude (opens in new tab)

Netlify

Create, deploy, manage, and secure websites on Netlify.

By Netlify

Add Netlify in Claude (opens in new tab)

Lovable

Auto-connect

Build, iterate, inspect, and deploy Lovable apps

By Lovable

Add Lovable in Claude (opens in new tab)

Hostinger Connector

Manage your Hostinger services via Claude — deploy websites, launch eCommerce stores, configure domains and DNS, control VPS servers, run email marketing campaigns, and manage your subscriptions.

By Hostinger

Add Hostinger Connector in Claude (opens in new tab)