Coupler.io

Connect data from hundreds of data sources and apps to analyze it with Claude.

Add to Claude
(opens in new tab)

Key features:

* Access data via natural language: Analyze data without SQL or coding skills. Connect to hundreds of data flows and dashboards, and get answers just by asking like you'd ask your colleague.

* Always stay up to date: Coupler.io keeps your data fresh based on the schedule you create, so Claude delivers on-demand reports and insights whenever you need them.

* Blend data across sources: Combine data from multiple sources and interact with it directly in your AI chat.

* Analyze big data with AI: Coupler.io MCP enables Claude to handle large datasets without limits, so you get complete insights without context window restrictions.

* Turn your data into dialogue: analyze, explore, and automate insights directly in Claude.

Tools

  • get-data
  • get-schema
  • list-dataflows
  • get-dataflow

Only use plugins from developers you trust. Anthropic does not control which tools developers make available and cannot verify that they will work as intended or that they won’t change.

View all plugins

Google Drive

Search, read, and upload files instantly

By Google

Add Google Drive in Claude (opens in new tab)

Gmail

Draft replies, summarize threads, & search your inbox

By Google

Add Gmail in Claude (opens in new tab)

Google Calendar

Manage your schedule and coordinate meetings effortlessly

By Google

Add Google Calendar in Claude (opens in new tab)

Microsoft 365

Access SharePoint, OneDrive, Outlook, and Teams directly in Claude

By Anthropic

Add Microsoft 365 in Claude (opens in new tab)

Canva

Auto-connect

Search, create, autofill, and export Canva designs

By Canva

Add Canva in Claude (opens in new tab)

Slack

Auto-connect

Send messages, create canvases, and fetch Slack data

By Slack

Add Slack in Claude (opens in new tab)