Coursera

Transform your prompts into active skill-building

Add to Claude
(opens in new tab)

Bring your organization's trusted Coursera catalog into the flow of your Claude conversations. The Coursera connector enables seamless integration between Claude and your learning content, allowing you to instantly discover courses, short videos, hands-on projects, learning paths, and certificates. Going beyond simple search, the connector makes active learning a native part of your day by dynamically generating real-world practice scenarios, like professional role plays, grounded in verified learning material. Bridge theory to practice in a safe environment and receive structured feedback to accelerate skill mastery, all without leaving the chat.

Tools

  • coursera_roleplay_practice
  • search_courses
  • search_videos
  • search_hands_on_learning
  • get_course_material
  • coursera_learning_canvas

Only use plugins from developers you trust. Anthropic does not control which tools developers make available and cannot verify that they will work as intended or that they won’t change.

View all plugins

Articulate

Build interactive training right from Claude

By Articulate

Add Articulate in Claude (opens in new tab)

Brisk Teaching

Turn your ideas into interactive student activities, standards-aligned materials, and teaching resources

By Brisk Teaching

Add Brisk Teaching in Claude (opens in new tab)

ClickFunnels

Connect Claude to ClickFunnels to view, create, and update your funnels, contacts, courses, and store data.

By ClickFunnels

Add ClickFunnels in Claude (opens in new tab)

O’Reilly

Discover O'Reilly's expert learning content

By O’Reilly Media

Add O’Reilly in Claude (opens in new tab)

DataCamp

DataCamp catalog and team admin for your AI assistant

By DataCamp

Add DataCamp in Claude (opens in new tab)

Udemy Business

Search and explore skill-building resources

By Udemy, Inc.

Add Udemy Business in Claude (opens in new tab)