CourtListener

Legal research across millions of court records

Add to Claude
(opens in new tab)

Connects Claude to CourtListener, the Free Law Project's legal research platform, with access to millions of U.S. court opinions, PACER dockets, judge profiles, oral arguments, and citation data. Search case law across federal and state courts, retrieve full case metadata, extract and verify legal citations against a canonical database, and set up alerts for new opinions or docket updates. Built and operated by Free Law Project, a 501(c)(3) nonprofit dedicated to making the law broadly accessible. Suited for attorneys, legal researchers, journalists, academics, and pro se litigants who need fast, reliable access to primary legal sources.

Tools

  • search
  • get_endpoint_schema
  • call_endpoint
  • get_endpoint_item
  • get_choices
  • get_counts
  • get_more_results
  • extract_citations
  • analyze_citations
  • resume_citation_analysis
  • create_search_alert
  • delete_search_alert
  • subscribe_to_docket_alert
  • unsubscribe_from_docket_alert

Only use plugins from developers you trust. Anthropic does not control which tools developers make available and cannot verify that they will work as intended or that they won’t change.

View all plugins

Vercel

Auto-connect

Analyze, debug, and manage projects and deployments

By Vercel

Add Vercel in Claude (opens in new tab)

Context7

Up-to-date docs for LLMs and AI code editors

By Context7

Add Context7 in Claude (opens in new tab)

Stripe

Payment processing and financial infrastructure tools

By Stripe

Add Stripe in Claude (opens in new tab)

Microsoft Learn

Search trusted Microsoft docs to power your development

By Microsoft

Add Microsoft Learn in Claude (opens in new tab)

Legal Data Hunter

Search 23M+ legal docs in 160+ jurisdictions.

By GoodLegal

Add Legal Data Hunter in Claude (opens in new tab)

Lawstronaut

52+ million verified legal records, sourced directly from official authorities.

By Lawstronaut

Add Lawstronaut in Claude (opens in new tab)