Courtroom5

Civil legal guidance for self-represented litigants

Add to Claude
(opens in new tab)

Courtroom5 provides legal guidance to the 80% of civil litigants who appear in court without an attorney. Three jurisdiction-aware tools cover serious civil matters across all 50 US states: a case intake assessment that identifies viable claims and first steps; a deadline calculator that returns precise procedural deadlines and miss-consequences by state and court level; and next-step guidance for users mid-litigation. Built for self-represented homeowners facing foreclosure, employees fired in retaliation, defendants in debt collection lawsuits, and others priced out of legal representation.

Tools

  • case_intake_assessment
  • deadline_calculator
  • next_step_guidance

Only use plugins from developers you trust. Anthropic does not control which tools developers make available and cannot verify that they will work as intended or that they won’t change.

View all plugins

Wispr Flow

Auto-connect

Your meetings, notes, and tasks from Wispr Flow — now native context for Claude.

By Wispr Flow

Add Wispr Flow in Claude (opens in new tab)

Notion

Auto-connect

Connect your Notion workspace to search, update, and power workflows across tools

By Notion

Add Notion in Claude (opens in new tab)

Atlassian

Auto-connect

Search, read and update Jira, Confluence, Bitbucket, Loom and other Atlassian apps with your existing Atlassian permissions.

By Atlassian

Add Atlassian in Claude (opens in new tab)

HubSpot

Auto-connect

CRM context for every answer, insight, and action

By HubSpot

Add HubSpot in Claude (opens in new tab)

Linear

Auto-connect

Manage issues, projects & team workflows in Linear

By Linear (Linear Orbit, Inc.)

Add Linear in Claude (opens in new tab)

Granola

Auto-connect

The AI notepad for meetings, now in Claude. Ask about your notes, transcripts and meeting context.

By Granola

Add Granola in Claude (opens in new tab)