Cowork Memory

Persistent memory across Cowork sessions. Automatically recalls past decisions, file changes, insights, and errors so you never lose context between sessions. Inspired by claude-mem, rebuilt natively for Cowork.

Add to Claude
(opens in new tab)

What’s included

  • cowork-memPersistent memory across Cowork sessions. Use this skill at the START of every session to recall what happened before, and throughout any session to save important context — decisions, file changes, i…
  • doExecute a task using memory for context — the memory-aware task runner. Use when the user says "do X", "implement Y", "fix Z", "build this", "continue working on", "pick up where we left off", "keep g…
  • knowledge-agentAnswer questions using accumulated project memory as a knowledge base. Use when the user asks "why did we choose X", "what's our approach to Y", "what do we know about Z", "explain how our auth works"…
  • make-planCreate a work plan using memory context from past sessions. Use when the user says "make a plan", "what should we do next", "plan this out", "give me a roadmap", "help me prioritize", "what's the next…
  • mem-searchSearch persistent memory using keyword or semantic (TF-IDF) search. Use when the user asks "do we have any notes on X", "what do we know about Y", "did we decide anything about Z", "search memory for"…
  • smart-exploreExplore a project or codebase using memory as a guide. Use when the user says "explore this project", "understand the codebase", "give me an overview", "catch me up on this project", "what's the state…
  • timeline-reportGenerate a chronological report of what happened across sessions. Use when the user asks "what have we done this week", "give me a history", "summarize what happened", "what changed recently", "show m…

  • PostToolUseRuns after a tool call
View all plugins

Notion

Auto-connect

Connect your Notion workspace to search, update, and power workflows across tools

Add Notion in Claude (opens in new tab)

Atlassian

Auto-connect

Search, read and update Jira, Confluence, Bitbucket, Loom and other Atlassian apps with your existing Atlassian permissions.

Add Atlassian in Claude (opens in new tab)

Superpowers

Core skills library for Claude Code: TDD, debugging, collaboration patterns, and proven techniques

Add Superpowers in Claude (opens in new tab)

Supabase

Auto-connect

Manage databases, authentication, and storage

Add Supabase in Claude (opens in new tab)

Vercel

Auto-connect

Analyze, debug, and manage projects and deployments

Add Vercel in Claude (opens in new tab)

Linear

Auto-connect

Manage issues, projects & team workflows in Linear

Add Linear in Claude (opens in new tab)