Plugin Management

Create, customize, and manage plugins tailored to your organization's tools and workflows. Configure MCP servers, adjust plugin behavior, and adapt templates to match how your team works.

Add to Claude
(opens in new tab)

Create, customize, and manage plugins tailored to your organization's tools and workflows. Configure MCP servers, adjust plugin behavior, and adapt templates to match how your team works.

What’s included

  • cowork-plugin-customizerCustomize a Claude Code plugin for a specific organization's tools and workflows. Use when: customize plugin, set up plugin, configure plugin, tailor plugin, adjust plugin settings, customize plugin c…
  • create-cowork-pluginGuide users through creating a new plugin from scratch in a cowork session. Use when users want to create a plugin, build a plugin, make a new plugin, develop a plugin, scaffold a plugin, start a plug…
View all plugins

Small Business

Pre-built small business workflows to help you run and grow your business. Supports a majority of the tools you already use. You approve every step that touches money or customers. Install and then ask Claude to help you get onboarded.

Add Small Business in Claude (opens in new tab)

Desktop Commander

MCP server for terminal commands, process management, and file operations across text, code, PDF, DOCX, Excel, images, and structured data.

Add Desktop Commander in Claude (opens in new tab)

Operations

Optimize business operations — vendor management, process documentation, change management, capacity planning, and compliance tracking. Keep your organization running efficiently.

Add Operations in Claude (opens in new tab)

Hookify

Easily create hooks to prevent unwanted behaviors by analyzing conversation patterns

Add Hookify in Claude (opens in new tab)

Enterprise Search

Search across all of your company's tools in one place. Find anything across email, chat, documents, and wikis without switching between apps.

Add Enterprise Search in Claude (opens in new tab)

Claude for Manufacturing

The manufacturing plugin. Skills for the work a plant actually runs on: joining the exports and systems into one dataset, quoting make-to-order jobs from drawings, writing nonconformances and 8Ds, diagnosing breakdowns, and reporting the morning numbers. Works with Microsoft 365, Oracle NetSuite, Infor M3 and Autodesk Fusion once connected, connects anything else through custom-connector, and runs on scheduled file exports when a system has no connector at all. Install and then ask Claude to

Add Claude for Manufacturing in Claude (opens in new tab)