Cowork Session Fixer

Fixes the 'RPC error: process with name already running' bug in Claude Cowork by detecting and clearing orphaned session processes. Works on Windows and macOS.

Add to Claude
(opens in new tab)

What’s included

fix-stuck-sessionFixes the "RPC error: process with name already running" bug in Claude Cowork. Use this skill when the user reports: "process already running", "RPC error", "session won't load", "task didn't load pro…Skill
View all plugins

Supabase

Auto-connect

Manage databases, authentication, and storage

Add Supabase in Claude (opens in new tab)

Vercel

Auto-connect

Analyze, debug, and manage projects and deployments

Add Vercel in Claude (opens in new tab)

Datadog

Auto-connect

Debug and resolve issues using Datadog telemetry

Add Datadog in Claude (opens in new tab)

Sentry

Search, query, and debug errors intelligently

Add Sentry in Claude (opens in new tab)

Atlassian

Auto-connect

Search, read and update Jira, Confluence, Bitbucket, Loom and other Atlassian apps with your existing Atlassian permissions.

Add Atlassian in Claude (opens in new tab)

Superpowers

Core skills library for Claude Code: TDD, debugging, collaboration patterns, and proven techniques

Add Superpowers in Claude (opens in new tab)