Craft

Notes & second brain

Add to Claude
(opens in new tab)

Create beautifully structured documents, manage tasks, and build a personal knowledge base - all directly from Claude. Give Claude a persistent workspace to save research, draft content, track to-dos, and organize everything into folders, so your best thinking lives beyond the conversation.

Tools

  • blocks_get
  • blocks_add
  • markdown_add
  • blocks_update
  • blocks_delete
  • blocks_move
  • blocks_revert
  • collections_list
  • collectionSchema_create
  • collectionSchema_get
  • collectionSchema_update
  • collectionItems_get
  • collectionItems_add
  • collectionItems_update
  • collectionItems_delete
  • tasks_get
  • tasks_add
  • tasks_update
  • tasks_delete
  • documents_list
  • documents_create
  • documents_move
  • documents_delete
  • folders_list

Only use plugins from developers you trust. Anthropic does not control which tools developers make available and cannot verify that they will work as intended or that they won’t change.

View all plugins

Notion

Auto-connect

Connect your Notion workspace to search, update, and power workflows across tools

By Notion

Add Notion in Claude (opens in new tab)

Atlassian

Auto-connect

Search, read and update Jira, Confluence, Bitbucket, Loom and other Atlassian apps with your existing Atlassian permissions.

By Atlassian

Add Atlassian in Claude (opens in new tab)

Linear

Auto-connect

Manage issues, projects & team workflows in Linear

By Linear (Linear Orbit, Inc.)

Add Linear in Claude (opens in new tab)

ClickUp

Auto-connect

Project management & collaboration for teams & agents

By ClickUp

Add ClickUp in Claude (opens in new tab)

Zoom for Claude

Auto-connect

Search, recap, and act on your Zoom meetings

By Zoom

Add Zoom for Claude in Claude (opens in new tab)

monday.com

Auto-connect

monday.com project management & CRM for projects, tasks, portfolios, boards, workflows, milestones, dependencies, forms, dashboards, cross-project portfolio status, and critical paths.

By monday.com

Add monday.com in Claude (opens in new tab)