Craft.io

Manage your end-to-end product lifecycle - backlog, PRDs, customer feedback, roadmaps, and strategic OKRs - with Claude connected directly to your Craft.io data.

Add to Claude
(opens in new tab)

Craft.io is a product management platform that gives Claude persistent, structured context about your product - work items, customer feedback, and strategic OKRs - so it can reason about your product from high-level strategy down to granular execution, across every conversation.

With the Craft.io MCP server, Claude works with full awareness of your product context: it can query and manage backlog items, draft PRDs grounded in real customer evidence, and prioritize work across workspaces and portfolios - all without leaving your AI workflow.

Capabilities include:

Backlog management: Create, update, and prioritize work items across all your workspaces, including statuses, priorities, sprints, labels, and custom fields.

Specs: Draft PRDs and break them into user stories with full awareness of your feedback, OKRs, and existing work items.

Feedback triage: Submit, update and analyze customer feedback to surface feature requests, cluster themes, and connect insights directly to work items.

Strategy: Align tactical work with high-level strategy by managing portfolios, initiatives, objectives, and key results.

Execution planning: Build data-driven roadmaps, plan sprints against team capacity, and map dependencies between items.

Tools

  • add_feedback_comment
  • add_item_comment
  • bulk_create_items
  • bulk_manage_feedback_connections
  • bulk_update_feedback_items
  • bulk_update_items
  • create_feedback
  • create_item
  • delete_item
  • get_feedback_item
  • get_item
  • get_portal_categories
  • get_portal_companies
  • get_portal_custom_fields
  • get_portal_forms
  • get_portal_importances
  • get_portfolio_fields
  • get_portfolio_item
  • get_portfolio_terminology
  • get_workspace_custom_fields
  • get_workspace_terminology
  • list_feedback_items
  • list_feedback_portals
  • list_items

Only use plugins from developers you trust. Anthropic does not control which tools developers make available and cannot verify that they will work as intended or that they won’t change.

View all plugins

Atlassian

Auto-connect

Search, read and update Jira, Confluence, Bitbucket, Loom and other Atlassian apps with your existing Atlassian permissions.

Add Atlassian in Claude (opens in new tab)

HubSpot

Auto-connect

CRM context for every answer, insight, and action

Add HubSpot in Claude (opens in new tab)

Linear

Auto-connect

Manage issues, projects & team workflows in Linear

Add Linear in Claude (opens in new tab)

Asana

Auto-connect

Connect to Asana to coordinate tasks, projects, and goals

Add Asana in Claude (opens in new tab)

ClickUp

Auto-connect

Project management & collaboration for teams & agents

Add ClickUp in Claude (opens in new tab)

monday.com

Auto-connect

monday.com project management & CRM for projects, tasks, portfolios, boards, workflows, milestones, dependencies, forms, dashboards, cross-project portfolio status, and critical paths.

Add monday.com in Claude (opens in new tab)