Create Listing for Etsy

Create an Etsy listing from a photo and a few facts: title, 13 tags, description and category, saved as a draft for you to check. Add sizes, colours and personalization, copy your own listing, or write text for a Printify product.

Add to Claude
(opens in new tab)

What’s included

  • MakeboxConnects to mcp.makebox.ai

  • add-options-and-sizesSet up options such as size, colour or style on an Etsy listing, with a price and stock for each combination. Use when a seller wants variations, sizes, colours or different prices in one listing.
  • add-personalizationSet up personalization fields on an Etsy listing: a name to engrave, a choice list or a photo upload, with clear instructions and an optional extra price. Use when a seller sells custom or personalize…
  • copy-a-listingMake a new Etsy listing from one the seller already has, for a similar product, reusing its facts, photos, options and personalization with new text. Use when a seller wants to duplicate, clone or cop…
  • digital-listingCreate an Etsy listing for a digital download such as a printable, template, pattern, SVG or planner, with clear file details and no shipping. Use when the buyer receives files instead of a parcel, or…
  • listing-from-photoCreate a complete Etsy listing from a product photo or a few facts, with title, 13 tags, description and category, then save it as a draft after approval. Use when a seller wants to list a new physica…
  • missing-facts-checkCheck which facts an Etsy listing still needs before it can be saved as a draft, and ask only for those. Use when a seller asks what is missing, what Etsy requires, why a draft could not be created, o…
  • printify-listingWrite an Etsy title, 13 tags and description for a Printify product and put them back on the product in Printify. Use when a seller works with Printify or print on demand and wants better listing text…
View all plugins

Adobe

Design, combine, and edit with Adobe pro tools

Add Adobe in Claude (opens in new tab)

Small Business

Pre-built small business workflows to help you run and grow your business. Supports a majority of the tools you already use. You approve every step that touches money or customers. Install and then ask Claude to help you get onboarded.

Add Small Business in Claude (opens in new tab)

Miro

Access and create new content on Miro boards

Add Miro in Claude (opens in new tab)

Google Drive

Search, read, and upload files instantly

Add Google Drive in Claude (opens in new tab)

Microsoft 365

Access SharePoint, OneDrive, Outlook, and Teams directly in Claude

Add Microsoft 365 in Claude (opens in new tab)

Canva

Auto-connect

Search, create, autofill, and export Canva designs

Add Canva in Claude (opens in new tab)