CREparser Deal Review

Review rent rolls, T12s, offering memoranda, loans and leases for screening and due diligence, with every figure cited to its source page or cells. Includes lease abstraction, so CREparser Lease Abstraction is not needed alongside it.

Add to Claude
(opens in new tab)

What’s included

  • Creparser DealsConnects to mcp.creparser.com

  • deal-reviewReview commercial real estate deal documents with CREparser Deal Review (cre_* tools): abstract leases and loan agreements, review rent rolls and tie them out against leases, check T12 operating state…
View all plugins

Google Drive

Search, read, and upload files instantly

Add Google Drive in Claude (opens in new tab)

Microsoft 365

Access SharePoint, OneDrive, Outlook, and Teams directly in Claude

Add Microsoft 365 in Claude (opens in new tab)

Slack

Auto-connect

Send messages, create canvases, and fetch Slack data

Add Slack in Claude (opens in new tab)

Notion

Auto-connect

Connect your Notion workspace to search, update, and power workflows across tools

Add Notion in Claude (opens in new tab)

Atlassian

Auto-connect

Search, read and update Jira, Confluence, Bitbucket, Loom and other Atlassian apps with your existing Atlassian permissions.

Add Atlassian in Claude (opens in new tab)

Linear

Auto-connect

Manage issues, projects & team workflows in Linear

Add Linear in Claude (opens in new tab)