CREparser Deal Review

Cited reviews of rent rolls, T12s, OMs, loans and leases

Add to Claude
(opens in new tab)

CREparser Deal Review reads the documents behind a commercial real estate deal: rent rolls and T12 operating statements (PDF, Excel or CSV), offering memoranda, loan agreements and leases. Every figure links to the highlighted passage or spreadsheet cells it came from. Tie each rent roll unit out against its lease, check a T12's totals and NOI month by month, test an offering memorandum's claims against the property's own documents, and abstract a loan's terms, reserves and deadlines. Approve or flag each item, then export a PDF report, a spreadsheet or the highlighted source.

It also checks estoppel certificates, CAM reconciliations and tenant ledgers against the leases they rely on, abstracts appraisals and tests their valuation arithmetic, compares a letter of intent or term sheet with the signed lease, and runs consent sweeps across a portfolio: which leases need the landlord's consent for an asset sale, merger or change of control.

Tools

  • cre_account
  • cre_combine_pdfs
  • cre_delete
  • cre_open_upload
  • cre_prepare_upload
  • cre_read_document
  • cre_read_pages
  • cre_search_text
  • lease_save_template
  • lease_show_abstract
  • lease_validate_abstract
  • loan_show_abstract
  • loan_validate_abstract
  • om_show
  • om_validate
  • rentroll_show
  • rentroll_validate
  • t12_show
  • t12_validate
  • estoppel_validate
  • estoppel_show
  • cam_validate
  • cam_show
  • billing_validate

Only use plugins from developers you trust. Anthropic does not control which tools developers make available and cannot verify that they will work as intended or that they won’t change.

View all plugins

Wispr Flow

Auto-connect

Your meetings, notes, and tasks from Wispr Flow — now native context for Claude.

Add Wispr Flow in Claude (opens in new tab)

Notion

Auto-connect

Connect your Notion workspace to search, update, and power workflows across tools

Add Notion in Claude (opens in new tab)

Atlassian

Auto-connect

Search, read and update Jira, Confluence, Bitbucket, Loom and other Atlassian apps with your existing Atlassian permissions.

Add Atlassian in Claude (opens in new tab)

HubSpot

Auto-connect

CRM context for every answer, insight, and action

Add HubSpot in Claude (opens in new tab)

Linear

Auto-connect

Manage issues, projects & team workflows in Linear

Add Linear in Claude (opens in new tab)

Granola

Auto-connect

The AI notepad for meetings, now in Claude. Ask about your notes, transcripts and meeting context.

Add Granola in Claude (opens in new tab)