CREparser Lease Abstraction

Abstract commercial real estate leases into key terms, rent schedules, critical dates and risk flags, with every term linked to its highlighted clause in the PDF.

Add to Claude
(opens in new tab)

What’s included

  • Creparser LeasesConnects to mcp.creparser.com

  • lease-abstractionAbstract and review commercial real estate lease PDFs (and amendments) into key terms, rent schedules, critical dates, and risk flags, with every term cited to its highlighted clause, using CREparser…
View all plugins

Google Drive

Search, read, and upload files instantly

Add Google Drive in Claude (opens in new tab)

Microsoft 365

Access SharePoint, OneDrive, Outlook, and Teams directly in Claude

Add Microsoft 365 in Claude (opens in new tab)

Slack

Auto-connect

Send messages, create canvases, and fetch Slack data

Add Slack in Claude (opens in new tab)

Notion

Auto-connect

Connect your Notion workspace to search, update, and power workflows across tools

Add Notion in Claude (opens in new tab)

Atlassian

Auto-connect

Search, read and update Jira, Confluence, Bitbucket, Loom and other Atlassian apps with your existing Atlassian permissions.

Add Atlassian in Claude (opens in new tab)

Linear

Auto-connect

Manage issues, projects & team workflows in Linear

Add Linear in Claude (opens in new tab)