CREparser Lease Abstraction

Lease abstracts with every term linked to its highlighted clause

Add to Claude
(opens in new tab)

Attach a lease and get a lease abstract: parties, premises, rent and escalations, expenses, deposit, renewal, termination, assignment, holdover and more. CREparser finds every quoted clause in the PDF and checks each figure and date before anything is shown.

It also checks a letter of intent or term sheet against the signed lease, flagging every term that deviates and every right or obligation the lease adds that the LOI never mentioned, and runs consent sweeps across a portfolio: which leases need the landlord's consent for an asset sale, merger or change of control, with the clauses that decide it.

Tools

  • lease_combine_pdfs
  • lease_delete
  • lease_open_upload
  • lease_prepare_upload
  • lease_read_pages
  • lease_read_pdf
  • lease_save_template
  • lease_search_text
  • lease_show_abstract
  • lease_validate_abstract
  • loi_validate
  • loi_show
  • consent_validate
  • consent_show
  • lease_account
  • lease_refresh_pdf_access
  • lease_save_review
  • lease_load_review
  • lease_export

Only use plugins from developers you trust. Anthropic does not control which tools developers make available and cannot verify that they will work as intended or that they won’t change.

View all plugins

Wispr Flow

Auto-connect

Your meetings, notes, and tasks from Wispr Flow — now native context for Claude.

Add Wispr Flow in Claude (opens in new tab)

Notion

Auto-connect

Connect your Notion workspace to search, update, and power workflows across tools

Add Notion in Claude (opens in new tab)

Atlassian

Auto-connect

Search, read and update Jira, Confluence, Bitbucket, Loom and other Atlassian apps with your existing Atlassian permissions.

Add Atlassian in Claude (opens in new tab)

HubSpot

Auto-connect

CRM context for every answer, insight, and action

Add HubSpot in Claude (opens in new tab)

Linear

Auto-connect

Manage issues, projects & team workflows in Linear

Add Linear in Claude (opens in new tab)

Granola

Auto-connect

The AI notepad for meetings, now in Claude. Ask about your notes, transcripts and meeting context.

Add Granola in Claude (opens in new tab)