Crossbeam Skills

Ready-made Claude Skills for partnership and go-to-market teams. Brings partner overlap, co-sell context, and ecosystem signals from Crossbeam into revenue workflows — co-sell plays, ecosystem-qualified prospecting, account briefs, pipeline prioritization, and partner outreach.

Add to Claude
(opens in new tab)

What’s included

  • crossbeam-api-guideRoutes any "how do I get Crossbeam data into X" question to the right access method — REST API, Webhooks/Signals, the MCP server, or the in-app AI Chat — and points to the exact docs, scopes, and endp…
  • crossbeam-co-sell-copilotHelp a rep win, unblock, or break into an account by bringing in the right partner — find who can help, work out the specific co-sell play, and draft the outreach that gets it moving. Works on a singl…
  • crossbeam-ecosystem-prospectingTurn your partner ecosystem into a ranked, reasoned prospecting list — find the prospects worth working now, why each one, and the warm way in. Crosses your prospects against partners' customers and o…
  • ecosystem-informed-account-briefProduce a structured account brief enriched with Crossbeam's ecosystem intelligence and signals — partner overlap, ecosystem relationships, and recent partner activity signals. Uses the sources the us…
  • ecosystem-informed-outreach-writerDrafts rep-quality outbound emails and 1, 3, or 7-email sequences for any sales, partnerships, or GTM motion (cold, warm/intent, re-engagement, expansion, event follow-up, referral, partner angle, pos…
  • ecosystem-powered-pipeline-prioritizationScans a configured list of accounts for Crossbeam ecosystem intelligence and signals — partner deal activity, overlap populations, and recent partner movements — then ranks accounts by signal strength…
View all plugins

HubSpot

Auto-connect

CRM context for every answer, insight, and action

Add HubSpot in Claude (opens in new tab)

Small Business

Pre-built small business workflows to help you run and grow your business. Supports a majority of the tools you already use. You approve every step that touches money or customers. Install and then ask Claude to help you get onboarded.

Add Small Business in Claude (opens in new tab)

monday.com

Auto-connect

monday.com project management & CRM for projects, tasks, portfolios, boards, workflows, milestones, dependencies, forms, dashboards, cross-project portfolio status, and critical paths.

Add monday.com in Claude (opens in new tab)

Atlassian

Auto-connect

Search, read and update Jira, Confluence, Bitbucket, Loom and other Atlassian apps with your existing Atlassian permissions.

Add Atlassian in Claude (opens in new tab)

Shopify

Build, manage, and analyze your Shopify store

Add Shopify in Claude (opens in new tab)

Linear

Auto-connect

Manage issues, projects & team workflows in Linear

Add Linear in Claude (opens in new tab)