Crossword Puzzle Maker

Ask Claude for a crossword about a topic, a list of words or a person, and get a sheet to print with the grid, the clues and the answers on the last page. It works for lessons, birthdays and languages you learn.

Add to Claude
(opens in new tab)
  • Developer tierVerified plugins come from developers whose identity Anthropic has verified. Learn more. Verified
  • Made by Pagespool

What’s included

  • Pagespool for genxwordConnects to api.pagespool.com

  • crossword-puzzle-makerUse when someone wants a crossword puzzle to print, from a list of words, a topic, a vocabulary unit or facts about a person, such as a worksheet for a class, practice for a language, a birthday, wedd…
View all plugins

Google Drive

Search, read, and upload files instantly

Add Google Drive in Claude (opens in new tab)

Microsoft 365

Access SharePoint, OneDrive, Outlook, and Teams directly in Claude

Add Microsoft 365 in Claude (opens in new tab)

Slack

Auto-connect

Send messages, create canvases, and fetch Slack data

Add Slack in Claude (opens in new tab)

Notion

Auto-connect

Connect your Notion workspace to search, update, and power workflows across tools

Add Notion in Claude (opens in new tab)

Atlassian

Auto-connect

Search, read and update Jira, Confluence, Bitbucket, Loom and other Atlassian apps with your existing Atlassian permissions.

Add Atlassian in Claude (opens in new tab)

Linear

Auto-connect

Manage issues, projects & team workflows in Linear

Add Linear in Claude (opens in new tab)