CrowdSec

Operational skill for installing, configuring, operating, and debugging CrowdSec (cscli, LAPI/CAPI, hub, bouncers, WA...

An operational skill that turns Claude into a hands-on CrowdSec operator. Install, configure, manage, and debug the CrowdSec Security Engine directly from your terminal — across bare-metal/systemd, Docker, and Kubernetes environments. Covers the full operational lifecycle: installation and upgrades, hub collection management, bouncer deployment (iptables, nftables, nginx, traefik, caddy, haproxy, apache), WAF/AppSec setup, Console enrollment, LAPI/CAPI connectivity, and fail2ban migration.

The skill automatically detects your environment, verifies you're running an up-to-date version from the official repository, and routes your requests to the right operational workflow. It enforces safety confirmations before destructive operations like purging all decisions or mutating firewall state. Covers troubleshooting for parsing failures, missing alerts, and blocking issues with structured diagnostic steps.

How to use: Simply describe what you need in natural language. Try prompts like "Install CrowdSec and set up the nginx bouncer", "Enroll my Kubernetes cluster in the CrowdSec Console", "Enable the WAF/AppSec component for my web app", "Why isn't CrowdSec detecting SSH brute-force attacks?", "Migrate my fail2ban setup to CrowdSec", or "Check CrowdSec health and show me current metrics".

Other plugins

Frontend Design

Frontend design skill for UI/UX implementation

Superpowers

Core skills library for Claude Code: TDD, debugging, collaboration patterns, and proven techniques

Code Review

Automated code review for pull requests using multiple specialized agents with confidence-based scoring

Context7

Upstash Context7 MCP server for up-to-date documentation lookup. Connects to Context7's hosted remote MCP server (https://mcp.context7.com/mcp) — no local Node.js or npx required — to pull version-specific documentation and code examples directly from source repositories into your LLM context. Authenticate with Context7 when prompted.

Code Simplifier

Agent that simplifies and refines code for clarity, consistency, and maintainability while preserving functionality

Playwright

Browser automation and end-to-end testing MCP server by Microsoft. Enables Claude to interact with web pages, take screenshots, fill forms, click elements, and perform automated browser testing workflows.