CrowdStrike Falcon Foundry

CrowdStrike Falcon Foundry development skills for building cybersecurity applications on the Falcon platform. Includes UI development, collections, functions, workflows, API integration, security patterns, and debugging workflows. Swagger 2.0 specs are auto-converted to OpenAPI 3.0 via npx swagger2openapi (requires Node.js; network call to npm registry).

  • Install in
  • Plugin source View source
  • Installs 1,273

Build Falcon Foundry apps from a natural language prompt. Describe what you want, and Claude scaffolds the entire app with the Foundry CLI, imports OpenAPI specs for API integrations, creates Falcon Fusion SOAR workflows in YAML, writes serverless Go or Python functions, builds React or Vue UI pages with the Falcon Shoelace design system, and models collection schemas. Ten specialized skills cover the full app lifecycle from scaffolding through deployment and end-to-end testing.

The plugin enforces platform-specific patterns that are difficult to learn from documentation alone. A CLI guard hook validates commands to prevent common failures like missing --no-prompt flags or manually creating directories that bypass the manifest. A skill router detects Foundry-related intent and loads the right skill before Claude starts working.

How to use: Describe the app you want to build. For example: "Create a Falcon Foundry app with an Okta API integration. Share its listUsers endpoint with Falcon Fusion SOAR. Create a workflow to list users on demand, and a UI extension that displays the results." Claude breaks this into capabilities, scaffolds each one with the Foundry CLI, delegates implementation to the appropriate skill, validates the manifest, and deploys to the Falcon console. Each skill includes reference implementations from CrowdStrike's open-source sample apps.

The plugin also covers cross-cutting concerns: OAuth scope hardening and input validation via security patterns, systematic troubleshooting for deploy and manifest errors, and correct patterns for calling Falcon platform APIs from serverless functions using CrowdStrike's gofalcon and FalconPy SDKs.

Other plugins

Frontend Design

Frontend design skill for UI/UX implementation

Superpowers

Core skills library for Claude Code: TDD, debugging, collaboration patterns, and proven techniques

Code Review

Automated code review for pull requests using multiple specialized agents with confidence-based scoring

Context7

Upstash Context7 MCP server for up-to-date documentation lookup. Connects to Context7's hosted remote MCP server (https://mcp.context7.com/mcp) — no local Node.js or npx required — to pull version-specific documentation and code examples directly from source repositories into your LLM context. Authenticate with Context7 when prompted.

Code Simplifier

Agent that simplifies and refines code for clarity, consistency, and maintainability while preserving functionality

Playwright

Browser automation and end-to-end testing MCP server by Microsoft. Enables Claude to interact with web pages, take screenshots, fill forms, click elements, and perform automated browser testing workflows.