CrowdStrike Falcon Fusion
CrowdStrike Falcon Fusion skills for authoring, deploying, and executing Fusion workflows. Includes live action discovery, YAML authoring with schema validation, workflow import and release, execution monitoring, and Falcon Next-Gen SIEM lookup files.
Build Falcon Fusion workflows from a natural language prompt. Describe what you want to automate, and Claude discovers real action IDs from the live API, authors workflow YAML with correct schema and CEL expressions, validates against the Charlotte JSON schema, imports the workflow to your CID, releases it, and triggers execution. Five specialized skills cover the full lifecycle: orchestration, authoring, deployment, execution, and lookup file management.
The plugin enforces discipline that prevents common failures. Action IDs are hex values only discoverable via live API search. The plugin never uses placeholders or guessed values. Every action gets a version constraint. YAML is validated locally before import, catching errors that would otherwise surface only at deploy time. A skill router hook detects workflow intent and loads the correct skill before Claude starts working.
How to use: Describe the workflow you want to build. For example: "Generate a Falcon Fusion workflow that will trigger from a Falcon Next-Gen SIEM detection. The workflow should hydrate the detection using an event query to get the full details of the detection. If a user, host, domain, url, file indicator, or ip indicator is found, enrich each in parallel using HTTP calls to VirusTotal or DomainTools. Summarize the enrichment across all the threat intelligence providers using an LLM completion action and then send an email formatted in HTML." Claude searches the action catalog for the right platform actions, resolves their IDs and parameters, authors the YAML with correct trigger configuration and CEL expressions, validates it, imports it to your CID, and releases it for execution. The plugin includes 25 production-grade example workflows from CrowdStrike's Content Library as reference implementations.
The plugin also handles adjacent concerns: HTTP actions that call external APIs (VirusTotal, Slack, PagerDuty) with credential config references, inline Python scripts that run directly in the workflow engine, schemaless event queries using CQL/FQL, loop and conditional patterns, and Falcon Next-Gen SIEM lookup files for threat hunting enrichment via CQL match() queries.