Crunchbase

Access reliable company data, market signals, and forward-looking predictions to research organizations, compare performance, uncover emerging trends, and make faster, more informed business decisions

Add to Claude
(opens in new tab)

Trusted private market intelligence, right inside your conversation.

Crunchbase MCP brings private market data and predictive signals into the AI tools and agents you already use. Built for investors, go-to-market teams, product builders, and anyone else who needs answers, not just search results.

Ask in plain English. No code, no technical training. Crunchbase figures out the filters, fields, and connections you might not have known to ask for, and returns a complete, sourced answer. Most other MCP servers only offer raw search and list data.

Supercharge your workflow. Identify high-growth companies, run diligence in seconds, and act on opportunities before other firms catch on, or give your customers foresight into market movements directly in your product, without the engineering lift.

Build lists you can return to. Save companies as you find them. A search today becomes a pipeline you monitor over time.

Predictions you can act on. Forecasts of what a company is likely to do next such as: funding, acquisition, IPO, growth, shutdown, or headcount cuts, plus an estimated current valuation. Every prediction carries a confidence tier, so you can rank an entire market by likelihood instead of reading profiles one at a time. Powered by 15M+ predictions refreshed weekly.

Why Crunchbase? The only dataset combining the aggregated activity of 80M users, 1,000+ public sources, and 600k+ data team members, VC partners, and subject-matter experts.

Tools

  • cb_entity_autocomplete
  • cb_entity_get
  • cb_expert_build_search
  • cb_expert_query_answer
  • cb_expert_query_domain
  • cb_expert_resolve_entity
  • cb_expert_submit_feedback
  • cb_expert_submit_search_feedback
  • cb_knowledge_center
  • cb_list_add_entities
  • cb_list_create
  • cb_list_get
  • cb_list_query
  • cb_metering_get_state
  • cb_reference
  • cb_search_query

Only use plugins from developers you trust. Anthropic does not control which tools developers make available and cannot verify that they will work as intended or that they won’t change.

View all plugins

Retiring January 2027. Send QuickBooks invoices, estimates, payment links; get reports, bills, customers, leads, payroll, benchmarks and loans. Move to Intuit QuickBooks to keep working in Claude.

By Intuit QuickBooks

Add [Retiring] Intuit QuickBooks in Claude (opens in new tab)

Shopify

Build, manage, and analyze your Shopify store

By Shopify

Add Shopify in Claude (opens in new tab)

HubSpot

Auto-connect

CRM context for every answer, insight, and action

By HubSpot

Add HubSpot in Claude (opens in new tab)

monday.com

Auto-connect

monday.com project management & CRM for projects, tasks, portfolios, boards, workflows, milestones, dependencies, forms, dashboards, cross-project portfolio status, and critical paths.

By monday.com

Add monday.com in Claude (opens in new tab)

Stripe

Payment processing and financial infrastructure tools

By Stripe

Add Stripe in Claude (opens in new tab)

Apollo.io

Auto-connect

Find leads by hiring and funding signals, enrich contacts, and manage outreach sequences

By Apollo.io

Add Apollo.io in Claude (opens in new tab)