Crustdata: B2B Contacts, Prospecting & Recruiting

People search and contact enrichment for sales prospecting, lead generation, recruiting and candidate sourcing: B2B contact data, company data, funding and job changes by CRM list or LinkedIn URL.

Add to Claude
(opens in new tab)

People search and company search over 1B+ profiles and 60M+ companies, plus job postings, contact enrichment and job-change data, all by asking Claude.

Prospecting and leads: build lead lists of companies and decision-makers that fit your ideal customer profile with 150+ filters (job title, seniority, industry, location, headcount, funding, technologies). Count matches to size your market.

Recruiting and candidate sourcing: find candidates by title, skills, work history, education and location; search alumni of a company or school; see who joined a company, who left and where they went.

People and company enrichment: work emails and phone numbers, full work history and education; company data such as industry, headcount growth, funding rounds, investors, tech stack and web traffic.

Job postings and hiring signals: search job listings by company, title, location and posting date, or pull a company's live openings.

More: search social posts, search the web and read web pages, and set up watches that send new matches to a webhook, Slack or Google Chat.

Tools

  • crustdata_people_search_db_v2
  • crustdata_people_contact_enrich
  • crustdata_job_search
  • crustdata_company_search_db_v2
  • crustdata_people_enrich_v2
  • crustdata_people_search_live_v2
  • crustdata_company_enrich_v2
  • crustdata_batch_person_contact_enrich
  • crustdata_people_search_semantic
  • crustdata_people_search_researchers
  • crustdata_people_search_developers
  • crustdata_person_identify
  • crustdata_company_search_v2
  • crustdata_company_search_semantic
  • crustdata_company_identify_v2
  • crustdata_company_search_by_technology
  • crustdata_company_technographics
  • crustdata_job_search_live
  • crustdata_social_post_search
  • crustdata_social_posts_by_keyword_v2
  • crustdata_social_posts_v2
  • crustdata_get_twitter_posts
  • crustdata_employee_reviews
  • crustdata_github_enrich

Only use plugins from developers you trust. Anthropic does not control which tools developers make available and cannot verify that they will work as intended or that they won’t change.

View all plugins

Shopify

Build, manage, and analyze your Shopify store

Add Shopify in Claude (opens in new tab)

HubSpot

Auto-connect

CRM context for every answer, insight, and action

Add HubSpot in Claude (opens in new tab)

monday.com

Auto-connect

monday.com project management & CRM for projects, tasks, portfolios, boards, workflows, milestones, dependencies, forms, dashboards, cross-project portfolio status, and critical paths.

Add monday.com in Claude (opens in new tab)

Small Business

Pre-built small business workflows to help you run and grow your business. Supports a majority of the tools you already use. You approve every step that touches money or customers. Install and then ask Claude to help you get onboarded.

Add Small Business in Claude (opens in new tab)

Retiring January 2027. Send QuickBooks invoices, estimates, payment links; get reports, bills, customers, leads, payroll, benchmarks and loans. Move to Intuit QuickBooks to keep working in Claude.

Add [Retiring] Intuit QuickBooks in Claude (opens in new tab)

Apollo.io

Auto-connect

Find leads by hiring and funding signals, enrich contacts, and manage outreach sequences

Add Apollo.io in Claude (opens in new tab)