Crypto.com

Real time prices, orders, charts, and more for crypto

Add to Claude
(opens in new tab)

Real time price quotes, order books, conversions, candlestick charts and more for cryptocurrency tokens from Crypto.com

Tools

  • get_trades
  • get_mark_price
  • get_instruments
  • get_instrument
  • get_index_price
  • Get_candlestick
  • Get_tickers
  • Get_ticker
  • Get_book

Only use plugins from developers you trust. Anthropic does not control which tools developers make available and cannot verify that they will work as intended or that they won’t change.

View all plugins

Interactive Brokers (IBKR)

Trade, invest, analyze, and manage global markets

By Interactive Brokers

Add Interactive Brokers (IBKR) in Claude (opens in new tab)

CoinGecko

Live crypto prices, charts, trends, and sector rankings, powered by CoinGecko.

By Gecko Labs Pte Ltd

Add CoinGecko in Claude (opens in new tab)

Era Context

Manage your personal finances using Claude

By Tinwell Labs Inc, DBA Era

Add Era Context in Claude (opens in new tab)

PocketSmith Complete Access

Search and categorise transactions, track your budgets and analyse spending trends, forecast your net worth and monitor your cashflow! Work with your live PocketSmith data in plain language.

By PocketSmith Ltd

Add PocketSmith Complete Access in Claude (opens in new tab)

Intuit Credit Karma

Credit score factors & insights

By Intuit Credit Karma

Add Intuit Credit Karma in Claude (opens in new tab)

Webull

Your Global Multi-Asset Trading & Analysis Powerhouse

By Webull

Add Webull in Claude (opens in new tab)