C# LSP

C# language server for code intelligence

  • Install in
  • Plugin source View source
  • Installs 43,741

C# language server integration for Claude Code, providing rich code intelligence for C# projects. Powered by the Roslyn-based csharp-ls language server, this plugin enables intelligent code completion, real-time diagnostics, symbol navigation, hover documentation, and refactoring capabilities for .cs files.

Key features include automatic error detection and reporting, go-to-definition, find references, code formatting with .editorconfig support, and smart suggestions based on your project context. The plugin supports .NET Core, .NET Framework, and multi-project solutions.

How to use: After installing the plugin and the csharp-ls language server (via dotnet tool install --global csharp-ls or brew install csharp-ls), Claude Code automatically provides enhanced C# support. Simply open a C# project and start coding—you'll get intelligent completions, inline diagnostics, and quick-fix suggestions as you work. Requires .NET SDK 6.0 or later.

Other plugins

Frontend Design

Frontend design skill for UI/UX implementation

Superpowers

Core skills library for Claude Code: TDD, debugging, collaboration patterns, and proven techniques

Code Review

Automated code review for pull requests using multiple specialized agents with confidence-based scoring

Context7

Upstash Context7 MCP server for up-to-date documentation lookup. Connects to Context7's hosted remote MCP server (https://mcp.context7.com/mcp) — no local Node.js or npx required — to pull version-specific documentation and code examples directly from source repositories into your LLM context. Authenticate with Context7 when prompted.

Code Simplifier

Agent that simplifies and refines code for clarity, consistency, and maintainability while preserving functionality

Playwright

Browser automation and end-to-end testing MCP server by Microsoft. Enables Claude to interact with web pages, take screenshots, fill forms, click elements, and perform automated browser testing workflows.