Cube Software

Bring trusted Cube financial context into Claude. Analyze performance, model scenarios, and move decisions into action, with your Cube permissions enforced on every request.

Add to Claude
(opens in new tab)

Cube is the agentic FP&A platform that helps finance teams shape what happens next. The Cube MCP server brings finance to where decisions happen. Claude works directly on your governed Cube data, so every answer and every change uses the same definitions, models, and numbers your team already trusts.

Understand what is happening:

- Explore your model: companies, chart of accounts, and dimensions like Department, Entity, Product, Time, and Scenario.

- Analyze performance: budget vs. actuals, forecast variance, opex by department, revenue and margin by product, headcount vs. plan, and cash burn.

- Trace to the source: drill from any number to the transactions behind it.

Evaluate what should change:

- Model scenarios: duplicate a scenario and test assumptions without touching the plan of record.

- Extend your model: create formulas, dimensions, and tags.

Tools

  • create_dashboard
  • create_dimension
  • create_formula
  • create_planning_table
  • create_tag
  • create_task
  • create_workflow
  • duplicate_scenario
  • get_change_history
  • get_chart_of_accounts
  • get_dashboard
  • get_dimension_children
  • get_drilldown_data
  • get_financial_slice_of_data
  • get_formula_syntax
  • get_planning_table_data
  • get_planning_table_schema_options
  • get_widget_settings_schema
  • initiate_import
  • list_companies
  • list_connections
  • list_dashboards
  • list_planning_tables
  • list_tags

Only use plugins from developers you trust. Anthropic does not control which tools developers make available and cannot verify that they will work as intended or that they won’t change.

View all plugins

Notion

Auto-connect

Connect your Notion workspace to search, update, and power workflows across tools

By Notion

Add Notion in Claude (opens in new tab)

Wispr Flow

Auto-connect

Your meetings, notes, and tasks from Wispr Flow — now native context for Claude.

By Wispr Flow

Add Wispr Flow in Claude (opens in new tab)

Google Cloud BigQuery

BigQuery: Advanced analytical insights for agents

By Google

Add Google Cloud BigQuery in Claude (opens in new tab)

Atlassian

Auto-connect

Search, read and update Jira, Confluence, Bitbucket, Loom and other Atlassian apps with your existing Atlassian permissions.

By Atlassian

Add Atlassian in Claude (opens in new tab)

Supabase

Auto-connect

Manage databases, authentication, and storage

By Supabase

Add Supabase in Claude (opens in new tab)

HubSpot

Auto-connect

CRM context for every answer, insight, and action

By HubSpot

Add HubSpot in Claude (opens in new tab)