Cube Solver

Get your mixed-up 3x3 puzzle cube solved. Send photos of the six sides or type the colors, and Claude makes a sheet that shows every turn as a numbered picture with an arrow, and how the front has to look after every five turns.

Add to Claude
(opens in new tab)

What’s included

  • Pagespool for DikcubeConnects to api.pagespool.com

  • cube-solverUse when someone has a mixed-up 3x3 puzzle cube, the toy with six colors that turns, and wants to get it solved, from photos of its sides, from the colors typed out, or from the turns that mixed it. A…
View all plugins

Canva

Auto-connect

Search, create, autofill, and export Canva designs

Add Canva in Claude (opens in new tab)

Figma

Auto-connect

Generate diagrams and better code from Figma context

Add Figma in Claude (opens in new tab)

Frontend Design

Frontend design skill for UI/UX implementation

Add Frontend Design in Claude (opens in new tab)

vidIQ

Research and create for YouTube, Instagram & TikTok

Add vidIQ in Claude (opens in new tab)

Adobe

Design, combine, and edit with Adobe pro tools

Add Adobe in Claude (opens in new tab)

Design

Accelerate design workflows — critique, design system management, UX writing, accessibility audits, research synthesis, and dev handoff. From exploration to pixel-perfect specs.

Add Design in Claude (opens in new tab)