Cucumber Studio MCP

MCP server for Cucumber Studio API integration - access test scenarios, action words, and execution data

Add to Claude
(opens in new tab)

A Model Context Protocol (MCP) server that provides LLM access to Cucumber Studio's testing platform. This server enables AI assistants to retrieve test scenarios, action words, test runs, and project information from Cucumber Studio. Features include project management, scenario browsing, reusable test steps access, and test execution monitoring with comprehensive error handling and type safety.

Tools

  • cucumberstudio_list_projects
  • cucumberstudio_get_project
  • cucumberstudio_list_scenarios
  • cucumberstudio_get_scenario
  • cucumberstudio_find_scenarios_by_tags
  • cucumberstudio_list_action_words
  • cucumberstudio_get_action_word
  • cucumberstudio_find_action_words_by_tags
  • cucumberstudio_list_test_runs
  • cucumberstudio_get_test_run
  • cucumberstudio_get_test_executions
  • cucumberstudio_list_builds
  • cucumberstudio_get_build
  • cucumberstudio_list_execution_environments

Only use plugins from developers you trust. Anthropic does not control which tools developers make available and cannot verify that they will work as intended or that they won’t change.

View all plugins

Google Drive

Search, read, and upload files instantly

By Google

Add Google Drive in Claude (opens in new tab)

Gmail

Draft replies, summarize threads, & search your inbox

By Google

Add Gmail in Claude (opens in new tab)

Google Calendar

Manage your schedule and coordinate meetings effortlessly

By Google

Add Google Calendar in Claude (opens in new tab)

Microsoft 365

Access SharePoint, OneDrive, Outlook, and Teams directly in Claude

By Anthropic

Add Microsoft 365 in Claude (opens in new tab)

Canva

Auto-connect

Search, create, autofill, and export Canva designs

By Canva

Add Canva in Claude (opens in new tab)

Slack

Auto-connect

Send messages, create canvases, and fetch Slack data

By Slack

Add Slack in Claude (opens in new tab)