Cue — Beyond Slides

Turn notes into animated presentations, pitch decks and workshop slides. Open a private preview, revise it in Claude and present with cue. Also supports print-ready documents.

Add to Claude
(opens in new tab)

What’s included

  • CueConnects to cue.humanmeetsai.com

  • cue-decksCreates and revises animated presentations, pitch decks, workshop slides and print-ready documents in cue. Use for a requested cue draft, a presentation built from notes with a private preview, or man…
View all plugins

Adobe

Design, combine, and edit with Adobe pro tools

Add Adobe in Claude (opens in new tab)

Small Business

Pre-built small business workflows to help you run and grow your business. Supports a majority of the tools you already use. You approve every step that touches money or customers. Install and then ask Claude to help you get onboarded.

Add Small Business in Claude (opens in new tab)

Miro

Access and create new content on Miro boards

Add Miro in Claude (opens in new tab)

Google Drive

Search, read, and upload files instantly

Add Google Drive in Claude (opens in new tab)

Microsoft 365

Access SharePoint, OneDrive, Outlook, and Teams directly in Claude

Add Microsoft 365 in Claude (opens in new tab)

Canva

Auto-connect

Search, create, autofill, and export Canva designs

Add Canva in Claude (opens in new tab)