Customer.io

Connect Claude to Customer.io with the official MCP connector: build and analyze automations, segments and profiles in Journeys, draft Design Studio emails, add the SDKs to your apps, and set up integrations with your data warehouse, CRM and other tools. New to Customer.io? Create your account while you connect.

Other plugins

Frontend Design

Frontend design skill for UI/UX implementation

Superpowers

Core skills library for Claude Code: TDD, debugging, collaboration patterns, and proven techniques

Code Review

Automated code review for pull requests using multiple specialized agents with confidence-based scoring

Context7

Upstash Context7 MCP server for up-to-date documentation lookup. Connects to Context7's hosted remote MCP server (https://mcp.context7.com/mcp) — no local Node.js or npx required — to pull version-specific documentation and code examples directly from source repositories into your LLM context. Authenticate with Context7 when prompted.

Code Simplifier

Agent that simplifies and refines code for clarity, consistency, and maintainability while preserving functionality

Playwright

Browser automation and end-to-end testing MCP server by Microsoft. Enables Claude to interact with web pages, take screenshots, fill forms, click elements, and perform automated browser testing workflows.