Customer.io

Create automations, segments, and emails, analyze campaign performance, and manage customer data in your Customer.io workspace. New to Customer.io? Create your account while you connect.

Add to Claude
(opens in new tab)

Connect Claude to your Customer.io accounts and workspaces with read, write, and delete access through OAuth.

New to Customer.io? Create your account while you connect.

What Claude can do today:

• Build and edit automations (campaigns), broadcasts, and newsletters

• Create segments from plain-English audience definitions

• Inspect and update customer profiles and attributes

• Draft, QA, and publish emails in Design Studio

• Analyze deliveries, opens, clicks, and conversions; diagnose deliverability

• Set up integrations with your data warehouse, CRM, and other tools

• Add the SDKs to your apps

Reads, writes, and deletes go through separate tools (cio_read_api, cio_write_api, cio_delete_api), so you can approve each kind on its own. Skills kept current on the server (cio_skills_list / cio_skills_read) and schema lookup (cio_schema) guide Claude through complex work like automation wiring, segment conditions, and email design, scoped to your account's plan.

Safety is built in: before any write or delete, Claude names the account and workspace it will change and waits for your yes, and the server refuses a call whose names don't match. Writes can be previewed with a dry run first. In Claude's apps, every delete needs your approval, and that approval can't be set to always allow. Your Customer.io password never passes through Claude. You sign in with OAuth and choose accounts, workspaces, and permission scopes when you connect.

Try: "Analyze last month's welcome automation performance." "Build a segment of users inactive for 90 days." "Draft a re-engagement email and QA it." "Why did deliveries drop this week?"

Tools

  • cio_auth_status
  • cio_delete_api
  • cio_feedback
  • cio_prime
  • cio_read_api
  • cio_schema
  • cio_skills_list
  • cio_skills_read
  • cio_write_api

Only use plugins from developers you trust. Anthropic does not control which tools developers make available and cannot verify that they will work as intended or that they won’t change.

View all plugins

Small Business

Pre-built small business workflows to help you run and grow your business. Supports a majority of the tools you already use. You approve every step that touches money or customers. Install and then ask Claude to help you get onboarded.

Skills · anthropics/knowledge-work-plugins

Add Small Business in Claude (opens in new tab)

Gmail

Draft replies, summarize threads, & search your inbox

By Google

Add Gmail in Claude (opens in new tab)

Microsoft 365

Access SharePoint, OneDrive, Outlook, and Teams directly in Claude

By Anthropic

Add Microsoft 365 in Claude (opens in new tab)

Slack

Auto-connect

Send messages, create canvases, and fetch Slack data

By Slack

Add Slack in Claude (opens in new tab)

Supabase

Auto-connect

Manage databases, authentication, and storage

By Supabase

Add Supabase in Claude (opens in new tab)

Shopify

Build, manage, and analyze your Shopify store

By Shopify

Add Shopify in Claude (opens in new tab)