Customer Support

Triage tickets, draft responses, escalate issues, and build your knowledge base. Research customer context and turn resolved issues into self-service content.

Add to Claude
(opens in new tab)

Customer Support turns Claude into a support co-pilot for your team. It triages incoming tickets with structured categorization and priority assessment, researches customer questions across multiple sources, and drafts professional responses tailored to the situation and channel.

When issues need engineering or product attention, the plugin packages escalations with full context, reproduction steps, and business impact. It can also turn resolved issues into knowledge base articles to reduce future ticket volume.

Use /triage to categorize and route tickets, /research to look up answers across your connected tools, /draft-response to write customer-facing replies, /escalate to build escalation briefs, and /kb-article to create self-service content from resolved cases.

Connect your support platform, CRM, knowledge base, and project tracker for the richest experience — or provide context manually and use the built-in frameworks.

Other plugins

Slack

Slack AI tools for users and developers: interact with your workspace via the Slack MCP server and use skills to develop Slack apps.

Data

Write SQL, explore datasets, and generate insights faster. Build visualizations and dashboards, and turn raw data into clear stories for stakeholders.

Adobe

Brings together Adobe Creative Cloud tools for images, vectors, design, and video. Edit multiple assets at once, adapt for different platforms, and complete multi-step creative workflows for polished results.

ZoomInfo

Search companies and contacts, enrich leads, find lookalikes, and get AI-ranked contact recommendations. Pre-built skills chain multiple ZoomInfo tools into complete B2B sales workflows.

Apollo

Prospect, enrich leads, load outreach sequences, and query sales analytics with Apollo.io — one-click MCP server integration for Claude Code and Cowork.

BigQuery

Connect, query, and generate data insights for BigQuery datasets and data.