CWC Makers

Seamless onboarding for the Code-with-Claude Makers Cardputer: one /maker-setup command clones the build-with-claude repo, flashes UIFlow firmware, and installs the Claude Buddy app bundle onto a freshly-plugged-in M5Stack Cardputer-Adv.

  • Install in
  • Plugin source View source
  • Installs 731

Onboard a Code-with-Claude Makers Cardputer with one /maker-setup command — clones the build-with-claude repo, flashes UIFlow firmware, and installs the Claude Buddy app bundle.

Other plugins

Frontend Design

Frontend design skill for UI/UX implementation

Superpowers

Core skills library for Claude Code: TDD, debugging, collaboration patterns, and proven techniques

Code Review

Automated code review for pull requests using multiple specialized agents with confidence-based scoring

Context7

Upstash Context7 MCP server for up-to-date documentation lookup. Connects to Context7's hosted remote MCP server (https://mcp.context7.com/mcp) — no local Node.js or npx required — to pull version-specific documentation and code examples directly from source repositories into your LLM context. Authenticate with Context7 when prompted.

Code Simplifier

Agent that simplifies and refines code for clarity, consistency, and maintainability while preserving functionality

Playwright

Browser automation and end-to-end testing MCP server by Microsoft. Enables Claude to interact with web pages, take screenshots, fill forms, click elements, and perform automated browser testing workflows.