Cypress

Create, update, and fix Cypress tests. Connect to Cypress Cloud to see test results and use data to manage your test suite.

Add to Claude
(opens in new tab)

What’s included

  • Cypress CloudConnects to mcp.cypress.io

  • cypress-authorCreates, updates, and fixes Cypress tests (E2E/end-to-end and component tests). Use when the user asks to create tests, add tests, write tests, update tests, test this file/component, new spec, or fix…
  • cypress-cloud-cliRuns the cy-cloud CLI to inspect Cypress Cloud organizations, projects, runs, specs, tests, failure screenshots, and Test Replay data. Use when the user mentions Cypress Cloud, cy-cloud, cypress-cloud…
  • cypress-cloud-mcpUses the Cypress Cloud MCP server tools to answer questions about recorded Cypress Cloud data. Use when Cypress Cloud MCP tools are available and the user asks about Cypress Cloud runs, a run URL, the…
  • cypress-docsSearch and extract Cypress information from official documentation (docs.cypress.io, cypress.io); prefer LLM markdown under /llm/* and refuse unverified API or behavior claims.
  • cypress-explainExplains Cypress tests (E2E and component tests), and answers questions about Cypress use and behavior. Use when the user asks to explain how a test works, explain how Cypress works, review or critiqu…
  • cypress-tapDrives a Cypress open-mode session through `cypress tap` to run and rerun specs, wait for fresh results, inspect reporter and command logs, and query or rewind the app under test through DOM, accessib…
View all plugins

Supabase

Auto-connect

Manage databases, authentication, and storage

Add Supabase in Claude (opens in new tab)

Vercel

Auto-connect

Analyze, debug, and manage projects and deployments

Add Vercel in Claude (opens in new tab)

Superpowers

Core skills library for Claude Code: TDD, debugging, collaboration patterns, and proven techniques

Add Superpowers in Claude (opens in new tab)

Cloudflare

Build websites and applications, and manage your Cloudflare account

Add Cloudflare in Claude (opens in new tab)

Playwright

Browser automation and end-to-end testing MCP server by Microsoft. Enables Claude to interact with web pages, take screenshots, fill forms, click elements, and perform automated browser testing workflows.

Add Playwright in Claude (opens in new tab)

Netlify

Create, deploy, manage, and secure websites on Netlify.

Add Netlify in Claude (opens in new tab)