D&B Digital Audiences

Discover the Right Audiences Faster

Add to Claude
(opens in new tab)

Dun & Bradstreet enables marketers and media teams to discover and explore over 80,000 audience segments across Dun & Bradstreet and our data partners directly within Claude. Use natural language to discover relevant business and consumer audiences, explore targeting opportunities, and accelerate campaign planning using trusted audience intelligence from Dun & Bradstreet and Eyeota, a Dun & Bradstreet Company.

Tools

  • atportal_taxonomy_search_download
  • atportal_taxonomy_search_download_status
  • atportal_taxonomy_search_request
  • atportal_taxonomy_search_status
  • atportal_user_profile

Only use plugins from developers you trust. Anthropic does not control which tools developers make available and cannot verify that they will work as intended or that they won’t change.

View all plugins

HubSpot

Auto-connect

CRM context for every answer, insight, and action

By HubSpot

Add HubSpot in Claude (opens in new tab)

Schedule posts, analyze, and manage social media with AI

By Metricool

Add Metricool Social Media Management in Claude (opens in new tab)

Windsor.ai

Instagram, Meta Ads, Google Ads, Google Analytics, Google Search Console, Google Business Profile, YouTube, TikTok, LinkedIn & 350+ sources. Report on them and manage ads and posts.

By Windsor.ai

Add Windsor.ai in Claude (opens in new tab)

Windsor.ai for Social Media

Analyze and post organic social content across Instagram, Facebook, TikTok, YouTube, LinkedIn, Threads and Google Business Profile. Reply to comments and reviews, update videos and listings.

By Windsor.ai

Add Windsor.ai for Social Media in Claude (opens in new tab)

Apollo.io

Auto-connect

Find leads by hiring and funding signals, enrich contacts, and manage outreach sequences

By Apollo.io

Add Apollo.io in Claude (opens in new tab)

Jotform

Create forms, surveys, quizzes & analyze submissions

By Jotform

Add Jotform in Claude (opens in new tab)