D&B Hoovers

Access trusted D&B intelligence, contacts, and signals to uncover opportunities and take the next best action.

Add to Claude
(opens in new tab)

D&B Hoovers brings trusted commercial intelligence directly into Claude, helping sales and revenue teams identify, prioritize, and act on buying signals. By combining company and contact intelligence with buyer intent, website activity, trigger events, news, and contextual business insights, Claude with D&B Hoovers data can help users understand who to engage, when to engage, and why now.

Use the connector to research accounts, identify decision makers, analyze buying signals, map corporate hierarchies, uncover industry and competitor insights, monitor business changes, and prepare for customer conversations. Access trusted D&B intelligence including company profiles, contacts, financials, news, trigger events, technologies in use, and website visitor intelligence directly within Claude.

Built for prospecting, account planning, sales research, revenue operations, and solution engineering, D&B Hoovers helps teams move from signal to insight to action faster with AI-powered workflows and trusted commercial intelligence.

Tools

  • BomboraIntentTool
  • CompanyCompetitorTool
  • CompanySearchTool
  • CompanySummaryTool
  • CompanyWikiTool
  • ContactSearchTool
  • ContactTool
  • CorporateFamilyTool
  • DnBMatchTool
  • EmailGenerationTool
  • IDSearchTool
  • IndustryOverviewTool
  • ListReadTool
  • ListWriteTool
  • NewsAndTriggersTool
  • ProximityTool
  • ReportingTool
  • TechnologiesInUseTool
  • UCCFilingTool
  • VisitorIntelligenceTool
  • corporate_overview_link_tool
  • finance_geo_segment_report_link_tool
  • financial_health_report_link_tool
  • standardized_financial_reports_link_tool

Only use plugins from developers you trust. Anthropic does not control which tools developers make available and cannot verify that they will work as intended or that they won’t change.

View all plugins

HubSpot

Auto-connect

CRM context for every answer, insight, and action

Add HubSpot in Claude (opens in new tab)

Schedule posts, analyze, and manage social media with AI

Add Metricool Social Media Management in Claude (opens in new tab)

Windsor.ai

Instagram, Meta Ads, Google Ads, Google Analytics, Google Search Console, Google Business Profile, YouTube, TikTok, LinkedIn & 350+ sources. Report on them and manage ads and posts.

Add Windsor.ai in Claude (opens in new tab)

Windsor.ai for Social Media

Analyze and post organic social content across Instagram, Facebook, TikTok, YouTube, LinkedIn, Threads and Google Business Profile. Reply to comments and reviews, update videos and listings.

Add Windsor.ai for Social Media in Claude (opens in new tab)

Jotform

Create forms, surveys, quizzes & analyze submissions

Add Jotform in Claude (opens in new tab)

Tally

Create beautiful forms

Add Tally in Claude (opens in new tab)