Daffy MCP

Check your Daffy fund, donations and charities

Add to Claude
(opens in new tab)

Daffy is a donor-advised fund: one account for all your giving. Add cash, stock, or crypto, get your tax deduction when you contribute, invest it to grow tax-free, and give to any of 1.5 million+ US charities whenever you're ready.

With Daffy in Claude, your giving is one question away:

• Know where you stand. Ask for your balance, how much you can give right now, how your fund is invested, and how it has performed.

• See your giving history. Pull up donations by year or charity, review your contributions, and export a fund statement as CSV for tax time.

• Find the right charity. Search 1.5M+ US nonprofits by name or cause, or look one up by EIN, and get its mission, location, website, and Daffy profile.

Everything runs through your existing Daffy account with your normal login. Read-only questions never change anything.

You'll need a Daffy account (daffy.org). Available to Daffy members in the US.

Tools

  • cancel_donation
  • get_charity
  • get_fund_balance
  • get_portfolio
  • get_statement_csv
  • list_contributions
  • list_donations
  • search_charities

Only use plugins from developers you trust. Anthropic does not control which tools developers make available and cannot verify that they will work as intended or that they won’t change.

View all plugins

Jotform

Create forms, surveys, quizzes & analyze submissions

By Jotform

Add Jotform in Claude (opens in new tab)

Intuit QuickBooks

Categorize bank transactions, reconcile accounts, send invoices, and run reports with QuickBooks in Claude.

By Intuit QuickBooks

Add Intuit QuickBooks in Claude (opens in new tab)

Intuit Accountant Suite

Beta

Categorize, reconcile, close and report on QuickBooks client books, built for accounting and bookkeeping firms.

By Intuit QuickBooks

Add Intuit Accountant Suite in Claude (opens in new tab)

Polywhaler

Whale trades, trade scores and Smart Money rankings for Polymarket and Kalshi, so Claude can research prediction market flow for you.

By Polywhaler

Add Polywhaler in Claude (opens in new tab)

Pennylane

Ask Claude about your Pennylane data: invoices, bank transactions, ledger, financial statements and VAT, read-only.

By Pennylane

Add Pennylane in Claude (opens in new tab)

AnythingMCP

Connect Claude to SAP, weclapp, DATEV, Odoo, Etsy, Shopware, Billbee, Sendcloud, Deutsche Bahn, Telegram, Bundesbank & 180+ business APIs — or turn any REST, SOAP, GraphQL or SQL API into MCP tools.

By helpcode.ai

Add AnythingMCP in Claude (opens in new tab)