Dagster+ MCP

Investigate issues and take action in your Dagster+ deployment from Claude.

Add to Claude
(opens in new tab)

Dagster+ MCP gives Claude access to run logs and Insights, helping you trace failures and spot trends. Based on what you find, you can materialize assets, launch or rerun work, and create alert policies directly from the conversation.

Tools

  • add_link_to_issue
  • create_issue
  • create_or_update_alert_policy
  • delete_alert_policy
  • get_alert_policies_as_document
  • get_alert_policies_for_job
  • get_alert_policy
  • get_alert_policy_notifications
  • get_asset
  • get_asset_location
  • get_asset_metrics
  • get_asset_selection_metrics
  • get_assets
  • get_assets_locations
  • get_deployment_info
  • get_deployment_metrics
  • get_job_metrics
  • get_run
  • get_run_alert_notifications
  • get_run_logs
  • launch_asset_run
  • launch_job_run
  • list_alert_policies
  • list_asset_checks

Only use plugins from developers you trust. Anthropic does not control which tools developers make available and cannot verify that they will work as intended or that they won’t change.

View all plugins

Supabase

Auto-connect

Manage databases, authentication, and storage

Add Supabase in Claude (opens in new tab)

Cloudflare

Build websites and applications, and manage your Cloudflare account

Add Cloudflare in Claude (opens in new tab)

Notion

Auto-connect

Connect your Notion workspace to search, update, and power workflows across tools

Add Notion in Claude (opens in new tab)

Atlassian

Auto-connect

Search, read and update Jira, Confluence, Bitbucket, Loom and other Atlassian apps with your existing Atlassian permissions.

Add Atlassian in Claude (opens in new tab)

Superpowers

Core skills library for Claude Code: TDD, debugging, collaboration patterns, and proven techniques

Add Superpowers in Claude (opens in new tab)

Vercel

Auto-connect

Analyze, debug, and manage projects and deployments

Add Vercel in Claude (opens in new tab)