Daloopa

Financial analysis skills powered by Daloopa's institutional-grade data

Add to Claude
(opens in new tab)

What’s included

  • build-modelBuild a multi-tab Excel financial model
  • bull-bearBull/bear/base case scenario framework for a given company
  • capital-allocationDeep dive into capital deployment, buybacks, dividends, and shareholder yield
  • comp-sheetBuild an industry comp sheet Excel model with deep operational KPIs
  • compsTrading comparables analysis with peer multiples and implied valuation
  • dcfDiscounted cash flow valuation with sensitivity analysis
View all plugins

Small Business

Pre-built small business workflows to help you run and grow your business. Supports a majority of the tools you already use. You approve every step that touches money or customers. Install and then ask Claude to help you get onboarded.

Add Small Business in Claude (opens in new tab)

Stripe

Payment processing and financial infrastructure tools

Add Stripe in Claude (opens in new tab)

Google Drive

Search, read, and upload files instantly

Add Google Drive in Claude (opens in new tab)

Microsoft 365

Access SharePoint, OneDrive, Outlook, and Teams directly in Claude

Add Microsoft 365 in Claude (opens in new tab)

Slack

Auto-connect

Send messages, create canvases, and fetch Slack data

Add Slack in Claude (opens in new tab)

Notion

Auto-connect

Connect your Notion workspace to search, update, and power workflows across tools

Add Notion in Claude (opens in new tab)