Daloopa

Financial fundamental data and KPIs with hyperlinks

Add to Claude
(opens in new tab)

Daloopa supplies high quality fundamental data sourced from SEC Filings, investor presentations and any public financial documents, with hyperlinks to source document overlaying each data point. Provides a zero-hallucination foundation for any quantitative financial analysis in Claude.

Tools

  • discover_companies
  • discover_company_series
  • get_company_fundamentals

Only use plugins from developers you trust. Anthropic does not control which tools developers make available and cannot verify that they will work as intended or that they won’t change.

View all plugins

Small Business

Pre-built small business workflows to help you run and grow your business. Supports a majority of the tools you already use. You approve every step that touches money or customers. Install and then ask Claude to help you get onboarded.

Skills · anthropics/knowledge-work-plugins

Add Small Business in Claude (opens in new tab)

Stripe

Payment processing and financial infrastructure tools

By Stripe

Add Stripe in Claude (opens in new tab)

Retiring January 2027. Send QuickBooks invoices, estimates, payment links; get reports, bills, customers, leads, payroll, benchmarks and loans. Move to Intuit QuickBooks to keep working in Claude.

By Intuit QuickBooks

Add [Retiring] Intuit QuickBooks in Claude (opens in new tab)

Bigdata.com

Financial news, SEC filings, earnings call transcripts, fundamentals, sentiment, market data and stock research for AI, with every answer cited. The sources that move markets.

By RavenPack

Add Bigdata.com in Claude (opens in new tab)

Intuit QuickBooks

Do your QuickBooks Online bookkeeping in Claude. New to QuickBooks? Create your company right in Claude and connect your bank to get started. Categorize and match transactions, reconcile accounts, and run reports like P&L, balance sheet, cash flow and A/R and A/P aging. Create and send invoices, estimates and payment links, and record bills, expenses and payments, always with a preview and your confirmation first. Switch between companies in one conversation.

Skills · By Intuit

Add Intuit QuickBooks in Claude (opens in new tab)

PitchBook Premium

PitchBook data, embedded in the way you work.

By PitchBook

Add PitchBook Premium in Claude (opens in new tab)