Dart and Flutter

Official Claude plugin for Dart and Flutter that installs Flutter/Dart Skills and Dart MCP server for building natively compiled, visually stunning applications for mobile, web, desktop, and embedded devices from a single codebase

Add to Claude
(opens in new tab)

What’s included

  • Dart MCP ServerRuns on your computer

  • dart-add-unit-testWrite and organize unit tests for functions, methods, and classes using `package:test`. Use when creating new logic or fixing bugs to ensure code remains correct and regression-free.
  • dart-build-cli-appArchitectural patterns, entrypoint structure, exit codes, stream routing, and subprocess spawning for Dart command-line interface (CLI) applications. Use when building CLI tools, console utilities, sc…
  • dart-collect-coverageCollect coverage using the coverage packge and create an LCOV report
  • dart-fix-runtime-errorsUses get_runtime_errors and lsp to fetch an active stack trace, locate the failing line, apply a fix, and verify resolution via hot_reload.
  • dart-generate-test-mocksDefine and generate mock objects for external dependencies using `package:mockito` and `build_runner`. Use when unit testing classes that depend on complex external services like APIs or databases.
  • dart-migrate-to-checks-packageReplace the usage of `expect` and similar functions from `package:matcher` to `package:checks` equivalents.
View all plugins

Atlassian

Auto-connect

Search, read and update Jira, Confluence, Bitbucket, Loom and other Atlassian apps with your existing Atlassian permissions.

Add Atlassian in Claude (opens in new tab)

Superpowers

Core skills library for Claude Code: TDD, debugging, collaboration patterns, and proven techniques

Add Superpowers in Claude (opens in new tab)

Supabase

Auto-connect

Manage databases, authentication, and storage

Add Supabase in Claude (opens in new tab)

Linear

Auto-connect

Manage issues, projects & team workflows in Linear

Add Linear in Claude (opens in new tab)

Cloudflare

Build websites and applications, and manage your Cloudflare account

Add Cloudflare in Claude (opens in new tab)

Playwright

Browser automation and end-to-end testing MCP server by Microsoft. Enables Claude to interact with web pages, take screenshots, fill forms, click elements, and perform automated browser testing workflows.

Add Playwright in Claude (opens in new tab)