Darwinbox

Apply leave, track attendance, manage hiring and onboarding, file expenses and more in Darwinbox with your existing Darwinbox permissions.

Add to Claude
(opens in new tab)

Darwinbox’s MCP server gives Claude secure, permission-aware access to the Darwinbox HR platform across Leave, Attendance, Recruitment, Onboarding, Expenses, Helpdesk, Performance, Talent and Payroll self-service. Employees can check balances, apply for leave or WFH, regularize attendance, raise helpdesk tickets and pull payslips.

Managers can review team attendance, goals and reportees. Recruiters and HR teams can search candidates, move them through the pipeline, schedule interviews, submit feedback, trigger offers and run onboarding end to end.

Every action runs as the signed-in user with their existing Darwinbox role permissions, so people only see and change what they already can in Darwinbox. Write actions use a review-then-submit flow, so Claude shows the details and asks for confirmation before anything is filed. Available tools depend on the modules and the tool visibility configuration your organization has enabled for you.

Tools

  • darwinbox_activate_employee
  • darwinbox_active_employee_search
  • darwinbox_add_candidate_form
  • darwinbox_add_candidate_tags
  • darwinbox_add_edit_goals
  • darwinbox_add_expense_report_comment
  • darwinbox_add_unlinked_expenses_to_report
  • darwinbox_apply_assign_shift_weeklyoff
  • darwinbox_apply_leave_encashment
  • darwinbox_apply_optional_holiday
  • darwinbox_apply_outduty
  • darwinbox_apply_shift_change
  • darwinbox_apply_shift_change_regularize
  • darwinbox_apply_shift_swap
  • darwinbox_apply_short_leave
  • darwinbox_apply_weeklyoff_change
  • darwinbox_apply_work_from_home
  • darwinbox_are_shortlist_screen_enabled
  • darwinbox_assign_buddy
  • darwinbox_assign_manager
  • darwinbox_assign_onboarding_spoc
  • darwinbox_assign_recruiter
  • darwinbox_assign_verification
  • darwinbox_blacklist_candidates

Only use plugins from developers you trust. Anthropic does not control which tools developers make available and cannot verify that they will work as intended or that they won’t change.

View all plugins

ClickUp

Auto-connect

Project management & collaboration for teams & agents

By ClickUp

Add ClickUp in Claude (opens in new tab)

Wispr Flow

Auto-connect

Your meetings, notes, and tasks from Wispr Flow — now native context for Claude.

By Wispr Flow

Add Wispr Flow in Claude (opens in new tab)

Gmail

Draft replies, summarize threads, & search your inbox

By Google

Add Gmail in Claude (opens in new tab)

Microsoft 365

Access SharePoint, OneDrive, Outlook, and Teams directly in Claude

By Anthropic

Add Microsoft 365 in Claude (opens in new tab)

Slack

Auto-connect

Send messages, create canvases, and fetch Slack data

By Slack

Add Slack in Claude (opens in new tab)

Notion

Auto-connect

Connect your Notion workspace to search, update, and power workflows across tools

By Notion

Add Notion in Claude (opens in new tab)