Dash

Search and browse documentation from Dash, the macOS API documentation browser.

Add to Claude
(opens in new tab)

Access your Dash documentation library directly from Claude. List installed docsets, search across documentation and code snippets, load full documentation pages, and enable full-text search for specific docsets. Dash supports 200+ docsets including Swift, Python, JavaScript, TypeScript, React, Node.js, Ruby, Go, Rust, Java, C++, Django, Ruby on Rails, PostgreSQL, Docker, and many more.

Tools

  • list_installed_docsets
  • search_documentation
  • load_documentation_page
  • enable_docset_fts

Only use plugins from developers you trust. Anthropic does not control which tools developers make available and cannot verify that they will work as intended or that they won’t change.

View all plugins

Google Drive

Search, read, and upload files instantly

By Google

Add Google Drive in Claude (opens in new tab)

Gmail

Draft replies, summarize threads, & search your inbox

By Google

Add Gmail in Claude (opens in new tab)

Google Calendar

Manage your schedule and coordinate meetings effortlessly

By Google

Add Google Calendar in Claude (opens in new tab)

Microsoft 365

Access SharePoint, OneDrive, Outlook, and Teams directly in Claude

By Anthropic

Add Microsoft 365 in Claude (opens in new tab)

Canva

Auto-connect

Search, create, autofill, and export Canva designs

By Canva

Add Canva in Claude (opens in new tab)

Slack

Auto-connect

Send messages, create canvases, and fetch Slack data

By Slack

Add Slack in Claude (opens in new tab)