Dash0

OpenTelemetry observability for Claude Code sessions. Captures tool calls, LLM invocations, token usage, and errors a...

  • Install in
  • Made by Dash0
  • Plugin source View source
  • Installs 955

OpenTelemetry observability for Claude Code sessions. Captures tool calls, LLM invocations, token usage, and errors as OTel traces. Send telemetry to Dash0 or any OpenTelemetry-compatible backend.

Other plugins

Frontend Design

Frontend design skill for UI/UX implementation

Superpowers

Core skills library for Claude Code: TDD, debugging, collaboration patterns, and proven techniques

Code Review

Automated code review for pull requests using multiple specialized agents with confidence-based scoring

Context7

Upstash Context7 MCP server for up-to-date documentation lookup. Connects to Context7's hosted remote MCP server (https://mcp.context7.com/mcp) — no local Node.js or npx required — to pull version-specific documentation and code examples directly from source repositories into your LLM context. Authenticate with Context7 when prompted.

Code Simplifier

Agent that simplifies and refines code for clarity, consistency, and maintainability while preserving functionality

Playwright

Browser automation and end-to-end testing MCP server by Microsoft. Enables Claude to interact with web pages, take screenshots, fill forms, click elements, and perform automated browser testing workflows.