Data

Write SQL, explore datasets, and generate insights faster. Build visualizations and dashboards, and turn raw data into clear stories for stakeholders.

Add to Claude
(opens in new tab)

Data transforms Claude into a data analyst collaborator. Explore datasets, write optimized SQL for any dialect, build publication-quality visualizations, and create interactive dashboards — all in one plugin.

Connect your data warehouse (Snowflake, Databricks, BigQuery, or any SQL-compatible database) and Claude will query directly, explore schemas, and iterate on analyses end-to-end. Without a connection, paste SQL results or upload CSV/Excel files for analysis.

Use /analyze for ad-hoc data questions, /explore-data to profile a dataset's shape and quality, /write-query for optimized SQL with best practices, /create-viz for Python visualizations, /build-dashboard for interactive HTML dashboards with filters and charts, and /validate to QA an analysis before sharing.

The plugin covers SQL best practices across dialects, statistical analysis, data profiling, and pre-delivery validation to catch issues like survivorship bias or incorrect aggregation before results go to stakeholders.

Other plugins

Slack

Slack AI tools for users and developers: interact with your workspace via the Slack MCP server and use skills to develop Slack apps.

Adobe

Brings together Adobe Creative Cloud tools for images, vectors, design, and video. Edit multiple assets at once, adapt for different platforms, and complete multi-step creative workflows for polished results.

ZoomInfo

Search companies and contacts, enrich leads, find lookalikes, and get AI-ranked contact recommendations. Pre-built skills chain multiple ZoomInfo tools into complete B2B sales workflows.

Apollo

Prospect, enrich leads, load outreach sequences, and query sales analytics with Apollo.io — one-click MCP server integration for Claude Code and Cowork.

BigQuery

Connect, query, and generate data insights for BigQuery datasets and data.

Dropbox

The Dropbox plugin for Claude connects your Dropbox files directly to Claude, so you can search, organize, save generated content, and create sharing links without switching tools. It respects your existing Dropbox permissions, and Claude only works with files you already have access to.