Data Agent Kit Starter Pack

This plugin provides a specialized suite of skills for data engineers and database practitioners working on Google Cloud. It acts as an expert assistant, allowing you to use natural language prompts in your preferred coding agent to architect complex data pipelines, transform data with dbt, write Spark and BigQuery SQL notebooks, and orchestrate end-to-end workflows across GCP's data ecosystem.

  • Install in
  • Plugin sourceView source
  • Installs2,308

Specialized suite of skills for data engineers on Google Cloud — architect data pipelines, transform data with dbt, write Spark and BigQuery SQL notebooks, and orchestrate end-to-end workflows across BigQuery, Spanner, BigLake, and Dataproc.

Other plugins

Frontend Design

Frontend design skill for UI/UX implementation

Superpowers

Core skills library for Claude Code: TDD, debugging, collaboration patterns, and proven techniques

Code Review

Automated code review for pull requests using multiple specialized agents with confidence-based scoring

Context7

Upstash Context7 MCP server for up-to-date documentation lookup. Connects to Context7's hosted remote MCP server (https://mcp.context7.com/mcp) — no local Node.js or npx required — to pull version-specific documentation and code examples directly from source repositories into your LLM context. Authenticate with Context7 when prompted.

Code Simplifier

Agent that simplifies and refines code for clarity, consistency, and maintainability while preserving functionality

Playwright

Browser automation and end-to-end testing MCP server by Microsoft. Enables Claude to interact with web pages, take screenshots, fill forms, click elements, and perform automated browser testing workflows.