Data Engineering

Data engineering plugin - warehouse exploration, pipeline authoring, Airflow integration

A comprehensive data engineering plugin that brings warehouse exploration, pipeline authoring, and Apache Airflow management directly into your coding workflow. It provides over 30 specialized skills spanning DAG development, data analysis, dbt integration, data lineage tracing, and Airflow deployment — plus an MCP server for full Airflow REST API access. An integrated af CLI tool lets you interact with Airflow instances from your terminal to list DAGs, trigger runs, diagnose failures, and manage connections.

Query your data warehouse to answer business questions using natural language, profile tables, check data freshness, and trace upstream or downstream lineage across your pipelines. The plugin caches discovered patterns and table-to-concept mappings so repeated analysis gets faster over time.

Author new Airflow DAGs through a guided Discover → Plan → Implement → Validate → Test → Iterate workflow, with built-in validation commands that catch errors before you deploy. Integrate dbt projects into Airflow using Astronomer Cosmos, with support for multiple execution modes and parsing strategies. Migrate pipelines from Airflow 2.x to 3.x with dedicated upgrade assistance.

How to use: Ask questions and give commands like: "Create a new DAG that ingests data from S3 into Snowflake every hour", "Why did my ETL pipeline fail last night?", "Trace the upstream lineage of the orders table", "How many active users signed up last month?", "Profile the customers table and check freshness", "Help me migrate this DAG from Airflow 2 to 3", or "Set up a dbt project with Cosmos in my Airflow environment".

Other plugins

Frontend Design

Frontend design skill for UI/UX implementation

Superpowers

Core skills library for Claude Code: TDD, debugging, collaboration patterns, and proven techniques

Code Review

Automated code review for pull requests using multiple specialized agents with confidence-based scoring

Context7

Upstash Context7 MCP server for up-to-date documentation lookup. Connects to Context7's hosted remote MCP server (https://mcp.context7.com/mcp) — no local Node.js or npx required — to pull version-specific documentation and code examples directly from source repositories into your LLM context. Authenticate with Context7 when prompted.

Code Simplifier

Agent that simplifies and refines code for clarity, consistency, and maintainability while preserving functionality

Playwright

Browser automation and end-to-end testing MCP server by Microsoft. Enables Claude to interact with web pages, take screenshots, fill forms, click elements, and perform automated browser testing workflows.