Data Studio Skills - Automations.app

Build and audit Google Data Studio (formerly Looker Studio) dashboards with skills for GA4, Search Console, Google Sheets, BigQuery, calculated fields, blends, filters, and secure report sharing.

Add to Claude
(opens in new tab)

What’s included

  • data-studio-bigquery-sourcePlan a scoped BigQuery table, view, or custom query for Data Studio, audit IAM and estimate query cost before using it.
  • data-studio-blend-and-joinDiagnose duplicate totals and missing rows in Data Studio blends. Match grain, keys, join type and filters across sources.
  • data-studio-calculated-fieldsWrite and validate Data Studio calculated fields for KPIs, weighted ratios, CASE groups, and null-aware comparisons.
  • data-studio-controls-date-filtersDesign Data Studio date ranges, dropdown filters and viewer controls that affect the intended charts and sources.
  • data-studio-dashboard-briefPlan a Data Studio or Looker Studio dashboard, choose KPIs, and specify a report layout for a real business decision.
  • data-studio-freshness-and-performanceDiagnose stale, slow, or quota-limited Data Studio reports by isolating source lag, caching, query cost, and chart load.
View all plugins

Small Business

Pre-built small business workflows to help you run and grow your business. Supports a majority of the tools you already use. You approve every step that touches money or customers. Install and then ask Claude to help you get onboarded.

Add Small Business in Claude (opens in new tab)

Notion

Auto-connect

Connect your Notion workspace to search, update, and power workflows across tools

Add Notion in Claude (opens in new tab)

Supabase

Auto-connect

Manage databases, authentication, and storage

Add Supabase in Claude (opens in new tab)

Cloudflare

Build websites and applications, and manage your Cloudflare account

Add Cloudflare in Claude (opens in new tab)

Google Drive

Search, read, and upload files instantly

Add Google Drive in Claude (opens in new tab)

Microsoft 365

Access SharePoint, OneDrive, Outlook, and Teams directly in Claude

Add Microsoft 365 in Claude (opens in new tab)