Databases on AWS

Expert database guidance for the AWS database portfolio. Design schemas, execute queries, handle migrations, and choose the right database for your workload.

Add to Claude
(opens in new tab)
  • Developer tierVerified plugins come from developers whose identity Anthropic has verified. Learn more. Verified
  • Install in
  • Installs 2,495

Expert database guidance for the AWS database portfolio. Design schemas, execute queries, handle migrations, and choose the right database for your workload.

What’s included

  • Aurora DsqlRuns on your computer
  • AwsknowledgeConnects to knowledge-mcp.global.api.aws
  • CloudwatchRuns on your computer

  • dsqlBuild with Aurora DSQL — manage schemas, execute queries, handle migrations, diagnose query plans, diagnose cluster performance, load data, and develop applications with a serverless, distributed SQL…

  • PostToolUseRuns after a tool call
View all plugins

Supabase

Auto-connect

Manage databases, authentication, and storage

Add Supabase in Claude (opens in new tab)

Cloudflare

Build websites and applications, and manage your Cloudflare account

Add Cloudflare in Claude (opens in new tab)

Notion

Auto-connect

Connect your Notion workspace to search, update, and power workflows across tools

Add Notion in Claude (opens in new tab)

Atlassian

Auto-connect

Search, read and update Jira, Confluence, Bitbucket, Loom and other Atlassian apps with your existing Atlassian permissions.

Add Atlassian in Claude (opens in new tab)

Superpowers

Core skills library for Claude Code: TDD, debugging, collaboration patterns, and proven techniques

Add Superpowers in Claude (opens in new tab)

Vercel

Auto-connect

Analyze, debug, and manage projects and deployments

Add Vercel in Claude (opens in new tab)