Databricks

Databricks skills for the CLI, Apps, Lakebase, Model Serving, Lakeflow Jobs, Spark Declarative Pipelines, Declarative Automation Bundles (DABs), and classic-to-serverless migration.

Add to Claude
(opens in new tab)

Databricks skills for the CLI, Apps, Lakebase, Model Serving, Lakeflow Jobs, Spark Declarative Pipelines, Declarative Automation Bundles (DABs), and classic-to-serverless migration.

What’s included

  • databricks-agent-bricksCreate Agent Bricks: Knowledge Assistants (KA) for document Q&A and Supervisor Agents for multi-agent orchestration (MAS).
  • databricks-ai-functionsUse Databricks built-in AI Functions (ai_classify, ai_extract, ai_summarize, ai_mask, ai_translate, ai_fix_grammar, ai_gen, ai_analyze_sentiment, ai_similarity, ai_parse_document, ai_prep_search, ai_q…
  • databricks-ai-runtimeDatabricks AI Runtime, the `databricks air` CLI commands for submitting and managing GPU training workloads on Databricks serverless compute. Use for: writing and submitting `databricks air` workload…
  • databricks-aibi-dashboardsCreate Databricks AI/BI dashboards. Must use when creating, updating, or deploying Lakeview dashboards as Databricks Dashboard have a unique json structure. CRITICAL: You MUST test ALL SQL queries via…
  • databricks-app-designDesign the UX of custom-code Databricks Apps (AppKit/React) data screens — KPI/overview pages, reports, charts, tables, and Genie/chat data assistants — mapped to concrete AppKit components. Use when…
  • databricks-appsBuild apps on Databricks Apps platform. Use when asked to create data apps, analytics tools, or custom interactive visualizations. A plain "create a dashboard" request means a managed AI/BI (Lakeview)…

  • /doctorRead-only Databricks health check: CLI, profiles, auth validity via one API call. Pass `full` to also check compute and recent job failures.
  • /setupSet up Databricks CLI auth: install check, then an OAuth / PAT / service-principal profile (workspace or account-level), then verify.

  • PostToolUseRuns after a tool call
  • SessionStartRuns when a session starts
  • UserPromptSubmitRuns when a prompt is submitted
View all plugins

Supabase

Auto-connect

Manage databases, authentication, and storage

Add Supabase in Claude (opens in new tab)

Small Business

Pre-built small business workflows to help you run and grow your business. Supports a majority of the tools you already use. You approve every step that touches money or customers. Install and then ask Claude to help you get onboarded.

Add Small Business in Claude (opens in new tab)

Cloudflare

Build websites and applications, and manage your Cloudflare account

Add Cloudflare in Claude (opens in new tab)

Lovable

Auto-connect

Build, iterate, inspect, and deploy Lovable apps

Add Lovable in Claude (opens in new tab)

Notion

Auto-connect

Connect your Notion workspace to search, update, and power workflows across tools

Add Notion in Claude (opens in new tab)

Figma

Auto-connect

Generate diagrams and better code from Figma context

Add Figma in Claude (opens in new tab)