Databricks Genie

Ground your agent in Genie's trusted data insights.

Add to Claude
(opens in new tab)

The Databricks Genie connector exposes Genie as an agentic analytics tool over MCP. Claude sends a natural-language question, and Genie searches your enterprise structured and unstructured data, writes SQL, and returns an answer grounded in the Genie ontology with deep links back to your cited Databricks sources. Unity Catalog permissions are always enforced, so users and agents can only query data they're allowed to access. Ask with view_ask/genie_ask, get responses with genie_poll_response, and fetch full query datasets with genie_get_query_result if needed. Pass a conversation id to ask follow-ups in the same context. Clients that support MCP Apps render an interactive View showing Genie's progress, visualizations, and results inline.

Tools

  • genie_ask
  • genie_poll_response
  • genie_get_query_result
  • genie_cancel_response
  • view_ask

Only use plugins from developers you trust. Anthropic does not control which tools developers make available and cannot verify that they will work as intended or that they won’t change.

View all plugins

Notion

Auto-connect

Connect your Notion workspace to search, update, and power workflows across tools

By Notion

Add Notion in Claude (opens in new tab)

Supabase

Auto-connect

Manage databases, authentication, and storage

By Supabase

Add Supabase in Claude (opens in new tab)

Small Business

Pre-built small business workflows to help you run and grow your business. Supports a majority of the tools you already use. You approve every step that touches money or customers. Install and then ask Claude to help you get onboarded.

Skills · anthropics/knowledge-work-plugins

Add Small Business in Claude (opens in new tab)

Airtable

Bring your structured data to Claude

By Airtable

Add Airtable in Claude (opens in new tab)

Cloudflare

Build websites and applications, and manage your Cloudflare account

By Cloudflare

Add Cloudflare in Claude (opens in new tab)

Lovable

Auto-connect

Build, iterate, inspect, and deploy Lovable apps

By Lovable

Add Lovable in Claude (opens in new tab)