DataCamp

DataCamp catalog and team admin for your AI assistant

Add to Claude
(opens in new tab)

Give your AI assistant direct access to DataCamp's full catalog of courses, tutorials, projects, and exercises. Search by keyword, look up any course or exercise by ID, or retrieve summaries on demand—no sign-in required.

Authenticate to unlock team admin: manage groups, members, and assignments. Run live reporting on progress, engagement, and adoption to track how learning is landing across your organization.

Tools

  • add_member_to_group_assignment
  • add_team_member
  • approve_waitlist_entry
  • archive_custom_track
  • archive_group_assignment
  • create_custom_track
  • create_custom_track_external_resource
  • create_group_assignment
  • create_invite_link
  • create_team
  • delete_group_assignment
  • delete_team
  • deny_waitlist_entry
  • edit_custom_track
  • get_blog
  • get_certification
  • get_cheat_sheet
  • get_code_along
  • get_competition
  • get_course
  • get_custom_track
  • get_custom_track_enrollees
  • get_exercise
  • get_group

Only use plugins from developers you trust. Anthropic does not control which tools developers make available and cannot verify that they will work as intended or that they won’t change.

View all plugins

Coursera

Transform your prompts into active skill-building

Add Coursera in Claude (opens in new tab)

Articulate

Build interactive training right from Claude

Add Articulate in Claude (opens in new tab)

Brisk Teaching

Turn your ideas into interactive student activities, standards-aligned materials, and teaching resources

Add Brisk Teaching in Claude (opens in new tab)

ClickFunnels

Connect Claude to ClickFunnels to view, create, and update your funnels, contacts, courses, and store data.

Add ClickFunnels in Claude (opens in new tab)

O’Reilly

Discover O'Reilly's expert learning content

Add O’Reilly in Claude (opens in new tab)

Udemy Business

Search and explore skill-building resources

Add Udemy Business in Claude (opens in new tab)