Datadog

Use Datadog directly in Claude Code through a preconfigured Datadog MCP server. Query logs, metrics, traces, dashboards, and more through natural conversation. This plugin is in preview.

  • Install in
  • Plugin source View source
  • Installs 15,678

Use Datadog directly in Claude Code through a preconfigured Datadog MCP server. Query logs, metrics, traces, dashboards, and more through natural conversation. This plugin is in preview.

Other plugins

Frontend Design

Frontend design skill for UI/UX implementation

Superpowers

Core skills library for Claude Code: TDD, debugging, collaboration patterns, and proven techniques

Code Review

Automated code review for pull requests using multiple specialized agents with confidence-based scoring

Context7

Upstash Context7 MCP server for up-to-date documentation lookup. Connects to Context7's hosted remote MCP server (https://mcp.context7.com/mcp) — no local Node.js or npx required — to pull version-specific documentation and code examples directly from source repositories into your LLM context. Authenticate with Context7 when prompted.

Code Simplifier

Agent that simplifies and refines code for clarity, consistency, and maintainability while preserving functionality

Playwright

Browser automation and end-to-end testing MCP server by Microsoft. Enables Claude to interact with web pages, take screenshots, fill forms, click elements, and perform automated browser testing workflows.