Datadog

Debug and resolve issues using Datadog telemetry

Add to Claude
(opens in new tab)

Analyze, investigate, and act on your Datadog telemetry directly from Claude using natural language. Ask questions about your production applications. Identify, visualize, and remediate issues in your critical services. Run agentic loops to ensure you continue to maintain good observability and service management posture.

Tools

  • search_datadog_logs
  • analyze_datadog_logs
  • search_datadog_events
  • aggregate_events
  • get_datadog_metric
  • search_datadog_metrics
  • get_datadog_metric_context
  • search_datadog_monitors
  • get_datadog_trace
  • search_datadog_spans
  • aggregate_spans
  • search_datadog_incidents
  • get_datadog_incident
  • search_datadog_hosts
  • search_datadog_services
  • search_datadog_service_dependencies
  • search_datadog_dashboards
  • get_datadog_notebook
  • search_datadog_notebooks
  • create_datadog_notebook
  • edit_datadog_notebook
  • search_datadog_rum_events
  • aggregate_rum_events
  • submit_mcp_feedback

Only use plugins from developers you trust. Anthropic does not control which tools developers make available and cannot verify that they will work as intended or that they won’t change.

View all plugins

Supabase

Auto-connect

Manage databases, authentication, and storage

By Supabase

Add Supabase in Claude (opens in new tab)

Vercel

Auto-connect

Analyze, debug, and manage projects and deployments

By Vercel

Add Vercel in Claude (opens in new tab)

Cloudflare

Build websites and applications, and manage your Cloudflare account

By Cloudflare

Add Cloudflare in Claude (opens in new tab)

Netlify

Create, deploy, manage, and secure websites on Netlify.

By Netlify

Add Netlify in Claude (opens in new tab)

Sentry

Search, query, and debug errors intelligently

By Sentry.io

Add Sentry in Claude (opens in new tab)

Atlassian

Auto-connect

Search, read and update Jira, Confluence, Bitbucket, Loom and other Atlassian apps with your existing Atlassian permissions.

By Atlassian

Add Atlassian in Claude (opens in new tab)