Prophecy DataGPT

Governed data work for business teams, right in Claude

Add to Claude
(opens in new tab)

Your business context. Prophecy's governed data work. Answers you can check and rerun, in Claude.

You know which accounts matter, what "on track" means and where the numbers break. What slows you down is the data work behind the answer: pulling, cleaning and joining messy data across systems. Prophecy DataGPT does that work end to end, from raw data to finished analysis and reports, without leaving the conversation.

Ask "Which regions are behind on pipeline this quarter?" DataGPT pulls CRM exports and warehouse tables, cleans and matches records, applies your rules, and returns the answer with the visual workflow behind it. Inspect any step, open the code, or say what to change in plain language.

For business teams:

Go from raw data to a trusted report in plain language, using your team's definitions

Turn messy, multi-tab Excel workbooks into clean tables on your data platform

Check any number: every answer comes with the workflow and code behind it

Rerun approved workflows on new data the same way every time, or schedule them

For data teams and IT:

Review and approve AI-built workflows instead of rebuilding them, backed by open code in Git

Run everything on the Snowflake, Databricks or BigQuery you already own, with no separate engine

Keep business-built work governed: traceable to source, separated by team, access by invite or domain

Grow a knowledge graph from your catalogs that learns from every approved workflow

About Prophecy: since 2017, Prophecy has built governed, code-backed data workflows for the world's largest enterprises. DataGPT brings that engine into the AI tools your teams already use.

Try asking:

"Reconcile this month's invoice export against payments in Snowflake and flag mismatches."

"Count anything within $1 as a match, rerun, and share the unmatched list with my AP manager."

Get started free: sign up for a Prophecy account when you connect. If your company manages connectors, your admin can add it for everyone.

Tools

  • prophecy_add_connection
  • prophecy_ai
  • prophecy_ai_wait
  • prophecy_analysis
  • prophecy_analysis_sources
  • prophecy_analyze_excel
  • prophecy_attach_fabric
  • prophecy_audit_chart
  • prophecy_branches
  • prophecy_create_analysis
  • prophecy_create_pipeline
  • prophecy_create_project
  • prophecy_create_tables_from_gem
  • prophecy_databox
  • prophecy_databox_copy
  • prophecy_databox_create_folder
  • prophecy_databox_delete
  • prophecy_databox_download_file
  • prophecy_databox_list
  • prophecy_databox_move
  • prophecy_databox_preview_file
  • prophecy_databox_search
  • prophecy_databox_upload_file
  • prophecy_delete_analysis

Only use plugins from developers you trust. Anthropic does not control which tools developers make available and cannot verify that they will work as intended or that they won’t change.

View all plugins

Google Cloud BigQuery

BigQuery: Advanced analytical insights for agents

By Google

Add Google Cloud BigQuery in Claude (opens in new tab)

Notion

Auto-connect

Connect your Notion workspace to search, update, and power workflows across tools

By Notion

Add Notion in Claude (opens in new tab)

Supabase

Auto-connect

Manage databases, authentication, and storage

By Supabase

Add Supabase in Claude (opens in new tab)

Airtable

Bring your structured data to Claude

By Airtable

Add Airtable in Claude (opens in new tab)

Cloudflare

Build websites and applications, and manage your Cloudflare account

By Cloudflare

Add Cloudflare in Claude (opens in new tab)

Lovable

Auto-connect

Build, iterate, inspect, and deploy Lovable apps

By Lovable

Add Lovable in Claude (opens in new tab)