DataHub

Connect AI agents to enterprise data & context

Add to Claude
(opens in new tab)

DataHub's MCP server gives AI agents the enterprise context they need to work with your data. Surface curated knowledge — runbooks, FAQs, business definitions, and vocabularies — so agents operate with the same shared understanding as your teams. Search across datasets, dashboards, and pipelines, then pull ownership, governance policies, quality signals, and documentation to understand what you're looking at. Trace lineage at the table and column level. Surface real SQL queries to see how data is actually used. Apply tags, glossary terms, owners, and descriptions at scale. The context layer that makes AI agents enterprise-ready.

Tools

  • accept_or_reject_proposals
  • add_owners
  • add_related_terms
  • add_structured_properties
  • add_tags
  • add_terms
  • compare_glossary_term_versions
  • create_glossary_term
  • create_glossary_term_version
  • draft_sql_for_tables
  • get_dataset_queries
  • get_entities
  • get_glossary_term_versions
  • get_lineage
  • get_lineage_paths_between
  • get_me
  • grep_documents
  • list_lifecycle_stages
  • list_pending_proposals
  • list_schema_fields
  • note_metadata_observation
  • propose_create_glossary_term
  • propose_lifecycle_stage
  • remove_domains

Only use plugins from developers you trust. Anthropic does not control which tools developers make available and cannot verify that they will work as intended or that they won’t change.

View all plugins

Supabase

Auto-connect

Manage databases, authentication, and storage

By Supabase

Add Supabase in Claude (opens in new tab)

Vercel

Auto-connect

Analyze, debug, and manage projects and deployments

By Vercel

Add Vercel in Claude (opens in new tab)

Lovable

Auto-connect

Build, iterate, inspect, and deploy Lovable apps

By Lovable

Add Lovable in Claude (opens in new tab)

Google Cloud BigQuery

BigQuery: Advanced analytical insights for agents

By Google

Add Google Cloud BigQuery in Claude (opens in new tab)

Notion

Auto-connect

Connect your Notion workspace to search, update, and power workflows across tools

By Notion

Add Notion in Claude (opens in new tab)

Context7

Up-to-date docs for LLMs and AI code editors

By Context7

Add Context7 in Claude (opens in new tab)