DataHub Cloud

DataHub Cloud plugin — search the catalog, trace lineage, check data quality, and write SQL grounded in real metadata via the DataHub Cloud MCP server.

Add to Claude
(opens in new tab)

What’s included

  • datahub-setupVerify and troubleshoot the DataHub Cloud connection — confirm the MCP server is reachable, authentication is working, and Claude can access the catalog. Use when the user wants to set up DataHub, tes…
View all plugins

Notion

Auto-connect

Connect your Notion workspace to search, update, and power workflows across tools

Add Notion in Claude (opens in new tab)

Supabase

Auto-connect

Manage databases, authentication, and storage

Add Supabase in Claude (opens in new tab)

Vercel

Auto-connect

Analyze, debug, and manage projects and deployments

Add Vercel in Claude (opens in new tab)

Context7

Up-to-date docs for LLMs and AI code editors

Add Context7 in Claude (opens in new tab)

Cloudflare

Build websites and applications, and manage your Cloudflare account

Add Cloudflare in Claude (opens in new tab)

Small Business

Pre-built small business workflows to help you run and grow your business. Supports a majority of the tools you already use. You approve every step that touches money or customers. Install and then ask Claude to help you get onboarded.

Add Small Business in Claude (opens in new tab)