DataHub Skills

DataHub development and interaction toolkit with connector planning, PR review, catalog search, metadata enrichment, lineage tracing, data quality management, and connection setup skills

Add to Claude
(opens in new tab)

DataHub development and interaction toolkit with connector planning, PR review, catalog search, metadata enrichment, lineage tracing, data quality management, and connection setup skills

What’s included

  • datahub-connector-planningPlans new DataHub connectors by classifying the source system, researching it using a dedicated agent or inline research, and generating a _PLANNING.md blueprint with entity mapping and architecture d…
  • datahub-connector-pr-reviewReviews DataHub connector implementations against 22 golden standards for compliance, code quality, silent failures, test coverage, type design, and merge readiness. Use when reviewing connector code,…
  • datahub-enrichUse this skill when the user wants to add or update metadata in DataHub: descriptions, tags, glossary terms, ownership, deprecation, domains, data products, structured properties, documents, or field-…
  • datahub-evalsUse this skill to run DataHub's saved evals and report answers for judging. Triggers on: "run our evals", "run the eval suite", "run eval urn:li:eval:...", "how are our evals doing", "check for eval r…
  • datahub-lineageUse this skill when the user wants to explore lineage, trace data dependencies, perform impact analysis, find root causes, map data pipelines, or understand how data flows between systems. Triggers on…
  • datahub-mfe-configure-appConfigure a DataHub instance to load and display a Micro Frontend (MFE) app. Use when the user wants to register an MFE with DataHub, add an MFE to the nav sidebar, set up MFE config for local dev or…

  • /catalog-enrichAdd or update metadata in DataHub - descriptions, tags, glossary terms, ownership
  • /catalog-lineageExplore lineage, trace data dependencies, and perform impact analysis
  • /catalog-qualityManage data quality — assertions, incidents, and subscriptions
  • /catalog-searchSearch the DataHub catalog and answer questions about your data
  • /catalog-setupSet up DataHub connection, install CLI, configure authentication and default scopes
  • /connector-planningPlan a new DataHub connector - research the source system, map entities, design architecture, and create a planning document
  • /connector-reviewReview DataHub connector code for standards compliance and quality
  • /load-standardsRead and confirm all golden connector standard files have been loaded.

  • comment-resolution-checkerUse this agent when you need to verify whether a PR author has genuinely addressed previous review comments before re-review. This agent fetches review comments, classifies them by type (code change r…
  • connector-researcherResearch source systems for DataHub connector development. Gathers documentation, finds similar connectors, identifies entity mappings, and assesses implementation complexity. Returns structured findi…
  • connector-validatorRun provided validation scripts, analyze their output, and report results for DataHub connector verification steps. Handles extraction verification, capability checks, code quality gates, source conne…
  • metadata-searcherExecute DataHub search, browse, and lineage operations, retrieve entity metadata, and return structured results. Used by the datahub-search and datahub-lineage skills to delegate catalog queries. <exa…
View all plugins

Supabase

Auto-connect

Manage databases, authentication, and storage

Add Supabase in Claude (opens in new tab)

Lovable

Auto-connect

Build, iterate, inspect, and deploy Lovable apps

Add Lovable in Claude (opens in new tab)

Cloudflare

Build websites and applications, and manage your Cloudflare account

Add Cloudflare in Claude (opens in new tab)

Notion

Auto-connect

Connect your Notion workspace to search, update, and power workflows across tools

Add Notion in Claude (opens in new tab)

Figma

Auto-connect

Generate diagrams and better code from Figma context

Add Figma in Claude (opens in new tab)

Superpowers

Core skills library for Claude Code: TDD, debugging, collaboration patterns, and proven techniques

Add Superpowers in Claude (opens in new tab)