Dataiku Headless
Anthropic verifiedConnect your agent to Dataiku: inspect projects, datasets, recipes, ML, and agents with typed MCP tools, and drive Dataiku Cobuild to build project-level assets.
- Made by Dataiku
Other plugins
Frontend Design
Anthropic verifiedFrontend design skill for UI/UX implementation
Superpowers
Anthropic verifiedCore skills library for Claude Code: TDD, debugging, collaboration patterns, and proven techniques
Code Review
Anthropic verifiedAutomated code review for pull requests using multiple specialized agents with confidence-based scoring
Context7
Anthropic verifiedUpstash Context7 MCP server for up-to-date documentation lookup. Connects to Context7's hosted remote MCP server (https://mcp.context7.com/mcp) — no local Node.js or npx required — to pull version-specific documentation and code examples directly from source repositories into your LLM context. Authenticate with Context7 when prompted.
Code Simplifier
Anthropic verifiedAgent that simplifies and refines code for clarity, consistency, and maintainability while preserving functionality
Playwright
Anthropic verifiedBrowser automation and end-to-end testing MCP server by Microsoft. Enables Claude to interact with web pages, take screenshots, fill forms, click elements, and perform automated browser testing workflows.