Dataproc

Manage Dataproc clusters and jobs.

Add to Claude
(opens in new tab)

Manage Dataproc clusters and jobs.

What’s included

DataprocRuns on your computerConnector
View all plugins

Supabase

Auto-connect

Manage databases, authentication, and storage

Add Supabase in Claude (opens in new tab)

Vercel

Auto-connect

Analyze, debug, and manage projects and deployments

Add Vercel in Claude (opens in new tab)

Netlify

Create, deploy, manage, and secure websites on Netlify.

Add Netlify in Claude (opens in new tab)

Cloudflare

Build websites and applications, and manage your Cloudflare account

Add Cloudflare in Claude (opens in new tab)

Datadog

Auto-connect

Debug and resolve issues using Datadog telemetry

Add Datadog in Claude (opens in new tab)

Atlassian

Auto-connect

Search, read and update Jira, Confluence, Bitbucket, Loom and other Atlassian apps with your existing Atlassian permissions.

Add Atlassian in Claude (opens in new tab)