Datarails FinanceOS

Query and analyze your company's consolidated financial data from Datarails FinanceOS.

Add to Claude
(opens in new tab)

Datarails FinanceOS connects Claude to your company's consolidated financial data — actuals, budgets, forecasts, and business metrics. Ask questions in plain language and get answers grounded in your live finance tables: discover your org's defined business metrics and check their health, aggregate and filter raw finance tables, profile data quality, look up FX rates and DR.GET Excel functions, and browse your company profile, filebox, and org structure. Built for FP&A teams, controllers, and CFOs who want their numbers at their fingertips. The connector is read-only — it never creates, modifies, or deletes financial data in Datarails.

Tools

  • get_aggregation_result_by_alias
  • get_aggregation_result_by_id
  • get_company_profile_sections
  • get_connector_status
  • get_currency_rates
  • get_data_by_alias
  • get_data_by_id
  • get_distinct_values_result_by_alias
  • get_distinct_values_result_by_id
  • get_fields_by_id
  • get_org_users
  • get_workflow_guide
  • list_aliased_fields
  • list_business_metrics
  • list_company_profile_sections
  • list_data_models
  • list_filebox
  • list_xl_functions
  • profile_categorical_fields
  • profile_numeric_fields
  • start_aggregation_by_alias
  • start_aggregation_by_id
  • start_distinct_values_by_alias
  • start_distinct_values_by_id

Only use plugins from developers you trust. Anthropic does not control which tools developers make available and cannot verify that they will work as intended or that they won’t change.

View all plugins

Stripe

Payment processing and financial infrastructure tools

By Stripe

Add Stripe in Claude (opens in new tab)

Retiring January 2027. Send QuickBooks invoices, estimates, payment links; get reports, bills, customers, leads, payroll, benchmarks and loans. Move to Intuit QuickBooks to keep working in Claude.

By Intuit QuickBooks

Add [Retiring] Intuit QuickBooks in Claude (opens in new tab)

Xero

Access your Xero financials from any conversation

By Xero Limited

Add Xero in Claude (opens in new tab)

NetSuite

Connect Claude to NetSuite data for analysis & insights

By Oracle NetSuite

Add NetSuite in Claude (opens in new tab)

freee

freeeの各種プロダクトへのデータ下書作成、自動登録、登録済みデータの分析 / Draft, register, and analyze data across freee products

By freee K.K.

Add freee in Claude (opens in new tab)

Ramp

Auto-connect

Analyze spend and handle expenses, bills and approvals in Ramp

By Ramp

Add Ramp in Claude (opens in new tab)