DataRobot Agent Skills

DataRobot skills for AI/ML workflows — model training, deployment, predictions, feature engineering, monitoring, explainability, data preparation, App Framework CI/CD, and external agent monitoring.

Add to Claude
(opens in new tab)

DataRobot skills for AI/ML workflows — model training, deployment, predictions, feature engineering, monitoring, explainability, data preparation, App Framework CI/CD, and external agent monitoring.

What’s included

  • datarobot-agent-assistUse when the user wants to design, build, code, simulate, or deploy an AI agent (not a predictive model) to DataRobot; mentions agent_spec.md, dr-assist, datarobot-agent-assist, dress rehearsal, swarm…
  • datarobot-agent-assist-buildUse when the user wants to design, build, code, or deploy an AI agent on DataRobot; mentions agent_spec.md, dress rehearsal, the DataRobot agent template, LangGraph, CrewAI, LlamaIndex, NAT, Base agen…
  • datarobot-agent-assist-simulateUse when the user wants to adversarially test, evaluate, or harden an implemented AI agent before deployment; mentions swarm simulation, attack testing, persistence testing, evaluation criteria, or ev…
  • datarobot-agent-llm-selectionUse when the user wants to configure LLM integration for a DataRobot agent application. This skill helps to change LLM model, switch between the LLM integrations the project supports (LLM Gateway, a D…
  • datarobot-app-framework-cicdGuidance for setting up CI/CD pipelines for DataRobot application templates using GitLab, GitHub Actions, and Pulumi for infrastructure as code. Use when setting up CI/CD pipelines, configuring deploy…
  • datarobot-data-preparationTools and guidance for data upload, dataset management, data validation, and preparing data for DataRobot projects. Use when uploading datasets, managing data, or validating data for DataRobot.
View all plugins

Supabase

Auto-connect

Manage databases, authentication, and storage

Add Supabase in Claude (opens in new tab)

Lovable

Auto-connect

Build, iterate, inspect, and deploy Lovable apps

Add Lovable in Claude (opens in new tab)

Superpowers

Core skills library for Claude Code: TDD, debugging, collaboration patterns, and proven techniques

Add Superpowers in Claude (opens in new tab)

Vercel

Auto-connect

Analyze, debug, and manage projects and deployments

Add Vercel in Claude (opens in new tab)

Cloudflare

Build websites and applications, and manage your Cloudflare account

Add Cloudflare in Claude (opens in new tab)

Notion

Auto-connect

Connect your Notion workspace to search, update, and power workflows across tools

Add Notion in Claude (opens in new tab)