Microsoft Dataverse

Microsoft Dataverse plugin for coding agents, covering record CRUD, bulk data operations, advanced queries, schema and metadata, administration, security, environment management, and solution lifecycle through MCP, CLI, and SDK workflows.

  • Install in
  • Plugin source View source
  • Installs 2,707

Microsoft Dataverse Plugin empowers your AI coding agents to seamlessly connect with Microsoft Dataverse—the enterprise-grade data platform behind Dynamics 365 and Power Platform. Leveraging the official Dataverse MCP server, Dataverse CLI, Python SDK, and PAC CLI, this plugin enables you to build tables and forms, import or generate data, query and analyze records, deploy solutions across environments, and manage your tenant—entirely through natural language interactions, from initial setup to production deployment, without the need to toggle between multiple tools and skills.

Specialized agent skills intelligently orchestrate every aspect of the Dataverse workflow, including schema authoring, record creation and updates (CRUD), bulk data import, advanced queries and analytics, solution lifecycle management, environment administration, and security and access controls. The agent automatically selects the optimal tool for each task: MCP for straightforward reads and writes, the Python SDK for high-volume operations and analytics, Dataverse CLI for data-plane commands and MCP proxying, and PAC CLI for solution and tenant operations—eliminating the complexity of manual tool selection.

Getting started is simple: install the plugin and prompt your agent to "Connect to Dataverse" to initiate a streamlined, one-time setup that installs the Dataverse CLI, manages authentication, and registers the MCP server. Once connected, describe your goals in plain English and let your agent handle the rest. Example use cases include:

  • "Show me my open deals over $100K closing this quarter"
  • "Import this CSV into the contacts table"
  • "Create a customer feedback table with name, rating, and comment columns"
  • "Pull the schema and pack it into a solution"
  • "Bulk delete activities older than 2024"
  • "Add a teammate to the sales team on the dev environment"

Transform how you interact with enterprise data—making Dataverse accessible, secure, and easy to operate for both developers and business users.

Other plugins

Frontend Design

Frontend design skill for UI/UX implementation

Superpowers

Core skills library for Claude Code: TDD, debugging, collaboration patterns, and proven techniques

Code Review

Automated code review for pull requests using multiple specialized agents with confidence-based scoring

Context7

Upstash Context7 MCP server for up-to-date documentation lookup. Connects to Context7's hosted remote MCP server (https://mcp.context7.com/mcp) — no local Node.js or npx required — to pull version-specific documentation and code examples directly from source repositories into your LLM context. Authenticate with Context7 when prompted.

Code Simplifier

Agent that simplifies and refines code for clarity, consistency, and maintainability while preserving functionality

Playwright

Browser automation and end-to-end testing MCP server by Microsoft. Enables Claude to interact with web pages, take screenshots, fill forms, click elements, and perform automated browser testing workflows.