Microsoft Dataverse

Query, create, update, and search your Dataverse data

Add to Claude
(opens in new tab)

Connect AI assistants to Microsoft Dataverse to query, create, update, delete, and search data in Dataverse.

Tools

  • create_record
  • describe_table
  • list_tables
  • read_query
  • update_record
  • create_table
  • update_table
  • delete_table
  • delete_record
  • search
  • fetch

Only use plugins from developers you trust. Anthropic does not control which tools developers make available and cannot verify that they will work as intended or that they won’t change.

View all plugins

Notion

Auto-connect

Connect your Notion workspace to search, update, and power workflows across tools

By Notion

Add Notion in Claude (opens in new tab)

Supabase

Auto-connect

Manage databases, authentication, and storage

By Supabase

Add Supabase in Claude (opens in new tab)

Small Business

Pre-built small business workflows to help you run and grow your business. Supports a majority of the tools you already use. You approve every step that touches money or customers. Install and then ask Claude to help you get onboarded.

Skills · anthropics/knowledge-work-plugins

Add Small Business in Claude (opens in new tab)

Airtable

Bring your structured data to Claude

By Airtable

Add Airtable in Claude (opens in new tab)

Cloudflare

Build websites and applications, and manage your Cloudflare account

By Cloudflare

Add Cloudflare in Claude (opens in new tab)

Lovable

Auto-connect

Build, iterate, inspect, and deploy Lovable apps

By Lovable

Add Lovable in Claude (opens in new tab)