Day AI

Know everything about your prospects & customers with CRMx

Add to Claude
(opens in new tab)

Day AI is an AI-Native CRM that transforms emails, chats and meetings into richly-structured CRM data, stored in an LLM-optimized format for seamless and deep, relevant context retrieval. Use this Connector to give Claude direct access to your richly-structured customer data, enabling intelligent automation and decision-making grounded in real customer context.

Tools

  • open_sidebar
  • get_share_url
  • analyze_before_create_or_update
  • create_or_update_person_organization
  • create_or_update_opportunity
  • create_or_update_pipeline_stage
  • update_property_definition
  • read_crm_schema
  • read_object_history
  • search_related_objects
  • create_email_draft
  • send_email
  • create_page
  • update_page
  • create_view
  • keyword_search
  • create_action
  • get_assistant_actions
  • web_search
  • send_notification
  • dismiss_objects
  • update_assistant
  • create_custom_property
  • create_chart

Only use plugins from developers you trust. Anthropic does not control which tools developers make available and cannot verify that they will work as intended or that they won’t change.

View all plugins

HubSpot

Auto-connect

CRM context for every answer, insight, and action

Add HubSpot in Claude (opens in new tab)

Shopify

Build, manage, and analyze your Shopify store

Add Shopify in Claude (opens in new tab)

monday.com

Auto-connect

monday.com project management & CRM for projects, tasks, portfolios, boards, workflows, milestones, dependencies, forms, dashboards, cross-project portfolio status, and critical paths.

Add monday.com in Claude (opens in new tab)

Small Business

Pre-built small business workflows to help you run and grow your business. Supports a majority of the tools you already use. You approve every step that touches money or customers. Install and then ask Claude to help you get onboarded.

Add Small Business in Claude (opens in new tab)

Retiring January 2027. Send QuickBooks invoices, estimates, payment links; get reports, bills, customers, leads, payroll, benchmarks and loans. Move to Intuit QuickBooks to keep working in Claude.

Add [Retiring] Intuit QuickBooks in Claude (opens in new tab)

Apollo.io

Auto-connect

Find leads by hiring and funding signals, enrich contacts, and manage outreach sequences

Add Apollo.io in Claude (opens in new tab)