Dazzer

Dazzer for your AI: a memory you and your team's AI tools read from and save to. It connects your AI to Dazzer, where you sign in with your Dazzer account, and adds Dazzer's rules for using it as skills. It runs no hooks or scripts on your computer.

Add to Claude
(opens in new tab)

What’s included

  • DazzerConnects to graph.dazzer.io

  • capturing-what-settlesWhen work is captured into the memory: at each boundary where a decision, fact or correction settles, or a task finishes. It covers confirming what is already recorded, saving what is new, replacing w…
  • checking-before-answeringHow Dazzer answers from what is recorded: one live answer per question, the whole picture for a topic, the record for a name. It covers anchoring each claim in a returned record and what an empty answ…
  • handing-over-documentsHow a whole document reaches the memory and is read back. It covers handing over writing that was read with its description, sending a file or folder over the web, and reading one back quoted. It also…
  • keeping-your-placeHow an agent's working place survives a reset, a compaction or a fresh session. Keeping that place is part of what the person installed Dazzer for. It covers resuming when work carries on from an earl…
  • saving-and-correctingHow a record is saved and changed: one live answer per claim, a correction that replaces rather than duplicates, and subjects that only gather. Every fact carries a quoted source and its connections.
  • talking-with-the-personHow output is written for its reader: the reader named first, the answer or next action leading, plain words sized to the need. It covers jargon and padding left out, and one clear recommendation once…
  • using-dazzerThe entrance to a Dazzer memory: the verbs that read, save, correct, confirm, forget and track the work. It covers checking before answering and saving what settles with its source. It also covers tak…
View all plugins

Notion

Auto-connect

Connect your Notion workspace to search, update, and power workflows across tools

Add Notion in Claude (opens in new tab)

Superpowers

Core skills library for Claude Code: TDD, debugging, collaboration patterns, and proven techniques

Add Superpowers in Claude (opens in new tab)

ElevenLabs

Manage your ElevenAgents voice agents in your chat

Add ElevenLabs in Claude (opens in new tab)

Granola

Auto-connect

The AI notepad for meetings, now in Claude. Ask about your notes, transcripts and meeting context.

Add Granola in Claude (opens in new tab)

Zoom for Claude

Auto-connect

Search, recap, and act on your Zoom meetings

Add Zoom for Claude in Claude (opens in new tab)

monday.com

Auto-connect

monday.com project management & CRM for projects, tasks, portfolios, boards, workflows, milestones, dependencies, forms, dashboards, cross-project portfolio status, and critical paths.

Add monday.com in Claude (opens in new tab)