D&B Finance Analytics

Commercial credit decisioning and portfolio risk workflows for AI

Add to Claude
(opens in new tab)

Enable AI-powered credit decisioning, portfolio monitoring, and risk management workflows using trusted D&B data and analytics.

For inquiries, please contact anthropicleads@dnb.com

D&B Finance Analytics empowers finance and credit teams to verify businesses, evaluate financial and predictive risk, accelerate credit decisions, monitor portfolio health, and take action through AI assistants, agents, and enterprise applications. By combining trusted D&B business intelligence, financial risk insights, predictive analytics, and workflow capabilities, organizations can bring credit and portfolio management processes directly into AI-driven workflows.

Anchored by the global standard D‑U‑N‑S® Number and powered by the D&B Commercial Graph™, D&B Finance Analytics helps organizations reduce ambiguity, improve consistency, and make more confident commercial credit decisions at scale. It also enables teams to move from insight to action through portfolio management and workflow capabilities available within D&B Finance Analytics.

Use D&B Finance Analytics to:

Evaluate credit recommendation:

"What is the recommended credit limit for [Company Name], and what factors contributed to that recommendation?"

Assess business risk:

"Summarize the financial risk, payment behavior, and predictive risk indicators for [Company Name]."

Monitor portfolio health:

"Which customers in my portfolio show elevated risk or signs of deterioration?"

Prioritize risk management activities:

"Which customers should I review first based on recent alerts, exposure, and risk changes?"

Analyze ownership and corporate linkage:

"Show the ownership structure and related entities for [Company Name]."

Take action on portfolio:

"Create a folder named [Folder Name], move [Company Name] to the folder and assign Alert Profile [Alert Profile Name] to the folder."

Note: Requires a D&B Finance Analytics license.

Tools

  • fa_search_tool
  • get_company_ownership_tree
  • get_company_report
  • list_folders
  • manage_folder

Only use plugins from developers you trust. Anthropic does not control which tools developers make available and cannot verify that they will work as intended or that they won’t change.

View all plugins

Stripe

Payment processing and financial infrastructure tools

By Stripe

Add Stripe in Claude (opens in new tab)

Retiring January 2027. Send QuickBooks invoices, estimates, payment links; get reports, bills, customers, leads, payroll, benchmarks and loans. Move to Intuit QuickBooks to keep working in Claude.

By Intuit QuickBooks

Add [Retiring] Intuit QuickBooks in Claude (opens in new tab)

Xero

Access your Xero financials from any conversation

By Xero Limited

Add Xero in Claude (opens in new tab)

NetSuite

Connect Claude to NetSuite data for analysis & insights

By Oracle NetSuite

Add NetSuite in Claude (opens in new tab)

freee

freeeの各種プロダクトへのデータ下書作成、自動登録、登録済みデータの分析 / Draft, register, and analyze data across freee products

By freee K.K.

Add freee in Claude (opens in new tab)

Ramp

Auto-connect

Analyze spend and handle expenses, bills and approvals in Ramp

By Ramp

Add Ramp in Claude (opens in new tab)