dbt

Explore, query, and build with dbt projects

Add to Claude
(opens in new tab)

Discover, query, run, and manage your dbt projects directly from Claude. Browse models, sources, and lineage; query metrics from the semantic layer; and trigger jobs on the dbt platform. Make dbt a native part of your AI workflow that helps you understand your project, ship changes, and answer questions from your data faster, with full context and less friction.

Tools

  • execute_sql
  • text_to_sql
  • get_dimension_values
  • get_dimensions
  • get_entities
  • get_metrics_compiled_sql
  • list_metrics
  • list_saved_queries
  • query_metrics
  • get_all_macros
  • get_all_models
  • get_all_sources
  • get_exposure_details
  • get_exposures
  • get_lineage
  • get_macro_details
  • get_mart_models
  • get_model_children
  • get_model_details
  • get_model_health
  • get_model_parents
  • get_model_performance
  • get_related_models
  • get_seed_details

Only use plugins from developers you trust. Anthropic does not control which tools developers make available and cannot verify that they will work as intended or that they won’t change.

View all plugins

Supabase

Auto-connect

Manage databases, authentication, and storage

Add Supabase in Claude (opens in new tab)

Lovable

Auto-connect

Build, iterate, inspect, and deploy Lovable apps

Add Lovable in Claude (opens in new tab)

Cloudflare

Build websites and applications, and manage your Cloudflare account

Add Cloudflare in Claude (opens in new tab)

Notion

Auto-connect

Connect your Notion workspace to search, update, and power workflows across tools

Add Notion in Claude (opens in new tab)

Figma

Auto-connect

Generate diagrams and better code from Figma context

Add Figma in Claude (opens in new tab)

Superpowers

Core skills library for Claude Code: TDD, debugging, collaboration patterns, and proven techniques

Add Superpowers in Claude (opens in new tab)