dealpuffin

Saas coupon marketplace for early adopters

Add to Claude
(opens in new tab)

Dealpuffin helps Claude find and claim real SaaS promo codes, and helps founders list products, sync billing coupons (Stripe, Paddle, Polar), publish deals, attach verified proof points like MRR and uptime, and manage reviews — all through the Dealpuffin skill and remote MCP.

Tools

  • connect_coupon_provider
  • connect_proof_point
  • create_review
  • get_product
  • list_categories
  • list_my_coupons
  • list_wishes
  • publish_coupon
  • reveal_offer
  • search_offers
  • submit_feedback
  • submit_product
  • update_product
  • update_proof_config

Only use plugins from developers you trust. Anthropic does not control which tools developers make available and cannot verify that they will work as intended or that they won’t change.

View all plugins

Wispr Flow

Auto-connect

Your meetings, notes, and tasks from Wispr Flow — now native context for Claude.

Add Wispr Flow in Claude (opens in new tab)

Notion

Auto-connect

Connect your Notion workspace to search, update, and power workflows across tools

Add Notion in Claude (opens in new tab)

Atlassian

Auto-connect

Search, read and update Jira, Confluence, Bitbucket, Loom and other Atlassian apps with your existing Atlassian permissions.

Add Atlassian in Claude (opens in new tab)

Shopify

Build, manage, and analyze your Shopify store

Add Shopify in Claude (opens in new tab)

HubSpot

Auto-connect

CRM context for every answer, insight, and action

Add HubSpot in Claude (opens in new tab)

Linear

Auto-connect

Manage issues, projects & team workflows in Linear

Add Linear in Claude (opens in new tab)