Deel

Manage your global workforce, right in Claude.

Add to Claude
(opens in new tab)

Connect Claude to your Deel account and take action across your entire global workforce. Manage contracts, track payments, handle time-off, run payroll calculations, and query your HRIS data — all in natural language. Ask questions, get instant answers, and make decisions faster, securely. Whether you're managing a team of 5 or 5,000, Deel brings your people data and workflows directly into Claude.

Tools

  • add_off_cycle_payment_for_contract
  • add_workflow_actions
  • add_workflow_trigger
  • amend_contract
  • calculate_employment_cost
  • calculate_employment_cost_for_multiple_countries
  • calculate_eor_versus_entity_hiring_costs
  • calculate_take_home_pay
  • cancel_time_off_request
  • check_visa_requirement
  • create_analytics_tile
  • create_a_new_contract
  • create_contract_for_eor
  • create_invoice_adjustment
  • create_time_off_request
  • create_worker_access_token
  • download_employee_compliance_document_template
  • download_submitted_compliance_document
  • get_adjustments
  • get_advance_eligibility_check
  • get_analytics_metadata_by_entity_name
  • get_contract_payment_dates
  • get_current_organization
  • get_custom_field_from_people_by_id

Only use plugins from developers you trust. Anthropic does not control which tools developers make available and cannot verify that they will work as intended or that they won’t change.

View all plugins

Stripe

Payment processing and financial infrastructure tools

By Stripe

Add Stripe in Claude (opens in new tab)

Retiring January 2027. Send QuickBooks invoices, estimates, payment links; get reports, bills, customers, leads, payroll, benchmarks and loans. Move to Intuit QuickBooks to keep working in Claude.

By Intuit QuickBooks

Add [Retiring] Intuit QuickBooks in Claude (opens in new tab)

Gusto

Query and analyze your Gusto data

By Gusto

Add Gusto in Claude (opens in new tab)

Remote

Connect any AI to your Remote employment infrastructure

By Remote Technology Services, Inc.

Add Remote in Claude (opens in new tab)

Xero

Access your Xero financials from any conversation

By Xero Limited

Add Xero in Claude (opens in new tab)

Hostinger Connector

Manage your Hostinger services via Claude — deploy websites, launch eCommerce stores, configure domains and DNS, control VPS servers, run email marketing campaigns, and manage your subscriptions.

By Hostinger

Add Hostinger Connector in Claude (opens in new tab)