Deepcalc
Anthropic verifiedRead, check and change spreadsheets in Deepcalc; every change waits on a branch for the person.
- Made by system operator
Other plugins
Frontend Design
Anthropic verifiedFrontend design skill for UI/UX implementation
Superpowers
Anthropic verifiedCore skills library for Claude Code: TDD, debugging, collaboration patterns, and proven techniques
Code Review
Anthropic verifiedAutomated code review for pull requests using multiple specialized agents with confidence-based scoring
Context7
Anthropic verifiedUpstash Context7 MCP server for up-to-date documentation lookup. Connects to Context7's hosted remote MCP server (https://mcp.context7.com/mcp) — no local Node.js or npx required — to pull version-specific documentation and code examples directly from source repositories into your LLM context. Authenticate with Context7 when prompted.
Code Simplifier
Anthropic verifiedAgent that simplifies and refines code for clarity, consistency, and maintainability while preserving functionality
Playwright
Anthropic verifiedBrowser automation and end-to-end testing MCP server by Microsoft. Enables Claude to interact with web pages, take screenshots, fill forms, click elements, and perform automated browser testing workflows.