DeepEval

Skills for adding DeepEval evaluations, tracing, datasets, Confident AI reports, and iterative improvement loops to AI applications.

Add to Claude
(opens in new tab)

Skills for adding DeepEval evaluations, tracing, datasets, Confident AI reports, and iterative improvement loops to AI applications.

What’s included

  • deepevalDeepEval evaluation workflow for AI agents and LLM applications. TRIGGER when the user wants to evaluate or improve an AI agent, tool-using workflow, multi-turn chatbot, RAG pipeline, or LLM app; add…
  • deepeval-otelExport raw OpenTelemetry traces from an AI application to Confident AI's Observatory. TRIGGER when the user wants to send OpenTelemetry or OTLP traces/spans from an LLM app, agent, RAG pipeline, or ch…
  • deepeval-tracingInstrument an AI application with DeepEval's native tracing so its behavior is visible in Confident AI. TRIGGER when the user wants to add DeepEval tracing or @observe to an LLM app, agent, RAG pipeli…
View all plugins

Superpowers

Core skills library for Claude Code: TDD, debugging, collaboration patterns, and proven techniques

Add Superpowers in Claude (opens in new tab)

Supabase

Auto-connect

Manage databases, authentication, and storage

Add Supabase in Claude (opens in new tab)

Vercel

Auto-connect

Analyze, debug, and manage projects and deployments

Add Vercel in Claude (opens in new tab)

Playwright

Browser automation and end-to-end testing MCP server by Microsoft. Enables Claude to interact with web pages, take screenshots, fill forms, click elements, and perform automated browser testing workflows.

Add Playwright in Claude (opens in new tab)

Cloudflare

Build websites and applications, and manage your Cloudflare account

Add Cloudflare in Claude (opens in new tab)

Datadog

Auto-connect

Debug and resolve issues using Datadog telemetry

Add Datadog in Claude (opens in new tab)