DeepIP

Patent search, file history, and litigation tools

Add to Claude
(opens in new tab)

DeepIP is an AI patent intelligence platform. This connector lets Claude search patents and assignees, retrieve patent details, look up USPTO file history and cited prior art, search PTAB decisions, standards documents, non-patent literature, and case law (including German RIS), and run DeepIP claim-chart workflows for signed-in users.

DeepIP gives Claude search and retrieval over patent and IP-legal sources: keyword prior-art search and patent lookup, non-patent literature, telecom standards, prosecution file histories and cited prior art, USPTO PTAB decisions, German federal case law, and IP-office examination guidelines and manuals (MPEP, EPO Guidelines, UKIPO). Claim-chart analysis, context creation, and document import are not available on this connector. Every tool on this connector is read-only retrieval.

Setup: add the DeepIP MCP URL that matches your region as a custom connector in Claude, then sign in with a DeepIP account. United States: `https://app.deepip.ai/mcp`. Europe: `https://app.eu.deepip.ai/mcp`. Product docs: https://docs.deepip.ai/ — privacy: https://www.deepip.ai/privacy-policy.

Tools

  • getChunk
  • getDocumentMetadata
  • getFileHistory
  • getFileHistoryDocument
  • getGermanCaseLaw
  • getPatentDetails
  • getPriorArt
  • getPriorArtDocument
  • getPtabDecision
  • lookupDocumentsByNumber
  • searchAssignees
  • searchCaseLaw
  • searchGermanCaseLaw
  • searchNpl
  • searchPtabDecisions
  • searchStandards
  • standaloneSearch

Only use plugins from developers you trust. Anthropic does not control which tools developers make available and cannot verify that they will work as intended or that they won’t change.

View all plugins

Arca FDA, Trials & PubMed

Free biomedical research and regulatory intelligence: FDA guidance, warning letters, drug labels, device approvals & scientific literature, with original-source citations. No account needed.

Add Arca FDA, Trials & PubMed in Claude (opens in new tab)

Clio

Research the law, analyze dockets and develop case strategy with Clio Library and Clio Docket, with citations back to the sources.

Add Clio in Claude (opens in new tab)

DocSend

Manage data rooms, track engagement, and move deals forward with Dropbox DocSend in Claude

Add DocSend in Claude (opens in new tab)

Airwallex

Manage global finances

Add Airwallex in Claude (opens in new tab)

Zoho Sign

Digital signature workflows for businesses

Add Zoho Sign in Claude (opens in new tab)

SpotDraft

Search, review, and manage contracts from your SpotDraft workspace, right inside Claude.

Add SpotDraft in Claude (opens in new tab)