DeepL

Translate text and documents across 100+ languages, with your preferred styles applied

Add to Claude
(opens in new tab)

DeepL brings high-accuracy translation into Claude.

Translate text and entire documents across 100+ languages, control formality and tone, and rephrase or correct your writing, all from chat. Your organization's glossaries, style rules, and custom instructions are applied automatically, so terminology and brand voice stay consistent in every language.

Tools

  • correct-text
  • download-document
  • get-custom-instruction
  • get-document-status
  • get-glossary-dictionary-entries
  • get-glossary-info
  • get-source-languages
  • get-style-rule
  • get-target-languages
  • list-glossaries
  • list-style-rules
  • rephrase-text
  • translate-text
  • upload-document

Only use plugins from developers you trust. Anthropic does not control which tools developers make available and cannot verify that they will work as intended or that they won’t change.

View all plugins

Google Drive

Search, read, and upload files instantly

By Google

Add Google Drive in Claude (opens in new tab)

Microsoft 365

Access SharePoint, OneDrive, Outlook, and Teams directly in Claude

By Anthropic

Add Microsoft 365 in Claude (opens in new tab)

Slack

Auto-connect

Send messages, create canvases, and fetch Slack data

By Slack

Add Slack in Claude (opens in new tab)

Notion

Auto-connect

Connect your Notion workspace to search, update, and power workflows across tools

By Notion

Add Notion in Claude (opens in new tab)

Atlassian

Auto-connect

Search, read and update Jira, Confluence, Bitbucket, Loom and other Atlassian apps with your existing Atlassian permissions.

By Atlassian

Add Atlassian in Claude (opens in new tab)

Linear

Auto-connect

Manage issues, projects & team workflows in Linear

By Linear (Linear Orbit, Inc.)

Add Linear in Claude (opens in new tab)