Deepline

Find prospects, enrich work contacts and automate GTM workflows. Track account signals like hiring, funding and company news. Plan comparisons may promote Deepline’s paid plans. Your sending platform’s unsubscribe rules apply to outreach.

Add to Claude
(opens in new tab)

What’s included

  • account-signalsTrack account signals across a watchlist of companies. Use for hiring trends, funding rounds, company news, industry trends and a daily Slack digest.
  • build-tamBuild a Total Addressable Market list: size the audience, source companies from ICP filters, then find contacts at those companies at scale.
  • build-viewShare results or keep a recurring report through a view: a fixed URL on views.deepline.com that shows what a Play returns, with every run kept as a version. Use when results go to other people, inside…
  • clay-to-deeplineMigrate a customer’s tables and workflows to Deepline from a CSV, shared template, screenshots or pasted column settings. Draft Plays and identify missing logic before running anything.
  • deepline-ads-audiencesMatch a customer list against first-party records and create Google Customer Match or Meta Custom Audiences, or replace an existing Meta audience.
  • deepline-analyticsUse this skill when answering business analytics, RevOps, GTM metric, pipeline, revenue, funnel, customer, or warehouse questions with Deepline. Triggers on phrases like 'query Snowflake', 'analyze pi…
View all plugins

Small Business

Pre-built small business workflows to help you run and grow your business. Supports a majority of the tools you already use. You approve every step that touches money or customers. Install and then ask Claude to help you get onboarded.

Add Small Business in Claude (opens in new tab)

HubSpot

Auto-connect

CRM context for every answer, insight, and action

Add HubSpot in Claude (opens in new tab)

Notion

Auto-connect

Connect your Notion workspace to search, update, and power workflows across tools

Add Notion in Claude (opens in new tab)

Supabase

Auto-connect

Manage databases, authentication, and storage

Add Supabase in Claude (opens in new tab)

Shopify

Build, manage, and analyze your Shopify store

Add Shopify in Claude (opens in new tab)

monday.com

Auto-connect

monday.com project management & CRM for projects, tasks, portfolios, boards, workflows, milestones, dependencies, forms, dashboards, cross-project portfolio status, and critical paths.

Add monday.com in Claude (opens in new tab)