Defense.com Threat Analysis

Access your Defense.com portal to view open threats, security issues, and team workload

Add to Claude
(opens in new tab)

Connect Claude to your Defense.com portal to query open threats, security issues, and remediation status. Filter by risk level, source type, assignee, or keyword. View team workload and assignments. Includes interactive security training sessions. Supports 200+ source type aliases for natural language queries like 'show me pentest findings' or 'get m365 threats'.

Tools

  • get_biggest_risks
  • get_new_threats
  • get_threat_to_remediate_first
  • search_threats_by_keyword
  • get_latest_detections
  • get_threats_by_assignee
  • get_threats_by_source
  • get_threat_details_with_context
  • get_workload_analysis
  • generate_training_questions
  • get_training_for_threat
  • get_security_awareness_brief
  • start_training_session
  • submit_training_answer
  • get_training_hint
  • get_training_session_status

Only use plugins from developers you trust. Anthropic does not control which tools developers make available and cannot verify that they will work as intended or that they won’t change.

View all plugins

Google Drive

Search, read, and upload files instantly

By Google

Add Google Drive in Claude (opens in new tab)

Gmail

Draft replies, summarize threads, & search your inbox

By Google

Add Gmail in Claude (opens in new tab)

Google Calendar

Manage your schedule and coordinate meetings effortlessly

By Google

Add Google Calendar in Claude (opens in new tab)

Microsoft 365

Access SharePoint, OneDrive, Outlook, and Teams directly in Claude

By Anthropic

Add Microsoft 365 in Claude (opens in new tab)

Canva

Auto-connect

Search, create, autofill, and export Canva designs

By Canva

Add Canva in Claude (opens in new tab)

Slack

Auto-connect

Send messages, create canvases, and fetch Slack data

By Slack

Add Slack in Claude (opens in new tab)