Deid

Gives Claude the text of a document with names and other personal information replaced by placeholders, on your computer, and puts the original information back into Claude's answer there. Requires the Deid application on a Mac.

Add to Claude
(opens in new tab)
  • Developer tierVerified plugins come from developers whose identity Anthropic has verified. Learn more. Verified
  • Made by roselabs

What’s included

  • DeidRuns on your computer

  • deidWork on a document that holds personal information through the Deid application. Use when the user asks to work on the document open in Deid, to de-identify a file before working on it, or to put the…
View all plugins

Google Drive

Search, read, and upload files instantly

Add Google Drive in Claude (opens in new tab)

Microsoft 365

Access SharePoint, OneDrive, Outlook, and Teams directly in Claude

Add Microsoft 365 in Claude (opens in new tab)

Slack

Auto-connect

Send messages, create canvases, and fetch Slack data

Add Slack in Claude (opens in new tab)

Notion

Auto-connect

Connect your Notion workspace to search, update, and power workflows across tools

Add Notion in Claude (opens in new tab)

Atlassian

Auto-connect

Search, read and update Jira, Confluence, Bitbucket, Loom and other Atlassian apps with your existing Atlassian permissions.

Add Atlassian in Claude (opens in new tab)

Linear

Auto-connect

Manage issues, projects & team workflows in Linear

Add Linear in Claude (opens in new tab)