Delegating to Agents

Hand bounded work to another AI agent CLI or TUI (Codex, Cursor, Pi, Claude Code, Hermes) with a complete brief, an isolated workspace, watchable progress and results reported back up the chain. Adapted by Lex from SigmaStudioz from davidondrej/skills (MIT).

Add to Claude
(opens in new tab)

What’s included

delegating-to-agentsHand bounded work to another AI agent CLI or TUI (Codex, Cursor, Pi, Claude Code, Hermes) with a complete brief, an isolated workspace, progress updates you can watch, and results reported back up the…Skill
View all plugins

Superpowers

Core skills library for Claude Code: TDD, debugging, collaboration patterns, and proven techniques

Add Superpowers in Claude (opens in new tab)

Atlassian

Auto-connect

Search, read and update Jira, Confluence, Bitbucket, Loom and other Atlassian apps with your existing Atlassian permissions.

Add Atlassian in Claude (opens in new tab)

Supabase

Auto-connect

Manage databases, authentication, and storage

Add Supabase in Claude (opens in new tab)

Linear

Auto-connect

Manage issues, projects & team workflows in Linear

Add Linear in Claude (opens in new tab)

monday.com

Auto-connect

monday.com project management & CRM for projects, tasks, portfolios, boards, workflows, milestones, dependencies, forms, dashboards, cross-project portfolio status, and critical paths.

Add monday.com in Claude (opens in new tab)

Playwright

Browser automation and end-to-end testing MCP server by Microsoft. Enables Claude to interact with web pages, take screenshots, fill forms, click elements, and perform automated browser testing workflows.

Add Playwright in Claude (opens in new tab)