Delinea Secret Server

Work with Delinea Secret Server and the Delinea Platform from Claude: find and use secrets without exposing passwords, run SQL reports, and manage folders, users, groups, roles and access requests.

Other plugins

Frontend Design

Frontend design skill for UI/UX implementation

Superpowers

Core skills library for Claude Code: TDD, debugging, collaboration patterns, and proven techniques

Code Review

Automated code review for pull requests using multiple specialized agents with confidence-based scoring

Context7

Upstash Context7 MCP server for up-to-date documentation lookup. Connects to Context7's hosted remote MCP server (https://mcp.context7.com/mcp) — no local Node.js or npx required — to pull version-specific documentation and code examples directly from source repositories into your LLM context. Authenticate with Context7 when prompted.

Code Simplifier

Agent that simplifies and refines code for clarity, consistency, and maintainability while preserving functionality

Playwright

Browser automation and end-to-end testing MCP server by Microsoft. Enables Claude to interact with web pages, take screenshots, fill forms, click elements, and perform automated browser testing workflows.