Delulus Director

Course guidance for students of the Delulus Productions filmmaking course: story, Script Draft, characters, directing, performance, editing and video prompts.

Add to Claude
(opens in new tab)

What’s included

  • Delulus DirectorConnects to director.delulus.productions

  • course-routingUse for Delulus Productions course work with the Delulus Director connector: developing ideas, story and the Beat Map, the Script Draft, characters and Midjourney prompts, acting, editing, and writing…
View all plugins

Canva

Auto-connect

Search, create, autofill, and export Canva designs

Add Canva in Claude (opens in new tab)

Figma

Auto-connect

Generate diagrams and better code from Figma context

Add Figma in Claude (opens in new tab)

Frontend Design

Frontend design skill for UI/UX implementation

Add Frontend Design in Claude (opens in new tab)

vidIQ

Research and create for YouTube, Instagram & TikTok

Add vidIQ in Claude (opens in new tab)

Adobe

Design, combine, and edit with Adobe pro tools

Add Adobe in Claude (opens in new tab)

Design

Accelerate design workflows — critique, design system management, UX writing, accessibility audits, research synthesis, and dev handoff. From exploration to pixel-perfect specs.

Add Design in Claude (opens in new tab)