Denodo MCP Connector

Connect Claude Desktop to a Denodo Virtual DataPort database via MCP

Add to Claude
(opens in new tab)

This extension connects Claude Desktop to a running Denodo MCP Server, enabling AI-powered querying of Denodo Virtual DataPort databases. Supports three authentication modes: (1) Basic Auth with username and password; (2) OAuth bearer token — paste a static JWT, optionally with automatic refresh via a refresh token grant; (3) OAuth Authorization Code flow — a browser window opens for you to log in, and the connector handles token refresh silently from then on (uses PKCE for public clients). Requires a Denodo MCP Server (v9, build 20260317 or later) running and accessible.

Tools

  • get_database_schema
  • get_view_names
  • get_view_schema
  • run_vql_query
  • validate_vql_query
  • <database_name>_query_<tagged_view_name>

Only use plugins from developers you trust. Anthropic does not control which tools developers make available and cannot verify that they will work as intended or that they won’t change.

View all plugins

Google Drive

Search, read, and upload files instantly

By Google

Add Google Drive in Claude (opens in new tab)

Gmail

Draft replies, summarize threads, & search your inbox

By Google

Add Gmail in Claude (opens in new tab)

Google Calendar

Manage your schedule and coordinate meetings effortlessly

By Google

Add Google Calendar in Claude (opens in new tab)

Microsoft 365

Access SharePoint, OneDrive, Outlook, and Teams directly in Claude

By Anthropic

Add Microsoft 365 in Claude (opens in new tab)

Canva

Auto-connect

Search, create, autofill, and export Canva designs

By Canva

Add Canva in Claude (opens in new tab)

Slack

Auto-connect

Send messages, create canvases, and fetch Slack data

By Slack

Add Slack in Claude (opens in new tab)