Deploy on AWS

Deploy applications to AWS with architecture recommendations, cost estimates, and IaC deployment. Generate validated AWS architecture diagrams as draw.io XML.

  • Install in
  • Plugin source View source
  • Installs 10,426

Deploy applications to AWS through a guided five-stage workflow: analyze your codebase, receive service recommendations, get monthly cost estimates, generate Infrastructure as Code (CDK/CloudFormation), and execute deployments — all without leaving your editor. The plugin defaults to dev-sized configurations and makes straightforward decisions automatically, only prompting you when choices are genuinely ambiguous.

Three MCP servers power the experience: awsknowledge for architecture validation and AWS documentation, awspricing for real-time cost calculations, and awsiac for infrastructure-as-code best practices. Security defaults are applied during code generation, and a security check runs before every deployment.

How to use: Trigger the deploy skill with natural language prompts such as deploy to AWS, host on AWS, estimate AWS cost, or generate infrastructure. For production workloads, specify "production-ready" to get multi-AZ, redundant configurations instead of the default minimal setup. Requires AWS CLI with configured credentials.

Other plugins

Frontend Design

Frontend design skill for UI/UX implementation

Superpowers

Core skills library for Claude Code: TDD, debugging, collaboration patterns, and proven techniques

Code Review

Automated code review for pull requests using multiple specialized agents with confidence-based scoring

Context7

Upstash Context7 MCP server for up-to-date documentation lookup. Connects to Context7's hosted remote MCP server (https://mcp.context7.com/mcp) — no local Node.js or npx required — to pull version-specific documentation and code examples directly from source repositories into your LLM context. Authenticate with Context7 when prompted.

Code Simplifier

Agent that simplifies and refines code for clarity, consistency, and maintainability while preserving functionality

Playwright

Browser automation and end-to-end testing MCP server by Microsoft. Enables Claude to interact with web pages, take screenshots, fill forms, click elements, and perform automated browser testing workflows.