Descope

Descope authentication skills: integration, Auth0/Okta/WorkOS/Stytch/PingOne/Frontegg/FusionAuth migration, Terraform, FGA authorization schemas, security review, BYOS custom UI, and Descope flows

Add to Claude
(opens in new tab)
  • Developer tierVerified plugins come from developers whose identity Anthropic has verified. Learn more. Verified
  • Categories Engineering, APIs, Code

What’s included

  • auth-reviewStatic security review for authentication and authorization vulnerabilities. Use when the user invokes /auth-review, asks to audit auth, find identity breaches, review access control, hunt for IDOR/BO…
  • auth0-to-descopeUse this skill whenever anyone asks about migrating from Auth0 to Descope — whether they're a developer doing it themselves or a technical lead evaluating the move. Triggers on: "how do I migrate from…
  • azure-ad-b2c-to-descopeUse this skill whenever anyone asks about migrating from Azure AD B2C (Azure Active Directory B2C) to Descope — whether they're a developer doing it themselves or a technical lead evaluating the move.…
  • descope-authIntegrate Descope authentication into applications. Use when implementing login, signup, passwordless auth (OTP, Magic Link, Passkeys), OAuth, SSO, or MFA. Detects framework and provides targeted guid…
  • descope-byos-builderUse when building React "Bring Your Own Screen" (BYOS) custom UI on top of a Descope flow — reads the flow JSON (through the Descope MCP Server when connected, otherwise from Console exports), extract…
  • descope-fga-schemaAuthor, edit, or apply a Descope FGA schema using the ReBAC/ABAC DSL. Use this skill whenever the user asks to create a new FGA schema, modify an existing one, add types/relations/permissions/conditio…
View all plugins

Superpowers

Core skills library for Claude Code: TDD, debugging, collaboration patterns, and proven techniques

Add Superpowers in Claude (opens in new tab)

Supabase

Auto-connect

Manage databases, authentication, and storage

Add Supabase in Claude (opens in new tab)

Cloudflare

Build websites and applications, and manage your Cloudflare account

Add Cloudflare in Claude (opens in new tab)

Playwright

Browser automation and end-to-end testing MCP server by Microsoft. Enables Claude to interact with web pages, take screenshots, fill forms, click elements, and perform automated browser testing workflows.

Add Playwright in Claude (opens in new tab)

Atlassian

Auto-connect

Search, read and update Jira, Confluence, Bitbucket, Loom and other Atlassian apps with your existing Atlassian permissions.

Add Atlassian in Claude (opens in new tab)

Figma

Auto-connect

Generate diagrams and better code from Figma context

Add Figma in Claude (opens in new tab)