Descript

Transcribe, edit, clean up, and clip videos and podcasts

Add to Claude
(opens in new tab)

Descript is a video and podcast editor you direct from Claude. Start from a file, a link, or your Descript drive, and describe what you want: clean up a podcast episode, cut an interview down to its best moments, or turn a webinar into short social clips for TikTok, Instagram, or YouTube. Underlord, Descript’s AI editor, makes each edit in a Descript project you can open and finish by hand.

Key features:

- Edit video by transcript. Ask Claude to cut a section by what was said, trim an intro, or remove a retake.

- Clean up audio. Remove filler words and long pauses, and reduce background noise with Studio Sound.

- Make social clips. Find the strongest moments in a long recording and cut vertical clips with captions and speaker cropping.

- Caption and translate. Add captions to any video and translate subtitles into more than 60 languages.

- Polish the cut. Add titles, lower thirds, animated text, and b-roll. Blur or replace the background, and fix eye contact so the speaker looks directly into the camera.

- Add background music and sound effects. Put music in the intro, lower it when speaking starts, or add stock sound effects.

- Search and summarize. Find recordings in your Descript drive, summarize what was said, and draft show notes from the transcript.

- Publish and export. Create a shareable video link, export SRT subtitles, or send an editable timeline to Premiere Pro, DaVinci Resolve, or Final Cut Pro.

Try asking:

- “Remove the ums and long pauses, then cut this to 3 minutes.”

- “Find the three best moments in this interview and make vertical clips with captions.”

- “Make a 30-second promo from my footage, with music and b-roll.”

- “Add Spanish subtitles and export the SRT file.”

Tools

  • prompt_project_agent
  • transcribe_audio_video
  • import_media
  • publish_project
  • create_social_clips
  • export_transcript
  • export_timeline
  • search_drive
  • list_projects
  • get_project
  • import_drive_media
  • list_folders
  • get_drive_info
  • open_descript
  • import-claude-motion-from-url
  • wait_for_job
  • list_jobs
  • cancel_job
  • report_upload_status
  • send_feedback

Only use plugins from developers you trust. Anthropic does not control which tools developers make available and cannot verify that they will work as intended or that they won’t change.

View all plugins

Canva

Auto-connect

Search, create, autofill, and export Canva designs

By Canva

Add Canva in Claude (opens in new tab)

Figma

Auto-connect

Generate diagrams and better code from Figma context

By Figma

Add Figma in Claude (opens in new tab)

vidIQ

Research and create for YouTube, Instagram & TikTok

By vidIQ

Add vidIQ in Claude (opens in new tab)

Adobe

Design, combine, and edit with Adobe pro tools

By Adobe Inc.

Add Adobe in Claude (opens in new tab)

Spotify

Music and podcast recommendations, just for you.

By Spotify

Add Spotify in Claude (opens in new tab)

Miro

Access and create new content on Miro boards

By Miro

Add Miro in Claude (opens in new tab)