Descript

Descript is a video and podcast editor you direct from Claude. Describe what you want: clean up a podcast episode, cut an interview down to its best moments, or turn a webinar into short social clips. Descript can transcribe recordings, remove filler words and retakes, improve audio, add captions, and apply brand styles. Then publish the video, export captions or a timeline for another editor, or open the project in the Descript editor to finish by hand.

Add to Claude
(opens in new tab)

What’s included

  • article-to-videoTurns a blog post, article, or newsletter into a short video with its key points as on-screen text over stock b-roll and music, made for sound-off feeds like LinkedIn and Instagram.
  • batch-edit-recordingsRuns one edit across many recordings, like cleaning up every episode in a folder or making vertical versions of a series. Tests it on the first recording, then runs the rest and reports links. Use whe…
  • create-clipsClips the best moments of a long podcast, interview, or livestream into captioned TikToks, Reels, and YouTube Shorts, or audiograms for audio-only podcasts. Use when someone says "clip this episode" o…
  • create-social-adMakes a 15 to 60 second ad or promo for Reels, TikTok, Shorts, or LinkedIn from the user's own footage, product shots, or testimonials. Writes the hook and on-screen text, then cuts the ad. Use when s…
  • edit-podcast-recordingTurns a raw podcast or interview into a finished episode. Removes filler words, retakes, and pre-show chatter, and adds the user's intro, outro, or music. Video shows also get speaker cuts and lower-t…
  • edit-talking-head-videoTurns a raw talking-head recording, like a vlog, tutorial, or course lesson, into a finished video. Removes retakes and filler words, tightens the pacing, and adds layouts, lower-thirds, and b-roll fr…
View all plugins

Adobe

Design, combine, and edit with Adobe pro tools

Add Adobe in Claude (opens in new tab)

Small Business

Pre-built small business workflows to help you run and grow your business. Supports a majority of the tools you already use. You approve every step that touches money or customers. Install and then ask Claude to help you get onboarded.

Add Small Business in Claude (opens in new tab)

Miro

Access and create new content on Miro boards

Add Miro in Claude (opens in new tab)

Google Drive

Search, read, and upload files instantly

Add Google Drive in Claude (opens in new tab)

Microsoft 365

Access SharePoint, OneDrive, Outlook, and Teams directly in Claude

Add Microsoft 365 in Claude (opens in new tab)

Canva

Auto-connect

Search, create, autofill, and export Canva designs

Add Canva in Claude (opens in new tab)