Descrybe Legal Engine

Ground your work in clean, structured U.S. primary law

Add to Claude
(opens in new tab)

The Descrybe Connector gives Claude access to legal research tools for working with primary law. It can help analyze a research question, search cases by legal concept or exact wording, find cases from citations or messy references, extract authorities from pasted text, retrieve summaries, case PDFs, and focused opinion passages, search statutes and regulations, check case treatment status, find citing cases, and verify quoted language against known cases.

Tools

  • analyze_legal_question
  • search_cases_by_concept
  • search_case_text
  • find_case_from_reference
  • extract_case_references
  • get_case_details
  • get_case_pdf
  • get_case_passages
  • get_case_summary
  • search_laws_and_rules
  • check_case_status
  • find_cases_that_cite
  • verify_quote

Only use plugins from developers you trust. Anthropic does not control which tools developers make available and cannot verify that they will work as intended or that they won’t change.

View all plugins

Vercel

Auto-connect

Analyze, debug, and manage projects and deployments

By Vercel

Add Vercel in Claude (opens in new tab)

Context7

Up-to-date docs for LLMs and AI code editors

By Context7

Add Context7 in Claude (opens in new tab)

Stripe

Payment processing and financial infrastructure tools

By Stripe

Add Stripe in Claude (opens in new tab)

Microsoft Learn

Search trusted Microsoft docs to power your development

By Microsoft

Add Microsoft Learn in Claude (opens in new tab)

CoCounsel Legal

Thomson Reuters CoCounsel Legal, in Claude

By Thomson Reuters

Add CoCounsel Legal in Claude (opens in new tab)

Midpage Legal Research

Research US case law, statutes, and regulations, plus live dockets from federal and state courts.

By Midpage

Add Midpage Legal Research in Claude (opens in new tab)