Design

Accelerate design workflows — critique, design system management, UX writing, accessibility audits, research synthesis, and dev handoff. From exploration to pixel-perfect specs.

Add to Claude
(opens in new tab)

Accelerate design workflows — critique, design system management, UX writing, accessibility audits, research synthesis, and dev handoff.

You can use Design to:

Design Critique:
"Review this mockup for usability issues and consistency with our design system"

UX Writing:
"Write microcopy for our checkout flow error states"

Accessibility Audit:
"Audit this page design for WCAG 2.1 AA compliance issues"

Research Synthesis:
"Synthesize findings from our last 5 user interviews into actionable insights"

Other plugins

Slack

Slack AI tools for users and developers: interact with your workspace via the Slack MCP server and use skills to develop Slack apps.

Data

Write SQL, explore datasets, and generate insights faster. Build visualizations and dashboards, and turn raw data into clear stories for stakeholders.

Adobe

Brings together Adobe Creative Cloud tools for images, vectors, design, and video. Edit multiple assets at once, adapt for different platforms, and complete multi-step creative workflows for polished results.

ZoomInfo

Search companies and contacts, enrich leads, find lookalikes, and get AI-ranked contact recommendations. Pre-built skills chain multiple ZoomInfo tools into complete B2B sales workflows.

Apollo

Prospect, enrich leads, load outreach sequences, and query sales analytics with Apollo.io — one-click MCP server integration for Claude Code and Cowork.

BigQuery

Connect, query, and generate data insights for BigQuery datasets and data.