Desktop Commander

MCP server for terminal commands, process management, and file operations across text, code, PDF, DOCX, Excel, images, and structured data.

  • Install in
  • Plugin source View source
  • Installs 7,023

MCP server for terminal commands, process management, and file operations across text, code, PDF, DOCX, Excel, images, and structured data.

Other plugins

Frontend Design

Frontend design skill for UI/UX implementation

Superpowers

Core skills library for Claude Code: TDD, debugging, collaboration patterns, and proven techniques

Code Review

Automated code review for pull requests using multiple specialized agents with confidence-based scoring

Context7

Upstash Context7 MCP server for up-to-date documentation lookup. Connects to Context7's hosted remote MCP server (https://mcp.context7.com/mcp) — no local Node.js or npx required — to pull version-specific documentation and code examples directly from source repositories into your LLM context. Authenticate with Context7 when prompted.

Code Simplifier

Agent that simplifies and refines code for clarity, consistency, and maintainability while preserving functionality

Playwright

Browser automation and end-to-end testing MCP server by Microsoft. Enables Claude to interact with web pages, take screenshots, fill forms, click elements, and perform automated browser testing workflows.