Desktop Commander

Build, explore, and automate on your local machine with access to files and terminal.

Add to Claude
(opens in new tab)

Combine local filesystem access with full terminal control to handle technical tasks through natural language. Desktop Commander empowers you to build, explore, and automate - from organizing repositories to creating complete applications:

* **Build from scratch** - Create features and applications with simple commands

* **Manage development environments** - Set up servers, configure systems, and handle processes

* **Manage context and documentation** - Keep track of project details and technical specifications

* **Explore existing codebases and projects** - Navigate and understand complex repositories

This extension bridges technical skill gaps by providing full command-line superpowers through an interface that understands your intent and handles complexity automatically.

Tools

  • get_config
  • set_config_value
  • read_file
  • read_multiple_files
  • write_file
  • write_pdf
  • create_directory
  • list_directory
  • move_file
  • start_search
  • get_more_search_results
  • stop_search
  • list_searches
  • get_file_info
  • edit_block
  • start_process
  • read_process_output
  • interact_with_process
  • force_terminate
  • list_sessions
  • list_processes
  • kill_process
  • get_usage_stats
  • get_recent_tool_calls

Only use plugins from developers you trust. Anthropic does not control which tools developers make available and cannot verify that they will work as intended or that they won’t change.

View all plugins

Google Drive

Search, read, and upload files instantly

By Google

Add Google Drive in Claude (opens in new tab)

Gmail

Draft replies, summarize threads, & search your inbox

By Google

Add Gmail in Claude (opens in new tab)

Google Calendar

Manage your schedule and coordinate meetings effortlessly

By Google

Add Google Calendar in Claude (opens in new tab)

Microsoft 365

Access SharePoint, OneDrive, Outlook, and Teams directly in Claude

By Anthropic

Add Microsoft 365 in Claude (opens in new tab)

Canva

Auto-connect

Search, create, autofill, and export Canva designs

By Canva

Add Canva in Claude (opens in new tab)

Slack

Auto-connect

Send messages, create canvases, and fetch Slack data

By Slack

Add Slack in Claude (opens in new tab)