Desktop Steward

Let Claude work with your files safely through the Desktop Steward app on your computer: tidy and find files, fill in and sign PDFs, read bank statements and bills, find deadlines, check messages for scams. Asks before anything risky, every change can be undone. Works with the free Desktop Steward app.

Add to Claude
(opens in new tab)

What’s included

  • Desktop StewardConnects to relay.desktopsteward.com

  • desktop-stewardWork with files and paperwork on the user's computer through Desktop Steward. Use when the user asks to tidy or sort a folder, find duplicate photos, free disk space, find documents by topic, fill in…
View all plugins

Small Business

Pre-built small business workflows to help you run and grow your business. Supports a majority of the tools you already use. You approve every step that touches money or customers. Install and then ask Claude to help you get onboarded.

Add Small Business in Claude (opens in new tab)

Google Drive

Search, read, and upload files instantly

Add Google Drive in Claude (opens in new tab)

Microsoft 365

Access SharePoint, OneDrive, Outlook, and Teams directly in Claude

Add Microsoft 365 in Claude (opens in new tab)

Slack

Auto-connect

Send messages, create canvases, and fetch Slack data

Add Slack in Claude (opens in new tab)

Notion

Auto-connect

Connect your Notion workspace to search, update, and power workflows across tools

Add Notion in Claude (opens in new tab)

Atlassian

Auto-connect

Search, read and update Jira, Confluence, Bitbucket, Loom and other Atlassian apps with your existing Atlassian permissions.

Add Atlassian in Claude (opens in new tab)