DevExpress Blazor Components

DevExpress Blazor skills: AI Chat, charts, gauges, Grid, Treelist, Pivot Table, Scheduler, Combo Box, Ribbon, and Toolbar.

Add to Claude
(opens in new tab)
  • Developer tierVerified plugins come from developers whose identity Anthropic has verified. Learn more. Verified
  • Categories Engineering, Code

What’s included

  • DxdocsConnects to api.devexpress.com

  • devexpress-blazor-ai-chatGenerate and configure DevExpress Blazor AI Chat (DxAIChat) — an AI-powered chat UI for Blazor apps. Use for building conversational assistants, integrating providers (OpenAI, Azure OpenAI, Ollama, or…
  • devexpress-blazor-chartsGenerate and configure DevExpress Blazor Charts (DxChart, DxPieChart, DxPolarChart) for common chart types (line/bar/area/pie/donut/scatter/bubble/financial), data binding, axes, series, labels, toolt…
  • devexpress-blazor-comboboxBuild and configure the DevExpress Blazor ComboBox (DxComboBox) — a drop-down/select editor for Blazor Server, WebAssembly, and Hybrid apps. Use for data binding (sync/async), searching/filtering, gro…
  • devexpress-blazor-gaugesGenerate and configure DevExpress Blazor visualization components such as DxBarGauge, DxRangeSelector, DxSankey, DxSparkline, and DxMap. Use when building dashboards with gauges and range selection, S…
  • devexpress-blazor-gridBuild and configure the DevExpress Blazor Grid (DxGrid) — a full-featured data grid for Blazor Server, WebAssembly, and Hybrid apps. Use when binding tabular data (IEnumerable/IQueryable/EF Core/serve…
  • devexpress-blazor-pivot-tableBuild and configure the DevExpress Blazor Pivot Table (DxPivotTable) — an interactive pivot grid / cross-tab analysis component for Blazor. Use for pivot-style row/column aggregation (sum/count/avg/mi…
View all plugins

Superpowers

Core skills library for Claude Code: TDD, debugging, collaboration patterns, and proven techniques

Add Superpowers in Claude (opens in new tab)

Supabase

Auto-connect

Manage databases, authentication, and storage

Add Supabase in Claude (opens in new tab)

Cloudflare

Build websites and applications, and manage your Cloudflare account

Add Cloudflare in Claude (opens in new tab)

Playwright

Browser automation and end-to-end testing MCP server by Microsoft. Enables Claude to interact with web pages, take screenshots, fill forms, click elements, and perform automated browser testing workflows.

Add Playwright in Claude (opens in new tab)

Atlassian

Auto-connect

Search, read and update Jira, Confluence, Bitbucket, Loom and other Atlassian apps with your existing Atlassian permissions.

Add Atlassian in Claude (opens in new tab)

Figma

Auto-connect

Generate diagrams and better code from Figma context

Add Figma in Claude (opens in new tab)