DevExpress Office & PDF File API

DevExpress Office File API skills: Spreadsheet, Word Processing, legacy PDF, new PDF (CTP), Presentation, Barcode, Unit Conversion, Excel Export, Zip, and AI-Powered Extensions for headless .NET document automation.

Add to Claude
(opens in new tab)

What’s included

  • DxdocsConnects to api.devexpress.com

  • devexpress-office-file-api-ai-powered-extensionsBuild .NET applications with the DevExpress AI-Powered Extensions for Office File API to add NLP-powered document processing capabilities — proofreading, translation, and text transformation for Word…
  • devexpress-office-file-api-barcodeBuild .NET applications with the DevExpress Barcode Generation API for generating barcode images programmatically. Use when generating QR codes, Data Matrix, Code 128, EAN, UPC, PDF417, Aztec, GS1 bar…
  • devexpress-office-file-api-excel-exportBuild .NET applications with the DevExpress Excel Export Library for streaming generation of Excel files with low memory footprint. Use when generating large Excel reports, writing rows sequentially,…
  • devexpress-office-file-api-pdfBuild .NET applications with the DevExpress PDF Document API for creating, reading, editing, merging, signing, and extracting content from PDF files programmatically. Use when working with PDF documen…
  • devexpress-office-file-api-pdf-newCreate, load, modify, secure, and print PDF documents using the new DevExpress.Docs.Pdf API — a modern object-oriented DOM approach for .NET. Use for any PDF task in a project that references the DevE…
  • devexpress-office-file-api-presentationBuild .NET applications with the DevExpress Presentation API for creating, reading, modifying, and exporting PowerPoint presentations programmatically without Microsoft Office. Use when working with .…
View all plugins

Atlassian

Auto-connect

Search, read and update Jira, Confluence, Bitbucket, Loom and other Atlassian apps with your existing Atlassian permissions.

Add Atlassian in Claude (opens in new tab)

Superpowers

Core skills library for Claude Code: TDD, debugging, collaboration patterns, and proven techniques

Add Superpowers in Claude (opens in new tab)

Supabase

Auto-connect

Manage databases, authentication, and storage

Add Supabase in Claude (opens in new tab)

Linear

Auto-connect

Manage issues, projects & team workflows in Linear

Add Linear in Claude (opens in new tab)

Cloudflare

Build websites and applications, and manage your Cloudflare account

Add Cloudflare in Claude (opens in new tab)

Playwright

Browser automation and end-to-end testing MCP server by Microsoft. Enables Claude to interact with web pages, take screenshots, fill forms, click elements, and perform automated browser testing workflows.

Add Playwright in Claude (opens in new tab)