DevRev

Search and update your company's knowledge graph

Add to Claude
(opens in new tab)

Interact with your DevRev workspace to search your enterprise knowledge graph and manage customer-product relationships. Query and update issues, tickets, enhancements, and customer data.

Tools

  • create_issue
  • update_issue
  • get_issue
  • list_issues
  • create_ticket
  • update_ticket
  • get_ticket
  • get_enhancement
  • update_enhancement
  • list_enhancements
  • get_part
  • hybrid_search
  • get_org_user
  • fetch_object_context

Only use plugins from developers you trust. Anthropic does not control which tools developers make available and cannot verify that they will work as intended or that they won’t change.

View all plugins

Google Drive

Search, read, and upload files instantly

By Google

Add Google Drive in Claude (opens in new tab)

Opus Growth

Manage Google Ads, Meta Ads, Microsoft Advertising, TikTok Ads, LinkedIn Ads, ChatGPT Ads, Apple Ads, Snapchat Ads and Reddit Ads by chatting with AI

By Opus Growth

Add Opus Growth in Claude (opens in new tab)

Schedule posts, analyze, and manage social media with AI

By Metricool

Add Metricool Social Media Management in Claude (opens in new tab)

OpenAlex

Search 250M+ research papers, citations and authors

By OurResearch

Add OpenAlex in Claude (opens in new tab)

Buffer

Plan, schedule and analyze your social media posts

By Buffer

Add Buffer in Claude (opens in new tab)

Retiring January 2027. Send QuickBooks invoices, estimates, payment links; get reports, bills, customers, leads, payroll, benchmarks and loans. Move to Intuit QuickBooks to keep working in Claude.

By Intuit QuickBooks

Add [Retiring] Intuit QuickBooks in Claude (opens in new tab)