Dext

For accounting and bookkeeping firms: ask Dext about client data health, VAT and CT positions, aged debt, workflow and team capacity - across one client or your whole portfolio. Read-only.

Add to Claude
(opens in new tab)

Dext is the bookkeeping automation platform used by 12,000+ accounting and bookkeeping firms. This connector brings your practice data into Claude, so you can ask questions across your whole client portfolio instead of clicking through it.

Ask things like "which clients have high-severity data health issues?", "what's the VAT position for my practice this quarter?", or "where did the team's time actually go last month?" - and get an answer grounded in live Dext data.

What you can do:

Portfolio - list and filter clients by accounting integration, product, managed status, health score or next deadline. See who manages what and who has access.

Data health - surface active insights by severity, review workflow checks, and verify critical accounts (PAYE, dividends, DLA, entertainment) are configured correctly before you file.

Workflow - track flows by status, due date or assignee to see what's in progress, in review, or at risk across the practice.

UK tax prep - VAT return summaries with tax-code breakdowns, Corporation Tax estimates for an accounting period, P11D requirement checks, and assets eligible for Annual Investment Allowance.

Ledger detail - invoices, aged payables and receivables, fixed assets, journals and wages journals, plus live bank balances for clients connected to Xero.

Capacity - time spent by client, by colleague, or across the team.

Every tool is read-only. The connector reads from Dext and your connected accounting software; it does not create, edit or delete records, post journals or file returns. Access follows your existing Dext permissions, so users only see the practices and clients they can already see in the app.

Requires a Dext practice account. GDPR and ISO compliant - see trust.dext.com.

Tools

  • check_account_config
  • client_access
  • client_list
  • client_managers
  • client_users
  • colleague_time_spent
  • get_client_activity
  • get_client_stats
  • get_ct_estimate
  • get_vat_return
  • get_xero_bank_balances
  • invoice_lookup
  • list_aged_payables
  • list_aged_receivables
  • list_assets
  • list_checks
  • list_flows
  • list_insights
  • list_invoices
  • list_journals
  • list_wages_journals
  • organisations
  • practice_users
  • submit_feedback

Only use plugins from developers you trust. Anthropic does not control which tools developers make available and cannot verify that they will work as intended or that they won’t change.

View all plugins

Wispr Flow

Auto-connect

Your meetings, notes, and tasks from Wispr Flow — now native context for Claude.

By Wispr Flow

Add Wispr Flow in Claude (opens in new tab)

Notion

Auto-connect

Connect your Notion workspace to search, update, and power workflows across tools

By Notion

Add Notion in Claude (opens in new tab)

Atlassian

Auto-connect

Search, read and update Jira, Confluence, Bitbucket, Loom and other Atlassian apps with your existing Atlassian permissions.

By Atlassian

Add Atlassian in Claude (opens in new tab)

HubSpot

Auto-connect

CRM context for every answer, insight, and action

By HubSpot

Add HubSpot in Claude (opens in new tab)

Linear

Auto-connect

Manage issues, projects & team workflows in Linear

By Linear (Linear Orbit, Inc.)

Add Linear in Claude (opens in new tab)

Granola

Auto-connect

The AI notepad for meetings, now in Claude. Ask about your notes, transcripts and meeting context.

By Granola

Add Granola in Claude (opens in new tab)