Demographic and Health Surveys

Data from The Demographic and Health Surveys Program

Add to Claude
(opens in new tab)

The Demographic and Health Surveys (DHS) Program spans more than 90 countries and 450+ nationally representative household surveys on population, health, and nutrition. This MCP enables AI tools to query the DHS Program's public aggregate-indicator API to answer questions on fertility, mortality, maternal and child health, nutrition, family planning, and more. Results can be disaggregated by sex, age, residence, and wealth. No individual-level survey records are exposed; microdata access remains governed by DHS's existing registration flow. All results include appropriate citation (survey, country, year).

Tools

  • list_dhs_countries
  • list_dhs_surveys
  • list_dhs_indicators
  • search_dhs_indicators_by_text
  • get_dhs_indicator_profile
  • list_dhs_tags
  • list_dhs_survey_characteristics
  • resolve_dhs_filters
  • search_dhs_indicator_data
  • get_dhs_data_availability
  • list_dhs_datasets
  • list_dhs_publications
  • list_dhs_geometry
  • list_dhs_data_updates

Only use plugins from developers you trust. Anthropic does not control which tools developers make available and cannot verify that they will work as intended or that they won’t change.

View all plugins

Strava

Analyze, summarize, and explore your Strava data

By Strava, Inc.

Add Strava in Claude (opens in new tab)

athletedata

Connect Garmin, WHOOP, Oura, Apple Health and 40+ apps so Claude can analyse your training, sleep and HRV and send workouts straight to your watch.

By HealthspanOS AG

Add athletedata in Claude (opens in new tab)

Hevy

Hevy is a mobile app for tracking gym workouts. Analyse your workouts, build programs and save them to Hevy.

By Hevy Studios S.L.

Add Hevy in Claude (opens in new tab)

NPI Registry

Access US National Provider Identifier (NPI) Registry

By Anthropic

Add NPI Registry in Claude (opens in new tab)

ICD-10 Codes

Access ICD-10-CM and ICD-10-PCS code sets

By Anthropic

Add ICD-10 Codes in Claude (opens in new tab)

Rula

Find a mental health provider who gets you, and takes your insurance.

By Rula

Add Rula in Claude (opens in new tab)