Dice

Find active tech jobs on Dice

Add to Claude
(opens in new tab)

Access Dice's database of active tech jobs through conversational AI search. With 30+ years of tech-only specialization, Dice offers unparalleled breadth and depth—covering every tech discipline from AI/ML to cybersecurity, across companies of all sizes. Use natural language to search faster and more easily than ever. Ask for what you want conversationally, refine your criteria through chat, and navigate to real opportunities. Skip the complexity of traditional job board filters and narrow down your job search within Claude.

Tools

  • search_jobs

Only use plugins from developers you trust. Anthropic does not control which tools developers make available and cannot verify that they will work as intended or that they won’t change.

View all plugins

Indeed

Search for jobs on Indeed

Add Indeed in Claude (opens in new tab)

Upwork

Post jobs, hire talent, or find work

Add Upwork in Claude (opens in new tab)

Productivity

Manage tasks, plan your day, and build up memory of important context about your work. Syncs with your calendar, email, and chat to keep everything organized and on track.

Add Productivity in Claude (opens in new tab)

ZipRecruiter

Search ZipRecruiter jobs and apply without leaving Claude. Find remote, part time and full time jobs near you.

Add ZipRecruiter in Claude (opens in new tab)

Snagajob

Find your next job.

Add Snagajob in Claude (opens in new tab)

Outliner

New

Your Apple Notes, Reminders, Calendar, Contacts, Messages and Mail in Claude, through Outliner Pro on your Mac: the outliner command in Claude Code, the Outliner connector everywhere else

Add Outliner in Claude (opens in new tab)