Didit

Verify identities, screen for fraud, and monitor transactions in natural language

Add to Claude
(opens in new tab)

The Didit MCP server gives Claude access to a complete identity and fraud stack over natural language. Verify identities with ID checks, biometric liveness, and face matching; verify businesses with registry lookups, beneficial owners, and officer data; and screen people, companies, wallets, and transactions for AML and fraud risk. Create and manage verification sessions, build verification workflows with conditional branching and webhooks, run investigations across cases, blocklists, and review queues, and track billing, credit balance, and live conversion rates. Every action runs as the authenticated user and respects your existing Didit roles and permissions, with coverage across 220+ countries, 14,000+ document types, and 48+ languages, plus 500 free verifications every month.

Tools

  • didit_alert_configure
  • didit_alert_list
  • didit_allowlist_add
  • didit_analytics
  • didit_audit_log_list
  • didit_blocklist_add
  • didit_blocklist_get
  • didit_blocklist_remove
  • didit_branding_get
  • didit_branding_update
  • didit_case_create
  • didit_case_get
  • didit_case_list
  • didit_case_manage
  • didit_case_search
  • didit_case_statistics
  • didit_compliance_check_workflow
  • didit_compliance_generate_workflow
  • didit_compliance_interview_next
  • didit_compliance_profile_set
  • didit_compliance_requirements
  • didit_context_get
  • didit_lists_create
  • didit_lists_delete

Only use plugins from developers you trust. Anthropic does not control which tools developers make available and cannot verify that they will work as intended or that they won’t change.

View all plugins

Atlassian

Auto-connect

Search, read and update Jira, Confluence, Bitbucket, Loom and other Atlassian apps with your existing Atlassian permissions.

By Atlassian

Add Atlassian in Claude (opens in new tab)

Supabase

Auto-connect

Manage databases, authentication, and storage

By Supabase

Add Supabase in Claude (opens in new tab)

Vercel

Auto-connect

Analyze, debug, and manage projects and deployments

By Vercel

Add Vercel in Claude (opens in new tab)

Linear

Auto-connect

Manage issues, projects & team workflows in Linear

By Linear (Linear Orbit, Inc.)

Add Linear in Claude (opens in new tab)

Context7

Up-to-date docs for LLMs and AI code editors

By Context7

Add Context7 in Claude (opens in new tab)

Cloudflare

Build websites and applications, and manage your Cloudflare account

By Cloudflare

Add Cloudflare in Claude (opens in new tab)