Diffchecker
Anthropic verifiedCompare text, images, and spreadsheets, or redline Word and PDF documents, on your computer with Diffchecker Desktop.
- Made by Diffchecker
Other plugins
Frontend Design
Anthropic verifiedFrontend design skill for UI/UX implementation
Superpowers
Anthropic verifiedCore skills library for Claude Code: TDD, debugging, collaboration patterns, and proven techniques
Code Review
Anthropic verifiedAutomated code review for pull requests using multiple specialized agents with confidence-based scoring
Context7
Anthropic verifiedUpstash Context7 MCP server for up-to-date documentation lookup. Connects to Context7's hosted remote MCP server (https://mcp.context7.com/mcp) — no local Node.js or npx required — to pull version-specific documentation and code examples directly from source repositories into your LLM context. Authenticate with Context7 when prompted.
Code Simplifier
Anthropic verifiedAgent that simplifies and refines code for clarity, consistency, and maintainability while preserving functionality
Playwright
Anthropic verifiedBrowser automation and end-to-end testing MCP server by Microsoft. Enables Claude to interact with web pages, take screenshots, fill forms, click elements, and perform automated browser testing workflows.