Diffit

Quality, classroom-ready resources for anything

Add to Claude
(opens in new tab)

Get quality supplemental resources and differentiation support for any topic, skill or standard. Just ask Claude for what you need, and Diffit generates it while you watch. Open in Diffit to edit, add activities, and print or export to your favorite tool.

Tools

  • create_resource
  • get_resource_status

Only use plugins from developers you trust. Anthropic does not control which tools developers make available and cannot verify that they will work as intended or that they won’t change.

View all plugins

OpenAlex

Search 250M+ research papers, citations and authors

By OurResearch

Add OpenAlex in Claude (opens in new tab)

Lacuna Research

Literature search over 2.3M ML and AI papers with full text, author profiles and research directions.

By Tiptree Systems

Add Lacuna Research in Claude (opens in new tab)

SciSpace

Search 280M+ research papers for literature reviews, then build evidence tables with AI columns for methods, results, limitations and datasets

By SciSpace

Add SciSpace in Claude (opens in new tab)

Claude Academy

Search, read, and work through Claude Academy courses and tutorials

By Anthropic

Add Claude Academy in Claude (opens in new tab)

Jotform

Create forms, surveys, quizzes & analyze submissions

By Jotform

Add Jotform in Claude (opens in new tab)

Goony

Plans your whole week (classes, deadlines, gym, shifts, plans with friends) right from your chat with Claude.

By Goony

Add Goony in Claude (opens in new tab)