Digits

Track and analyze your finances with Digits

Add to Claude
(opens in new tab)

Turn your Digits financials into a live data feed for Claude. Get instant answers about transactions, balances, and financial statements, or configure Claude to automate recurring tasks — weekly cash summaries, burn rate alerts, board-ready reports.

Tools

  • list_businesses
  • select_business
  • list_business_users
  • query_transactions

Only use plugins from developers you trust. Anthropic does not control which tools developers make available and cannot verify that they will work as intended or that they won’t change.

View all plugins

Stripe

Payment processing and financial infrastructure tools

Add Stripe in Claude (opens in new tab)

Retiring January 2027. Send QuickBooks invoices, estimates, payment links; get reports, bills, customers, leads, payroll, benchmarks and loans. Move to Intuit QuickBooks to keep working in Claude.

Add [Retiring] Intuit QuickBooks in Claude (opens in new tab)

Small Business

Pre-built small business workflows to help you run and grow your business. Supports a majority of the tools you already use. You approve every step that touches money or customers. Install and then ask Claude to help you get onboarded.

Add Small Business in Claude (opens in new tab)

Xero

Access your Xero financials from any conversation

Add Xero in Claude (opens in new tab)

NetSuite

Connect Claude to NetSuite data for analysis & insights

Add NetSuite in Claude (opens in new tab)

freee

freeeの各種プロダクトへのデータ下書作成、自動登録、登録済みデータの分析 / Draft, register, and analyze data across freee products

Add freee in Claude (opens in new tab)