DirectBooker

Find great hotels, then book direct. Search, availability, and reservations.

Add to Claude
(opens in new tab)

DirectBooker — Book hotels direct for better rates and better service

DirectBooker helps you discover, compare, and book hotels at your destination for all your travel planning needs. Find accommodation in the right neighborhood, with the right vibe, and the amenities you need. See photos, real-time rates and availability for every property. Unlock member prices and special packages available only when you book directly.

And when you book, you book directly with the hotel on their official website, so you get the direct rate and keep everything you've earned: points, elite status and benefits, and exclusive member offers. DirectBooker helps you find great rates for booking independent and boutique hotels, as well as hotels from all major hotel brands worldwide, including Best Western, Choice, Hilton, Hyatt, Marriott, Radisson, and more.

From a last-minute airport room tonight to a resort or wellness retreat booked weeks ahead, DirectBooker helps you plan your trip and book smarter.

Direct is best. Better rates, better service, better travel.

Travel planning • hotel search • hotel booking • compare hotel rates • direct hotel deals • trip planning • accommodation • loyalty points & rewards • hotels • hotel • accommodations • booking • travel • resorts • hotel spas • pet friendly hotels • family friendly hotels • vacation planning • family travel

Tools

  • hotel-search
  • hotel-details
  • hotel-availability-lowest-direct-rate
  • hotel-lookup-by-name-and-coordinates
  • hotel-lookup-by-google-place-id
  • hotel-photos
  • create-context

Only use plugins from developers you trust. Anthropic does not control which tools developers make available and cannot verify that they will work as intended or that they won’t change.

View all plugins

Booking.com

Find hotels, homes and more

By Booking BV

Add Booking.com in Claude (opens in new tab)

Expedia

Plan travel: search flights and hotels with real-time prices and maps

By Expedia Group

Add Expedia in Claude (opens in new tab)

Kiwi.com

Search flights in Claude

By Kiwi.com

Add Kiwi.com in Claude (opens in new tab)

AccuWeather®

Hyper-local forecasts & alerts

By AccuWeather Inc.

Add AccuWeather® in Claude (opens in new tab)

lastminute.com

Search, compare and book flights, dynamic packages (flight + hotel) and hotels across global airlines and hotel suppliers.

By lastminute.com

Add lastminute.com in Claude (opens in new tab)

SlickTrip

Search flights, hotels and seats, then get alerted the moment a price drops.

By SlickTrip

Add SlickTrip in Claude (opens in new tab)