Discord

Discord channel for Claude Code — messaging bridge with built-in access control. Manage pairing, allowlists, and policy via /discord:access.

  • Install in
  • Plugin source View source
  • Installs 32,323

Discord messaging bridge with built-in access control. Manage pairing, allowlists, and policy via /discord:access.

Other plugins

Frontend Design

Frontend design skill for UI/UX implementation

Superpowers

Core skills library for Claude Code: TDD, debugging, collaboration patterns, and proven techniques

Code Review

Automated code review for pull requests using multiple specialized agents with confidence-based scoring

Context7

Upstash Context7 MCP server for up-to-date documentation lookup. Connects to Context7's hosted remote MCP server (https://mcp.context7.com/mcp) — no local Node.js or npx required — to pull version-specific documentation and code examples directly from source repositories into your LLM context. Authenticate with Context7 when prompted.

Code Simplifier

Agent that simplifies and refines code for clarity, consistency, and maintainability while preserving functionality

Playwright

Browser automation and end-to-end testing MCP server by Microsoft. Enables Claude to interact with web pages, take screenshots, fill forms, click elements, and perform automated browser testing workflows.