Discord Messages Skills by Automations.app

Independent writing skills developed by Automations.app for use with Discord. Not affiliated with, sponsored by, or endorsed by Discord. Draft channel messages, announcements, replies, forum posts, event reminders and community notices. 15 instruction-only skills; no account connection or sending.

Add to Claude
(opens in new tab)

What’s included

  • discord-announcement-writingWrite Discord community announcements, release notes, product updates and important notices using verified availability, impact and reader instructions.
  • discord-channel-thread-repliesDraft concise in-context Discord replies, thread starters, Q&A prompts and topic redirects while preserving context and avoiding unwanted pings.
  • discord-community-event-promotionsDraft Discord event promotion, reminder, agenda, cancellation and attendance copy with exact time zones and verified access details.
  • discord-community-reportingSummarize authorized aggregate Discord community communication outcomes and suggest editorial improvements without member profiling or private scraping.
  • discord-feedback-poll-designDesign neutral Discord community feedback prompts, poll questions and interpretable follow-ups without coercion, identity collection or fake engagement.
  • discord-forum-post-designDraft Discord forum post titles, first messages, useful tags and follow-up questions for organized community discussions and support.
View all plugins

Gmail

Draft replies, summarize threads, & search your inbox

Add Gmail in Claude (opens in new tab)

Microsoft 365

Access SharePoint, OneDrive, Outlook, and Teams directly in Claude

Add Microsoft 365 in Claude (opens in new tab)

Slack

Auto-connect

Send messages, create canvases, and fetch Slack data

Add Slack in Claude (opens in new tab)

Schedule posts, analyze, and manage social media with AI

Add Metricool Social Media Management in Claude (opens in new tab)

ClickUp

Auto-connect

Project management & collaboration for teams & agents

Add ClickUp in Claude (opens in new tab)

Windsor.ai

Instagram, Meta Ads, Google Ads, Google Analytics, Google Search Console, Google Business Profile, YouTube, TikTok, LinkedIn & 350+ sources. Report on them and manage ads and posts.

Add Windsor.ai in Claude (opens in new tab)