Display & Video 360 by Markifact

Create, manage and report on DV360 in Claude. Markifact's Display & Video 360 MCP builds campaigns, insertion orders and line items, manages budgets, pacing, targeting, channels and keyword lists, and pulls reports. Every change waits for your approval.

Other plugins

Frontend Design

Frontend design skill for UI/UX implementation

Superpowers

Core skills library for Claude Code: TDD, debugging, collaboration patterns, and proven techniques

Code Review

Automated code review for pull requests using multiple specialized agents with confidence-based scoring

Context7

Upstash Context7 MCP server for up-to-date documentation lookup. Connects to Context7's hosted remote MCP server (https://mcp.context7.com/mcp) — no local Node.js or npx required — to pull version-specific documentation and code examples directly from source repositories into your LLM context. Authenticate with Context7 when prompted.

Code Simplifier

Agent that simplifies and refines code for clarity, consistency, and maintainability while preserving functionality

Playwright

Browser automation and end-to-end testing MCP server by Microsoft. Enables Claude to interact with web pages, take screenshots, fill forms, click elements, and perform automated browser testing workflows.