Display & Video 360 Skills - Automations.app

12 AI agent skills for Google Display & Video 360 (DV360): programmatic campaign planning, PMP deals, pacing, creative, Floodlight, reporting and experiments.

Add to Claude
(opens in new tab)

What’s included

  • dv360-account-accessAudit DV360 account access, user roles, advertiser IDs, report permissions, and approval boundaries.
  • dv360-attribution-reconciliationReconcile DV360 performance with Floodlight, Campaign Manager 360, commerce or analytics reports.
  • dv360-brand-suitabilityAudit DV360 brand suitability, inventory restrictions, exclusions and measurement coverage without changing targeting.
  • dv360-budget-pacingDiagnose DV360 insertion-order and line-item budget pacing using a flight-aware spend forecast.
  • dv360-campaign-planningPlan DV360 campaigns, insertion orders and line items by objective, inventory, audience and conversion measurement.
  • dv360-creative-qaReview DV360 creative formatting, preview, landing destinations, creative approval and inventory compatibility.
View all plugins

vidIQ

Research and create for YouTube, Instagram & TikTok

Add vidIQ in Claude (opens in new tab)

Schedule posts, analyze, and manage social media with AI

Add Metricool Social Media Management in Claude (opens in new tab)

Windsor.ai

Instagram, Meta Ads, Google Ads, Google Analytics, Google Search Console, Google Business Profile, YouTube, TikTok, LinkedIn & 350+ sources. Report on them and manage ads and posts.

Add Windsor.ai in Claude (opens in new tab)

Small Business

Pre-built small business workflows to help you run and grow your business. Supports a majority of the tools you already use. You approve every step that touches money or customers. Install and then ask Claude to help you get onboarded.

Add Small Business in Claude (opens in new tab)

Windsor.ai for Social Media

Analyze and post organic social content across Instagram, Facebook, TikTok, YouTube, LinkedIn, Threads and Google Business Profile. Reply to comments and reviews, update videos and listings.

Add Windsor.ai for Social Media in Claude (opens in new tab)

Analyze Instagram, Meta Ads (Facebook Ads), Google Ads, Google Analytics 4, YouTube, Search Console, TikTok, Google Business Profile and Facebook Pages in Claude, Cowork and Claude Code through Windsor.ai, along with LinkedIn, Shopify, Google Merchant Center, Amazon, Threads, Microsoft Ads, GoHighLevel, HubSpot, Salesforce, Stripe and the rest of Windsor.ai's 350+ sources, and make changes on many of them. Report on campaigns, keywords, search terms, quality score, impression share, ROAS and

Add Windsor.ai Ads and Marketing Data in Claude (opens in new tab)