Diversion

Link Claude Code conversations to commits in Diversion and synced Git repos to ask why a change was made. Session recording is off by default. Run /plugin configure diversion@diversion, turn on "Record sessions" and restart Claude Code. Requires dv.

Add to Claude
(opens in new tab)

What’s included

  • /askInvestigate AI conversations behind commits, files, or features. A sub-agent blames files, walks the commit log, fetches the linked Claude Code transcripts for any commits it discovers, and synthesize…
  • /checkpoint-statusShow the Diversion plugin checkpoint state for the current session.

  • ask-analystUse whenever the user asks anything that requires reading the AI conversations captured for Diversion commits, or general questions about repo files that benefit from blame + linked-trajectory analysi…
  • ask-analyst-gitGit-workspace counterpart of ask-analyst. Use whenever the user asks anything that requires reading the AI conversations captured for commits in a `.git/` repo continuously synced to Diversion, or gen…

  • PostToolUseRuns after a tool call
  • SessionEndRuns when a session ends
  • SessionStartRuns when a session starts
View all plugins

Superpowers

Core skills library for Claude Code: TDD, debugging, collaboration patterns, and proven techniques

Add Superpowers in Claude (opens in new tab)

Supabase

Auto-connect

Manage databases, authentication, and storage

Add Supabase in Claude (opens in new tab)

Cloudflare

Build websites and applications, and manage your Cloudflare account

Add Cloudflare in Claude (opens in new tab)

Playwright

Browser automation and end-to-end testing MCP server by Microsoft. Enables Claude to interact with web pages, take screenshots, fill forms, click elements, and perform automated browser testing workflows.

Add Playwright in Claude (opens in new tab)

Atlassian

Auto-connect

Search, read and update Jira, Confluence, Bitbucket, Loom and other Atlassian apps with your existing Atlassian permissions.

Add Atlassian in Claude (opens in new tab)

Figma

Auto-connect

Generate diagrams and better code from Figma context

Add Figma in Claude (opens in new tab)