D&B Risk Analytics

Execute risk workflows powered by the D&B Commercial Graph™

Add to Claude
(opens in new tab)

Dun & Bradstreet empowers teams to execute risk workflows such as KYC/KYB, entity resolution, screening, alert triage, and more using relationship-aware business context from the D&B Commercial Graph™. Verified risk data, anchored in the global standard D‑U‑N‑S® Number business identifier, and policy-driven logic provide the foundation for consistent decisioning across systems of record and scalable risk operations in regulated environments.

Tools

  • RAPortfolioTool
  • RASearchTool
  • RAOverviewTool
  • RAScoreAndRAtingsTool
  • RACompositeRiskScorecardTool
  • RAFinancialTool
  • RACorporateLinkageTool
  • RAUltimateBeneficialOwnerTool
  • RAPublicFilingsTool
  • RAGovernmentIndicatorsTool
  • RASpecialEventsTool
  • RAESGTool
  • RAControlAndOwnershipTool
  • RACyberRiskTool
  • RARiskEngineTool
  • RACounterpartiesTool
  • RAScreeningEventsTool
  • RAScreeningMatchesTool
  • RAScreeningSubjectsTool
  • RADiversityTool
  • RAHistoryTool
  • RADnBAlertsTool
  • RANotificationsTool
  • RAScreeningAlertsTool

Only use plugins from developers you trust. Anthropic does not control which tools developers make available and cannot verify that they will work as intended or that they won’t change.

View all plugins

Intuit QuickBooks

Categorize bank transactions, reconcile accounts, send invoices, and run reports with QuickBooks in Claude.

By Intuit QuickBooks

Add Intuit QuickBooks in Claude (opens in new tab)

Intuit Accountant Suite

Beta

Categorize, reconcile, close and report on QuickBooks client books, built for accounting and bookkeeping firms.

By Intuit QuickBooks

Add Intuit Accountant Suite in Claude (opens in new tab)

Pennylane

Ask Claude about your Pennylane data: invoices, bank transactions, ledger, financial statements and VAT, read-only.

By Pennylane

Add Pennylane in Claude (opens in new tab)

AnythingMCP

Connect Claude to SAP, weclapp, DATEV, Odoo, Etsy, Shopware, Billbee, Sendcloud, Deutsche Bahn, Telegram, Bundesbank & 180+ business APIs — or turn any REST, SOAP, GraphQL or SQL API into MCP tools.

By helpcode.ai

Add AnythingMCP in Claude (opens in new tab)

Gemini

Connect AI assistants to live crypto markets, prediction markets, your trading accounts, all through our secure read-only plugin

By Gemini Space Station, LLC

Add Gemini in Claude (opens in new tab)

etoro

etoro. Where Our Collective Intelligence Meets Your Claude

By etoro

Add etoro in Claude (opens in new tab)