Docling MCP

Docling MCP Server - Document processing and analysis with remote API and local conversion support

Add to Claude
(opens in new tab)
  • Developer tierVerified plugins come from developers whose identity Anthropic has verified. Learn more. Verified
  • Made by Docling team

Docling MCP Server - Document processing and analysis with remote API and local conversion support

View all plugins

Google Drive

Search, read, and upload files instantly

Add Google Drive in Claude (opens in new tab)

Gmail

Draft replies, summarize threads, & search your inbox

Add Gmail in Claude (opens in new tab)

Google Calendar

Manage your schedule and coordinate meetings effortlessly

Add Google Calendar in Claude (opens in new tab)

Microsoft 365

Access SharePoint, OneDrive, Outlook, and Teams directly in Claude

Add Microsoft 365 in Claude (opens in new tab)

Canva

Auto-connect

Search, create, autofill, and export Canva designs

Add Canva in Claude (opens in new tab)

Slack

Auto-connect

Send messages, create canvases, and fetch Slack data

Add Slack in Claude (opens in new tab)