DocSend

Manage data rooms, track engagement, and move deals forward with Dropbox DocSend in Claude

Add to Claude
(opens in new tab)

Connect DocSend to Claude to manage document workflows, analyze engagement, and take action using natural language.

Use the DocSend connector to support workflows such as:

- M&A and due diligence: Create and manage data rooms, add content, grant or update access, create secure links, review buyer activity, and identify the most engaged parties.

- Fundraising: Share pitch decks and fundraising materials, track investor engagement, identify interested investors, and prepare personalized follow-ups.

- Sales: Create links for proposals and presentations, manage prospect access, understand how buyers are engaging, and prioritize your next steps.

- Financial services: Manage sensitive client and stakeholder workflows, control access to shared materials, monitor engagement, and quickly answer questions about your DocSend data.

The connector lets Claude work with your authorized DocSend Spaces, content, links, permissions, and engagement data while respecting your existing access controls.

Tools

  • create_space
  • create_space_folder
  • create_space_group
  • create_space_link
  • list_space_content
  • list_space_events
  • list_space_permissions
  • list_spaces
  • list_visits
  • move_space_content
  • read_document
  • rename_space_content
  • request_space_upload
  • search_contacts
  • set_space_permission_visibility
  • update_space
  • update_space_group
  • update_space_link
  • upload_file_to_space

Only use plugins from developers you trust. Anthropic does not control which tools developers make available and cannot verify that they will work as intended or that they won’t change.

View all plugins

Notion

Auto-connect

Connect your Notion workspace to search, update, and power workflows across tools

By Notion

Add Notion in Claude (opens in new tab)

HubSpot

Auto-connect

CRM context for every answer, insight, and action

By HubSpot

Add HubSpot in Claude (opens in new tab)

Wispr Flow

Auto-connect

Your meetings, notes, and tasks from Wispr Flow — now native context for Claude.

By Wispr Flow

Add Wispr Flow in Claude (opens in new tab)

Google Cloud BigQuery

BigQuery: Advanced analytical insights for agents

By Google

Add Google Cloud BigQuery in Claude (opens in new tab)

Atlassian

Auto-connect

Search, read and update Jira, Confluence, Bitbucket, Loom and other Atlassian apps with your existing Atlassian permissions.

By Atlassian

Add Atlassian in Claude (opens in new tab)

Supabase

Auto-connect

Manage databases, authentication, and storage

By Supabase

Add Supabase in Claude (opens in new tab)