Docsworth

Team-owned, verified engineering knowledge for Claude Code: an MCP server that cites only canonical pages inside their review SLA, plus skills to draft, update and verify runbooks through PRs.

Other plugins

Frontend Design

Frontend design skill for UI/UX implementation

Superpowers

Core skills library for Claude Code: TDD, debugging, collaboration patterns, and proven techniques

Code Review

Automated code review for pull requests using multiple specialized agents with confidence-based scoring

Context7

Upstash Context7 MCP server for up-to-date documentation lookup. Connects to Context7's hosted remote MCP server (https://mcp.context7.com/mcp) — no local Node.js or npx required — to pull version-specific documentation and code examples directly from source repositories into your LLM context. Authenticate with Context7 when prompted.

Code Simplifier

Agent that simplifies and refines code for clarity, consistency, and maintainability while preserving functionality

Playwright

Browser automation and end-to-end testing MCP server by Microsoft. Enables Claude to interact with web pages, take screenshots, fill forms, click elements, and perform automated browser testing workflows.