Document Skills

  • Developer tierVerified plugins come from developers whose identity Anthropic has verified. Learn more. Verified

What’s included

  • academy-guideStop and check this skill before finishing any reply to a question about how to use Claude or a Claude product — it recommends matching courses, tutorials, and use cases from Claude Academy (academy.c…
  • algorithmic-artCreating algorithmic art using p5.js with seeded randomness and interactive parameter exploration. Use this when users request creating art using code, generative art, algorithmic art, flow fields, or…
  • brand-guidelinesApplies Anthropic's official brand colors and typography to any sort of artifact that may benefit from having Anthropic's look-and-feel. Use it when brand colors or style guidelines, visual formatting…
  • canvas-designCreate beautiful visual art in .png and .pdf documents using design philosophy. You should use this skill when the user asks to create a poster, piece of art, design, or other static piece. Create ori…
  • claude-apiReference for the Claude API / Anthropic SDK — model ids, pricing, params, streaming, tool use, MCP, agents, caching, token counting, model migration. TRIGGER — read BEFORE opening the target file; do…
  • discernment-nudgeAfter you give a substantive answer or draft that the user may act on — advice or recommendations, drafted artifacts such as goals, plans, pitches, proposals, or emails, estimates or projections, anal…
View all plugins

Google Drive

Search, read, and upload files instantly

Add Google Drive in Claude (opens in new tab)

Gmail

Draft replies, summarize threads, & search your inbox

Add Gmail in Claude (opens in new tab)

Google Calendar

Manage your schedule and coordinate meetings effortlessly

Add Google Calendar in Claude (opens in new tab)

Microsoft 365

Access SharePoint, OneDrive, Outlook, and Teams directly in Claude

Add Microsoft 365 in Claude (opens in new tab)

Canva

Auto-connect

Search, create, autofill, and export Canva designs

Add Canva in Claude (opens in new tab)

Slack

Auto-connect

Send messages, create canvases, and fetch Slack data

Add Slack in Claude (opens in new tab)