DocuSeal

Sign, send & manage documents with DocuSeal

Add to Claude
(opens in new tab)

DocuSeal lets you create document templates, send them for signing, and track submission status — all through Claude. Search your existing templates by name, upload new PDFs to create signable forms with auto-detected fields, send documents to multiple signers via email, and search signed or pending submissions by submitter name, email, or template. Built for teams that need fast, simple e-signatures without leaving their workflow.

Tools

  • search_templates
  • create_template
  • send_documents
  • search_documents
  • load_template

Only use plugins from developers you trust. Anthropic does not control which tools developers make available and cannot verify that they will work as intended or that they won’t change.

View all plugins

Google Drive

Search, read, and upload files instantly

By Google

Add Google Drive in Claude (opens in new tab)

Microsoft 365

Access SharePoint, OneDrive, Outlook, and Teams directly in Claude

By Anthropic

Add Microsoft 365 in Claude (opens in new tab)

Slack

Auto-connect

Send messages, create canvases, and fetch Slack data

By Slack

Add Slack in Claude (opens in new tab)

Notion

Auto-connect

Connect your Notion workspace to search, update, and power workflows across tools

By Notion

Add Notion in Claude (opens in new tab)

Atlassian

Auto-connect

Search, read and update Jira, Confluence, Bitbucket, Loom and other Atlassian apps with your existing Atlassian permissions.

By Atlassian

Add Atlassian in Claude (opens in new tab)

Linear

Auto-connect

Manage issues, projects & team workflows in Linear

By Linear (Linear Orbit, Inc.)

Add Linear in Claude (opens in new tab)