Docusign

Intelligent, secure contract management by Docusign

Add to Claude
(opens in new tab)

Simplify contract management with intelligent automation powered by Docusign. Go beyond simple execution to make complex agreement workflows effortless. Use natural language to connect with your agreement data, instantly surface insights like renewal dates and key obligations, and create automated workflows that keep your business moving faster and with less friction.

Tools

  • getUserInfo
  • getUser
  • getUsers
  • getAccount
  • getEnvelopes
  • getEnvelope
  • getTemplates
  • resolveEnvelopeSendMethod
  • createEnvelope
  • createEnvelopeWithDocuments
  • updateEnvelope
  • listEnvelopeDocuments
  • listRecipients
  • updateEnvelopeRecipients
  • updateEnvelopeTabs
  • sendReminder
  • getAllAgreements
  • getAgreementDetails
  • getAgreementFilterSkill
  • getEnvelopeVsAgreementSkill
  • getWorkflowsList
  • getWorkflowTriggerRequirements
  • triggerWorkflow
  • getWorkflowInstancesList

Only use plugins from developers you trust. Anthropic does not control which tools developers make available and cannot verify that they will work as intended or that they won’t change.

View all plugins

Google Drive

Search, read, and upload files instantly

By Google

Add Google Drive in Claude (opens in new tab)

Microsoft 365

Access SharePoint, OneDrive, Outlook, and Teams directly in Claude

By Anthropic

Add Microsoft 365 in Claude (opens in new tab)

Slack

Auto-connect

Send messages, create canvases, and fetch Slack data

By Slack

Add Slack in Claude (opens in new tab)

Notion

Auto-connect

Connect your Notion workspace to search, update, and power workflows across tools

By Notion

Add Notion in Claude (opens in new tab)

Atlassian

Auto-connect

Search, read and update Jira, Confluence, Bitbucket, Loom and other Atlassian apps with your existing Atlassian permissions.

By Atlassian

Add Atlassian in Claude (opens in new tab)

Linear

Auto-connect

Manage issues, projects & team workflows in Linear

By Linear (Linear Orbit, Inc.)

Add Linear in Claude (opens in new tab)