Does It Make Sense?
Anthropic verifiedExplain an existing build, trace actual behavior back to the end goal, and recommend evidence-backed refinements within scope. By Lex from SigmaStudioz.
- Made by Lex from SigmaStudioz
Other plugins
Frontend Design
Anthropic verifiedFrontend design skill for UI/UX implementation
Superpowers
Anthropic verifiedCore skills library for Claude Code: TDD, debugging, collaboration patterns, and proven techniques
Code Review
Anthropic verifiedAutomated code review for pull requests using multiple specialized agents with confidence-based scoring
Context7
Anthropic verifiedUpstash Context7 MCP server for up-to-date documentation lookup. Connects to Context7's hosted remote MCP server (https://mcp.context7.com/mcp) — no local Node.js or npx required — to pull version-specific documentation and code examples directly from source repositories into your LLM context. Authenticate with Context7 when prompted.
Code Simplifier
Anthropic verifiedAgent that simplifies and refines code for clarity, consistency, and maintainability while preserving functionality
Playwright
Anthropic verifiedBrowser automation and end-to-end testing MCP server by Microsoft. Enables Claude to interact with web pages, take screenshots, fill forms, click elements, and perform automated browser testing workflows.