Domain Driven Design
Anthropic verifiedPrincipal Driven Domain Design: principal-level domain architecture, reusable engines, module gap tracing, and explicit agent handoffs.
- Made by Lex from SigmaStudioz
Other plugins
Frontend Design
Anthropic verifiedFrontend design skill for UI/UX implementation
Superpowers
Anthropic verifiedCore skills library for Claude Code: TDD, debugging, collaboration patterns, and proven techniques
Code Review
Anthropic verifiedAutomated code review for pull requests using multiple specialized agents with confidence-based scoring
Context7
Anthropic verifiedUpstash Context7 MCP server for up-to-date documentation lookup. Connects to Context7's hosted remote MCP server (https://mcp.context7.com/mcp) — no local Node.js or npx required — to pull version-specific documentation and code examples directly from source repositories into your LLM context. Authenticate with Context7 when prompted.
Code Simplifier
Anthropic verifiedAgent that simplifies and refines code for clarity, consistency, and maintainability while preserving functionality
Playwright
Anthropic verifiedBrowser automation and end-to-end testing MCP server by Microsoft. Enables Claude to interact with web pages, take screenshots, fill forms, click elements, and perform automated browser testing workflows.