Domino Data Lab

Full Domino Data Lab platform support — workspaces, jobs, model deployment, experiment tracking, GenAI tracing, Spark/Ray/Dask, and app deployment for data science teams

Add to Claude
(opens in new tab)

Full Domino Data Lab platform support — workspaces, jobs, model deployment, experiment tracking, GenAI tracing, Spark/Ray/Dask, and app deployment for data science teams

What’s included

  • Domino ServerRuns on your computer

  • domino-ai-gatewayAccess external LLM providers through Domino AI Gateway - a secure proxy with centralized API key management, usage monitoring, and compliance. Supports OpenAI, AWS Bedrock, Azure OpenAI, Anthropic, a…
  • domino-appsDeploy web applications to Domino Data Lab with expertise in React apps (Vite) behind Domino's reverse proxy. Covers app.sh configuration, port configuration, base path handling for SPAs, CI/CD with G…
  • domino-data-connectivityConnect Domino workloads to external data sources including AWS S3 (via Mountpoint CSI driver), credential propagation with AWS IRSA and Azure Entra ID, and External Data Volumes. Use when configuring…
  • domino-data-sdkUse the domino-data Python SDK (dominodatalab-data) for programmatic data access in Domino. Covers DataSourceClient for SQL queries and object storage, DatasetClient for dataset files, TrainingSets fo…
  • domino-datasetsWork with Domino Datasets - high-performance, versioned filesystem storage. Covers dataset creation, snapshots for versioning, sharing across projects, mounting paths (/domino/datasets/), and performa…
  • domino-distributed-computingWork with distributed computing frameworks in Domino including Apache Spark, Ray, and Dask clusters. Covers cluster configuration, on-demand clusters, choosing between frameworks, PySpark usage, and s…

  • /domino-app-initInitialize a new Domino-ready web application with Vite+React, Streamlit, Dash, or Flask. Configures proxy-compatible settings and app.sh.
  • /domino-debug-proxyDebug Domino proxy and routing issues for web applications. Analyzes vite.config.js, package.json, and app.sh for misconfigurations.
  • /domino-experiment-setupSet up MLflow experiment tracking for traditional ML. Configures unique experiment names and auto-logging.
  • /domino-trace-setupSet up GenAI tracing for an agent or LLM application. Adds Domino SDK imports, @add_tracing decorators, and DominoRun context.

  • domino-debugSpecialized agent for debugging Domino issues including app deployment problems, job failures, environment build errors, and connectivity issues. Use PROACTIVELY when troubleshooting errors or unexpec…
  • domino-deploySpecialized agent for deploying applications, models, and endpoints to Domino. Use PROACTIVELY when deploying React/Streamlit/Dash apps, publishing model APIs, or configuring deployments.
  • domino-setupSpecialized agent for setting up new Domino projects, environments, and configurations. Use PROACTIVELY when starting a new project, configuring experiment tracking, setting up GenAI tracing, or initi…
View all plugins

Supabase

Auto-connect

Manage databases, authentication, and storage

Add Supabase in Claude (opens in new tab)

Vercel

Auto-connect

Analyze, debug, and manage projects and deployments

Add Vercel in Claude (opens in new tab)

Small Business

Pre-built small business workflows to help you run and grow your business. Supports a majority of the tools you already use. You approve every step that touches money or customers. Install and then ask Claude to help you get onboarded.

Add Small Business in Claude (opens in new tab)

Cloudflare

Build websites and applications, and manage your Cloudflare account

Add Cloudflare in Claude (opens in new tab)

Lovable

Auto-connect

Build, iterate, inspect, and deploy Lovable apps

Add Lovable in Claude (opens in new tab)

Notion

Auto-connect

Connect your Notion workspace to search, update, and power workflows across tools

Add Notion in Claude (opens in new tab)