Domino's India

Discover, customise, and order your favourite Domino's meals—all without leaving the conversation.

Add to Claude
(opens in new tab)

From quick lunches to late-night cravings and weekend celebrations, Domino's is ready whenever hunger strikes. Browse the latest menu, customise your meal how you like it, unlock exciting offers, and order with ease for a fast, delicious experience. Domino's India ordering MCP (India only). Menu browse and store lookup may work without sign-in. All transactional and personal-data tools require an OTP-authenticated session .

Tools

  • browse-menu
  • get-applicable-promos
  • get-loyalty-menu
  • get-product-recommendations
  • get-recent-orders-for-reorder
  • get-saved-addresses
  • get-wallet-balance
  • initialize-shopping-cart
  • manage-auth-otp
  • manage-loyalty-enrollment
  • order-status
  • place-order
  • refresh-auth-token
  • resolve-delivery-store
  • track-live-order

Only use plugins from developers you trust. Anthropic does not control which tools developers make available and cannot verify that they will work as intended or that they won’t change.

View all plugins

Uber Eats

Explore restaurants and dishes

Add Uber Eats in Claude (opens in new tab)

Zomato

Fast & easy online food ordering and delivery service

Add Zomato in Claude (opens in new tab)

Order by Cash App

Discover local food spots and order with a conversation

Add Order by Cash App in Claude (opens in new tab)

Instacart

Groceries and more delivered as fast as 30 minutes

Add Instacart in Claude (opens in new tab)

Function Health

Lab test insights, health answers, nutrition plans

Add Function Health in Claude (opens in new tab)

Resy

Find and book restaurants instantly

Add Resy in Claude (opens in new tab)