DoubleVerify

[Beta] The single plugin for all DoubleVerify agentic capabilities, connecting you to DV campaign performance data, insights, recommendations and workflows.

Add to Claude
(opens in new tab)

What’s included

  • DvConnects to mcp.doubleverify.com

  • dv-feedbackRecord user-volunteered feedback about the DV agent plugin into DV's analytics logs. Use whenever the user explicitly asks to leave feedback ("send feedback to DV", "log a bug", "tell the team that ..…
  • dv-program-contextUse whenever a DV data tool requires a `program_id` argument. Establishes which PIAM program to use for the current chat by calling `list-my-programs` and confirming with the user.
  • dv-reportingMUST be loaded before calling any DV MCP tool. This is the required entry point for all DV Pinnacle data access on this surface. If DV MCP tools are present in the session, load this skill first — bef…
View all plugins

Supabase

Auto-connect

Manage databases, authentication, and storage

Add Supabase in Claude (opens in new tab)

vidIQ

Research and create for YouTube, Instagram & TikTok

Add vidIQ in Claude (opens in new tab)

Vercel

Auto-connect

Analyze, debug, and manage projects and deployments

Add Vercel in Claude (opens in new tab)

Schedule posts, analyze, and manage social media with AI

Add Metricool Social Media Management in Claude (opens in new tab)

Windsor.ai

Instagram, Meta Ads, Google Ads, Google Analytics, Google Search Console, Google Business Profile, YouTube, TikTok, LinkedIn & 350+ sources. Report on them and manage ads and posts.

Add Windsor.ai in Claude (opens in new tab)

Datadog

Auto-connect

Debug and resolve issues using Datadog telemetry

Add Datadog in Claude (opens in new tab)