Dovetail

Turn scattered feedback into decisions grounded in customer evidence

Add to Claude
(opens in new tab)

Connect your customer intelligence to Claude and put real customer data behind every answer.

Tools

  • get_project_highlights
  • get_project_insight
  • get_insight_content
  • list_project_insights
  • get_data_content
  • get_project_data
  • list_project_data
  • get_dovetail_projects
  • search_workspace

Only use plugins from developers you trust. Anthropic does not control which tools developers make available and cannot verify that they will work as intended or that they won’t change.

View all plugins

Wispr Flow

Auto-connect

Your meetings, notes, and tasks from Wispr Flow — now native context for Claude.

By Wispr Flow

Add Wispr Flow in Claude (opens in new tab)

Notion

Auto-connect

Connect your Notion workspace to search, update, and power workflows across tools

By Notion

Add Notion in Claude (opens in new tab)

Atlassian

Auto-connect

Search, read and update Jira, Confluence, Bitbucket, Loom and other Atlassian apps with your existing Atlassian permissions.

By Atlassian

Add Atlassian in Claude (opens in new tab)

HubSpot

Auto-connect

CRM context for every answer, insight, and action

By HubSpot

Add HubSpot in Claude (opens in new tab)

Linear

Auto-connect

Manage issues, projects & team workflows in Linear

By Linear (Linear Orbit, Inc.)

Add Linear in Claude (opens in new tab)

Granola

Auto-connect

The AI notepad for meetings, now in Claude. Ask about your notes, transcripts and meeting context.

By Granola

Add Granola in Claude (opens in new tab)