Drafts

MCP server for interacting with the Drafts app on macOS

Add to Claude
(opens in new tab)

A Model Context Protocol (MCP) server that enables AI assistants to interact with the Drafts app on macOS through AppleScript. Manage drafts, workspaces, tags, and run actions programmatically.

Tools

  • drafts_list_workspaces
  • drafts_list_tags
  • drafts_get_tag
  • drafts_get_current_workspace
  • drafts_get_current
  • drafts_get_workspace_drafts
  • drafts_get_drafts
  • drafts_create_draft
  • drafts_get_draft
  • drafts_update_draft
  • drafts_add_tags
  • drafts_search
  • drafts_run_action
  • drafts_list_actions
  • drafts_flag
  • drafts_archive
  • drafts_inbox
  • drafts_trash
  • drafts_open

Only use plugins from developers you trust. Anthropic does not control which tools developers make available and cannot verify that they will work as intended or that they won’t change.

View all plugins

Google Drive

Search, read, and upload files instantly

Add Google Drive in Claude (opens in new tab)

Gmail

Draft replies, summarize threads, & search your inbox

Add Gmail in Claude (opens in new tab)

Google Calendar

Manage your schedule and coordinate meetings effortlessly

Add Google Calendar in Claude (opens in new tab)

Microsoft 365

Access SharePoint, OneDrive, Outlook, and Teams directly in Claude

Add Microsoft 365 in Claude (opens in new tab)

Canva

Auto-connect

Search, create, autofill, and export Canva designs

Add Canva in Claude (opens in new tab)

Slack

Auto-connect

Send messages, create canvases, and fetch Slack data

Add Slack in Claude (opens in new tab)