Dragonboat

Run agentic PDLC with Dragonboat's live operating context: from strategy, insights, investments, to products, portfolio, roadmaps, delivery, and outcomes.

Add to Claude
(opens in new tab)

Product, engineering and go-to-market teams can work with live data and insight from Dragonboat and the tools synced into it:

• Strategy and steering: create goals and OKRs, get update on progress, and analyze and adjust investments.

• Insights and feedback: turn calls, meeting notes and other insights into intake with semantic and ontology meaning, then analyze, prioritize and link to portfolio items.

• Products and roadmaps: plan roadmaps, with scenarios and ripple effects shown before you commit.

• Delivery: let coding agents build with context, track progress, close the loop on documentation, and automate release notes, enablement and launch plans.

• Outcomes: automate outcome tracking, spot opportunities and strategic/ investment risks.

Example:

• Search — "Show me all initiatives that are at risk." Returns at-risk items with owners and health status.

• Create intake — "Create intake from this meeting note and assign to me." Parses notes into structured intake items.

• Agentic workflow — "Find Q2 2026 portfolio items for the Platform team and create a slide deck." Filters data and hands off to generate a presentation.

--

Requires a Dragonboat account with MCP enabled.

Access: <your-account>.dragonboat.io/mcp

Tools

  • create_capability
  • create_customer_request
  • create_entity_comment
  • create_objective
  • create_portfolio_item
  • create_solution_request
  • get_custom_fields
  • get_org_integrations
  • get_portfolio_item_integrations
  • get_portfolio_item_pdlc_deliverables
  • get_system_field_names
  • link_portfolio_item_to_integration
  • link_portfolio_item_to_request
  • link_request_to_portfolio_item
  • promote_request_to_portfolio_item
  • search_capabilities
  • search_customer_requests
  • search_metadata
  • search_objectives
  • search_portfolio_history
  • search_portfolio_items
  • search_solution_requests
  • search_timeframes
  • search_user_views

Only use plugins from developers you trust. Anthropic does not control which tools developers make available and cannot verify that they will work as intended or that they won’t change.

View all plugins

Atlassian

Auto-connect

Search, read and update Jira, Confluence, Bitbucket, Loom and other Atlassian apps with your existing Atlassian permissions.

By Atlassian

Add Atlassian in Claude (opens in new tab)

HubSpot

Auto-connect

CRM context for every answer, insight, and action

By HubSpot

Add HubSpot in Claude (opens in new tab)

Linear

Auto-connect

Manage issues, projects & team workflows in Linear

By Linear (Linear Orbit, Inc.)

Add Linear in Claude (opens in new tab)

Asana

Auto-connect

Connect to Asana to coordinate tasks, projects, and goals

By Asana

Add Asana in Claude (opens in new tab)

ClickUp

Auto-connect

Project management & collaboration for teams & agents

By ClickUp

Add ClickUp in Claude (opens in new tab)

monday.com

Auto-connect

monday.com project management & CRM for projects, tasks, portfolios, boards, workflows, milestones, dependencies, forms, dashboards, cross-project portfolio status, and critical paths.

By monday.com

Add monday.com in Claude (opens in new tab)