Drata

Agentic Trust Management on demand.

Add to Claude
(opens in new tab)

Drata's MCP server allows automating all aspects of GRC covering the full lifecycle of controls, policies, risks, evidence, frameworks, vendors, personnel, and devices directly inside the Drata platform.

Tools

  • Drata_createControl
  • Drata_createEvidence
  • Drata_createRisk
  • Drata_createVendor
  • Drata_deleteEvidence
  • Drata_deleteEvidenceArtifact
  • Drata_deleteRisk
  • Drata_deleteVendor
  • Drata_getCompany
  • Drata_getEvidence
  • Drata_getVendor
  • Drata_listDevices
  • Drata_listEvidence
  • Drata_listEvidenceArtifacts
  • Drata_listPersonnel
  • Drata_listPersonnelGroups
  • Drata_listPolicies
  • Drata_listRequirements
  • Drata_listRiskRegisters
  • Drata_listVendorDocuments
  • Drata_listVendorSecurityReviews
  • Drata_listVendors
  • Drata_listWorkspaces
  • Drata_lookupUserIdentity

Only use plugins from developers you trust. Anthropic does not control which tools developers make available and cannot verify that they will work as intended or that they won’t change.

View all plugins

Freshservice

Manage tickets, assets, changes, and IT requests

By Freshworks

Add Freshservice in Claude (opens in new tab)

Tines

Securely deploy servers in a matter of seconds in Tines

By Tines

Add Tines in Claude (opens in new tab)

Sprinto MCP

Manage trust workflows

By Sprinto

Add Sprinto MCP in Claude (opens in new tab)

Phished

Phished's entire ZIR app at your fingertips directly in Claude

By Phished BV

Add Phished in Claude (opens in new tab)

Fingerprint

Fraud prevention through device intelligence. Query identification events and manage your Fingerprint workspace to detect bots, account takeovers, and suspicious activity.

By Fingerprint

Add Fingerprint in Claude (opens in new tab)

atlasFindings

Search, investigate, and act on Atlas data

By eSentire

Add atlasFindings in Claude (opens in new tab)