Draup for Sales

Account intelligence for B2B sellers: priorities, buyers, signals, tech stack, deals and hiring for any company, from Draup's proprietary data.

Add to Claude
(opens in new tab)

Draup Sales brings Draup's account and market intelligence into your AI assistant, so sellers and account teams can research any company in the flow of work instead of switching between tools.

Ask about an account or an industry and get answers grounded in Draup's proprietary data:

- Account profile and financials: what the company does, where it operates, revenue, IT and R&D spend, revenue by business unit and region

- Strategic priorities: board-level priorities, with the incumbents and technology tied to each

- Buyers: key executives with their functions and budget influence, plus recent executive arrivals and exits

- Signals: news and events such as launches, partnerships, acquisitions, investments and leadership changes

- Technology: the products an account uses and dated technology adoptions

- Outsourcing and deals: the service providers an account works with, and for which workloads

- Hiring and workforce: job postings, headcount trends and the skills an account is hiring for

- Industry views: top priorities, IT spend, outsourcing vendors, top employers and fast-growing or shrinking companies in a vertical

Typical uses: prepare for a meeting in minutes, find the right decision makers, spot why-now triggers, map incumbents before a displacement play, and prioritize a territory.

The connector is read only. It retrieves Draup data and never changes anything in your Draup account. Access follows each user's Draup subscription and permissions.

Tools

  • accounts_customers_summary_v3
  • accounts_financials_forecast_v3
  • accounts_financials_get_financials_tabs_v3
  • accounts_financials_revenue_by_region_post_v3
  • accounts_financials_revenue_rnd_timelines_v3
  • accounts_get_skills_architecture_v3
  • accounts_hiring_demand_category_v3
  • accounts_hiring_timeline_v3
  • accounts_talent_flow_insights_locations_v3
  • accounts_talent_flow_top_metrics_v3
  • accounts_talent_flow_workforce_trends_v3
  • build_company_filters_v3
  • build_news_filters_v3
  • customers_deals_v3
  • deals_get_data_count
  • ecosystem_get_organization_decreasing_workforce
  • ecosystem_get_organization_increasing_workforce
  • ecosystem_get_vertical_it_spend
  • ecosystem_get_vertical_key_priorities
  • ecosystem_get_vertical_organization_top_employers
  • ecosystem_get_vertical_organization_top_startups
  • ecosystem_get_vertical_organization_top_top_hiring_accounts
  • ecosystem_get_vertical_outsourcing_customers
  • ecosystem_get_vertical_outsourcing_vendors

Only use plugins from developers you trust. Anthropic does not control which tools developers make available and cannot verify that they will work as intended or that they won’t change.

View all plugins

Notion

Auto-connect

Connect your Notion workspace to search, update, and power workflows across tools

By Notion

Add Notion in Claude (opens in new tab)

HubSpot

Auto-connect

CRM context for every answer, insight, and action

By HubSpot

Add HubSpot in Claude (opens in new tab)

Small Business

Pre-built small business workflows to help you run and grow your business. Supports a majority of the tools you already use. You approve every step that touches money or customers. Install and then ask Claude to help you get onboarded.

Skills · anthropics/knowledge-work-plugins

Add Small Business in Claude (opens in new tab)

Wispr Flow

Auto-connect

Your meetings, notes, and tasks from Wispr Flow — now native context for Claude.

By Wispr Flow

Add Wispr Flow in Claude (opens in new tab)

Atlassian

Auto-connect

Search, read and update Jira, Confluence, Bitbucket, Loom and other Atlassian apps with your existing Atlassian permissions.

By Atlassian

Add Atlassian in Claude (opens in new tab)

Supabase

Auto-connect

Manage databases, authentication, and storage

By Supabase

Add Supabase in Claude (opens in new tab)