Dremio Cloud

Analyze and get insights from your lakehouse data

Add to Claude
(opens in new tab)

Dremio provides a Model Context Protocol (MCP) server that allows AI agents to securely access, query, and reason over enterprise lakehouse data through Dremio's unified semantic layer. With Dremio's MCP offering, agents interact with data exactly as users do in Dremio—respecting fine-grained access controls, row- and column-level security, and shared business definitions. Queries are executed directly on data in your lakehouse (Iceberg, Parquet, Delta), with no data duplication or movement. Dremio's MCP server ensures that AI agents see only what they're authorized to see, while benefiting from the same semantic consistency and performance that teams rely on for analytics and BI.

Tools

  • GetFailedJobDetails
  • BuildUsageReport
  • GetRelevantMetrics
  • RunSqlQuery
  • GetSchemaOfTable
  • GetTableOrViewLineage
  • SemanticSearch

Only use plugins from developers you trust. Anthropic does not control which tools developers make available and cannot verify that they will work as intended or that they won’t change.

View all plugins

Google Cloud BigQuery

BigQuery: Advanced analytical insights for agents

By Google

Add Google Cloud BigQuery in Claude (opens in new tab)

Notion

Auto-connect

Connect your Notion workspace to search, update, and power workflows across tools

By Notion

Add Notion in Claude (opens in new tab)

Supabase

Auto-connect

Manage databases, authentication, and storage

By Supabase

Add Supabase in Claude (opens in new tab)

Airtable

Bring your structured data to Claude

By Airtable

Add Airtable in Claude (opens in new tab)

Cloudflare

Build websites and applications, and manage your Cloudflare account

By Cloudflare

Add Cloudflare in Claude (opens in new tab)

Lovable

Auto-connect

Build, iterate, inspect, and deploy Lovable apps

By Lovable

Add Lovable in Claude (opens in new tab)