Dropbox

The Dropbox plugin for Claude connects your Dropbox files directly to Claude, so you can search, organize, save generated content, and create sharing links without switching tools. It respects your existing Dropbox permissions, and Claude only works with files you already have access to.

Add to Claude
(opens in new tab)

The Dropbox plugin connects Claude to your Dropbox account so you can find, inspect, organize, share, and clean up content without leaving Claude, and it works only with files you already have access to and respects your existing Dropbox permissions.

Key features

  • Search files and folders by name, keyword, type, or location, and browse folder and file metadata.
  • Read and summarize supported file content.
  • Save generated content and outputs directly back to Dropbox.
  • Inspect, create, or reuse Dropbox shared links after confirmation.
  • Create and inspect file requests to collect uploads.
  • Organize folders by creating, copying, and moving content, with async job-status checks.

How to use

Install the plugin, complete Dropbox OAuth when prompted, and review the requested permissions. Then ask in plain language:

  • "Find the Q4 planning deck in Dropbox."
  • "Summarize this Dropbox file and tell me when it was last modified."
  • "Create a shared link for the Launch folder."
  • "Create a Dropbox file request for vendor invoices."
  • "Review duplicate exports in this folder and ask before deleting anything."

Other plugins

Frontend Design

Frontend design skill for UI/UX implementation

Superpowers

Core skills library for Claude Code: TDD, debugging, collaboration patterns, and proven techniques

Code Review

Automated code review for pull requests using multiple specialized agents with confidence-based scoring

Context7

Upstash Context7 MCP server for up-to-date documentation lookup. Connects to Context7's hosted remote MCP server (https://mcp.context7.com/mcp) — no local Node.js or npx required — to pull version-specific documentation and code examples directly from source repositories into your LLM context. Authenticate with Context7 when prompted.

Code Simplifier

Agent that simplifies and refines code for clarity, consistency, and maintainability while preserving functionality

Playwright

Browser automation and end-to-end testing MCP server by Microsoft. Enables Claude to interact with web pages, take screenshots, fill forms, click elements, and perform automated browser testing workflows.