Dropbox

Search, organize, and take action on your Dropbox content

Add to Claude
(opens in new tab)

The Dropbox connector for Claude connects your Dropbox files directly to Claude, so you can search, organize, save generated content, and create sharing links without switching tools. It respects your existing Dropbox permissions, and Claude only works with files you already have access to.

Tools

  • check_job_status
  • copy
  • create_file
  • create_file_request
  • create_folder
  • create_shared_link
  • delete
  • download_link
  • fetch
  • file_preview
  • get_file_metadata
  • get_file_request
  • get_shared_link_metadata
  • list_file_requests
  • list_folder
  • list_shared_links
  • move
  • search
  • who_am_i

Only use plugins from developers you trust. Anthropic does not control which tools developers make available and cannot verify that they will work as intended or that they won’t change.

View all plugins

Google Drive

Search, read, and upload files instantly

By Google

Add Google Drive in Claude (opens in new tab)

Microsoft 365

Access SharePoint, OneDrive, Outlook, and Teams directly in Claude

By Anthropic

Add Microsoft 365 in Claude (opens in new tab)

Slack

Auto-connect

Send messages, create canvases, and fetch Slack data

By Slack

Add Slack in Claude (opens in new tab)

Notion

Auto-connect

Connect your Notion workspace to search, update, and power workflows across tools

By Notion

Add Notion in Claude (opens in new tab)

Atlassian

Auto-connect

Search, read and update Jira, Confluence, Bitbucket, Loom and other Atlassian apps with your existing Atlassian permissions.

By Atlassian

Add Atlassian in Claude (opens in new tab)

Linear

Auto-connect

Manage issues, projects & team workflows in Linear

By Linear (Linear Orbit, Inc.)

Add Linear in Claude (opens in new tab)