droplinked

Discover and verify products across droplinked's KYB-attested merchant network. Read-only agentic-commerce discovery.

Add to Claude
(opens in new tab)

Discover and verify products across droplinked's KYB-attested merchant network. Read-only agentic-commerce discovery.

Tools

  • find_inventory
  • find_merchant
  • get_feed
  • find_affiliate_programs
  • verify_brand_attestation
  • get_brand_attestation_status
  • get_trust_fabric_stats

Only use plugins from developers you trust. Anthropic does not control which tools developers make available and cannot verify that they will work as intended or that they won’t change.

View all plugins

Google Drive

Search, read, and upload files instantly

By Google

Add Google Drive in Claude (opens in new tab)

Gmail

Draft replies, summarize threads, & search your inbox

By Google

Add Gmail in Claude (opens in new tab)

Google Calendar

Manage your schedule and coordinate meetings effortlessly

By Google

Add Google Calendar in Claude (opens in new tab)

Microsoft 365

Access SharePoint, OneDrive, Outlook, and Teams directly in Claude

By Anthropic

Add Microsoft 365 in Claude (opens in new tab)

Canva

Auto-connect

Search, create, autofill, and export Canva designs

By Canva

Add Canva in Claude (opens in new tab)

Slack

Auto-connect

Send messages, create canvases, and fetch Slack data

By Slack

Add Slack in Claude (opens in new tab)