DrugBank

Decision-ready biopharma intelligence for drug, target, and pipeline evaluation.

Add to Claude
(opens in new tab)

Make faster, defensible calls on drugs, targets, and pipelines without leaving Claude.

DrugBank’s Biopharma OS brings trusted intelligence directly into your workflow. Built from decades of continuous curation, it links scientific and commercial data into one deeply connected knowledge graph, giving you deterministic results you can trace back to the source.

An active Biopharma OS account is required. Existing Biopharma OS customers can connect directly, with no additional purchase.

With DrugBank, you can:

Conduct target diligence: see every drug that hits a target, its action type and phase, and safety liabilities such as adverse effects and interactions.

Run landscape analyses: map the drugs, targets, trials, and sponsors in a disease area or drug class, and see where it’s crowded or underexplored.

Track clinical pipelines: query trials by phase, sponsor, recruitment status, and intervention across any therapeutic area.

Benchmark safety across a drug class: compare mechanisms, approval status, safety profiles, drug-drug interactions, and categorized trial stop reasons.

Discover modality-fit targets: find validated targets where incumbent drugs carry liabilities your modality could address.

Querying is read-only: list_drugbank_skills and get_drugbank_skill load usage guides, explore_schema returns the data schema, and run_query returns structured results. The connector can also write to your own DrugBank projects when you ask it to: create and edit projects (pages of data and note blocks), and build landscapes (build_landscape, or the landscape builder agent through run_agent). Your organization's administrators can limit which actions are allowed.

Tools

  • list_drugbank_skills
  • get_drugbank_skill
  • explore_schema
  • run_query
  • create_project
  • list_projects
  • get_project
  • get_block
  • add_data_block
  • add_note_block
  • update_data_block
  • update_note_block
  • refresh_data_block
  • move_block
  • restyle_block
  • remove_block
  • mark_block_reviewed
  • set_project_status
  • update_project_overview
  • create_monitor
  • monitor_block
  • list_monitors
  • pending_changes
  • adopt_fetch

Only use plugins from developers you trust. Anthropic does not control which tools developers make available and cannot verify that they will work as intended or that they won’t change.

View all plugins

Notion

Auto-connect

Connect your Notion workspace to search, update, and power workflows across tools

Add Notion in Claude (opens in new tab)

Supabase

Auto-connect

Manage databases, authentication, and storage

Add Supabase in Claude (opens in new tab)

PubMed

Search biomedical literature from PubMed

Add PubMed in Claude (opens in new tab)

Small Business

Pre-built small business workflows to help you run and grow your business. Supports a majority of the tools you already use. You approve every step that touches money or customers. Install and then ask Claude to help you get onboarded.

Add Small Business in Claude (opens in new tab)

Cloudflare

Build websites and applications, and manage your Cloudflare account

Add Cloudflare in Claude (opens in new tab)

Airtable

Bring your structured data to Claude

Add Airtable in Claude (opens in new tab)