DualEntry

Search, create, and manage your DualEntry accounting data

Add to Claude
(opens in new tab)

Run your books without leaving the conversation. Access and create financial records across your ledger, draft revenue recognition contracts with automated billing and recognition schedules, and capitalize fixed assets with full depreciation schedules. Review bank-match suggestions to speed up reconciliation, look up any transaction by number, trace audit trails, and fuzzy-match customers, vendors, and accounts.

Access is governed by your existing DualEntry role and permissions.

Tools

  • create_contract
  • create_fixed_asset
  • get_contract_detail
  • get_record_by_number
  • get_record_detail
  • get_record_history
  • get_related_records
  • list_bank_match_suggestions
  • list_companies
  • preview_contract_schedule
  • preview_fixed_asset_schedule
  • save_entity
  • save_record
  • search_entities
  • search_records
  • create_bank_match
  • delete_fixed_asset
  • get_bank_match_status_counts
  • get_bank_transaction
  • get_depreciation_book
  • get_fixed_asset_schedule
  • list_bank_transactions
  • list_depreciation_books
  • patch_fixed_asset

Only use plugins from developers you trust. Anthropic does not control which tools developers make available and cannot verify that they will work as intended or that they won’t change.

View all plugins

Retiring January 2027. Send QuickBooks invoices, estimates, payment links; get reports, bills, customers, leads, payroll, benchmarks and loans. Move to Intuit QuickBooks to keep working in Claude.

Add [Retiring] Intuit QuickBooks in Claude (opens in new tab)

Small Business

Pre-built small business workflows to help you run and grow your business. Supports a majority of the tools you already use. You approve every step that touches money or customers. Install and then ask Claude to help you get onboarded.

Add Small Business in Claude (opens in new tab)

Stripe

Payment processing and financial infrastructure tools

Add Stripe in Claude (opens in new tab)

Shopify

Build, manage, and analyze your Shopify store

Add Shopify in Claude (opens in new tab)

HubSpot

Auto-connect

CRM context for every answer, insight, and action

Add HubSpot in Claude (opens in new tab)

monday.com

Auto-connect

monday.com project management & CRM for projects, tasks, portfolios, boards, workflows, milestones, dependencies, forms, dashboards, cross-project portfolio status, and critical paths.

Add monday.com in Claude (opens in new tab)