DuckDB Skills

DuckDB-powered skills for Claude Code: read any data file, attach and query DuckDB databases, search DuckDB/DuckLake ...

  • Install in
  • Made by DuckDB Foundation
  • Plugin source View source
  • Installs 1,188

DuckDB-powered skills for Claude Code: read any data file, attach and query DuckDB databases, search DuckDB/DuckLake docs, search past session logs, and install/update DuckDB extensions.

Other plugins

Frontend Design

Frontend design skill for UI/UX implementation

Superpowers

Core skills library for Claude Code: TDD, debugging, collaboration patterns, and proven techniques

Code Review

Automated code review for pull requests using multiple specialized agents with confidence-based scoring

Context7

Upstash Context7 MCP server for up-to-date documentation lookup. Connects to Context7's hosted remote MCP server (https://mcp.context7.com/mcp) — no local Node.js or npx required — to pull version-specific documentation and code examples directly from source repositories into your LLM context. Authenticate with Context7 when prompted.

Code Simplifier

Agent that simplifies and refines code for clarity, consistency, and maintainability while preserving functionality

Playwright

Browser automation and end-to-end testing MCP server by Microsoft. Enables Claude to interact with web pages, take screenshots, fill forms, click elements, and perform automated browser testing workflows.