Duende Agent Skills

Duende development skills and agents for Claude Code — covering OAuth/OIDC protocols, IdentityServer, token management, ASP.NET Core authentication/authorization, BFF patterns, and secure identity architecture

  • Install in
  • Plugin source View source
  • Installs 470

Duende development skills and agents for Claude Code — covering OAuth/OIDC protocols, IdentityServer, token management, ASP.NET Core authentication/authorization, BFF patterns, and secure identity architecture

Other plugins

Frontend Design

Frontend design skill for UI/UX implementation

Superpowers

Core skills library for Claude Code: TDD, debugging, collaboration patterns, and proven techniques

Code Review

Automated code review for pull requests using multiple specialized agents with confidence-based scoring

Context7

Upstash Context7 MCP server for up-to-date documentation lookup. Connects to Context7's hosted remote MCP server (https://mcp.context7.com/mcp) — no local Node.js or npx required — to pull version-specific documentation and code examples directly from source repositories into your LLM context. Authenticate with Context7 when prompted.

Code Simplifier

Agent that simplifies and refines code for clarity, consistency, and maintainability while preserving functionality

Playwright

Browser automation and end-to-end testing MCP server by Microsoft. Enables Claude to interact with web pages, take screenshots, fill forms, click elements, and perform automated browser testing workflows.