Duvo

Create, monitor, and manage your Duvo automations

Add to Claude
(opens in new tab)

Connect your Duvo workspace to start and monitor agent runs, manage case queues, and pull up Clarity processes and Pulse dashboards.

Tools

  • answerPulseDashboardQuestion
  • assignCaseLabels
  • assignClarityProcessLabels
  • attachPulseDashboardConnection
  • attachRevisionIntegrations
  • attachRevisionLogin
  • attachRevisionSecret
  • authorizeMcpOAuth
  • bulkReprocessCases
  • bulkUpdateCasePriority
  • bulkUpdateCaseStatus
  • checkMcpOAuth
  • consumeAgentSuggestion
  • createAgent
  • createAgentCaseTrigger
  • createAgentFolder
  • createCases
  • createClarityLandscapeNode
  • createClarityProcess
  • createClarityProcessLabel
  • createClarityProcessLink
  • createConnection
  • createCredential
  • createCustomIntegration

Only use plugins from developers you trust. Anthropic does not control which tools developers make available and cannot verify that they will work as intended or that they won’t change.

View all plugins

Notion

Auto-connect

Connect your Notion workspace to search, update, and power workflows across tools

By Notion

Add Notion in Claude (opens in new tab)

Atlassian

Auto-connect

Search, read and update Jira, Confluence, Bitbucket, Loom and other Atlassian apps with your existing Atlassian permissions.

By Atlassian

Add Atlassian in Claude (opens in new tab)

Supabase

Auto-connect

Manage databases, authentication, and storage

By Supabase

Add Supabase in Claude (opens in new tab)

Linear

Auto-connect

Manage issues, projects & team workflows in Linear

By Linear (Linear Orbit, Inc.)

Add Linear in Claude (opens in new tab)

Cloudflare

Build websites and applications, and manage your Cloudflare account

By Cloudflare

Add Cloudflare in Claude (opens in new tab)

Wispr Flow

Auto-connect

Your meetings, notes, and tasks from Wispr Flow — now native context for Claude.

By Wispr Flow

Add Wispr Flow in Claude (opens in new tab)