Dx Devextreme

DevExtreme skills: App Setup, DataGrid, Scheduler, Form, Chat, Button, SelectBox, DateBox, CheckBox, NumberBox, TextBox, TextArea, DataSource, and Theming for Angular, React, Vue, jQuery, and ASP.NET Core Controls.

Add to Claude
(opens in new tab)
  • Developer tierVerified plugins come from developers whose identity Anthropic has verified. Learn more. Verified
  • Made by DevExpress
  • Categories Engineering, Code

What’s included

  • DxdocsConnects to api.devexpress.com

  • devextreme-app-setupSet up DevExtreme in a new or existing Angular, React, Vue, jQuery or ASP.NET Core (Razor) app: scaffold a project, install devextreme and its UI wrapper, pick the version, load a theme. Use it before…
  • devextreme-buttonHelp developers use the DevExtreme Button component (dxButton) in Angular, React, Vue, jQuery, and ASP.NET Core Controls. Use when someone asks about Button configuration, click handling, icons, styli…
  • devextreme-chatHelp developers use the DevExtreme Chat component (dxChat) in Angular, React, Vue, jQuery, and ASP.NET Core Controls. Use when someone asks about Chat configuration, rendering messages, managing users…
  • devextreme-checkboxHelp developers use the DevExtreme CheckBox component (dxCheckBox) in Angular, React, Vue, jQuery, and ASP.NET Core Controls. Use when someone asks about CheckBox configuration, value states, three-st…
  • devextreme-datagridHelp developers use the DevExtreme DataGrid component (dxDataGrid) in Angular, React, Vue, jQuery, and ASP.NET Core Controls. Use when someone asks about DataGrid configuration, columns, data binding,…
  • devextreme-datasourceHelp developers configure the DevExtreme data layer across Angular, React, Vue, jQuery, and ASP.NET Core Controls: DataSource, ArrayStore, LocalStore, ODataStore, and CustomStore. Use when someone ask…
View all plugins

Superpowers

Core skills library for Claude Code: TDD, debugging, collaboration patterns, and proven techniques

Add Superpowers in Claude (opens in new tab)

Supabase

Auto-connect

Manage databases, authentication, and storage

Add Supabase in Claude (opens in new tab)

Playwright

Browser automation and end-to-end testing MCP server by Microsoft. Enables Claude to interact with web pages, take screenshots, fill forms, click elements, and perform automated browser testing workflows.

Add Playwright in Claude (opens in new tab)

Cloudflare

Build websites and applications, and manage your Cloudflare account

Add Cloudflare in Claude (opens in new tab)

Atlassian

Auto-connect

Search, read and update Jira, Confluence, Bitbucket, Loom and other Atlassian apps with your existing Atlassian permissions.

Add Atlassian in Claude (opens in new tab)

Figma

Auto-connect

Generate diagrams and better code from Figma context

Add Figma in Claude (opens in new tab)