Dx Reporting

DevExpress XtraReports skills for .NET, ASP.NET Core, Blazor, WinForms, WPF, and Visual Studio designer code patterns: runtime report creation, web and desktop viewer/designer integration, safe *.Designer.cs edits, report storage, customization, and export (PDF, XLSX, DOCX, and more).

Add to Claude
(opens in new tab)

What’s included

  • DxdocsConnects to api.devexpress.com

  • devexpress-reports-aspnetcoreIntegrate DevExpress Report Viewer and Report Designer into ASP.NET Core MVC and Razor Pages. Configure Program.cs with AddDevExpressControls, ConfigureReportingServices. Register client assets via pa…
  • devexpress-reports-blazorAdd, configure and fix DevExpress report viewers and the Report Designer in Blazor apps (Interactive Server, WebAssembly, Auto): DxReportViewer, DxDocumentViewer, DxReportDesigner, DxWasmDocumentViewe…
  • devexpress-reports-coreBuild, change and fix DevExpress reports in code with the XtraReports runtime API (.NET and .NET Framework): XtraReport classes, bands, XRLabel/XRTable, expressions, group totals, page numbers, parame…
  • devexpress-reports-winformsUse this skill to integrate DevExpress Reports into WinForms applications: show a report viewer/print preview with ReportPrintTool, open the built-in End-User Report Designer with ReportDesignTool, or…
  • devexpress-reports-wpfAI skill for DevExpress WPF Reporting (.NET and .NET Framework). Use when embedding DocumentPreviewControl in a WPF window, using PrintHelper for quick previews, opening the built-in End-User Report D…
  • devexpress-visual-studio-rider-report-designExpert skill for creating and modifying DevExpress XtraReport layout code in Visual Studio and JetBrains Rider — writing and editing *.Designer.cs files, InitializeComponent structure, bands, controls…

  • DevExpress Report Designer ExpertAn expert agent for creating and modifying DevExpress XtraReport layouts in Visual Studio and JetBrains Rider. Works with `.Designer.cs` files and the Report Designer surface. Use this agent for tasks…
View all plugins

Atlassian

Auto-connect

Search, read and update Jira, Confluence, Bitbucket, Loom and other Atlassian apps with your existing Atlassian permissions.

Add Atlassian in Claude (opens in new tab)

Superpowers

Core skills library for Claude Code: TDD, debugging, collaboration patterns, and proven techniques

Add Superpowers in Claude (opens in new tab)

Supabase

Auto-connect

Manage databases, authentication, and storage

Add Supabase in Claude (opens in new tab)

Linear

Auto-connect

Manage issues, projects & team workflows in Linear

Add Linear in Claude (opens in new tab)

Playwright

Browser automation and end-to-end testing MCP server by Microsoft. Enables Claude to interact with web pages, take screenshots, fill forms, click elements, and perform automated browser testing workflows.

Add Playwright in Claude (opens in new tab)

Cloudflare

Build websites and applications, and manage your Cloudflare account

Add Cloudflare in Claude (opens in new tab)