Dx Winforms

DevExpress WinForms skills: Data Grid, Tree List, Pivot Grid, Property Grid, Charts, Scheduler, AI Chat, Data Editors, Loading Indicators, Layout Management, Ribbon and Bars, Accordion, Tab Control, MVVM Framework.

Add to Claude
(opens in new tab)
  • Developer tierVerified plugins come from developers whose identity Anthropic has verified. Learn more. Verified
  • Made by DevExpress
  • Categories Engineering, Code

What’s included

  • DxdocsConnects to api.devexpress.com

  • devexpress-winforms-accordionExpert skill for the DevExpress WinForms AccordionControl (DevExpress.XtraBars.Navigation.AccordionControl, DevExpress.Win.Navigation NuGet). Covers creating and populating accordion menus, data-drive…
  • devexpress-winforms-ai-chatAI agent skill for the DevExpress WinForms AIChatControl. Covers NuGet setup, the project SDK change, AI client registration (OpenAI, Azure OpenAI, Ollama), adding the control to a form, streaming, Ma…
  • devexpress-winforms-chartsDevExpress WinForms Chart Control (DevExpress.XtraCharts.ChartControl) for 2D and 3D data visualization. Covers the element hierarchy (ChartControl, Diagram, Series, SeriesView); data binding (DataSou…
  • devexpress-winforms-data-gridDevExpress WinForms Data Grid — GridControl with GridView, BandedGridView, AdvBandedGridView, CardView, LayoutView, TileView, and WinExplorerView, plus the TreeList for hierarchical data. Covers data…
  • devexpress-winforms-editorsDevExpress WinForms Editors suite — every editor under DevExpress.XtraEditors: the BaseEdit hierarchy (TextEdit, ButtonEdit, MemoEdit, ComboBoxEdit, ImageComboBoxEdit, CheckedComboBoxEdit, LookUpEdit,…
  • devexpress-winforms-layoutDevExpress WinForms Layout Management — form layout and docking controls: LayoutControl (free/flow/table layout modes, groups, tabbed groups, size constraints, runtime customization), DataLayoutContro…
View all plugins

Superpowers

Core skills library for Claude Code: TDD, debugging, collaboration patterns, and proven techniques

Add Superpowers in Claude (opens in new tab)

Supabase

Auto-connect

Manage databases, authentication, and storage

Add Supabase in Claude (opens in new tab)

Playwright

Browser automation and end-to-end testing MCP server by Microsoft. Enables Claude to interact with web pages, take screenshots, fill forms, click elements, and perform automated browser testing workflows.

Add Playwright in Claude (opens in new tab)

Cloudflare

Build websites and applications, and manage your Cloudflare account

Add Cloudflare in Claude (opens in new tab)

Atlassian

Auto-connect

Search, read and update Jira, Confluence, Bitbucket, Loom and other Atlassian apps with your existing Atlassian permissions.

Add Atlassian in Claude (opens in new tab)

Figma

Auto-connect

Generate diagrams and better code from Figma context

Add Figma in Claude (opens in new tab)