Dx Xaf

DevExpress XAF (eXpressApp Framework) skills: business model, business logic, controllers, views, editors, filtering, appearance, validation, security, reports, and performance for EF Core and XPO.

Add to Claude
(opens in new tab)

What’s included

  • DxdocsConnects to api.devexpress.com

  • devexpress-xaf-appearanceXAF Conditional Appearance module for dynamic UI styling. Covers AppearanceAttribute for controlling FontColor, BackColor, FontStyle, Enabled, and Visibility on UI elements, AppearanceItemType (ViewIt…
  • devexpress-xaf-application-modelChange or explain the XAF Application Model: the .xafml files (Model.DesignedDiffs.xafml, Model.xafml) that the Model Editor edits. Load it first, before reading or editing any .xafml file, whenever a…
  • devexpress-xaf-business-logicImplement XAF CRUD operations and business logic with IObjectSpace. Use when creating, reading, updating, or deleting objects, calling CommitChanges, handling ObjectSpace events (Committing, Committed…
  • devexpress-xaf-business-logic-xpoXPO-specific CRUD and business logic patterns for XAF applications. Sub-skill of devexpress-xaf-business-logic — load this when XPO ORM is detected. Covers UnitOfWork, Session, XPCollection, XPQuery (…
  • devexpress-xaf-business-modelDesign XAF business model classes with EF Core or XPO. Use when creating persistent classes, defining entity relationships (one-to-many, many-to-many, aggregated), applying data annotations and XAF at…
  • devexpress-xaf-controllersXAF Controllers and Actions for implementing UI logic and user interaction. Covers ViewController, ObjectViewController<ViewType,ObjectType>, WindowController lifecycle (Activated/Deactivated/OnViewCo…
View all plugins

Supabase

Auto-connect

Manage databases, authentication, and storage

Add Supabase in Claude (opens in new tab)

Cloudflare

Build websites and applications, and manage your Cloudflare account

Add Cloudflare in Claude (opens in new tab)

Superpowers

Core skills library for Claude Code: TDD, debugging, collaboration patterns, and proven techniques

Add Superpowers in Claude (opens in new tab)

Playwright

Browser automation and end-to-end testing MCP server by Microsoft. Enables Claude to interact with web pages, take screenshots, fill forms, click elements, and perform automated browser testing workflows.

Add Playwright in Claude (opens in new tab)

Lovable

Auto-connect

Build, iterate, inspect, and deploy Lovable apps

Add Lovable in Claude (opens in new tab)

Notion

Auto-connect

Connect your Notion workspace to search, update, and power workflows across tools

Add Notion in Claude (opens in new tab)