DynamicWhere.ex

Helps Claude write correct C# and JSON for DynamicWhere.ex, the .NET library for dynamic filtering, sorting, paging, joins and grouping on Entity Framework Core. Holds the complete API reference, split by topic, so Claude reads only what a task needs: queries, field-level policies, errors and the reflection cache.

Add to Claude
(opens in new tab)

What’s included

dynamicwhereAPI reference for the DynamicWhere.ex .NET library and its Policies packages. JSON-driven dynamic filtering, sorting, paging, joins, grouping and aggregation over IQueryable and EF Core, plus field-le…Skill
View all plugins

Superpowers

Core skills library for Claude Code: TDD, debugging, collaboration patterns, and proven techniques

Add Superpowers in Claude (opens in new tab)

Supabase

Auto-connect

Manage databases, authentication, and storage

Add Supabase in Claude (opens in new tab)

Vercel

Auto-connect

Analyze, debug, and manage projects and deployments

Add Vercel in Claude (opens in new tab)

Context7

Up-to-date docs for LLMs and AI code editors

Add Context7 in Claude (opens in new tab)

Playwright

Browser automation and end-to-end testing MCP server by Microsoft. Enables Claude to interact with web pages, take screenshots, fill forms, click elements, and perform automated browser testing workflows.

Add Playwright in Claude (opens in new tab)

Cloudflare

Build websites and applications, and manage your Cloudflare account

Add Cloudflare in Claude (opens in new tab)