Dynatrace

Connect Claude Code to your Dynatrace environment and investigate production issues, review deployments, and check for vulnerabilities using real data pulled directly into your session: root cause details, logs, metrics, traces, and CPU/memory profiling. Ask in plain language and get answers grounded in what's actually happening in your environment, not just documentation summaries. Use Dynatrace Skills, alongside the MCP server, query your environment without leaving Claude Code. To also

Dynatrace observability skills: DQL query patterns, application and infrastructure monitoring, log analysis, problem investigation, and incident response workflows, with the Dynatrace MCP server for live platform access.

Other plugins

Frontend Design

Frontend design skill for UI/UX implementation

Superpowers

Core skills library for Claude Code: TDD, debugging, collaboration patterns, and proven techniques

Code Review

Automated code review for pull requests using multiple specialized agents with confidence-based scoring

Context7

Upstash Context7 MCP server for up-to-date documentation lookup. Connects to Context7's hosted remote MCP server (https://mcp.context7.com/mcp) — no local Node.js or npx required — to pull version-specific documentation and code examples directly from source repositories into your LLM context. Authenticate with Context7 when prompted.

Code Simplifier

Agent that simplifies and refines code for clarity, consistency, and maintainability while preserving functionality

Playwright

Browser automation and end-to-end testing MCP server by Microsoft. Enables Claude to interact with web pages, take screenshots, fill forms, click elements, and perform automated browser testing workflows.