Dynatrace MCP Server

[DEPRECATED] Access Dynatrace observability data: logs, metrics, problems, vulnerabilities via DQL and Dynatrace Intelligence

Add to Claude
(opens in new tab)

⚠️ This package is deprecated and no longer maintained. For local development (VS Code, Cursor, Claude Code, IntelliJ, …), migrate to Dynatrace-for-AI + dtctl: https://github.com/Dynatrace/dynatrace-for-ai/. For agent-to-agent use cases (Atlassian Rovo, GitHub Coding Agent, …), use the Dynatrace Remote MCP Server: https://www.dynatrace.com/hub/detail/dynatrace-mcp-server/

Tools

  • get_environment_info
  • list_vulnerabilities
  • list_problems
  • find_entity_by_name
  • send_slack_message
  • verify_dql
  • execute_dql
  • generate_dql_from_natural_language
  • explain_dql_in_natural_language
  • chat_with_davis_copilot
  • get_kubernetes_events
  • reset_grail_budget
  • send_email
  • send_event
  • list_exceptions
  • list_davis_analyzers
  • execute_davis_analyzer
  • create_dynatrace_notebook

Only use plugins from developers you trust. Anthropic does not control which tools developers make available and cannot verify that they will work as intended or that they won’t change.

View all plugins

Google Drive

Search, read, and upload files instantly

By Google

Add Google Drive in Claude (opens in new tab)

Gmail

Draft replies, summarize threads, & search your inbox

By Google

Add Gmail in Claude (opens in new tab)

Google Calendar

Manage your schedule and coordinate meetings effortlessly

By Google

Add Google Calendar in Claude (opens in new tab)

Microsoft 365

Access SharePoint, OneDrive, Outlook, and Teams directly in Claude

By Anthropic

Add Microsoft 365 in Claude (opens in new tab)

Canva

Auto-connect

Search, create, autofill, and export Canva designs

By Canva

Add Canva in Claude (opens in new tab)

Slack

Auto-connect

Send messages, create canvases, and fetch Slack data

By Slack

Add Slack in Claude (opens in new tab)