E2e

Write, run and debug tests. Installs e2e@0.26.1 in Claude's plugin cache and starts its MCP server. Asks before saving a telemetry ID, installing other tools or writing config, skills, tests or reports.

Add to Claude
(opens in new tab)

What’s included

  • E2eRuns on your computer

  • create-verification-skillGenerate a project-local verify-<app> skill and feature map on top of e2e so any coding agent can launch the app, run a smoke doctor check, exercise features over e2e mcp or tests, keep evidence, and…
  • e2eWrites, migrates, runs, and debugs web, mobile, desktop, and Electron end-to-end tests with e2e (mixing agent.act goals with locator assertions), drives apps live over e2e mcp, and runs e2e explore bu…
View all plugins

Playwright

Browser automation and end-to-end testing MCP server by Microsoft. Enables Claude to interact with web pages, take screenshots, fill forms, click elements, and perform automated browser testing workflows.

Add Playwright in Claude (opens in new tab)

Superpowers

Core skills library for Claude Code: TDD, debugging, collaboration patterns, and proven techniques

Add Superpowers in Claude (opens in new tab)

Supabase

Auto-connect

Manage databases, authentication, and storage

Add Supabase in Claude (opens in new tab)

Cloudflare

Build websites and applications, and manage your Cloudflare account

Add Cloudflare in Claude (opens in new tab)

Netlify

Create, deploy, manage, and secure websites on Netlify.

Add Netlify in Claude (opens in new tab)

Lovable

Auto-connect

Build, iterate, inspect, and deploy Lovable apps

Add Lovable in Claude (opens in new tab)