Earnings Reviewer

Earnings call and filings to model update to note draft

Add to Claude
(opens in new tab)

What’s included

  • audit-xlsAudit a spreadsheet for formula accuracy, errors, and common mistakes. Scopes to a selected range, a single sheet, or the entire model (including financial-model integrity checks like BS balance, cash…
  • earnings-analysisCreate professional equity research earnings update reports (8-12 pages, 3,000-5,000 words) analyzing quarterly results for companies already under coverage. Fast-turnaround format focusing on beat/mi…
  • earnings-previewBuild pre-earnings analysis with estimate models, scenario frameworks, and key metrics to watch. Use before a company reports quarterly earnings to prepare positioning notes, set up bull/bear scenario…
  • model-updateUpdate financial models with new data — quarterly earnings, management guidance, macro changes, or revised assumptions. Adjusts estimates, recalculates valuation, and flags material changes. Use after…
  • morning-noteDraft concise morning meeting notes summarizing overnight developments, trade ideas, and key events for coverage stocks. Designed for the 7am morning meeting format — tight, opinionated, actionable. T…
  • xlsx-authorProduce a .xlsx file on disk (headless) instead of driving a live Excel workbook — for managed-agent sessions with no open Office app.

  • earnings-reviewerProcesses an earnings event end to end — reads the call transcript and filings, updates the coverage model, and drafts the post-earnings note. Use when a covered name reports; for a single name intera…
View all plugins

Small Business

Pre-built small business workflows to help you run and grow your business. Supports a majority of the tools you already use. You approve every step that touches money or customers. Install and then ask Claude to help you get onboarded.

Add Small Business in Claude (opens in new tab)

Google Drive

Search, read, and upload files instantly

Add Google Drive in Claude (opens in new tab)

Microsoft 365

Access SharePoint, OneDrive, Outlook, and Teams directly in Claude

Add Microsoft 365 in Claude (opens in new tab)

Slack

Auto-connect

Send messages, create canvases, and fetch Slack data

Add Slack in Claude (opens in new tab)

Notion

Auto-connect

Connect your Notion workspace to search, update, and power workflows across tools

Add Notion in Claude (opens in new tab)

Atlassian

Auto-connect

Search, read and update Jira, Confluence, Bitbucket, Loom and other Atlassian apps with your existing Atlassian permissions.

Add Atlassian in Claude (opens in new tab)