EasyGerber

AI PCB design, layout, and routing

Add to Claude
(opens in new tab)

What’s included

  • EasygerberConnects to www.easygerber.com

  • easygerberCreate, inspect, revise, export, or explicitly delete EasyGerber circuit boards, or submit user-requested EasyGerber feedback, using its remote MCP tools. Use for EasyGerber board work, bug reports, a…
View all plugins

Atlassian

Auto-connect

Search, read and update Jira, Confluence, Bitbucket, Loom and other Atlassian apps with your existing Atlassian permissions.

Add Atlassian in Claude (opens in new tab)

Linear

Auto-connect

Manage issues, projects & team workflows in Linear

Add Linear in Claude (opens in new tab)

Adobe

Design, combine, and edit with Adobe pro tools

Add Adobe in Claude (opens in new tab)

Small Business

Pre-built small business workflows to help you run and grow your business. Supports a majority of the tools you already use. You approve every step that touches money or customers. Install and then ask Claude to help you get onboarded.

Add Small Business in Claude (opens in new tab)

Miro

Access and create new content on Miro boards

Add Miro in Claude (opens in new tab)

Google Drive

Search, read, and upload files instantly

Add Google Drive in Claude (opens in new tab)