EasyPost

Make smarter shipping decisions, instantly

Add to Claude
(opens in new tab)

Connect your EasyPost account and manage your shipping from Claude. Ask Claude to get rates, buy labels, check delivery status, confirm live carriers, add insurance coverage, or check a claim.

EasyPost brings shipping intelligence into Claude. See where your packages are, what you paid, and how your account is set up, all without leaving the conversation. It's the fastest way to get a clear read on your shipping operation before you make your next move.

Buying a label or adding insurance charges the payment method on your EasyPost account. Claude shows the carrier, service, and price and asks you to confirm first.

Tools

  • buy_pickup
  • buy_shipment
  • cancel_claim
  • cancel_pickup
  • carrier_metadata
  • claims
  • create_and_verify_address
  • create_claim
  • create_claim_message
  • create_pickup
  • create_refund
  • create_report
  • create_scan_form
  • create_shipment
  • create_tracker
  • get_address
  • get_shipment
  • get_tracker
  • insurances
  • insure_shipment
  • list_carrier_accounts
  • list_claim_messages
  • list_luma_rulesets
  • list_payment_methods

Only use plugins from developers you trust. Anthropic does not control which tools developers make available and cannot verify that they will work as intended or that they won’t change.

View all plugins

Wispr Flow

Auto-connect

Your meetings, notes, and tasks from Wispr Flow — now native context for Claude.

By Wispr Flow

Add Wispr Flow in Claude (opens in new tab)

Notion

Auto-connect

Connect your Notion workspace to search, update, and power workflows across tools

By Notion

Add Notion in Claude (opens in new tab)

Atlassian

Auto-connect

Search, read and update Jira, Confluence, Bitbucket, Loom and other Atlassian apps with your existing Atlassian permissions.

By Atlassian

Add Atlassian in Claude (opens in new tab)

HubSpot

Auto-connect

CRM context for every answer, insight, and action

By HubSpot

Add HubSpot in Claude (opens in new tab)

Linear

Auto-connect

Manage issues, projects & team workflows in Linear

By Linear (Linear Orbit, Inc.)

Add Linear in Claude (opens in new tab)

Granola

Auto-connect

The AI notepad for meetings, now in Claude. Ask about your notes, transcripts and meeting context.

By Granola

Add Granola in Claude (opens in new tab)