Anthropic Economic Index

Explore public data on how the world uses Claude

Add to Claude
(opens in new tab)

Query the Anthropic Economic Index — a public dataset tracking how Claude is used across countries, occupations, and tasks, measured from Claude conversations. Get worldwide usage patterns, country and subregion profiles, occupation and task breakdowns, and side-by-side regional comparisons. Read-only.

Tools

  • econ_index_get_dataset_overview
  • econ_index_get_global_usage
  • econ_index_list_countries
  • econ_index_get_usage_by_country
  • econ_index_list_subregions
  • econ_index_get_usage_by_subregion
  • econ_index_get_occupation_usage
  • econ_index_list_top_work_tasks
  • econ_index_compare_regions
View all plugins

Google Drive

Search, read, and upload files instantly

By Google

Add Google Drive in Claude (opens in new tab)

Gmail

Draft replies, summarize threads, & search your inbox

By Google

Add Gmail in Claude (opens in new tab)

Google Calendar

Manage your schedule and coordinate meetings effortlessly

By Google

Add Google Calendar in Claude (opens in new tab)

Microsoft 365

Access SharePoint, OneDrive, Outlook, and Teams directly in Claude

By Anthropic

Add Microsoft 365 in Claude (opens in new tab)

Canva

Auto-connect

Search, create, autofill, and export Canva designs

By Canva

Add Canva in Claude (opens in new tab)

Slack

Auto-connect

Send messages, create canvases, and fetch Slack data

By Slack

Add Slack in Claude (opens in new tab)