Eddie AI

Turn hours of footage into a story you can share. Multicam? Synced. Separate audio? Handled. A-roll and B-roll? Logged. Everything else? Eddie's got your back.

Add to Claude
(opens in new tab)

Turn hours of interview footage into a cut you can finish in Premiere Pro, Resolve or FCP.

Upload your footage to Eddie and give Claude the project link. Then ask for what you need: "Find every answer about pricing." "Make a 90-second story that opens on the strongest line." "Cut a vertical version with captions." Claude reads the transcripts and checks the shots, and Eddie builds the edit.

Export the timeline to Premiere, DaVinci Resolve or Final Cut Pro, or render an MP4.

New accounts get 500 free credits, about two hours of imported footage.

Tools

  • add_break
  • add_brolls
  • add_captions
  • add_comment
  • add_graphic
  • add_music_track
  • add_watermark
  • analyze_edit
  • animate_segments
  • append_to_edit
  • assign_media_to_multicam_group
  • build_document
  • correct_transcript
  • create_edit_result
  • create_multicam_group
  • create_recipe
  • create_video_sequence
  • crop_segments
  • delete_edit
  • detect_beats
  • export_edit
  • export_selects
  • find_stock_broll
  • find_transcript_segments

Only use plugins from developers you trust. Anthropic does not control which tools developers make available and cannot verify that they will work as intended or that they won’t change.

View all plugins

Wispr Flow

Auto-connect

Your meetings, notes, and tasks from Wispr Flow — now native context for Claude.

By Wispr Flow

Add Wispr Flow in Claude (opens in new tab)

Notion

Auto-connect

Connect your Notion workspace to search, update, and power workflows across tools

By Notion

Add Notion in Claude (opens in new tab)

Atlassian

Auto-connect

Search, read and update Jira, Confluence, Bitbucket, Loom and other Atlassian apps with your existing Atlassian permissions.

By Atlassian

Add Atlassian in Claude (opens in new tab)

vidIQ

Research and create for YouTube, Instagram & TikTok

By vidIQ

Add vidIQ in Claude (opens in new tab)

HubSpot

Auto-connect

CRM context for every answer, insight, and action

By HubSpot

Add HubSpot in Claude (opens in new tab)

Linear

Auto-connect

Manage issues, projects & team workflows in Linear

By Linear (Linear Orbit, Inc.)

Add Linear in Claude (opens in new tab)