EDEN by Basecamp Research

Design antibiotics and prioritise vaccine targets against drug-resistant pathogens using EDEN, Basecamp Research's biological foundation model

Add to Claude
(opens in new tab)

EDEN is Basecamp Research's frontier biological foundation model, trained on BaseData — the

world's largest biological dataset, encompassing over 10 billion novel genes from more than a million species collected across 200+ sampling expeditions in 30+ countries.

This connector gives Claude access to two EDEN capabilities:

Antibiotic design (EDEN-AMP): Generate novel antimicrobial peptide candidates with predicted

potency against 11 drug-resistant bacterial strains, including MRSA, Acinetobacter baumannii, and Pseudomonas aeruginosa. 97% of EDEN-designed AMPs are active in the lab; one candidate showed efficacy in mice comparable to last-resort antibiotics.

Vaccine target prioritisation (EDEN-Immunogenicity): Predict the probability that a protein-coding antigen will trigger an immune response, using EDEN embeddings with AUROC 0.85 on external validation data. Reduces weeks of empirical target selection to a single workflow. Every BaseData sequence is collected under informed-consent and benefit-sharing agreements, with each sequence traceable to country-specific collection permits. For research use only.

Tools

  • create_dataset_upload
  • delete_dataset
  • generate_antimicrobial_peptides
  • list_datasets
  • predict_immunogenicity
  • create_dataset_download

Only use plugins from developers you trust. Anthropic does not control which tools developers make available and cannot verify that they will work as intended or that they won’t change.