eDreams

Find flights and hotels

Add to Claude
(opens in new tab)

Skip the hassle of comparing dozens of tabs. eDreams helps you search and compare flights and hotels in one place, but through a simple conversation.

Just tell it where and when you want to travel, and it quickly shows the cheapest and best options so you can decide faster.

Tools

  • search_flights
  • search_hotels

Only use plugins from developers you trust. Anthropic does not control which tools developers make available and cannot verify that they will work as intended or that they won’t change.

View all plugins

AccuWeather®

Hyper-local forecasts & alerts

Add AccuWeather® in Claude (opens in new tab)

SlickTrip

Search flights, hotels and seats, then get alerted the moment a price drops.

Add SlickTrip in Claude (opens in new tab)

Mapbox

Location infrastructure for AI. Build maps, dashboards, and apps with live location data.

Add Mapbox in Claude (opens in new tab)

Don't book before checking here: same hotels often 20% cheaper, every airline in the world, real trip costs. Then we book it for you.

Add LetsFG | Book the best flights or hotels in Claude (opens in new tab)

Tineo

Connect Tineo to Claude to review trips, flights, hotels and activities, and add or update itinerary details. Organize and share plans with friends in Tineo.

Add Tineo in Claude (opens in new tab)

Yelp

Discover and connect with local services, restaurants, and nearby businesses

Add Yelp in Claude (opens in new tab)