Eedi

Access Eedi's high quality math questions

Add to Claude
(opens in new tab)

Find Diagnostic Questions that go beyond right and wrong to reveal student thinking and deepen insights. Quickly find questions that are aligned to your topics and standards, build sets of quizzes, and reveal student strengths and misconceptions.

Tools

  • search_questions
  • get_questions

Only use plugins from developers you trust. Anthropic does not control which tools developers make available and cannot verify that they will work as intended or that they won’t change.

View all plugins

Wolfram

Inject precise, real-time computation and knowledge

By Wolfram Research

Add Wolfram in Claude (opens in new tab)

Coteach

Create classroom-ready K-12 math diagrams in Claude

By Coteach

Add Coteach in Claude (opens in new tab)

Jotform

Create forms, surveys, quizzes & analyze submissions

By Jotform

Add Jotform in Claude (opens in new tab)

OpenAlex

Search 250M+ research papers, citations and authors

By OurResearch

Add OpenAlex in Claude (opens in new tab)

Claude Academy

Search, read, and work through Claude Academy courses and tutorials

By Anthropic

Add Claude Academy in Claude (opens in new tab)

Kahoot!

Create kahoots instantly

By Kahoot! ASA

Add Kahoot! in Claude (opens in new tab)