Egnyte

Securely search and analyze your Egnyte content

Add to Claude
(opens in new tab)

Egnyte MCP server enables AI agents to securely search, retrieve, and analyze content stored in any Egnyte domain. It wraps Egnyte’s public APIs and enforces native permissions, compliance rules, and audit logging.

Tools

  • advanced_search
  • ask_agent
  • ask_ai_assistant
  • ask_document
  • create_comment
  • create_folder
  • create_link
  • fetch
  • get_agent_ask_status
  • get_comment
  • get_download_url
  • get_file_content
  • get_link_details
  • get_upload_url
  • list_agents
  • list_comments
  • list_filesystem_by_path
  • list_links
  • list_metadata_namespaces
  • list_projects
  • search
  • set_file_metadata
  • summarize_document
  • upload_file

Only use plugins from developers you trust. Anthropic does not control which tools developers make available and cannot verify that they will work as intended or that they won’t change.

View all plugins

Google Drive

Search, read, and upload files instantly

By Google

Add Google Drive in Claude (opens in new tab)

Microsoft 365

Access SharePoint, OneDrive, Outlook, and Teams directly in Claude

By Anthropic

Add Microsoft 365 in Claude (opens in new tab)

Slack

Auto-connect

Send messages, create canvases, and fetch Slack data

By Slack

Add Slack in Claude (opens in new tab)

Notion

Auto-connect

Connect your Notion workspace to search, update, and power workflows across tools

By Notion

Add Notion in Claude (opens in new tab)

Atlassian

Auto-connect

Search, read and update Jira, Confluence, Bitbucket, Loom and other Atlassian apps with your existing Atlassian permissions.

By Atlassian

Add Atlassian in Claude (opens in new tab)

Linear

Auto-connect

Manage issues, projects & team workflows in Linear

By Linear (Linear Orbit, Inc.)

Add Linear in Claude (opens in new tab)