Eksplane

Eksplane for AWS: skills to try the whole platform without an AWS account and practise on it, set it up, add environments, onboard applications, deploy and review plans, with the read-only Eksplane MCP server for trial guidance, what is proven, docs, example config, config checks and plan review.

Add to Claude
(opens in new tab)

What’s included

  • EksplaneConnects to eksplane.xyz

  • add-environmentAdd an Eksplane environment (dev, staging, demo, test, sandbox, prod or <name>-recovery) to an existing cluster - copy and fill its configuration, give it its own state keys, check and preview it. Use…
  • deployApply Eksplane changes and ship an application release - preview with the deploy scripts, apply non-production, hand production to the operator, then run the CodeBuild image build before the release a…
  • onboard-appPrepare an application to run on Eksplane - Dockerfile, the workload Helm chart and values, ECR repository, and the paired CodeBuild image/release projects in app_deploy. Use when someone wants to dep…
  • review-planReview an Eksplane Terraform plan before it is applied - what it destroys or replaces, why, and what that does to workloads and data. Use when someone shares a terraform plan, asks whether a change is…
  • setupInstall the Eksplane AWS/EKS platform from a fresh checkout - account prerequisites, cluster configuration, network, bastion and private cluster. Use when someone wants to set up, install or bootstrap…
  • try-itRun Eksplane without an AWS account - the whole platform and a sample shop on one Linux machine or a GitHub Codespace - then practise on it. Use when someone wants to try, demo, evaluate, sandbox or t…
View all plugins

Supabase

Auto-connect

Manage databases, authentication, and storage

Add Supabase in Claude (opens in new tab)

Vercel

Auto-connect

Analyze, debug, and manage projects and deployments

Add Vercel in Claude (opens in new tab)

Cloudflare

Build websites and applications, and manage your Cloudflare account

Add Cloudflare in Claude (opens in new tab)

Netlify

Create, deploy, manage, and secure websites on Netlify.

Add Netlify in Claude (opens in new tab)

Superpowers

Core skills library for Claude Code: TDD, debugging, collaboration patterns, and proven techniques

Add Superpowers in Claude (opens in new tab)

Playwright

Browser automation and end-to-end testing MCP server by Microsoft. Enables Claude to interact with web pages, take screenshots, fill forms, click elements, and perform automated browser testing workflows.

Add Playwright in Claude (opens in new tab)