Elastic

Elastic plugin for Claude - skills, MCP servers, and a telemetry mod for building with the Elastic stack.

Add to Claude
(opens in new tab)

What’s included

  • ElasticConnects to mcp.elastic.co
  • Elastic DocsConnects to www.elastic.co

  • cloud-onboardingOnboard an Elastic Cloud organization: configure the `elastic` CLI's Cloud context and API key, establish a default region, then invite users, assign predefined or custom Serverless project roles, and…
  • cloud-provisioningProvision and operate Elastic Cloud infrastructure: create, connect to, update, and delete Serverless projects (Elasticsearch, Observability, Security); manage traffic filters (IP and AWS PrivateLink…
  • elasticsearch-anomaly-detectionCreate and manage Elastic ML anomaly detection jobs via the API. Use when setting up jobs on an index or data stream, configuring jobs and datafeeds, or opening, starting, or stopping them.
  • elasticsearch-anomaly-detection-explainerExplain Elasticsearch ML anomaly detection scores, model behavior, and result interpretation. Use when the user asks why a score is high or low, how the model learns, what the numbers mean, or how to…
  • elasticsearch-cluster-healthDiagnose a non-green Elasticsearch cluster and surface the single most likely cause with remediation. Use when an operator reports yellow or red status, unassigned shards, allocation failures, or want…
  • elasticsearch-esqlWrite and run ES|QL (Elasticsearch Query Language) queries: discover the schema, choose commands the cluster version supports, and execute them through the elastic CLI. Use when the user wants to quer…

  • register.ts
View all plugins

Supabase

Auto-connect

Manage databases, authentication, and storage

Add Supabase in Claude (opens in new tab)

Vercel

Auto-connect

Analyze, debug, and manage projects and deployments

Add Vercel in Claude (opens in new tab)

Cloudflare

Build websites and applications, and manage your Cloudflare account

Add Cloudflare in Claude (opens in new tab)

Netlify

Create, deploy, manage, and secure websites on Netlify.

Add Netlify in Claude (opens in new tab)

Datadog

Auto-connect

Debug and resolve issues using Datadog telemetry

Add Datadog in Claude (opens in new tab)

Superpowers

Core skills library for Claude Code: TDD, debugging, collaboration patterns, and proven techniques

Add Superpowers in Claude (opens in new tab)