Elastic Cloud Serverless

Search, Observe, and Protect your Elasticsearch Data

Add to Claude
(opens in new tab)

Connect Claude to your Elastic Cloud Serverless project to search and analyze your data using natural language. Run ES|QL queries, explore indices, investigate logs, manage cases, create visualizations, orchestrate workflows, and more — all powered by Kibana's MCP Server.

Tools

  • platform_core_execute_esql
  • platform_core_execute_workflow
  • platform_core_generate_esql
  • platform_core_generate_workflow
  • platform_core_get_document_by_id
  • platform_core_get_index_mapping
  • platform_core_get_workflow_execution_status
  • platform_core_index_explorer
  • platform_core_list_indices
  • platform_core_list_inference_endpoints
  • platform_core_list_workflow_executions
  • platform_core_product_documentation
  • platform_core_resume_workflow_execution
  • platform_core_search
  • platform_workflows_get_connectors
  • platform_workflows_get_examples
  • platform_workflows_get_step_definitions
  • platform_workflows_get_trigger_definitions
  • platform_workflows_get_workflow
  • platform_workflows_validate_workflow
  • platform_workflows_workflow_execute_step

Only use plugins from developers you trust. Anthropic does not control which tools developers make available and cannot verify that they will work as intended or that they won’t change.

View all plugins

Notion

Auto-connect

Connect your Notion workspace to search, update, and power workflows across tools

By Notion

Add Notion in Claude (opens in new tab)

Atlassian

Auto-connect

Search, read and update Jira, Confluence, Bitbucket, Loom and other Atlassian apps with your existing Atlassian permissions.

By Atlassian

Add Atlassian in Claude (opens in new tab)

Supabase

Auto-connect

Manage databases, authentication, and storage

By Supabase

Add Supabase in Claude (opens in new tab)

Linear

Auto-connect

Manage issues, projects & team workflows in Linear

By Linear (Linear Orbit, Inc.)

Add Linear in Claude (opens in new tab)

Cloudflare

Build websites and applications, and manage your Cloudflare account

By Cloudflare

Add Cloudflare in Claude (opens in new tab)

Wispr Flow

Auto-connect

Your meetings, notes, and tasks from Wispr Flow — now native context for Claude.

By Wispr Flow

Add Wispr Flow in Claude (opens in new tab)