ElevenLabs

Manage your ElevenAgents voice agents in your chat

Add to Claude
(opens in new tab)

Connect Claude to your ElevenLabs workspace to build with ElevenAgents without leaving your chat.

ElevenAgents: create AI natural-sounding voice and chat agents for customer support, phone answering, appointment scheduling, billing questions, and lead qualification by describing what you want.

Update prompts, voices, languages, and first messages. Compare configurations, duplicate your best performers, and get shareable widget links to deploy. Review conversations and read transcripts, explore the topics your agents handle, and estimate LLM usage and cost before making changes.

Sign in with ElevenLabs to get started.

Tools

  • agents_add_triage_ticket_comment
  • agents_add_triage_ticket_turn_comment
  • agents_bulk_delete_knowledge_base
  • agents_bulk_move_knowledge_base
  • agents_calculate_llm_usage
  • agents_compile_procedures
  • agents_create
  • agents_create_branch
  • agents_create_deployment
  • agents_create_draft
  • agents_create_kb_folder
  • agents_create_kb_text
  • agents_create_kb_url
  • agents_create_manual_triage_ticket
  • agents_create_mcp_server
  • agents_create_procedure
  • agents_create_test
  • agents_create_tool
  • agents_create_triage_ticket
  • agents_delete
  • agents_delete_draft
  • agents_delete_kb_document
  • agents_delete_mcp_server
  • agents_delete_phone_number

Only use plugins from developers you trust. Anthropic does not control which tools developers make available and cannot verify that they will work as intended or that they won’t change.

View all plugins

monday.com

Auto-connect

monday.com project management & CRM for projects, tasks, portfolios, boards, workflows, milestones, dependencies, forms, dashboards, cross-project portfolio status, and critical paths.

By monday.com

Add monday.com in Claude (opens in new tab)

Hugging Face

Access the Hugging Face Hub and thousands of Gradio Apps

By Hugging Face

Add Hugging Face in Claude (opens in new tab)

Speko

Make phone calls, transcribe audio, and narrate text.

By Speko

Add Speko in Claude (opens in new tab)

MyChatBot

Build and run an AI sales agent for your business

By MyChatBot Corp

Add MyChatBot in Claude (opens in new tab)

CodeWords

Build AI agents and automations by chatting

By Agemo

Add CodeWords in Claude (opens in new tab)

Roboflow

Build, search, and run computer vision with Roboflow

By Roboflow

Add Roboflow in Claude (opens in new tab)