Elfcare

Explore your Elfcare test results

Add to Claude
(opens in new tab)

Connect your account to ask Claude questions about your published health results, including your doctor summary, biomarkers, imaging results, body composition data, and trends over time. Access is read-only and requires your consent.

Tools

  • get_image
  • get_marker_history
  • get_marker_info
  • get_results

Only use plugins from developers you trust. Anthropic does not control which tools developers make available and cannot verify that they will work as intended or that they won’t change.

View all plugins

Strava

Analyze, summarize, and explore your Strava data

By Strava, Inc.

Add Strava in Claude (opens in new tab)

Function Health

Lab test insights, health answers, nutrition plans

By Function

Add Function Health in Claude (opens in new tab)

HealthEx

Connect your health records for personalized insights

By HDX Labs, Inc. (dba HealthEx)

Add HealthEx in Claude (opens in new tab)

Health Data Avatar (HDA)

Your complete health history structured for Claude

By Health Data Avatar

Add Health Data Avatar (HDA) in Claude (opens in new tab)

Alma

Your nutrition data, inside every Claude conversation.

By Alma

Add Alma in Claude (opens in new tab)

athletedata

Connect Garmin, WHOOP, Oura, Apple Health and 40+ apps so Claude can analyse your training, sleep and HRV and send workouts straight to your watch.

By HealthspanOS AG

Add athletedata in Claude (opens in new tab)