Elicit

Search and analyze scientific papers

Add to Claude
(opens in new tab)

Access a corpus of over 125 million academic papers. Search for relevant literature using natural language queries, create structured reports that extract and synthesize data across papers, and retrieve detailed report results — all programmatically. Built for life sciences R&D workflows, the server enables agents to rapidly survey evidence, compare findings across studies, and surface key data points without manual literature review, accelerating everything from target discovery to systematic evidence assessment.

Tools

  • search_papers
  • search_trials
  • create_report
  • list_reports
  • get_report

Only use plugins from developers you trust. Anthropic does not control which tools developers make available and cannot verify that they will work as intended or that they won’t change.

View all plugins

PubMed

Search biomedical literature from PubMed

By Anthropic

Add PubMed in Claude (opens in new tab)

Firecrawl

Search and extract web data

By Firecrawl

Add Firecrawl in Claude (opens in new tab)

Consensus

Explore scientific research

By Consensus

Add Consensus in Claude (opens in new tab)

bioRxiv

Access bioRxiv and medRxiv preprint data

By Anthropic

Add bioRxiv in Claude (opens in new tab)

SciSpace

Search 280M+ research papers for literature reviews, then build evidence tables with AI columns for methods, results, limitations and datasets

By SciSpace

Add SciSpace in Claude (opens in new tab)

Scite

Evidence-based answers grounded in research

By Scite

Add Scite in Claude (opens in new tab)