Elixir LS

ElixirLS for Claude Code — code intelligence and diagnostics for .ex, .exs, .heex files.

Integrates the ElixirLS language server with Claude Code, providing code intelligence and diagnostics for Elixir projects. Supports .ex (Elixir source), .exs (Elixir script), and .heex (Phoenix HEEx template) files.

With this plugin enabled, Claude Code gains access to real-time compiler diagnostics, code navigation, and language-aware analysis powered by ElixirLS — the same language server used by popular editors like VS Code and Neovim. This means more accurate code suggestions, better error detection, and richer understanding of your Elixir and Phoenix codebases.

Prerequisites: Elixir and Erlang must be installed. ElixirLS can be installed via Homebrew (brew install elixir-ls), Nix, or built from source.

How to use: Once installed, the plugin activates automatically when you work with Elixir files. Try prompts like: "Find all compiler warnings in this Phoenix project," "Refactor this GenServer module," or "Explain what this Ecto changeset pipeline does." The language server runs in the background, giving Claude deeper insight into your code structure, types, and potential issues.

Other plugins

Frontend Design

Frontend design skill for UI/UX implementation

Superpowers

Core skills library for Claude Code: TDD, debugging, collaboration patterns, and proven techniques

Code Review

Automated code review for pull requests using multiple specialized agents with confidence-based scoring

Context7

Upstash Context7 MCP server for up-to-date documentation lookup. Connects to Context7's hosted remote MCP server (https://mcp.context7.com/mcp) — no local Node.js or npx required — to pull version-specific documentation and code examples directly from source repositories into your LLM context. Authenticate with Context7 when prompted.

Code Simplifier

Agent that simplifies and refines code for clarity, consistency, and maintainability while preserving functionality

Playwright

Browser automation and end-to-end testing MCP server by Microsoft. Enables Claude to interact with web pages, take screenshots, fill forms, click elements, and perform automated browser testing workflows.