Email Campaigns - Automations.app

14 practical AI agent skills for email campaign setup and managing email campaigns in Poptin. Connect with OAuth, draft newsletters and promotions, use saved templates or import custom HTML, preview eligible subscribers, build reusable segments, and manage contact properties. Check sender readiness, personalize safely, send a test, schedule with explicit approval, compare campaign analytics, design A/B tests, and use the documented REST API. Instruction-only; connect Poptin separately for

Add to Claude
(opens in new tab)

What’s included

  • analyze-poptin-campaign-performanceCompare campaign opens, clicks, delivery, bounce and opt-out metrics, including link breakdowns and engagement timing.
  • apply-poptin-email-templateFind, preview, and attach a Poptin gallery or saved email template to a campaign without discarding edited HTML.
  • build-poptin-email-segmentCreate or update reusable Poptin segments from verified contact properties, tags, purchase behavior, or campaign engagement.
  • connect-poptin-campaignsConnect or troubleshoot Poptin for campaign work; choose the right MCP endpoint, account or REST authentication and diagnose missing tools.
  • control-poptin-campaign-deliveryInspect, pause, resume, or delete an existing Poptin campaign without confusing the campaign's state or continuing delivery by accident.
  • draft-poptin-campaignCreate or edit a Poptin newsletter, promotion, or announcement draft with verified sender details; never send it as part of drafting.
View all plugins

Small Business

Pre-built small business workflows to help you run and grow your business. Supports a majority of the tools you already use. You approve every step that touches money or customers. Install and then ask Claude to help you get onboarded.

Add Small Business in Claude (opens in new tab)

Gmail

Draft replies, summarize threads, & search your inbox

Add Gmail in Claude (opens in new tab)

Microsoft 365

Access SharePoint, OneDrive, Outlook, and Teams directly in Claude

Add Microsoft 365 in Claude (opens in new tab)

Slack

Auto-connect

Send messages, create canvases, and fetch Slack data

Add Slack in Claude (opens in new tab)

Shopify

Build, manage, and analyze your Shopify store

Add Shopify in Claude (opens in new tab)

HubSpot

Auto-connect

CRM context for every answer, insight, and action

Add HubSpot in Claude (opens in new tab)