Email Campaigns & Newsletters - Poptin

Draft and analyze email marketing campaigns, send test emails, and send, schedule, pause, resume, or delete campaigns in Poptin.

Add to Claude
(opens in new tab)

What’s included

  • Poptin Email CampaignsConnects to mcp.popt.in

  • analyze-poptin-email-campaignsReview Poptin email campaign performance and inspect saved segments using the connected Poptin account.
  • manage-poptin-email-campaignsCreate, edit and design Poptin email campaigns, review launch readiness, send approved tests, send or schedule campaigns with confirmation, and pause, resume or delete existing campaigns. Use for camp…
View all plugins

Gmail

Draft replies, summarize threads, & search your inbox

Add Gmail in Claude (opens in new tab)

Microsoft 365

Access SharePoint, OneDrive, Outlook, and Teams directly in Claude

Add Microsoft 365 in Claude (opens in new tab)

Slack

Auto-connect

Send messages, create canvases, and fetch Slack data

Add Slack in Claude (opens in new tab)

Schedule posts, analyze, and manage social media with AI

Add Metricool Social Media Management in Claude (opens in new tab)

ClickUp

Auto-connect

Project management & collaboration for teams & agents

Add ClickUp in Claude (opens in new tab)

Windsor.ai

Instagram, Meta Ads, Google Ads, Google Analytics, Google Search Console, Google Business Profile, YouTube, TikTok, LinkedIn & 350+ sources. Report on them and manage ads and posts.

Add Windsor.ai in Claude (opens in new tab)