Email Design & Copy - Automations.app

Email design, email copy, and an email writer in one pack. Start with a website URL and optional brand kit to create subject lines, preheaders, calls to action, and responsive email HTML. Built for creators, agencies, nonprofits, and teams in any industry. Design newsletters, launches, promotions, welcome emails, and more. Prepare custom HTML for Poptin, or use the pack for standalone design and copy drafts.

Add to Claude
(opens in new tab)

What’s included

  • design-emailTurn a website URL and optional brand kit into a complete branded email: subject, preheader, copy, downloadable responsive HTML, and plain text. Use for new email templates, newsletters, announcements…
  • design-lifecycle-emailDesign and write finished responsive HTML for welcome, onboarding, trial activation, abandoned cart, post-purchase, and win-back emails. Use when a message depends on lifecycle stage or a customer eve…
  • design-promo-emailBuild branded HTML for ecommerce sales, product launches, seasonal campaigns, discounts, restocks, or product announcements, with accurate offers, product imagery, and clear calls to action.
  • edit-email-htmlRevise an existing HTML email or convert user-owned design, copy, or mockup into inbox-safe HTML while preserving approved copy, brand elements, and campaign requirements.
  • prepare-poptin-campaignAfter the user opts in, turn approved email HTML and copy into a Poptin Campaign import package. Verify whether connected Poptin MCP supports the requested draft action; otherwise provide the direct i…
  • qa-email-htmlReview email HTML for responsive layout, Outlook fallbacks, accessibility, broken or unsafe links, asset handling, copy consistency, preheader, and marketing footer readiness without sending anything.…
  • write-email-copyWrite or rewrite email subject lines, preheaders, headlines, body copy, and calls to action in the language and tone of a supplied brand. Choose this for copy-only work, editorial polish, or meaningfu…
View all plugins

Small Business

Pre-built small business workflows to help you run and grow your business. Supports a majority of the tools you already use. You approve every step that touches money or customers. Install and then ask Claude to help you get onboarded.

Add Small Business in Claude (opens in new tab)

Microsoft 365

Access SharePoint, OneDrive, Outlook, and Teams directly in Claude

Add Microsoft 365 in Claude (opens in new tab)

Slack

Auto-connect

Send messages, create canvases, and fetch Slack data

Add Slack in Claude (opens in new tab)

Adobe

Design, combine, and edit with Adobe pro tools

Add Adobe in Claude (opens in new tab)

ClickUp

Auto-connect

Project management & collaboration for teams & agents

Add ClickUp in Claude (opens in new tab)

Miro

Access and create new content on Miro boards

Add Miro in Claude (opens in new tab)