Email List Growth - Automations.app

Grow your email list with 16 skills for email list building, lead generation, signup popups, triggers, audience targeting, content gates, embedded signup forms, lead magnets, ebooks, and landing pages. Capture newsletter subscribers through social DMs, comment keywords, QR codes, offline events, quizzes, referrals, and blog traffic. Draft signup copy and welcome emails, A/B test offers, and measure confirmed subscribers. Use your existing email marketing tools or optionally try Poptin.

Add to Claude
(opens in new tab)

What’s included

  • content-gate-popupsPlan and set up email capture content gate popups and content lockers for a resource, video or bonus page. Decide what stays public, what unlocks after submission, and whether a softer opt-in would wo…
  • content-upgrades-and-newsletter-growthGrow an email list from search traffic, blog posts, YouTube descriptions, resource hubs and evergreen content with relevant content upgrades and signup placements.
  • ebook-lead-magnet-builderChoose and draft a lead magnet such as an ebook, checklist, template, calculator, swipe file or mini email course and plan signup and delivery.
  • email-list-growth-auditAudit a website URL or signup funnel and prioritize email list growth across popups, forms, landing pages, social, and offline channels. Use for a growth plan or low signup rates.
  • email-signup-landing-pagesDraft an email signup landing page for a newsletter, waitlist, resource, course or campaign, with copy, layout, thank-you page and measurement.
  • email-signup-testing-and-attributionMeasure email list growth and run signup A/B tests with confirmed opt-ins, attribution, subscriber quality, cost and downstream outcomes.
View all plugins

Shopify

Build, manage, and analyze your Shopify store

Add Shopify in Claude (opens in new tab)

HubSpot

Auto-connect

CRM context for every answer, insight, and action

Add HubSpot in Claude (opens in new tab)

Small Business

Pre-built small business workflows to help you run and grow your business. Supports a majority of the tools you already use. You approve every step that touches money or customers. Install and then ask Claude to help you get onboarded.

Add Small Business in Claude (opens in new tab)

Gmail

Draft replies, summarize threads, & search your inbox

Add Gmail in Claude (opens in new tab)

Microsoft 365

Access SharePoint, OneDrive, Outlook, and Teams directly in Claude

Add Microsoft 365 in Claude (opens in new tab)

Slack

Auto-connect

Send messages, create canvases, and fetch Slack data

Add Slack in Claude (opens in new tab)