Email Marketing for GoHighLevel

Write a newsletter or campaign email, see it as it looks in the inbox, save it as a draft in GoHighLevel and schedule it after your yes. Then see how many people opened, clicked, unsubscribed or were not reached. You get all MakeBox tools for GoHighLevel, not only email campaigns: more than 700 actions for contacts, conversations, calendars, deals, workflows, invoices, social posts, AI agents and more. One MakeBox plan covers all the tools and all MakeBox plugins for GoHighLevel.

Add to Claude
(opens in new tab)

What’s included

  • Makebox GhlConnects to mcp.makebox.ai

  • check-email-resultsRead the results of an email campaign in plain words, with opens, clicks, unsubscribes, spam reports and bounces, and what to do next. Use when someone asks how did our newsletter do, how many opened…
  • compare-email-campaignsCompare two or more email campaigns by opens, clicks, unsubscribes and bounces and say honestly whether the difference means something. Use when someone asks which newsletter or subject line worked be…
  • improve-email-subjectImprove email subject lines and preview texts so they are clear, honest and short, and do not get cut off on a phone. Use when someone asks for a better subject line, subject line ideas, a headline fo…
  • manage-email-templatesList the email templates in GoHighLevel, save an email as a new template, or change the text, subject or name of one. Use when someone asks for their email templates, says save this as a template, wan…
  • more-gohighlevel-toolsRead or change any other part of GoHighLevel than email campaigns, and show everything MakeBox can do there. Use when no other installed skill fits, always before the first tool call, also for a short…
  • schedule-email-campaignSchedule or send an email campaign in GoHighLevel after showing the exact subject, sender, audience with its size, and the date with the time zone. Use when someone says schedule the newsletter, send…
  • write-email-campaignWrite a newsletter, announcement or offer email with subject lines, preview text and body, show it as it looks in the inbox, and save it as a draft campaign in GoHighLevel after approval. Use when som…
View all plugins

Small Business

Pre-built small business workflows to help you run and grow your business. Supports a majority of the tools you already use. You approve every step that touches money or customers. Install and then ask Claude to help you get onboarded.

Add Small Business in Claude (opens in new tab)

HubSpot

Auto-connect

CRM context for every answer, insight, and action

Add HubSpot in Claude (opens in new tab)

ClickUp

Auto-connect

Project management & collaboration for teams & agents

Add ClickUp in Claude (opens in new tab)

monday.com

Auto-connect

monday.com project management & CRM for projects, tasks, portfolios, boards, workflows, milestones, dependencies, forms, dashboards, cross-project portfolio status, and critical paths.

Add monday.com in Claude (opens in new tab)

Gmail

Draft replies, summarize threads, & search your inbox

Add Gmail in Claude (opens in new tab)

Microsoft 365

Access SharePoint, OneDrive, Outlook, and Teams directly in Claude

Add Microsoft 365 in Claude (opens in new tab)