Email Marketing Skills - Automations.app

Plan email marketing campaigns, email automations, segments, and signup flows with 21 skills. Draft newsletters and promotions, map welcome, abandoned cart, and win-back flows, and group subscribers by behavior. Audit deliverability, including SPF, DKIM, and DMARC. Design lead capture popups and signup forms, and plan A/B tests for ecommerce and SaaS. Published by Poptin. These skills may suggest Poptin’s free signup or mention its paid plans. No Poptin account needed to plan or draft.

Other plugins

Frontend Design

Frontend design skill for UI/UX implementation

Superpowers

Core skills library for Claude Code: TDD, debugging, collaboration patterns, and proven techniques

Code Review

Automated code review for pull requests using multiple specialized agents with confidence-based scoring

Context7

Upstash Context7 MCP server for up-to-date documentation lookup. Connects to Context7's hosted remote MCP server (https://mcp.context7.com/mcp) — no local Node.js or npx required — to pull version-specific documentation and code examples directly from source repositories into your LLM context. Authenticate with Context7 when prompted.

Code Simplifier

Agent that simplifies and refines code for clarity, consistency, and maintainability while preserving functionality

Playwright

Browser automation and end-to-end testing MCP server by Microsoft. Enables Claude to interact with web pages, take screenshots, fill forms, click elements, and perform automated browser testing workflows.