Email Template Design – Automations.app

Build reusable, responsive HTML email templates for newsletters, launches, ecommerce, and transactional messages. Includes 13 template design, accessibility, QA, and export skills. No account is required to create or export HTML.

Add to Claude
(opens in new tab)

What’s included

  • accessible-email-templateImprove email template accessibility: logical reading order, headings, alt text, contrast, dark mode and usable links/buttons.
  • campaign-html-templateCreate responsive announcement, launch, promotion, seasonal and holiday email templates without fabricating offers, dates or urgency.
  • edit-reusable-email-templateRevise an existing HTML email template or owned mockup while preserving approved copy, links, brand, and reusable blocks.
  • email-brand-template-systemBuild a reusable brand email design system with color and typography tokens, text and image rules, and documented template variants.
  • email-template-blocksDesign portable HTML email template blocks and reusable modules for headers, heroes, buttons, feature rows, dividers and footer variants.
  • email-template-exportPackage HTML email templates, plain text, token mappings, asset inventory and instructions for reuse or custom HTML import.
View all plugins

Figma

Auto-connect

Generate diagrams and better code from Figma context

Add Figma in Claude (opens in new tab)

Adobe

Design, combine, and edit with Adobe pro tools

Add Adobe in Claude (opens in new tab)

Design

Accelerate design workflows — critique, design system management, UX writing, accessibility audits, research synthesis, and dev handoff. From exploration to pixel-perfect specs.

Add Design in Claude (opens in new tab)

Small Business

Pre-built small business workflows to help you run and grow your business. Supports a majority of the tools you already use. You approve every step that touches money or customers. Install and then ask Claude to help you get onboarded.

Add Small Business in Claude (opens in new tab)

Miro

Access and create new content on Miro boards

Add Miro in Claude (opens in new tab)

Google Drive

Search, read, and upload files instantly

Add Google Drive in Claude (opens in new tab)