Embat

Ask Embat about cash, debt, payments, and accounting

Add to Claude
(opens in new tab)

Query your cash, debt, treasury forecasts, accounting, PSP reconciliations, payments, and intercompany positions in plain language — answered with your real numbers from Embat. TellMe is read-only and inherits your existing permissions, so every reply is scoped to what you can already see. Make your treasury management system a native part of your AI workflow, without leaving the conversation.

Tools

  • ask_tellme

Only use plugins from developers you trust. Anthropic does not control which tools developers make available and cannot verify that they will work as intended or that they won’t change.

View all plugins

Stripe

Payment processing and financial infrastructure tools

By Stripe

Add Stripe in Claude (opens in new tab)

Retiring January 2027. Send QuickBooks invoices, estimates, payment links; get reports, bills, customers, leads, payroll, benchmarks and loans. Move to Intuit QuickBooks to keep working in Claude.

By Intuit QuickBooks

Add [Retiring] Intuit QuickBooks in Claude (opens in new tab)

Xero

Access your Xero financials from any conversation

By Xero Limited

Add Xero in Claude (opens in new tab)

NetSuite

Connect Claude to NetSuite data for analysis & insights

By Oracle NetSuite

Add NetSuite in Claude (opens in new tab)

freee

freeeの各種プロダクトへのデータ下書作成、自動登録、登録済みデータの分析 / Draft, register, and analyze data across freee products

By freee K.K.

Add freee in Claude (opens in new tab)

Ramp

Auto-connect

Analyze spend and handle expenses, bills and approvals in Ramp

By Ramp

Add Ramp in Claude (opens in new tab)