Emem

Signed-in memory for AI agents, grounded in the physical world. Ask the world fact agent about any place and cite every number by a token another agent checks offline. Keep notes, files and observations private to your account; files can stay on your machine with only their tokens sent. Share sources with your organisation and partners, watch places for change, and hand work between agents. You sign in when you connect, with a passkey, Google, GitHub or your company's single sign-on; nothing is

Other plugins

Frontend Design

Frontend design skill for UI/UX implementation

Superpowers

Core skills library for Claude Code: TDD, debugging, collaboration patterns, and proven techniques

Code Review

Automated code review for pull requests using multiple specialized agents with confidence-based scoring

Context7

Upstash Context7 MCP server for up-to-date documentation lookup. Connects to Context7's hosted remote MCP server (https://mcp.context7.com/mcp) — no local Node.js or npx required — to pull version-specific documentation and code examples directly from source repositories into your LLM context. Authenticate with Context7 when prompted.

Code Simplifier

Agent that simplifies and refines code for clarity, consistency, and maintainability while preserving functionality

Playwright

Browser automation and end-to-end testing MCP server by Microsoft. Enables Claude to interact with web pages, take screenshots, fill forms, click elements, and perform automated browser testing workflows.