Employment Legal

Reviews hires and terminations for jurisdiction-specific risk flags, classifies workers against the controlling state test, tracks leave deadlines before they're missed, runs internal investigations, and drafts policies with state supplements where the law differs.

Add to Claude
(opens in new tab)

What’s included

  • cold-start-interviewCold-start setup — learns your jurisdictional footprint and escalation rules from your handbook and termination memos. Asks which states and countries have employees, reads seed documents, and builds…
  • customizeGuided customization of your employment practice profile — change one thing without re-running the whole cold-start interview. Adjust jurisdictional footprint, risk posture, escalation contacts, hirin…
  • expansion-kickoffKick off international expansion planning for a new country — gathers intake, runs EOR vs. entity framing, drafts cross-functional questions, surfaces country-specific flags, and creates a persistent…
  • expansion-updateUpdate the status of an in-progress international expansion project — recalculates what is now unblocked, flags anything overdue, and surfaces the next priorities. Use when work has happened since the…
  • handbook-updatesDiff a proposed handbook change against the current version, flag ripple effects and state supplement impacts. Use when user says "update the handbook", "add this to the handbook", "handbook change",…
  • hiring-reviewReview an offer letter and any restrictive covenants — jurisdiction check included. Substantive rules (covenant enforceability, pay-transparency, salary-history limits, exemption criteria) are researc…

  • leave-trackerWeekly agent that monitors open employee leaves with hard legal deadlines — FMLA, state equivalents (e.g., CA CFRA, NY PFL), USERRA, ADA leave as accommodation — and fires decision-point alerts before…
View all plugins

Notion

Auto-connect

Connect your Notion workspace to search, update, and power workflows across tools

Add Notion in Claude (opens in new tab)

Atlassian

Auto-connect

Search, read and update Jira, Confluence, Bitbucket, Loom and other Atlassian apps with your existing Atlassian permissions.

Add Atlassian in Claude (opens in new tab)

Linear

Auto-connect

Manage issues, projects & team workflows in Linear

Add Linear in Claude (opens in new tab)

ClickUp

Auto-connect

Project management & collaboration for teams & agents

Add ClickUp in Claude (opens in new tab)

Zoom for Claude

Auto-connect

Search, recap, and act on your Zoom meetings

Add Zoom for Claude in Claude (opens in new tab)

monday.com

Auto-connect

monday.com project management & CRM for projects, tasks, portfolios, boards, workflows, milestones, dependencies, forms, dashboards, cross-project portfolio status, and critical paths.

Add monday.com in Claude (opens in new tab)