Endform

Endform runs your existing Playwright suite in parallel, up to 10x faster, and helps you keep it healthy as it grows. This plugin lets your agent run your tests on Endform and find failing, flaky, and slow tests, then fix or quarantine them or verify user flows in a remote browser.

Other plugins

Frontend Design

Frontend design skill for UI/UX implementation

Superpowers

Core skills library for Claude Code: TDD, debugging, collaboration patterns, and proven techniques

Code Review

Automated code review for pull requests using multiple specialized agents with confidence-based scoring

Context7

Upstash Context7 MCP server for up-to-date documentation lookup. Connects to Context7's hosted remote MCP server (https://mcp.context7.com/mcp) — no local Node.js or npx required — to pull version-specific documentation and code examples directly from source repositories into your LLM context. Authenticate with Context7 when prompted.

Code Simplifier

Agent that simplifies and refines code for clarity, consistency, and maintainability while preserving functionality

Playwright

Browser automation and end-to-end testing MCP server by Microsoft. Enables Claude to interact with web pages, take screenshots, fill forms, click elements, and perform automated browser testing workflows.