Endgame

Use your Endgame customer and prospect context to prepare for meetings, write follow-ups, review pipeline and calls, map stakeholders, summarize customer evidence, and more.

Add to Claude
(opens in new tab)

What’s included

  • EndgameConnects to app.endgame.io

  • account-briefProduce a source-backed account brief for GTM work. Use when the user asks for an account overview, account brief, account research, account prep, account strategy snapshot, or a concise customer/pros…
  • call-reviewReview customer, prospect, partner, renewal, implementation, support, or sales calls using transcripts, recordings, summaries, CRM, and account context. Use when the user asks for call review, call co…
  • customer-evidenceFind, evaluate, and package source-backed customer evidence for GTM work. Use when the user asks for customer proof, examples, quotes, references, case-study material, win evidence, product feedback,…
  • meeting-follow-upGenerate source-backed follow-up after customer, prospect, renewal, implementation, partner, or internal account meetings. Use when the user asks for a recap, follow-up email, action items, CRM update…
  • meeting-prepPrepare a GTM user for a customer, prospect, partner, renewal, implementation, or internal account meeting. Use when the user asks to prep for a meeting, get a pre-read, identify attendees, draft an a…
  • pipeline-reviewReview active GTM pipeline for reps, managers, teams, segments, regions, accounts, or time periods. Use when the user asks for pipeline review, forecast inspection, deal risk, slip risk, close plan re…
  • stakeholder-mapBuild or update a stakeholder map for an account, opportunity, renewal, implementation, buying committee, executive relationship, or deal team. Use when the user asks who is involved, who to engage, r…
View all plugins

HubSpot

Auto-connect

CRM context for every answer, insight, and action

Add HubSpot in Claude (opens in new tab)

Small Business

Pre-built small business workflows to help you run and grow your business. Supports a majority of the tools you already use. You approve every step that touches money or customers. Install and then ask Claude to help you get onboarded.

Add Small Business in Claude (opens in new tab)

monday.com

Auto-connect

monday.com project management & CRM for projects, tasks, portfolios, boards, workflows, milestones, dependencies, forms, dashboards, cross-project portfolio status, and critical paths.

Add monday.com in Claude (opens in new tab)

Atlassian

Auto-connect

Search, read and update Jira, Confluence, Bitbucket, Loom and other Atlassian apps with your existing Atlassian permissions.

Add Atlassian in Claude (opens in new tab)

Shopify

Build, manage, and analyze your Shopify store

Add Shopify in Claude (opens in new tab)

Linear

Auto-connect

Manage issues, projects & team workflows in Linear

Add Linear in Claude (opens in new tab)