Energy Aspects

Access Energy Aspects' energy market research and data

Add to Claude
(opens in new tab)

Energy Aspects gives AI agents direct access to expert energy market intelligence — research reports, real-time analyst commentary, and timeseries data across oil, gas, power, and related markets.

Energy Aspects is an independent research firm trusted by traders, investors, and energy professionals worldwide. The connector draws on three content types: in-depth research publications with analysis and forecasts; EA Live posts with intraday market commentary from analysts; and a library of quantitative timeseries covering supply, demand, inventories, flows, and prices — including point-in-time queries against historical releases.

Tools

  • get_ea_live_posts
  • get_insight_and_data
  • get_publications
  • get_timeseries_data

Only use plugins from developers you trust. Anthropic does not control which tools developers make available and cannot verify that they will work as intended or that they won’t change.

View all plugins

PubMed

Search biomedical literature from PubMed

By Anthropic

Add PubMed in Claude (opens in new tab)

Firecrawl

Search and extract web data

By Firecrawl

Add Firecrawl in Claude (opens in new tab)

Consensus

Explore scientific research

By Consensus

Add Consensus in Claude (opens in new tab)

Hugging Face

Access the Hugging Face Hub and thousands of Gradio Apps

By Hugging Face

Add Hugging Face in Claude (opens in new tab)

SciSpace

Search 280M+ research papers for literature reviews, then build evidence tables with AI columns for methods, results, limitations and datasets

By SciSpace

Add SciSpace in Claude (opens in new tab)

bioRxiv

Access bioRxiv and medRxiv preprint data

By Anthropic

Add bioRxiv in Claude (opens in new tab)