Engineering

Streamline engineering workflows — standups, code review, architecture decisions, incident response, and technical documentation. Works with your existing tools or standalone.

Add to Claude
(opens in new tab)

Streamline engineering workflows — standups, code review, architecture decisions, incident response, and technical documentation.

You can use Engineering to:

Code Review:
"Review this pull request and flag potential issues with error handling and performance"

Architecture Decision:
"Draft an ADR for migrating our monolith to microservices"

Incident Response:
"Write a post-mortem for yesterday's database outage with root cause analysis"

Standup Summary:
"Summarize our team's recent commits and PRs into a standup update"

Other plugins

Slack

Slack AI tools for users and developers: interact with your workspace via the Slack MCP server and use skills to develop Slack apps.

Data

Write SQL, explore datasets, and generate insights faster. Build visualizations and dashboards, and turn raw data into clear stories for stakeholders.

Adobe

Brings together Adobe Creative Cloud tools for images, vectors, design, and video. Edit multiple assets at once, adapt for different platforms, and complete multi-step creative workflows for polished results.

ZoomInfo

Search companies and contacts, enrich leads, find lookalikes, and get AI-ranked contact recommendations. Pre-built skills chain multiple ZoomInfo tools into complete B2B sales workflows.

Apollo

Prospect, enrich leads, load outreach sequences, and query sales analytics with Apollo.io — one-click MCP server integration for Claude Code and Cowork.

BigQuery

Connect, query, and generate data insights for BigQuery datasets and data.