Engineering Spikes
Anthropic verifiedPlan timeboxed engineering spikes, trace evidence to decisions, and deliver separate stakeholder and technical documents for Confluence. By Lex from SigmaStudioz.
- Made by Lex from SigmaStudioz
Other plugins
Frontend Design
Anthropic verifiedFrontend design skill for UI/UX implementation
Superpowers
Anthropic verifiedCore skills library for Claude Code: TDD, debugging, collaboration patterns, and proven techniques
Code Review
Anthropic verifiedAutomated code review for pull requests using multiple specialized agents with confidence-based scoring
Context7
Anthropic verifiedUpstash Context7 MCP server for up-to-date documentation lookup. Connects to Context7's hosted remote MCP server (https://mcp.context7.com/mcp) — no local Node.js or npx required — to pull version-specific documentation and code examples directly from source repositories into your LLM context. Authenticate with Context7 when prompted.
Code Simplifier
Anthropic verifiedAgent that simplifies and refines code for clarity, consistency, and maintainability while preserving functionality
Playwright
Anthropic verifiedBrowser automation and end-to-end testing MCP server by Microsoft. Enables Claude to interact with web pages, take screenshots, fill forms, click elements, and perform automated browser testing workflows.