Enginy

Find B2B prospects by hiring signals, enrich contacts and preview personalized campaigns. See credit estimates before import and track replies after launch. Include an unsubscribe option in every cold email and honor opt-outs.

Add to Claude
(opens in new tab)

What’s included

  • EnginyConnects to openapi.enginy.ai

  • ai-message-builderWrite a personalized email for each prospect using their company and role. Use AI Messages to generate full emails at send time. Preview an example with missing data and include an unsubscribe option.…
  • ai-research-builderResearch every company on a list with one question. Create and test AI Research fields or AI variables to classify accounts, score prospect fit or save facts for personalization.
  • ai-snippet-builderPersonalize one line across a sequence. Create reusable AI snippets for opening lines, proof points or buying signals, with a fallback when a detail is missing.
  • build-targeted-lead-listFind prospects by role, industry, location or buying signal. Search existing records or preview AI Finder matches and estimated credits before importing a list.
  • campaign-angle-finderCompare three ways to approach the same buyer. Get a distinct opening line, pain point and reason to reach out for each campaign angle.
  • campaign-performance-analyzerFind where a campaign loses prospects. Compare engagement and replies across steps, identify the weakest point and choose what to test next using Enginy campaign data.
View all plugins

Small Business

Pre-built small business workflows to help you run and grow your business. Supports a majority of the tools you already use. You approve every step that touches money or customers. Install and then ask Claude to help you get onboarded.

Add Small Business in Claude (opens in new tab)

HubSpot

Auto-connect

CRM context for every answer, insight, and action

Add HubSpot in Claude (opens in new tab)

Gmail

Draft replies, summarize threads, & search your inbox

Add Gmail in Claude (opens in new tab)

Microsoft 365

Access SharePoint, OneDrive, Outlook, and Teams directly in Claude

Add Microsoft 365 in Claude (opens in new tab)

Slack

Auto-connect

Send messages, create canvases, and fetch Slack data

Add Slack in Claude (opens in new tab)

Notion

Auto-connect

Connect your Notion workspace to search, update, and power workflows across tools

Add Notion in Claude (opens in new tab)