Eno.vn

Search eno.vn, a marketplace in Vietnam, answer your chats and offers, and run your eno.vn shop from Claude Code: find listings to buy or rent, post and edit listings, sync a catalogue, read views, leads and ad results, and manage webhooks, through eno.vn's hosted MCP server. You sign in with your eno.vn account; no API key.

Add to Claude
(opens in new tab)

What’s included

  • Eno VnConnects to eno.vn

  • chat-and-offersRead and answer a person's eno.vn conversations with buyers and sellers, and make, counter or decline offers in VND. Use when someone asks what is waiting in their chats, wants a reply sent, or wants…
  • find-a-rentalFind a flat, house or room to rent in Vietnam on eno.vn (Ho Chi Minh City, Hanoi, Da Nang and the rest of the country) and ask the landlord about one. Use when someone wants a place to rent, compares…
  • sell-on-enoList and manage a shop's items, rentals, services or jobs on eno.vn: create listings that go live, fix refusals, mark sold, import or sync a catalogue, and read views and leads. Use when a seller want…
View all plugins

HubSpot

Auto-connect

CRM context for every answer, insight, and action

Add HubSpot in Claude (opens in new tab)

monday.com

Auto-connect

monday.com project management & CRM for projects, tasks, portfolios, boards, workflows, milestones, dependencies, forms, dashboards, cross-project portfolio status, and critical paths.

Add monday.com in Claude (opens in new tab)

Small Business

Pre-built small business workflows to help you run and grow your business. Supports a majority of the tools you already use. You approve every step that touches money or customers. Install and then ask Claude to help you get onboarded.

Add Small Business in Claude (opens in new tab)

Atlassian

Auto-connect

Search, read and update Jira, Confluence, Bitbucket, Loom and other Atlassian apps with your existing Atlassian permissions.

Add Atlassian in Claude (opens in new tab)

Shopify

Build, manage, and analyze your Shopify store

Add Shopify in Claude (opens in new tab)

Linear

Auto-connect

Manage issues, projects & team workflows in Linear

Add Linear in Claude (opens in new tab)