Enrichley

Find, enrich, and validate B2B leads inside Claude: People Search, Company Lookalike, Email Finder, and Email Validation.

Add to Claude
(opens in new tab)

Turn Claude into a B2B lead-generation workspace built around your best customers. Give Enrichley one customer website: Company Lookalike analyzes what that business actually does, then finds and scores similar companies, going beyond broad industry labels and keyword filters. Use People Search to find decision-makers at those companies, and Email Finder to find and verify their work emails (including catch-all domains), charging only for verified emails. You can also use Email Validation on its own to check existing email addresses, including catch-alls that other tools leave "catch-all". Build a precise company list first, so your enrichment spend and outreach go toward prospects that fit.

Work entirely in plain language: previews within your free allowance and quotes are free. Review the quantity and maximum credits, then confirm before any paid search or enrichment run. Standalone single-email validation costs 1 credit per check without a separate quote or confirmation. Download your completed prospect lists from Enrichley. Requires an Enrichley account with an active subscription; OAuth sign-in keeps your API key private.

Business contact data comes from third-party B2B data partners and public sources, including company websites, business registries and professional profiles. Email Finder derives likely work emails from names and company domains and checks them. Where Enrichley acts as controller, processing relies on legitimate interests under GDPR Art. 6(1)(f); CCPA/CPRA sale or sharing opt-outs are available. To ask whether we hold your data, request deletion, or opt out, visit https://enrichley.com/data-removal or email privacy@enrichley.com. Details: https://enrichley.com/privacy-policy.

Tools

  • enrichley_confirm_paid_company_lookalike_preview
  • enrichley_confirm_paid_people_search_preview
  • enrichley_create_company_lookalike_discovery
  • enrichley_create_people_search_discovery
  • enrichley_get_account_status
  • enrichley_get_business_context
  • enrichley_get_download_instructions
  • enrichley_get_job_metadata
  • enrichley_get_job_status
  • enrichley_get_result_schema
  • enrichley_get_usage_guide
  • enrichley_list_business_context_profiles
  • enrichley_list_company_lookalike_discoveries
  • enrichley_list_jobs
  • enrichley_list_people_search_discoveries
  • enrichley_prepare_company_lookalike_run
  • enrichley_prepare_email_finder_run
  • enrichley_prepare_people_search_run
  • enrichley_preview_company_lookalike
  • enrichley_preview_people_search
  • enrichley_run_company_lookalike
  • enrichley_run_email_finder
  • enrichley_run_people_search
  • enrichley_search_company_lookalike_cities

Only use plugins from developers you trust. Anthropic does not control which tools developers make available and cannot verify that they will work as intended or that they won’t change.

View all plugins

Notion

Auto-connect

Connect your Notion workspace to search, update, and power workflows across tools

Add Notion in Claude (opens in new tab)

Supabase

Auto-connect

Manage databases, authentication, and storage

Add Supabase in Claude (opens in new tab)

HubSpot

Auto-connect

CRM context for every answer, insight, and action

Add HubSpot in Claude (opens in new tab)

Schedule posts, analyze, and manage social media with AI

Add Metricool Social Media Management in Claude (opens in new tab)

Windsor.ai

Instagram, Meta Ads, Google Ads, Google Analytics, Google Search Console, Google Business Profile, YouTube, TikTok, LinkedIn & 350+ sources. Report on them and manage ads and posts.

Add Windsor.ai in Claude (opens in new tab)

Small Business

Pre-built small business workflows to help you run and grow your business. Supports a majority of the tools you already use. You approve every step that touches money or customers. Install and then ask Claude to help you get onboarded.

Add Small Business in Claude (opens in new tab)