Enrichr MCP Server

Gene set enrichment analysis using Enrichr API with multi-library support

Add to Claude
(opens in new tab)
  • Developer tierVerified plugins come from developers whose identity Anthropic has verified. Learn more. Verified
  • Made by Tianqi Tang

A Model Context Protocol (MCP) server that provides gene set enrichment analysis using the Enrichr API. This server supports all available gene set libraries from Enrichr and returns only statistically significant results (adjusted p < 0.05) for LLM tools to interpret.

Features:

- Multi-Library Enrichment Analysis: Query multiple Enrichr libraries simultaneously

- Comprehensive Library Support: Access to hundreds of gene set libraries including GO, pathways, diseases, tissues, drugs

- GO Enrichment Analysis: Specialized tool for GO Biological Process enrichment analysis

- Configurable output formats: detailed, compact, or minimal

- Export results to TSV files

Tools

  • enrichr_analysis
  • suggest_libraries

Only use plugins from developers you trust. Anthropic does not control which tools developers make available and cannot verify that they will work as intended or that they won’t change.

View all plugins

Google Drive

Search, read, and upload files instantly

By Google

Add Google Drive in Claude (opens in new tab)

Gmail

Draft replies, summarize threads, & search your inbox

By Google

Add Gmail in Claude (opens in new tab)

Google Calendar

Manage your schedule and coordinate meetings effortlessly

By Google

Add Google Calendar in Claude (opens in new tab)

Microsoft 365

Access SharePoint, OneDrive, Outlook, and Teams directly in Claude

By Anthropic

Add Microsoft 365 in Claude (opens in new tab)

Canva

Auto-connect

Search, create, autofill, and export Canva designs

By Canva

Add Canva in Claude (opens in new tab)

Slack

Auto-connect

Send messages, create canvases, and fetch Slack data

By Slack

Add Slack in Claude (opens in new tab)