Entendre

Manage accounting and reporting with agents

Add to Claude
(opens in new tab)

Connect Claude to Entendre’s Unified API and work across your accounting data from a single conversation—browse accounts, query transactions, review balances, classify activity, create journal entries, generate reports, and keep your general ledger in sync without exporting data or switching tools.

Tools

  • list_directory
  • read_file
  • execute_code

Only use plugins from developers you trust. Anthropic does not control which tools developers make available and cannot verify that they will work as intended or that they won’t change.

View all plugins

Stripe

Payment processing and financial infrastructure tools

Add Stripe in Claude (opens in new tab)

Retiring January 2027. Send QuickBooks invoices, estimates, payment links; get reports, bills, customers, leads, payroll, benchmarks and loans. Move to Intuit QuickBooks to keep working in Claude.

Add [Retiring] Intuit QuickBooks in Claude (opens in new tab)

Small Business

Pre-built small business workflows to help you run and grow your business. Supports a majority of the tools you already use. You approve every step that touches money or customers. Install and then ask Claude to help you get onboarded.

Add Small Business in Claude (opens in new tab)

Xero

Access your Xero financials from any conversation

Add Xero in Claude (opens in new tab)

NetSuite

Connect Claude to NetSuite data for analysis & insights

Add NetSuite in Claude (opens in new tab)

freee

freeeの各種プロダクトへのデータ下書作成、自動登録、登録済みデータの分析 / Draft, register, and analyze data across freee products

Add freee in Claude (opens in new tab)