Enterpret

Get answers from unified feedback of your customers.

Add to Claude
(opens in new tab)

Connect Enterpret to analyze customer feedback and voice of customer data in Claude. Ask what customers are saying across support tickets, sales call transcripts, app reviews, NPS and CSAT surveys, and Slack, all unified in your Enterpret customer context graph.

Enterpret brings together feedback from 50+ sources like Zendesk, Intercom, Salesforce, Gong, the App Store, Google Play, G2, Qualtrics, and more. Find top complaints and feature requests, uncover churn reasons and NPS drivers, track sentiment trends, measure feedback after a product launch, and pull customer evidence for PRDs and roadmap prioritization.

Built for Product, CX, and support teams, every insight links back to the real customer conversations behind it. No dashboards or query language needed. Just ask.

Tools

  • get_organization_details
  • get_graph_schema
  • run_graph_query
  • search_graph_values
  • get_query_examples
  • search_graph_fields
  • find_user_quote
  • resolve_taxonomy_scope

Only use plugins from developers you trust. Anthropic does not control which tools developers make available and cannot verify that they will work as intended or that they won’t change.

View all plugins

PostHog

Auto-connect

Query, analyze, and manage your PostHog insights

By PostHog

Add PostHog in Claude (opens in new tab)

Amplitude

Auto-connect

Search, access, and get insights on your Amplitude data

By Amplitude

Add Amplitude in Claude (opens in new tab)

Mixpanel

Auto-connect

Analyze, query, and manage your Mixpanel data

By Mixpanel

Add Mixpanel in Claude (opens in new tab)

Pendo

Auto-connect

Connect to Pendo for product and user insights

By Pendo

Add Pendo in Claude (opens in new tab)

Fullstory

Product analytics with receipts. Build segments, compute metrics, and analyze conversions from your Fullstory behavioral data. Then pull the real sessions to back it up.

By Fullstory

Add Fullstory in Claude (opens in new tab)

Craft.io

Manage your end-to-end product lifecycle - backlog, PRDs, customer feedback, roadmaps, and strategic OKRs - with Claude connected directly to your Craft.io data.

By Craft.io

Add Craft.io in Claude (opens in new tab)