Enterprise Search

Search across all of your company's tools in one place. Find anything across email, chat, documents, and wikis without switching between apps.

Enterprise Search treats all your company's tools as one searchable knowledge base. One query searches chat, email, cloud storage, wikis, project management, CRM, and ticketing simultaneously — no more switching between apps to find the answer.

Claude decomposes your natural language question into targeted searches across every connected source, then synthesizes the results into a single coherent answer with source attribution and confidence scoring based on freshness and authority.

Use /search to query across all sources at once, with support for filters like from:, in:, after:, and type:. Use /digest to generate daily or weekly activity summaries grouped by topic with action items and decisions highlighted.

The more MCP sources you connect, the more complete your results. Start with chat, email, and cloud storage, then add your wiki, project tracker, and CRM as needed.

Other plugins

Slack

Slack AI tools for users and developers: interact with your workspace via the Slack MCP server and use skills to develop Slack apps.

Data

Write SQL, explore datasets, and generate insights faster. Build visualizations and dashboards, and turn raw data into clear stories for stakeholders.

Adobe

Brings together Adobe Creative Cloud tools for images, vectors, design, and video. Edit multiple assets at once, adapt for different platforms, and complete multi-step creative workflows for polished results.

ZoomInfo

Search companies and contacts, enrich leads, find lookalikes, and get AI-ranked contact recommendations. Pre-built skills chain multiple ZoomInfo tools into complete B2B sales workflows.

Apollo

Prospect, enrich leads, load outreach sequences, and query sales analytics with Apollo.io — one-click MCP server integration for Claude Code and Cowork.

Dropbox

The Dropbox plugin for Claude connects your Dropbox files directly to Claude, so you can search, organize, save generated content, and create sharing links without switching tools. It respects your existing Dropbox permissions, and Claude only works with files you already have access to.