Eon

Eon MCP server — exposes the Eon AI agent tools and skills for multi-cloud backup, recovery, inventory, and onboarding.

Add to Claude
(opens in new tab)

What’s included

  • EonConnects to mcp.eon.io

  • aws-onboardingGuide users through connecting their AWS source accounts to the Eon platform. Covers viewing existing connections, deploying the Eon CloudFormation stack to provision the IAM role, registering the rol…
  • backup-policy-creationGuide users through creating a backup policy in Eon: choosing the policy type, defining the resource selector, configuring schedules with vaults and retention, and submitting the create request. Also…
  • cost-explorer-queryAnswer Eon customer questions about cloud-resource consumption — how many GB/month or USD/credits an account, project, or department spent on EC2, RDS, S3, Azure, or GCP storage, across any time range…
  • gcp-onboardingGuide users through onboarding their GCP cloud accounts to the Eon platform. Covers viewing existing connections, preparing the GCP environment, connecting organizations/folders/projects, and triggeri…
  • ransomware-remediationInvestigate ransomware, malware, and data-anomaly findings on Eon-protected resources, and build a remediation playbook to restore affected resources to their last verified-clean recovery point. Cover…
View all plugins

Supabase

Auto-connect

Manage databases, authentication, and storage

Add Supabase in Claude (opens in new tab)

Vercel

Auto-connect

Analyze, debug, and manage projects and deployments

Add Vercel in Claude (opens in new tab)

Datadog

Auto-connect

Debug and resolve issues using Datadog telemetry

Add Datadog in Claude (opens in new tab)

Cloudflare

Build websites and applications, and manage your Cloudflare account

Add Cloudflare in Claude (opens in new tab)

Netlify

Create, deploy, manage, and secure websites on Netlify.

Add Netlify in Claude (opens in new tab)

Sentry

Search, query, and debug errors intelligently

Add Sentry in Claude (opens in new tab)