Epiq Access

Secure, identity-aware access to the Epiq Access platform

Add to Claude
(opens in new tab)

Enhance decision-making by connecting to project and support request metrics from Epiq Access. Identify data quickly by asking natural language questions without navigating the platform. Ensure data security and governance with the same Epiq Access permissions and controls.

Identify active projects and key details. “What’s the project number for the Henderson matter?”

Identify available workspaces and applications. “What apps do I have access to?”

Discover reports and open dashboards. “Show me my dashboards.”

Track your submitted requests. “Show me my open work requests.”

Monitor requests across projects. “Show my team’s work requests.”

View, approve, and reject requests. “Approve request 12345.”

Check support issues and status. “Do I have any open tickets?”

Tools

  • get_my_applications
  • get_my_projects
  • get_my_support_tickets
  • get_my_workspaces
  • get_support_ticket_details

Only use plugins from developers you trust. Anthropic does not control which tools developers make available and cannot verify that they will work as intended or that they won’t change.

View all plugins

Arca FDA, Trials & PubMed

Free biomedical research and regulatory intelligence: FDA guidance, warning letters, drug labels, device approvals & scientific literature, with original-source citations. No account needed.

By Arca

Add Arca FDA, Trials & PubMed in Claude (opens in new tab)

Clio

Research the law, analyze dockets and develop case strategy with Clio Library and Clio Docket, with citations back to the sources.

By Themis Solutions Inc. (DBA Clio)

Add Clio in Claude (opens in new tab)

DocSend

Manage data rooms, track engagement, and move deals forward with Dropbox DocSend in Claude

By Dropbox DocSend

Add DocSend in Claude (opens in new tab)

Airwallex

Manage global finances

By Airwallex

Add Airwallex in Claude (opens in new tab)

Zoho Sign

Zoho Sign MCP Server lets AI assistants manage document signing workflows using natural language.

By Zoho Corporation

Add Zoho Sign in Claude (opens in new tab)

SpotDraft

Search, review, and manage contracts from your SpotDraft workspace, right inside Claude.

By SpotDraft

Add SpotDraft in Claude (opens in new tab)