Epiq AI

Accelerate fact research in legal and compliance matters in Epiq AI

Add to Claude
(opens in new tab)

Accelerate fact research by surfacing Epiq AI™ project and matter information directly in Claude. Discover and analyze key information and documents using natural language queries. Ensure data security and governance with the same Epiq AI permissions and controls.

Tools

  • list_collections
  • list_my_accounts
  • list_projects
  • search_documents
  • search_entities

Only use plugins from developers you trust. Anthropic does not control which tools developers make available and cannot verify that they will work as intended or that they won’t change.

View all plugins

General Legal

Submit contracts for attorney review, answer their questions, and get redlined documents back — without leaving Claude.

By General Legal

Add General Legal in Claude (opens in new tab)

RIA Sign

Electronic document signing via WhatsApp

By RIA

Add RIA Sign in Claude (opens in new tab)

Harvey

Answer legal queries, search vaults, and research

By Harvey

Add Harvey in Claude (opens in new tab)

Datasite

Manage your M&A data room from Claude

By Datasite

Add Datasite in Claude (opens in new tab)

Arca FDA, Trials & PubMed

Free biomedical research and regulatory intelligence: FDA guidance, warning letters, drug labels, device approvals & scientific literature, with original-source citations. No account needed.

By Arca

Add Arca FDA, Trials & PubMed in Claude (opens in new tab)

Zoho Sign

Zoho Sign MCP Server lets AI assistants manage document signing workflows using natural language.

By Zoho Corporation

Add Zoho Sign in Claude (opens in new tab)