Epiq Discover

Tools for the Epiq Discover eDiscovery platform.

Add to Claude
(opens in new tab)

Every call runs as the authenticated user; results are scoped to their permissions.

Workflow: resolve the project first (list_projects, set_active_project), then act. Tools accept names — project, saved search, folder, tag, coding form, production template — and resolve them server-side; ambiguous names return the candidate list.

Capabilities: projects (list / create / overview), Data Hub files (browse / manage / delete), search (ad-hoc + saved), reports, Early Data Assessment, email-domain analysis and flagging, document retrieval (metadata / text / markup) and history, tagging and coding, coding-form management, promotion to review, heavy document jobs (OCR, imaging, exports, near-dupe + threading), summarization, and Bates-numbered productions.

Long-running operations return a job handle — poll with get_jobs (waitUntilDone works well for short jobs); finished jobs carry a downloadHandle for their output.

Destructive tools (create_project, run_document_action, create_production, delete_file) require human approval.

Tools

  • analyze_domains
  • assess_data
  • browse_files
  • create_production
  • create_project
  • delete_file
  • download_document
  • export_data_assessment
  • generate_report
  • get_document
  • get_document_history
  • get_jobs
  • get_project_overview
  • list_custodians_and_sources
  • list_fields
  • list_job_templates
  • list_productions
  • list_projects
  • list_tags
  • manage_coding_forms
  • manage_files
  • manage_folders
  • manage_job
  • manage_saved_searches

Only use plugins from developers you trust. Anthropic does not control which tools developers make available and cannot verify that they will work as intended or that they won’t change.

View all plugins

General Legal

Submit contracts for attorney review, answer their questions, and get redlined documents back — without leaving Claude.

By General Legal

Add General Legal in Claude (opens in new tab)

RIA Sign

Electronic document signing via WhatsApp

By RIA

Add RIA Sign in Claude (opens in new tab)

Harvey

Answer legal queries, search vaults, and research

By Harvey

Add Harvey in Claude (opens in new tab)

Datasite

Manage your M&A data room from Claude

By Datasite

Add Datasite in Claude (opens in new tab)

Arca FDA, Trials & PubMed

Free biomedical research and regulatory intelligence: FDA guidance, warning letters, drug labels, device approvals & scientific literature, with original-source citations. No account needed.

By Arca

Add Arca FDA, Trials & PubMed in Claude (opens in new tab)

Zoho Sign

Zoho Sign MCP Server lets AI assistants manage document signing workflows using natural language.

By Zoho Corporation

Add Zoho Sign in Claude (opens in new tab)