Equibles

Stock research on live market data: prices, options, financials, filings with line citations, earnings calls, 13F and insider ownership, screens and valuations, every figure dated and sourced.

Add to Claude
(opens in new tab)

What’s included

  • EquiblesConnects to mcp.equibles.com

  • equiblesLoad before the first Equibles MCP tool call in a conversation, because it holds the call budget, citation and card rules every Equibles answer needs. Use for any question answered with market or comp…
View all plugins

Stripe

Payment processing and financial infrastructure tools

Add Stripe in Claude (opens in new tab)

Vercel

Auto-connect

Analyze, debug, and manage projects and deployments

Add Vercel in Claude (opens in new tab)

Context7

Up-to-date docs for LLMs and AI code editors

Add Context7 in Claude (opens in new tab)

Small Business

Pre-built small business workflows to help you run and grow your business. Supports a majority of the tools you already use. You approve every step that touches money or customers. Install and then ask Claude to help you get onboarded.

Add Small Business in Claude (opens in new tab)

S&P Global

S&P Global - Financial data and analytics skills including company tearsheets, earnings previews, and transaction summaries

Add S&P Global in Claude (opens in new tab)

FXMacroData

Official economic data, release calendars and actual release times, with source-linked charts, release replays and FX backtests.

Add FXMacroData in Claude (opens in new tab)