Equity Research

Equity research tools: earnings analysis, initiating coverage reports, and research workflows

Add to Claude
(opens in new tab)

Analyze earnings, generate investment ideas, and draft initiating coverage reports using structured equity research workflows.

You can use Equity Research to:

Earnings Analysis:
"Analyze AAPL earnings results vs consensus estimates and highlight key takeaways"

Initiating Coverage:
"Draft an initiating coverage report for Shopify with a bull/bear framework"

Idea Generation:
"Screen for high-conviction investment ideas in the enterprise software sector"

Morning Note:
"Generate a morning note summarizing overnight developments and key catalysts"

Other plugins

Slack

Slack AI tools for users and developers: interact with your workspace via the Slack MCP server and use skills to develop Slack apps.

Data

Write SQL, explore datasets, and generate insights faster. Build visualizations and dashboards, and turn raw data into clear stories for stakeholders.

Adobe

Brings together Adobe Creative Cloud tools for images, vectors, design, and video. Edit multiple assets at once, adapt for different platforms, and complete multi-step creative workflows for polished results.

ZoomInfo

Search companies and contacts, enrich leads, find lookalikes, and get AI-ranked contact recommendations. Pre-built skills chain multiple ZoomInfo tools into complete B2B sales workflows.

Apollo

Prospect, enrich leads, load outreach sequences, and query sales analytics with Apollo.io — one-click MCP server integration for Claude Code and Cowork.

BigQuery

Connect, query, and generate data insights for BigQuery datasets and data.