Era Context

Manage your personal finances using Claude

Add to Claude
(opens in new tab)

Era Context is a secure place to manage your finances. Set up automations, fix overspending, figure out your portfolio, or tell Claude a goal and get your full financial life in context.

Tools

  • accounts__check_account_balance
  • accounts__list_financial_accounts
  • billing__get_current_plan
  • billing__list_plans
  • billing__upgrade
  • connections__connect_bank_account
  • insights__analyze_spending
  • insights__compare_spending_periods
  • insights__forecast_spending
  • insights__get_cash_flow
  • insights__get_daily_financial_summary
  • knowledge__confirm_or_reject_inference
  • knowledge__defer_question
  • knowledge__forget
  • knowledge__get_financial_context_and_overview
  • knowledge__get_pending_questions
  • knowledge__recall_history
  • knowledge__remember
  • knowledge__show_question_ui
  • transactions__list_recurring_charges
  • transactions__list_spending_categories
  • transactions__list_transactions
  • transactions__manage_automation_rules
  • transactions__manage_transaction_tags

Only use plugins from developers you trust. Anthropic does not control which tools developers make available and cannot verify that they will work as intended or that they won’t change.

View all plugins

Stripe

Payment processing and financial infrastructure tools

By Stripe

Add Stripe in Claude (opens in new tab)

Retiring January 2027. Send QuickBooks invoices, estimates, payment links; get reports, bills, customers, leads, payroll, benchmarks and loans. Move to Intuit QuickBooks to keep working in Claude.

By Intuit QuickBooks

Add [Retiring] Intuit QuickBooks in Claude (opens in new tab)

Interactive Brokers (IBKR)

Trade, invest, analyze, and manage global markets

By Interactive Brokers

Add Interactive Brokers (IBKR) in Claude (opens in new tab)

PocketSmith Complete Access

Search and categorise transactions, track your budgets and analyse spending trends, forecast your net worth and monitor your cashflow! Work with your live PocketSmith data in plain language.

By PocketSmith Ltd

Add PocketSmith Complete Access in Claude (opens in new tab)

Intuit Credit Karma

Credit score factors & insights

By Intuit Credit Karma

Add Intuit Credit Karma in Claude (opens in new tab)

Webull

Your Global Multi-Asset Trading & Analysis Powerhouse

By Webull

Add Webull in Claude (opens in new tab)