Eraser

Generate, manage, and update Eraser diagrams and files

Add to Claude
(opens in new tab)

Generate, create, read, and update diagrams, documents and files in your Eraser workspace directly from Claude. Make Eraser a native part of your AI workflow — describe a system in natural language and have your agent generate a complete diagram, create rich technical docs from code or conversations, and manage files across your workspace. All changes are saved to your Eraser account and accessible from the app.

Tools

  • get
  • list
  • search
  • generate
  • generateEdit
  • create
  • update
  • delete
  • export
  • selectTeam

Only use plugins from developers you trust. Anthropic does not control which tools developers make available and cannot verify that they will work as intended or that they won’t change.

View all plugins

Atlassian

Auto-connect

Search, read and update Jira, Confluence, Bitbucket, Loom and other Atlassian apps with your existing Atlassian permissions.

By Atlassian

Add Atlassian in Claude (opens in new tab)

Linear

Auto-connect

Manage issues, projects & team workflows in Linear

By Linear (Linear Orbit, Inc.)

Add Linear in Claude (opens in new tab)

Adobe

Design, combine, and edit with Adobe pro tools

By Adobe Inc.

Add Adobe in Claude (opens in new tab)

Miro

Access and create new content on Miro boards

By Miro

Add Miro in Claude (opens in new tab)

Google Drive

Search, read, and upload files instantly

By Google

Add Google Drive in Claude (opens in new tab)

Microsoft 365

Access SharePoint, OneDrive, Outlook, and Teams directly in Claude

By Anthropic

Add Microsoft 365 in Claude (opens in new tab)