Etherscan

Explore wallets, tokens, transactions, contracts, logs, blocks, and gas across 60+ EVM chains with Etherscan

Add to Claude
(opens in new tab)

Etherscan is the most-used block explorer in crypto. This connector gives Claude read-only access to authoritative onchain data through the Etherscan API V2, covering 60+ EVM chains — Ethereum, BNB Chain, Polygon, Arbitrum, Optimism, Base, and more — through a single endpoint. No API key or account is required.

With it, Claude can:

• Look up native coin balances and ERC-20/721/1155 token transfer history for any address

• Retrieve normal, internal, and token-transfer transaction history

• Fetch a transaction by hash and check its status and receipt

• Read verified smart-contract source code and ABIs, and find a contract's creator and creation transaction

• Query event logs by address and topics over a block range

• Resolve a block by timestamp and read live gas-oracle prices

• List all supported chains

Every tool is read-only: it retrieves public blockchain data and never signs transactions, moves funds, or modifies state. Results preserve exact addresses, hashes, amounts, and timestamps so you can verify them on Etherscan. An optional interactive dashboard renders wallet, transaction, token, and contract results as a clean visual card.

Use it to investigate wallets and transactions, inspect and audit contracts, trace token flows, monitor gas, and answer onchain questions in plain language — across every major EVM network from one connector.

Tools

  • get_block_by_timestamp
  • get_contract_abi
  • get_contract_creation
  • get_contract_source
  • get_gas_oracle
  • get_internal_transactions
  • get_logs
  • get_native_balance
  • get_supported_chains
  • get_token_transfers
  • get_transaction_by_hash
  • get_transaction_receipt
  • get_transaction_receipt_status
  • get_transaction_status
  • get_transactions
  • render_etherscan_widget
  • resolve_ens_name

Only use plugins from developers you trust. Anthropic does not control which tools developers make available and cannot verify that they will work as intended or that they won’t change.

View all plugins

Gemini

Connect AI assistants to live crypto markets, prediction markets, your trading accounts, all through our secure read-only plugin

By Gemini Space Station, LLC

Add Gemini in Claude (opens in new tab)

NetSuite

Connect Claude to NetSuite data for analysis & insights

By Oracle NetSuite

Add NetSuite in Claude (opens in new tab)

Polywhaler

Whale trades, trade scores and Smart Money rankings for Polymarket and Kalshi, so Claude can research prediction market flow for you.

By Polywhaler

Add Polywhaler in Claude (opens in new tab)

Retiring January 2027. Send QuickBooks invoices, estimates, payment links; get reports, bills, customers, leads, payroll, benchmarks and loans. Move to Intuit QuickBooks to keep working in Claude.

By Intuit QuickBooks

Add [Retiring] Intuit QuickBooks in Claude (opens in new tab)

Google Drive

Search, read, and upload files instantly

By Google

Add Google Drive in Claude (opens in new tab)

Opus Growth

Manage Google Ads, Meta Ads, Microsoft Advertising, TikTok Ads, LinkedIn Ads, ChatGPT Ads, Apple Ads, Snapchat Ads and Reddit Ads by chatting with AI

By Opus Growth

Add Opus Growth in Claude (opens in new tab)