ETL Integrator
Anthropic verifiedGenerate ETL scripts, REST and GraphQL connectors and webhook handlers with Fibtec's ETL Integrator, from Claude Code. Drives the etlgen command-line client.
- Made by Fibtec Limited
Other plugins
Frontend Design
Anthropic verifiedFrontend design skill for UI/UX implementation
Superpowers
Anthropic verifiedCore skills library for Claude Code: TDD, debugging, collaboration patterns, and proven techniques
Code Review
Anthropic verifiedAutomated code review for pull requests using multiple specialized agents with confidence-based scoring
Context7
Anthropic verifiedUpstash Context7 MCP server for up-to-date documentation lookup. Connects to Context7's hosted remote MCP server (https://mcp.context7.com/mcp) — no local Node.js or npx required — to pull version-specific documentation and code examples directly from source repositories into your LLM context. Authenticate with Context7 when prompted.
Code Simplifier
Anthropic verifiedAgent that simplifies and refines code for clarity, consistency, and maintainability while preserving functionality
Playwright
Anthropic verifiedBrowser automation and end-to-end testing MCP server by Microsoft. Enables Claude to interact with web pages, take screenshots, fill forms, click elements, and perform automated browser testing workflows.