etoro

etoro. Where Our Collective Intelligence Meets Your Claude

Add to Claude
(opens in new tab)

Connect your etoro account to Claude and explore markets through conversation. Ask about your portfolio, open positions, balances, live and historical prices across stocks, ETFs, crypto and commodities, and how Popular Investors are positioned. This official connector is read-only. It cannot place, close, copy, or transfer. To trade, Claude will send you to etoro (app or web) to review and confirm there.

Tools

  • execute-read
  • get-all-routes
  • get-route-spec

Only use plugins from developers you trust. Anthropic does not control which tools developers make available and cannot verify that they will work as intended or that they won’t change.

View all plugins

Intuit QuickBooks

Categorize bank transactions, reconcile accounts, send invoices, and run reports with QuickBooks in Claude.

By Intuit QuickBooks

Add Intuit QuickBooks in Claude (opens in new tab)

Intuit Accountant Suite

Beta

Categorize, reconcile, close and report on QuickBooks client books, built for accounting and bookkeeping firms.

By Intuit QuickBooks

Add Intuit Accountant Suite in Claude (opens in new tab)

Polywhaler

Whale trades, trade scores and Smart Money rankings for Polymarket and Kalshi, so Claude can research prediction market flow for you.

By Polywhaler

Add Polywhaler in Claude (opens in new tab)

Pennylane

Ask Claude about your Pennylane data: invoices, bank transactions, ledger, financial statements and VAT, read-only.

By Pennylane

Add Pennylane in Claude (opens in new tab)

AnythingMCP

Connect Claude to SAP, weclapp, DATEV, Odoo, Etsy, Shopware, Billbee, Sendcloud, Deutsche Bahn, Telegram, Bundesbank & 180+ business APIs — or turn any REST, SOAP, GraphQL or SQL API into MCP tools.

By helpcode.ai

Add AnythingMCP in Claude (opens in new tab)

Gemini

Connect AI assistants to live crypto markets, prediction markets, your trading accounts, all through our secure read-only plugin

By Gemini Space Station, LLC

Add Gemini in Claude (opens in new tab)