EUDR compliance

Check farm plots for forest loss after the EU Deforestation Regulation cut-off, find missing Article 9 information per supplier, and prepare a signed Annex II Due Diligence Statement. Some tools do more than read: preparing a statement spends credits and publishes a 7-day share link, plot and farm tools send plot geometry to emem.dev for measurement, a supplier request creates a link that lets its holder submit data, and setting a farm boundary replaces the old one. The README lists which tool

Other plugins

Frontend Design

Frontend design skill for UI/UX implementation

Superpowers

Core skills library for Claude Code: TDD, debugging, collaboration patterns, and proven techniques

Code Review

Automated code review for pull requests using multiple specialized agents with confidence-based scoring

Context7

Upstash Context7 MCP server for up-to-date documentation lookup. Connects to Context7's hosted remote MCP server (https://mcp.context7.com/mcp) — no local Node.js or npx required — to pull version-specific documentation and code examples directly from source repositories into your LLM context. Authenticate with Context7 when prompted.

Code Simplifier

Agent that simplifies and refines code for clarity, consistency, and maintainability while preserving functionality

Playwright

Browser automation and end-to-end testing MCP server by Microsoft. Enables Claude to interact with web pages, take screenshots, fill forms, click elements, and perform automated browser testing workflows.