EULER

Manage your partner program and access your Partner Data Lake with Claude.

Add to Claude
(opens in new tab)

Manage your partner program and access your Partner Data Lake with Claude — instant actions and answers on deals, commissions, onboarding, and partner performance, no dashboard required. Partners can register deals and access live data across their pipeline, enablement, certifications, payouts and more.

Tools

  • list_accounts
  • partner_directory_search
  • partner_directory_manage
  • partner_directory_profiles
  • partners
  • partner_access_diagnosis
  • partner_artifacts
  • referrals
  • submit_referral
  • get_outbound_form
  • send_outbound_referral
  • resolve_referral
  • get_search_deals
  • charges_lookup
  • manage_deals
  • list_partner_contacts
  • create_partner_contact
  • invite_partners_to_portal
  • flows
  • flows_manage
  • quizzes
  • quizzes_manage
  • company_invoices
  • commissions

Only use plugins from developers you trust. Anthropic does not control which tools developers make available and cannot verify that they will work as intended or that they won’t change.

View all plugins

HubSpot

Auto-connect

CRM context for every answer, insight, and action

Add HubSpot in Claude (opens in new tab)

Small Business

Pre-built small business workflows to help you run and grow your business. Supports a majority of the tools you already use. You approve every step that touches money or customers. Install and then ask Claude to help you get onboarded.

Add Small Business in Claude (opens in new tab)

Retiring January 2027. Send QuickBooks invoices, estimates, payment links; get reports, bills, customers, leads, payroll, benchmarks and loans. Move to Intuit QuickBooks to keep working in Claude.

Add [Retiring] Intuit QuickBooks in Claude (opens in new tab)

Shopify

Build, manage, and analyze your Shopify store

Add Shopify in Claude (opens in new tab)

monday.com

Auto-connect

monday.com project management & CRM for projects, tasks, portfolios, boards, workflows, milestones, dependencies, forms, dashboards, cross-project portfolio status, and critical paths.

Add monday.com in Claude (opens in new tab)

Stripe

Payment processing and financial infrastructure tools

Add Stripe in Claude (opens in new tab)