EULER for Partner Managers

Skills for partner-relationship managers (customer-admin scope) that orchestrate the EULER MCP: generate a Quarterly Business Review, pre-meeting partner briefings, a whole-portfolio pulse, and approvals triage. Self-contained HTML output styled with the EULER design system.

Add to Claude
(opens in new tab)

What’s included

  • generate-qbrGenerate a Quarterly Business Review (QBR) document for a specific partner using EULER MCP tools. Use this skill whenever the user mentions a QBR, quarterly review, partner business review, quarterly…
  • partner-briefingGenerate a pre-meeting briefing about a specific partner — 30-second read with what they'll want to discuss, what you should bring up, and key stats from the last 30 days. Use this skill whenever the…
  • pending-approvals-triageBuild a prioritized, age-sorted worklist of everything awaiting a customer admin's approval — partner applications, pending referrals, and pending deal registrations — using EULER MCP tools. Use this…
  • portfolio-pulseGenerate a one-screen pulse of a customer's entire partner portfolio — totals, top performers, who needs attention, and coverage gaps — using EULER MCP tools. Use this skill whenever a partner manager…
View all plugins

HubSpot

Auto-connect

CRM context for every answer, insight, and action

Add HubSpot in Claude (opens in new tab)

monday.com

Auto-connect

monday.com project management & CRM for projects, tasks, portfolios, boards, workflows, milestones, dependencies, forms, dashboards, cross-project portfolio status, and critical paths.

Add monday.com in Claude (opens in new tab)

Small Business

Pre-built small business workflows to help you run and grow your business. Supports a majority of the tools you already use. You approve every step that touches money or customers. Install and then ask Claude to help you get onboarded.

Add Small Business in Claude (opens in new tab)

Atlassian

Auto-connect

Search, read and update Jira, Confluence, Bitbucket, Loom and other Atlassian apps with your existing Atlassian permissions.

Add Atlassian in Claude (opens in new tab)

Shopify

Build, manage, and analyze your Shopify store

Add Shopify in Claude (opens in new tab)

Linear

Auto-connect

Manage issues, projects & team workflows in Linear

Add Linear in Claude (opens in new tab)