Eulerian Marketing Platform

Ask Claude about your Eulerian data — analytics, multi-touch attribution, audience segments, and campaign activation — in plain English.

Add to Claude
(opens in new tab)

Eulerian Marketing Platform MCP connects Claude directly to your Eulerian Technologies account, giving you conversational access to the full suite of Eulerian's marketing analytics, attribution, and activation tools.

Analytics & Reporting

Query real-time and batch analytics data across any dimension or metric. Run flat aggregate reports, explore data-mining exports (sales, shopping carts, outbound clicks, search engine data), schedule automated reports, and generate AI-powered insights from your traffic and conversion data.

Attribution

Access multi-touch attribution models, marketing mix modeling (MMM) with saturation curves, incrementality testing, view-augmented attribution, and full customer journey analysis. Manage media categories and real-time attribution model configurations.

Audiences

Build, search, and manage audience segments and external segments, configure the audience engine, run saved queries, sync partner segments, and manage server-side user data workflows.

Activation

Deploy and monitor server-to-server (S2S) and tag management system (TMS) activations, clone and estimate campaigns, and troubleshoot activation errors.

Collect & Tracking Configuration

Manage the full tracking setup: campaigns, publishers, products, goals, funnels, profiles, sections, labels, custom parameters, SEM accounts/campaigns/creatives, websites, and tracking hostnames.

Consent & Cookie Management (CMP)

Configure cookie consent rules, TCF v2 vendors, consent categories, and query the Cookiepedia database for vendor and tool information.

Data Warehouse (EDW)

Launch, schedule, and monitor EDW jobs and templated data exports.

Documentation

Ask natural-language questions against Eulerian's official documentation to get guidance on report queries and platform usage.

Tools

  • ask_documentation_account
  • dimensions_batch_reporting
  • eulerian_tool_invoke
  • flat_aggregate_batch_reporting
  • getallowedwebsite_account
  • how_to_query_flat_aggregate_batch_reporting
  • kinds_batch_reporting
  • mcp_activation_runtimeerror
  • mcp_activation_s2s
  • mcp_activation_s2s_estimate
  • mcp_activation_s2s_order
  • mcp_activation_tms
  • mcp_activation_tms_estimate
  • mcp_activation_tms_order
  • mcp_analytics_autoreport
  • mcp_analytics_batch_reporting
  • mcp_analytics_datamining_estimates
  • mcp_analytics_datamining_goals
  • mcp_analytics_datamining_internal_searchengine_request
  • mcp_analytics_datamining_outbound_clicks
  • mcp_analytics_datamining_sales
  • mcp_analytics_datamining_shopping_carts
  • mcp_analytics_datamining_third_party_sales
  • mcp_analytics_dedimension

Only use plugins from developers you trust. Anthropic does not control which tools developers make available and cannot verify that they will work as intended or that they won’t change.

View all plugins

Google Cloud BigQuery

BigQuery: Advanced analytical insights for agents

By Google

Add Google Cloud BigQuery in Claude (opens in new tab)

Notion

Auto-connect

Connect your Notion workspace to search, update, and power workflows across tools

By Notion

Add Notion in Claude (opens in new tab)

Supabase

Auto-connect

Manage databases, authentication, and storage

By Supabase

Add Supabase in Claude (opens in new tab)

Airtable

Bring your structured data to Claude

By Airtable

Add Airtable in Claude (opens in new tab)

Cloudflare

Build websites and applications, and manage your Cloudflare account

By Cloudflare

Add Cloudflare in Claude (opens in new tab)

Lovable

Auto-connect

Build, iterate, inspect, and deploy Lovable apps

By Lovable

Add Lovable in Claude (opens in new tab)