Euromonitor Passport

Global market intelligence from Euromonitor Passport

Add to Claude
(opens in new tab)

Euromonitor Passport brings Euromonitor International's trusted global market

intelligence into Claude.

Designed for insights, strategy, research, marketing, and consulting

professionals, the connector answers your market questions in natural language,

grounded in Passport's proprietary data and expert analysis, with traceable

citations so you can verify every insight at the source.

What you can do:

- Ask quantitative questions in natural language to retrieve the data points,

statistics, historical series, and forward-looking figures you need across the

industries and geographies in your subscription.

- Ask qualitative questions to explore expert analysis, emerging trends, growth

drivers, and competitive context drawn from Passport's narrative research.

- Receive clear, sourced answers without leaving your workflow, and follow

citations back to the underlying Passport source to validate every figure before

you use it.

Key benefits:

- Cut the time spent finding and validating data, and move from question to

decision faster.

- Share with confidence: every response includes traceable citations to Passport

sources.

- Stay in your workflow: research, analysis, and drafting all happen in one place.

Requirements:

- An active Euromonitor Passport subscription covering the industries and

geographies you intend to query.

- Approval from your Claude workspace administrator to enable the connector, if

required by your organization's policies.

Tools

  • passport_ai_suggested_questions
  • passport_ai_summary

Only use plugins from developers you trust. Anthropic does not control which tools developers make available and cannot verify that they will work as intended or that they won’t change.

View all plugins

Notion

Auto-connect

Connect your Notion workspace to search, update, and power workflows across tools

Add Notion in Claude (opens in new tab)

HubSpot

Auto-connect

CRM context for every answer, insight, and action

Add HubSpot in Claude (opens in new tab)

Small Business

Pre-built small business workflows to help you run and grow your business. Supports a majority of the tools you already use. You approve every step that touches money or customers. Install and then ask Claude to help you get onboarded.

Add Small Business in Claude (opens in new tab)

Wispr Flow

Auto-connect

Your meetings, notes, and tasks from Wispr Flow — now native context for Claude.

Add Wispr Flow in Claude (opens in new tab)

Atlassian

Auto-connect

Search, read and update Jira, Confluence, Bitbucket, Loom and other Atlassian apps with your existing Atlassian permissions.

Add Atlassian in Claude (opens in new tab)

Supabase

Auto-connect

Manage databases, authentication, and storage

Add Supabase in Claude (opens in new tab)