Everlaw

Search and explore your Everlaw database in Claude.

Add to Claude
(opens in new tab)

Combine Everlaw's powerful AI and analytics with your Claude-based workflows. Connect Everlaw to Claude to search, analyze, and pull case insights in seconds—right from your documents. Stay in control and move faster on live matters without risking confidentiality or defensibility.

Tools

  • GetProjectSearchResult
  • PostProjectSearch
  • GetProjectBinders

Only use plugins from developers you trust. Anthropic does not control which tools developers make available and cannot verify that they will work as intended or that they won’t change.

View all plugins

Google Drive

Search, read, and upload files instantly

By Google

Add Google Drive in Claude (opens in new tab)

Microsoft 365

Access SharePoint, OneDrive, Outlook, and Teams directly in Claude

By Anthropic

Add Microsoft 365 in Claude (opens in new tab)

Slack

Auto-connect

Send messages, create canvases, and fetch Slack data

By Slack

Add Slack in Claude (opens in new tab)

Notion

Auto-connect

Connect your Notion workspace to search, update, and power workflows across tools

By Notion

Add Notion in Claude (opens in new tab)

Atlassian

Auto-connect

Search, read and update Jira, Confluence, Bitbucket, Loom and other Atlassian apps with your existing Atlassian permissions.

By Atlassian

Add Atlassian in Claude (opens in new tab)

Linear

Auto-connect

Manage issues, projects & team workflows in Linear

By Linear (Linear Orbit, Inc.)

Add Linear in Claude (opens in new tab)