Evernote

Connect Evernote to search, edit, and organize your notes, create new ones, and bring your knowledge into every conversation.

Add to Claude
(opens in new tab)

The Evernote MCP server connects your Evernote account to your AI tools, so they can work from the notes, documents, and files you've already collected. Search across years of captured material, edit and organize what's there, and file new work straight back into your notebooks.

Key features:

• Search by keyword or by meaning - Use Evernote's search grammar to filter by notebook, tag, and date, or search semantically to surface notes by what they're about, even when you can't remember the words you used.

• Find what you never typed - Search reaches text inside scanned documents, photos, and images, and inside transcribed audio and video — so handwritten pages, whiteboard shots, receipts, and recorded meetings are all searchable alongside your written notes. Attached files can be downloaded and new ones uploaded.

• Read, write, and edit real notes - Fetch a note's full content, tags, and attachments; create new notes in the right notebook; update titles and bodies; and restore anything that ends up in the trash.

• Keep your account organized - Move notes between notebooks, add and remove tags, rename and re-parent tags, and create notebooks and Spaces as your work grows.

• Manage tasks inside your notes - Create tasks, update status and due dates, and find the ones you own or have been assigned, filtered by priority.

Everything happens inside your own account, under your existing permissions.

Tools

  • create_note
  • create_notebook
  • create_space
  • create_tag
  • create_task
  • delete_note
  • delete_task
  • edit_note
  • edit_tag
  • finalize_attachment
  • get_attachment
  • get_note
  • get_space
  • get_task
  • move_notebook
  • move_notes
  • rename_notebook
  • restore_note
  • search_notebooks
  • search_notes
  • search_spaces
  • search_tags
  • search_tasks
  • semantic_search

Only use plugins from developers you trust. Anthropic does not control which tools developers make available and cannot verify that they will work as intended or that they won’t change.

View all plugins

Notion

Auto-connect

Connect your Notion workspace to search, update, and power workflows across tools

Add Notion in Claude (opens in new tab)

Atlassian

Auto-connect

Search, read and update Jira, Confluence, Bitbucket, Loom and other Atlassian apps with your existing Atlassian permissions.

Add Atlassian in Claude (opens in new tab)

Linear

Auto-connect

Manage issues, projects & team workflows in Linear

Add Linear in Claude (opens in new tab)

ClickUp

Auto-connect

Project management & collaboration for teams & agents

Add ClickUp in Claude (opens in new tab)

Zoom for Claude

Auto-connect

Search, recap, and act on your Zoom meetings

Add Zoom for Claude in Claude (opens in new tab)

monday.com

Auto-connect

monday.com project management & CRM for projects, tasks, portfolios, boards, workflows, milestones, dependencies, forms, dashboards, cross-project portfolio status, and critical paths.

Add monday.com in Claude (opens in new tab)