Evidence Skills by Devkind
Anthropic verifiedUnofficial Agent Skills for Evidence.dev by Devkind: charts, inputs, maps, data sources, CLI and custom components for AI coding agents.
- Made by Devkind
Other plugins
Frontend Design
Anthropic verifiedFrontend design skill for UI/UX implementation
Superpowers
Anthropic verifiedCore skills library for Claude Code: TDD, debugging, collaboration patterns, and proven techniques
Code Review
Anthropic verifiedAutomated code review for pull requests using multiple specialized agents with confidence-based scoring
Context7
Anthropic verifiedUpstash Context7 MCP server for up-to-date documentation lookup. Connects to Context7's hosted remote MCP server (https://mcp.context7.com/mcp) — no local Node.js or npx required — to pull version-specific documentation and code examples directly from source repositories into your LLM context. Authenticate with Context7 when prompted.
Code Simplifier
Anthropic verifiedAgent that simplifies and refines code for clarity, consistency, and maintainability while preserving functionality
Playwright
Anthropic verifiedBrowser automation and end-to-end testing MCP server by Microsoft. Enables Claude to interact with web pages, take screenshots, fill forms, click elements, and perform automated browser testing workflows.