Ex Parte

For Ex Parte Enterprise users: research U.S. patent litigation, explore legal profiles, and read existing reports and available source documents in Claude.

Add to Claude
(opens in new tab)

Bring Ex Parte research into Claude with your Enterprise account. Find U.S. patent-litigation cases, patents and reexaminations; explore parties, attorneys, law firms and judges; and inspect case dockets. Get source documents, read passages with page references, and inspect supported scanned-page images. Open original documents through Ex Parte links, review existing analytical reports alongside the filings, and continue longer source text in sections. Interactive case and firm cards keep records and sources together. Optional bookmark permission lets you save useful items. MCP must be enabled for your account, and record permissions and document availability apply. The connector reads existing reports; it does not generate new reports or automatically update court dockets.

Tools

  • bookmark_status
  • download_document
  • find
  • get_attorney
  • get_case
  • get_firm
  • get_judge
  • get_party
  • get_patent
  • get_ptab_institution_statistics
  • get_reexam
  • get_reexam_statistics
  • list_bookmarks
  • list_case_dockets
  • list_entity_analytics
  • list_entity_cases
  • list_itc_attachments
  • list_law_firm_attorneys
  • list_patent_records
  • list_recent_cases
  • list_reports
  • load_context
  • read_context
  • read_context_file_page

Only use plugins from developers you trust. Anthropic does not control which tools developers make available and cannot verify that they will work as intended or that they won’t change.

View all plugins

Google Cloud BigQuery

BigQuery: Advanced analytical insights for agents

By Google

Add Google Cloud BigQuery in Claude (opens in new tab)

Notion

Auto-connect

Connect your Notion workspace to search, update, and power workflows across tools

By Notion

Add Notion in Claude (opens in new tab)

Supabase

Auto-connect

Manage databases, authentication, and storage

By Supabase

Add Supabase in Claude (opens in new tab)

Airtable

Bring your structured data to Claude

By Airtable

Add Airtable in Claude (opens in new tab)

Cloudflare

Build websites and applications, and manage your Cloudflare account

By Cloudflare

Add Cloudflare in Claude (opens in new tab)

Lovable

Auto-connect

Build, iterate, inspect, and deploy Lovable apps

By Lovable

Add Lovable in Claude (opens in new tab)