Exa Deep Research

Exa web search, content fetching, and multi-step research via MCP tools and skills.

  • Install in
  • Plugin source View source
  • Installs 5,255

Exa AI web search, deep research, and content extraction. Provides MCP tools and research skills for comprehensive web search, people discovery, company research, academic papers, and more.

Other plugins

Frontend Design

Frontend design skill for UI/UX implementation

Superpowers

Core skills library for Claude Code: TDD, debugging, collaboration patterns, and proven techniques

Code Review

Automated code review for pull requests using multiple specialized agents with confidence-based scoring

Context7

Upstash Context7 MCP server for up-to-date documentation lookup. Connects to Context7's hosted remote MCP server (https://mcp.context7.com/mcp) — no local Node.js or npx required — to pull version-specific documentation and code examples directly from source repositories into your LLM context. Authenticate with Context7 when prompted.

Code Simplifier

Agent that simplifies and refines code for clarity, consistency, and maintainability while preserving functionality

Playwright

Browser automation and end-to-end testing MCP server by Microsoft. Enables Claude to interact with web pages, take screenshots, fill forms, click elements, and perform automated browser testing workflows.