Exa

Web Search + Code Docs Search

Add to Claude
(opens in new tab)

Exa MCP gives you real-time web searches and can extracts content from any URL. It also finds the best code examples and documentation, searches billions of GitHub repos, docs sites, and StackOverflow to give you fresh coding context.

Tools

  • web_search_exa
  • get_code_context_exa

Only use plugins from developers you trust. Anthropic does not control which tools developers make available and cannot verify that they will work as intended or that they won’t change.

View all plugins

Lovable

Auto-connect

Build, iterate, inspect, and deploy Lovable apps

By Lovable

Add Lovable in Claude (opens in new tab)

Figma

Auto-connect

Generate diagrams and better code from Figma context

By Figma

Add Figma in Claude (opens in new tab)

Supabase

Auto-connect

Manage databases, authentication, and storage

By Supabase

Add Supabase in Claude (opens in new tab)

Shopify

Build, manage, and analyze your Shopify store

By Shopify

Add Shopify in Claude (opens in new tab)

Vercel

Auto-connect

Analyze, debug, and manage projects and deployments

By Vercel

Add Vercel in Claude (opens in new tab)

HubSpot

Auto-connect

CRM context for every answer, insight, and action

By HubSpot

Add HubSpot in Claude (opens in new tab)