Excalidraw

MCP for creating interactive hand-drawn diagrams in Excalidraw

Add to Claude
(opens in new tab)

The official Excalidraw MCP app allowing you to build interactive visual applications right in Claude. Ask Claude to create hand-drawn style diagrams using Excalidraw with smooth viewport camera control and interactive fullscreen editing.

Tools

  • read_me
  • create_view
  • export_to_excalidraw
  • save_checkpoint
  • read_checkpoint

Only use plugins from developers you trust. Anthropic does not control which tools developers make available and cannot verify that they will work as intended or that they won’t change.

View all plugins

Canva

Auto-connect

Search, create, autofill, and export Canva designs

Add Canva in Claude (opens in new tab)

Figma

Auto-connect

Generate diagrams and better code from Figma context

Add Figma in Claude (opens in new tab)

Frontend Design

Frontend design skill for UI/UX implementation

Add Frontend Design in Claude (opens in new tab)

vidIQ

Research and create for YouTube, Instagram & TikTok

Add vidIQ in Claude (opens in new tab)

Adobe

Design, combine, and edit with Adobe pro tools

Add Adobe in Claude (opens in new tab)

Design

Accelerate design workflows — critique, design system management, UX writing, accessibility audits, research synthesis, and dev handoff. From exploration to pixel-perfect specs.

Add Design in Claude (opens in new tab)