Exotool

Build secure, full-stack PWAs (Progressive Web Apps) by describing them. To start, connect the Exotool connector that comes with this plugin and sign in; if you have no Exotool account, you can sign up for one on the sign-in page. Claude designs the screens, the logic and the stored data in your Exotool account, Exotool compiles them into the device side code and the server side code, and every save updates a live preview. On plans that include deployment, the complete code can be deployed to a

Other plugins

Frontend Design

Frontend design skill for UI/UX implementation

Superpowers

Core skills library for Claude Code: TDD, debugging, collaboration patterns, and proven techniques

Code Review

Automated code review for pull requests using multiple specialized agents with confidence-based scoring

Context7

Upstash Context7 MCP server for up-to-date documentation lookup. Connects to Context7's hosted remote MCP server (https://mcp.context7.com/mcp) — no local Node.js or npx required — to pull version-specific documentation and code examples directly from source repositories into your LLM context. Authenticate with Context7 when prompted.

Code Simplifier

Agent that simplifies and refines code for clarity, consistency, and maintainability while preserving functionality

Playwright

Browser automation and end-to-end testing MCP server by Microsoft. Enables Claude to interact with web pages, take screenshots, fill forms, click elements, and perform automated browser testing workflows.