Expedia

Plan travel: search flights and hotels with real-time prices and maps

Add to Claude
(opens in new tab)

Plan your next trip with Expedia, right inside Claude. Get real-time prices and availability for flights and hotels.

Search hotels by destination and dates and see them on a map. Compare flight options side by side.

When you’re ready, continue to Expedia to book and earn Expedia One Key rewards on eligible bookings. Currently available for travelers in the US.

Tools

  • search_hotels
  • search_flights
  • get_hotel_pdp_offers

Only use plugins from developers you trust. Anthropic does not control which tools developers make available and cannot verify that they will work as intended or that they won’t change.

View all plugins

Booking.com

Find hotels, homes and more

By Booking BV

Add Booking.com in Claude (opens in new tab)

Kiwi.com

Search flights in Claude

By Kiwi.com

Add Kiwi.com in Claude (opens in new tab)

AccuWeather®

Hyper-local forecasts & alerts

By AccuWeather Inc.

Add AccuWeather® in Claude (opens in new tab)

lastminute.com

Search, compare and book flights, dynamic packages (flight + hotel) and hotels across global airlines and hotel suppliers.

By lastminute.com

Add lastminute.com in Claude (opens in new tab)

SlickTrip

Search flights, hotels and seats, then get alerted the moment a price drops.

By SlickTrip

Add SlickTrip in Claude (opens in new tab)

Trivago

Use trivago's powerful metasearch to find your ideal hotel and compare prices from multiple providers.

By trivago

Add Trivago in Claude (opens in new tab)