Expensify

Search and analyze your Expensify data

Add to Claude
(opens in new tab)

The Expensify MCP server lets you connect Claude directly to your Expensify account. Once connected, you can ask questions about expenses, reports, reimbursements, receipts, trips, chats, tasks, invoices, and spending trends directly from Claude.

Tools

  • GetCurrentUser
  • GetWorkspaceList
  • Search

Only use plugins from developers you trust. Anthropic does not control which tools developers make available and cannot verify that they will work as intended or that they won’t change.

View all plugins

Stripe

Payment processing and financial infrastructure tools

By Stripe

Add Stripe in Claude (opens in new tab)

Retiring January 2027. Send QuickBooks invoices, estimates, payment links; get reports, bills, customers, leads, payroll, benchmarks and loans. Move to Intuit QuickBooks to keep working in Claude.

By Intuit QuickBooks

Add [Retiring] Intuit QuickBooks in Claude (opens in new tab)

Xero

Access your Xero financials from any conversation

By Xero Limited

Add Xero in Claude (opens in new tab)

NetSuite

Connect Claude to NetSuite data for analysis & insights

By Oracle NetSuite

Add NetSuite in Claude (opens in new tab)

freee

freeeの各種プロダクトへのデータ下書作成、自動登録、登録済みデータの分析 / Draft, register, and analyze data across freee products

By freee K.K.

Add freee in Claude (opens in new tab)

Ramp

Auto-connect

Analyze spend and handle expenses, bills and approvals in Ramp

By Ramp

Add Ramp in Claude (opens in new tab)