Explanatory Output Style

Adds educational insights about implementation choices and codebase patterns (mimics the deprecated Explanatory output style)

Add to Claude
(opens in new tab)
  • Developer tierVerified plugins come from developers whose identity Anthropic has verified. Learn more. Verified
  • Install in
  • Categories Engineering, Code
  • Installs 64,377

This plugin adds educational insights about implementation choices and codebase patterns to Claude's responses. It recreates the functionality of the deprecated "Explanatory" output style as a session hook that activates automatically when you start a new session.

When enabled, Claude will provide 2-3 key educational points about your codebase as you work, formatted in a distinctive insight box. These insights focus on implementation choices specific to your codebase, pattern conventions, and design trade-offs — not generic programming concepts.

How to use: Simply install the plugin and it activates automatically on each new session. Claude will include educational insights as it writes code, helping you learn about the codebase while completing tasks. Note that this plugin increases token usage due to the additional instructional output.

Example output format:
★ Insight ─────────────────────────────────────
[2-3 key educational points about the code]
─────────────────────────────────────────────────

What’s included

SessionStartRuns when a session startsHook
View all plugins

Superpowers

Core skills library for Claude Code: TDD, debugging, collaboration patterns, and proven techniques

Add Superpowers in Claude (opens in new tab)

Supabase

Auto-connect

Manage databases, authentication, and storage

Add Supabase in Claude (opens in new tab)

Playwright

Browser automation and end-to-end testing MCP server by Microsoft. Enables Claude to interact with web pages, take screenshots, fill forms, click elements, and perform automated browser testing workflows.

Add Playwright in Claude (opens in new tab)

Cloudflare

Build websites and applications, and manage your Cloudflare account

Add Cloudflare in Claude (opens in new tab)

Atlassian

Auto-connect

Search, read and update Jira, Confluence, Bitbucket, Loom and other Atlassian apps with your existing Atlassian permissions.

Add Atlassian in Claude (opens in new tab)

Figma

Auto-connect

Generate diagrams and better code from Figma context

Add Figma in Claude (opens in new tab)