Expo

Official Expo skills for building, deploying, upgrading, and debugging Expo apps

Add to Claude
(opens in new tab)

Official Expo skills for building, deploying, upgrading, and debugging React Native apps with Expo. Covers UI development with Expo Router, SwiftUI and Jetpack Compose components, Tailwind CSS setup, API routes, data fetching, CI/CD workflows, App Store and Play Store deployment, SDK upgrades, DOM components, and dev client distribution.

What’s included

  • eas-app-storesEAS service (paid). Deploy Expo apps to the app stores with EAS - build and submit to the iOS App Store, Google Play Store, and TestFlight, configure eas.json build and submit profiles, manage app ver…
  • eas-hostingEAS service (paid). Deploy Expo websites and Expo Router API routes to EAS Hosting - export the web bundle, run eas deploy for production and PR preview URLs, manage environment secrets and custom dom…
  • eas-observeEAS service (paid). Use for anything related to EAS Observe - adding `expo-observe` to an Expo project (AppMetricsRoot/ObserveRoot HOC, markInteractive and ObserveInteractiveMarker, the useObserve hoo…
  • eas-simulatorEAS service (paid). Run and control a user's app on a remote iOS/Android simulator hosted on EAS cloud. Read before running any `eas simulator:*` commands - it has the current syntax for this experime…
  • eas-updateEAS service (paid). Configure and use EAS Update for over-the-air JavaScript and asset updates with expo-updates and EAS CLI. Use when setting up OTA updates, running eas update:configure or eas updat…
  • eas-update-insightsEAS service (paid). Check the health of published EAS Update: crash rates, install/launch counts, unique users, payload size, and the split between embedded and OTA users per channel. Use when the use…

  • PostToolUseRuns after a tool call
  • UserPromptExpansion
View all plugins

Supabase

Auto-connect

Manage databases, authentication, and storage

Add Supabase in Claude (opens in new tab)

Vercel

Auto-connect

Analyze, debug, and manage projects and deployments

Add Vercel in Claude (opens in new tab)

Cloudflare

Build websites and applications, and manage your Cloudflare account

Add Cloudflare in Claude (opens in new tab)

Netlify

Create, deploy, manage, and secure websites on Netlify.

Add Netlify in Claude (opens in new tab)

Atlassian

Auto-connect

Search, read and update Jira, Confluence, Bitbucket, Loom and other Atlassian apps with your existing Atlassian permissions.

Add Atlassian in Claude (opens in new tab)

Superpowers

Core skills library for Claude Code: TDD, debugging, collaboration patterns, and proven techniques

Add Superpowers in Claude (opens in new tab)