Expo

Developer, Validate, Deploy and Monitor mobile apps

Add to Claude
(opens in new tab)

Develop, Verify, Deploy, and Monitor mobile apps, and the software around them, with Expo. Give your agent on-demand cloud compute: iOS simulators and Android emulators to test on, and build machines for release builds.

Key features:

- Devices: start iOS simulators and Android emulators, then tap, type, scroll, and take screenshots to check your app.

- Builds and submissions: start, cancel, and inspect cloud builds, read build logs, and submit to the App Store and Google Play (requires an Apple or Google developer account connected on expo.dev).

- CI/CD workflows: create, validate, run, and monitor Expo workflows and job logs.

- Observability: query errors, metrics, traces, sessions, and events with Expo Observe. Read Sentry issues.

- Store feedback: read App Store and Google Play reviews and reply to them. Read crashes and TestFlight feedback.

- Docs: search and read the latest Expo documentation.

Tools

  • appstore_delete_review_response
  • appstore_reply_review
  • appstore_reviews
  • automation_find_view
  • automation_scroll
  • automation_take_screenshot
  • automation_tap
  • automation_type
  • build_cancel
  • build_info
  • build_list
  • build_logs
  • build_run
  • build_submit
  • observe_error_breakdown
  • observe_error_occurrences
  • observe_errors
  • observe_event_names
  • observe_events
  • observe_metrics
  • observe_metrics_summary
  • observe_routes
  • observe_session
  • observe_span_names

Only use plugins from developers you trust. Anthropic does not control which tools developers make available and cannot verify that they will work as intended or that they won’t change.

View all plugins

Vercel

Auto-connect

Analyze, debug, and manage projects and deployments

By Vercel

Add Vercel in Claude (opens in new tab)

Supabase

Auto-connect

Manage databases, authentication, and storage

By Supabase

Add Supabase in Claude (opens in new tab)

Context7

Up-to-date docs for LLMs and AI code editors

By Context7

Add Context7 in Claude (opens in new tab)

Datadog

Auto-connect

Debug and resolve issues using Datadog telemetry

By Datadog

Add Datadog in Claude (opens in new tab)

Netlify

Create, deploy, manage, and secure websites on Netlify.

By Netlify

Add Netlify in Claude (opens in new tab)

Sentry

Search, query, and debug errors intelligently

By Sentry.io

Add Sentry in Claude (opens in new tab)