Exporter.dev
Anthropic verifiedSearch and read your Linear and Notion, and see what changed.
- Made by system operator
Other plugins
Frontend Design
Anthropic verifiedFrontend design skill for UI/UX implementation
Superpowers
Anthropic verifiedCore skills library for Claude Code: TDD, debugging, collaboration patterns, and proven techniques
Code Review
Anthropic verifiedAutomated code review for pull requests using multiple specialized agents with confidence-based scoring
Context7
Anthropic verifiedUpstash Context7 MCP server for up-to-date documentation lookup. Connects to Context7's hosted remote MCP server (https://mcp.context7.com/mcp) — no local Node.js or npx required — to pull version-specific documentation and code examples directly from source repositories into your LLM context. Authenticate with Context7 when prompted.
Code Simplifier
Anthropic verifiedAgent that simplifies and refines code for clarity, consistency, and maintainability while preserving functionality
Playwright
Anthropic verifiedBrowser automation and end-to-end testing MCP server by Microsoft. Enables Claude to interact with web pages, take screenshots, fill forms, click elements, and perform automated browser testing workflows.