Extend

Turn documents into structured data

Add to Claude
(opens in new tab)

Parse, extract, classify, and split documents from chat: pull fields, tables, and line items out of PDFs, images, Office files, and spreadsheets, identify document types, break bundles into separate documents, and fill PDF forms. Build and test reusable extractors, classifiers, and workflows on real documents, then run them at scale in your Extend workspace.

Tools

  • add_evaluation_items
  • cancel_classify_run
  • cancel_extract_run
  • cancel_split_run
  • cancel_workflow_run
  • classify_document
  • create_classifier
  • create_evaluation_set
  • create_extractor
  • create_splitter
  • create_webhook_endpoint
  • create_webhook_subscription
  • create_workflow
  • delete_classify_run
  • delete_edit_run
  • delete_evaluation_item
  • delete_extract_run
  • delete_file
  • delete_parse_run
  • delete_split_run
  • delete_webhook_endpoint
  • delete_webhook_subscription
  • delete_workflow_run
  • deploy_workflow_version

Only use plugins from developers you trust. Anthropic does not control which tools developers make available and cannot verify that they will work as intended or that they won’t change.

View all plugins

Google Drive

Search, read, and upload files instantly

By Google

Add Google Drive in Claude (opens in new tab)

Microsoft 365

Access SharePoint, OneDrive, Outlook, and Teams directly in Claude

By Anthropic

Add Microsoft 365 in Claude (opens in new tab)

Slack

Auto-connect

Send messages, create canvases, and fetch Slack data

By Slack

Add Slack in Claude (opens in new tab)

Notion

Auto-connect

Connect your Notion workspace to search, update, and power workflows across tools

By Notion

Add Notion in Claude (opens in new tab)

Atlassian

Auto-connect

Search, read and update Jira, Confluence, Bitbucket, Loom and other Atlassian apps with your existing Atlassian permissions.

By Atlassian

Add Atlassian in Claude (opens in new tab)

Supabase

Auto-connect

Manage databases, authentication, and storage

By Supabase

Add Supabase in Claude (opens in new tab)