Lena

Bulk-upload ad creative and build campaigns from your AI agent. Every ad lands paused, ready to review.

Add to Claude
(opens in new tab)

Lena (by Extuitive) is the AI connector for performance marketers and creative strategists running paid social on Meta (Facebook and Instagram). Manage ad accounts, launch campaigns and understand your creative from one conversation.

Build and launch: create campaigns, ad sets, ads, ad creatives and custom audiences; search targeting and estimate reach. Upload assets or send one-time upload links to clients and production partners so files land in your shared library and ad account, ready to publish. Multiple aspect ratios of the same creative can be grouped into one ad.

Meta ops and performance: read spend, ROAS, CPA, CTR, conversions and purchase value live from Meta Insights at account, campaign, ad set or ad level, broken down by age, gender, country, placement, device, hour or dynamic creative asset. List and update campaigns, ad sets and ads, manage audiences, and check ad identities and account setup without opening Ads Manager.

Creative intelligence: Lena indexes every image and video in your library, uploaded or already running in your ad accounts. Search by what a creative shows or says, find look-alikes of a winner, or filter by visual tags. For any video, get the spoken and on-screen hook, transcript, overlay text, CTA, offer, message angle, awareness stage, proof types and pacing. Connect these to performance to see which hooks, formats and angles win.

Try:

"Build a prospecting campaign with these three creatives."

"Which ads spent the most this week and what was their ROAS?"

"Pause the ad sets with CPA above $40."

"Which hooks drove the lowest CPA in the last 30 days?"

"Find every video where the product appears in the first 3 seconds."

"Find look-alikes of my best-performing ad."

Tools

  • complete_upload
  • contact_support
  • create_meta_adcreatives
  • create_meta_ads
  • create_meta_adset
  • create_meta_campaign
  • create_meta_custom_audience
  • create_upload_batch
  • create_upload_share_link
  • describe_creative
  • estimate_meta_reach
  • get_brand_research
  • get_meta_actions
  • get_meta_ad_config
  • get_meta_ad_identities
  • get_meta_audience
  • get_meta_insights
  • get_upload_content
  • get_upload_share_link
  • group_aspect_ratio_variants
  • list_ad_accounts
  • list_meta_audiences
  • list_meta_objects
  • list_organization_members

Only use plugins from developers you trust. Anthropic does not control which tools developers make available and cannot verify that they will work as intended or that they won’t change.

View all plugins

Canva

Auto-connect

Search, create, autofill, and export Canva designs

By Canva

Add Canva in Claude (opens in new tab)

Figma

Auto-connect

Generate diagrams and better code from Figma context

By Figma

Add Figma in Claude (opens in new tab)

HubSpot

Auto-connect

CRM context for every answer, insight, and action

By HubSpot

Add HubSpot in Claude (opens in new tab)

Adobe

Design, combine, and edit with Adobe pro tools

By Adobe Inc.

Add Adobe in Claude (opens in new tab)

Wispr Flow

Auto-connect

Your meetings, notes, and tasks from Wispr Flow — now native context for Claude.

By Wispr Flow

Add Wispr Flow in Claude (opens in new tab)

Notion

Auto-connect

Connect your Notion workspace to search, update, and power workflows across tools

By Notion

Add Notion in Claude (opens in new tab)