Facebook Ads by Markifact

Create, manage and report on Facebook Ads in Claude. Markifact's Facebook Ads MCP builds Facebook and Instagram campaigns, ad sets and ads, manages budgets, bids, audiences and creatives, and pulls Ads Manager reports with breakdowns. Every change waits for your approval.

Add to Claude
(opens in new tab)
  • Developer tierVerified plugins come from developers whose identity Anthropic has verified. Learn more. Verified
  • Made by Markifact
  • Categories Marketing, APIs

What’s included

  • MarkifactConnects to api.markifact.com

  • facebook-adsWork with Facebook Ads (Meta Ads Manager, including Instagram ads) through Markifact. Use for Facebook Ads reports, account audits, creative fatigue and wasted spend reviews, audiences, lead forms, an…
  • getting-startedLearn how to use the Markifact plugin to discover and run marketing operations, select connections and accounts, and work with files. Use for onboarding or guidance on the plugin's workflow.
View all plugins

Schedule posts, analyze, and manage social media with AI

Add Metricool Social Media Management in Claude (opens in new tab)

Windsor.ai

Instagram, Meta Ads, Google Ads, Google Analytics, Google Search Console, Google Business Profile, YouTube, TikTok, LinkedIn & 350+ sources. Report on them and manage ads and posts.

Add Windsor.ai in Claude (opens in new tab)

Small Business

Pre-built small business workflows to help you run and grow your business. Supports a majority of the tools you already use. You approve every step that touches money or customers. Install and then ask Claude to help you get onboarded.

Add Small Business in Claude (opens in new tab)

Windsor.ai for Social Media

Analyze and post organic social content across Instagram, Facebook, TikTok, YouTube, LinkedIn, Threads and Google Business Profile. Reply to comments and reviews, update videos and listings.

Add Windsor.ai for Social Media in Claude (opens in new tab)

Analyze Instagram, Meta Ads (Facebook Ads), Google Ads, Google Analytics 4, YouTube, Search Console, TikTok, Google Business Profile and Facebook Pages in Claude, Cowork and Claude Code through Windsor.ai, along with LinkedIn, Shopify, Google Merchant Center, Amazon, Threads, Microsoft Ads, GoHighLevel, HubSpot, Salesforce, Stripe and the rest of Windsor.ai's 350+ sources, and make changes on many of them. Report on campaigns, keywords, search terms, quality score, impression share, ROAS and

Add Windsor.ai Ads and Marketing Data in Claude (opens in new tab)

Adspirer

Cross-platform ad management for Google Ads, Meta Ads, TikTok Ads, and LinkedIn Ads. 91 tools for keyword research, campaign creation, performance analysis, and budget optimization.

Add Adspirer in Claude (opens in new tab)