Facebook Ads Optimizer - Automations.app

Audit Facebook and Instagram ads, check Meta Pixel and Conversions API, draft creative, and plan read-only Meta Ads improvements. Includes 10 instruction-only skills.

Add to Claude
(opens in new tab)

What’s included

  • facebook-ads-account-auditAudit Meta/Facebook Ads Manager exports for performance changes, funnel problems and priorities. Use when diagnosing rising CPA, lower ROAS, or weaker lead quality.
  • facebook-ads-action-planTurn a Meta Ads audit into a prioritized, review-only action plan with evidence, decision thresholds, owners and next checks.
  • facebook-ads-audience-placementsAnalyze Meta ad-set audiences, Advantage+ controls and placement breakdowns without proposing sensitive targeting or changing campaigns.
  • facebook-ads-budget-biddingReview Meta Ads spend pacing, cost targets, delivery constraints and proposed reallocations; no account or budget changes.
  • facebook-ads-conversion-qaReview Meta Pixel/CAPI event coverage, duplicate events, diagnostics, purchase values and measurement discrepancies. Use owner-provided evidence only.
  • facebook-ads-creative-copyDraft evidence-based Facebook and Instagram ads, primary text, headlines, descriptions and briefs. Use for Meta ads, Reels, Stories and creative iterations.
View all plugins

Small Business

Pre-built small business workflows to help you run and grow your business. Supports a majority of the tools you already use. You approve every step that touches money or customers. Install and then ask Claude to help you get onboarded.

Add Small Business in Claude (opens in new tab)

Canva

Auto-connect

Search, create, autofill, and export Canva designs

Add Canva in Claude (opens in new tab)

Figma

Auto-connect

Generate diagrams and better code from Figma context

Add Figma in Claude (opens in new tab)

Shopify

Build, manage, and analyze your Shopify store

Add Shopify in Claude (opens in new tab)

Frontend Design

Frontend design skill for UI/UX implementation

Add Frontend Design in Claude (opens in new tab)

vidIQ

Research and create for YouTube, Instagram & TikTok

Add vidIQ in Claude (opens in new tab)