Facebook Posts Skills - Automations.app

12 organic Facebook Page post Agent Skills for editorial briefs, captions, calendars, link previews, accessible visuals, approval packets, post inventory, insights, format reviews, comment drafts, experiments and weekly reports.

Add to Claude
(opens in new tab)

What’s included

  • facebook-post-approval-packetPrepare an exact organic Facebook Page post handoff that a human can review and publish in their authorized composer. For organic Page posts only; not Ads, Reels or publishing.
  • facebook-post-community-response-triageTriage supplied comments on owned organic Facebook Page posts and draft human-reviewed, privacy-respecting replies. For organic Page posts only; not Ads, Reels or publishing.
  • facebook-post-content-calendarPlan a realistic organic Facebook Page calendar with themes, timing hypotheses, owners and dependencies. For organic Page posts only; not Ads, Reels or publishing.
  • facebook-post-copy-variantsWrite native organic Facebook Page post captions with clear hooks, specific proof and a truthful call to action. For organic Page posts only; not Ads, Reels or publishing.
  • facebook-post-editorial-briefTurn a business goal into a focused organic Facebook Page post brief with one reader outcome and measurable evidence. For organic Page posts only; not Ads, Reels or publishing.
  • facebook-post-format-performance-reviewCompare organic Facebook Page post formats and themes fairly using matched observation age and explicitly scoped outcomes. For organic Page posts only; not Ads, Reels or publishing.
View all plugins

Canva

Auto-connect

Search, create, autofill, and export Canva designs

Add Canva in Claude (opens in new tab)

Notion

Auto-connect

Connect your Notion workspace to search, update, and power workflows across tools

Add Notion in Claude (opens in new tab)

Figma

Auto-connect

Generate diagrams and better code from Figma context

Add Figma in Claude (opens in new tab)

Shopify

Build, manage, and analyze your Shopify store

Add Shopify in Claude (opens in new tab)

Frontend Design

Frontend design skill for UI/UX implementation

Add Frontend Design in Claude (opens in new tab)

vidIQ

Research and create for YouTube, Instagram & TikTok

Add vidIQ in Claude (opens in new tab)