FactSet AI-Ready Data

Access institutional-quality financial data and analytics

Add to Claude
(opens in new tab)

Access, comprehensive financial data and analytics through AI-powered tools. Connect to FactSet global prices, fundamental analysis, earnings estimates, and research insights into Claude, to enhance your financial analysis, earning estimates and investment research with trusted, institutional-quality data.

Tools

  • FactSet_CalendarEvents
  • FactSet_EntityReference
  • FactSet_EstimatesConsensus
  • FactSet_Fundamentals
  • FactSet_FundsETF
  • FactSet_FundsScreener
  • FactSet_GeoRev
  • FactSet_GlobalPrices
  • FactSet_MergersAcquisitions
  • FactSet_Metrics
  • FactSet_Ownership
  • FactSet_People
  • FactSet_PrivateEquityVC
  • FactSet_RBICS
  • FactSet_SupplyChain
  • FactSet_UnstructuredContent
  • FactSet_CompanyScreener
  • FactSet_TermsConditions
  • FactSet_PrivateCompany
  • FactSet_DebtCapitalStructure
  • FactSet_Macroeconomics
  • FactSet_QFL
  • FactSet_BondPrices
  • FactSet_CorporateActivismGovernance

Only use plugins from developers you trust. Anthropic does not control which tools developers make available and cannot verify that they will work as intended or that they won’t change.

View all plugins

Stripe

Payment processing and financial infrastructure tools

By Stripe

Add Stripe in Claude (opens in new tab)

Retiring January 2027. Send QuickBooks invoices, estimates, payment links; get reports, bills, customers, leads, payroll, benchmarks and loans. Move to Intuit QuickBooks to keep working in Claude.

By Intuit QuickBooks

Add [Retiring] Intuit QuickBooks in Claude (opens in new tab)

Bigdata.com

Financial news, SEC filings, earnings call transcripts, fundamentals, sentiment, market data and stock research for AI, with every answer cited. The sources that move markets.

By RavenPack

Add Bigdata.com in Claude (opens in new tab)

PitchBook Premium

PitchBook data, embedded in the way you work.

By PitchBook

Add PitchBook Premium in Claude (opens in new tab)

Financial Datasets

Access stock market data

By Financial Datasets, Inc.

Add Financial Datasets in Claude (opens in new tab)

Quartr

Financial data and AI infrastructure for company research.

By Quartr

Add Quartr in Claude (opens in new tab)