Fakechat

Localhost iMessage-style web chat for Claude Code — test surface with file upload and edits. No tokens, no access control.

  • Install in
  • Plugin sourceView source
  • Installs7,896

Localhost web chat for testing the channel notification flow. No tokens, no access control, no third-party service.

Other plugins

Frontend Design

Frontend design skill for UI/UX implementation

Superpowers

Core skills library for Claude Code: TDD, debugging, collaboration patterns, and proven techniques

Code Review

Automated code review for pull requests using multiple specialized agents with confidence-based scoring

Context7

Upstash Context7 MCP server for up-to-date documentation lookup. Connects to Context7's hosted remote MCP server (https://mcp.context7.com/mcp) — no local Node.js or npx required — to pull version-specific documentation and code examples directly from source repositories into your LLM context. Authenticate with Context7 when prompted.

Code Simplifier

Agent that simplifies and refines code for clarity, consistency, and maintainability while preserving functionality

Playwright

Browser automation and end-to-end testing MCP server by Microsoft. Enables Claude to interact with web pages, take screenshots, fill forms, click elements, and perform automated browser testing workflows.