Fantastical

Read events and tasks, create new items, make basic edits, and delete items from Fantastical for Mac.

Add to Claude
(opens in new tab)

Read events and tasks, create new items, make basic edits, and delete items from Fantastical for Mac.

Tools

  • queryCalendars
  • queryCalendarItems
  • createCalendarItem
  • deleteCalendarItem
  • modifyCalendarItem

Only use plugins from developers you trust. Anthropic does not control which tools developers make available and cannot verify that they will work as intended or that they won’t change.

View all plugins

Google Drive

Search, read, and upload files instantly

By Google

Add Google Drive in Claude (opens in new tab)

Gmail

Draft replies, summarize threads, & search your inbox

By Google

Add Gmail in Claude (opens in new tab)

Google Calendar

Manage your schedule and coordinate meetings effortlessly

By Google

Add Google Calendar in Claude (opens in new tab)

Microsoft 365

Access SharePoint, OneDrive, Outlook, and Teams directly in Claude

By Anthropic

Add Microsoft 365 in Claude (opens in new tab)

Canva

Auto-connect

Search, create, autofill, and export Canva designs

By Canva

Add Canva in Claude (opens in new tab)

Slack

Auto-connect

Send messages, create canvases, and fetch Slack data

By Slack

Add Slack in Claude (opens in new tab)