Faraday

Get the context you need to engage your customers effectively

Add to Claude
(opens in new tab)

Faraday is a customer context platform. This connector lets Claude configure and operate your Faraday account in natural language — from configuration through deployment.

With it, Claude can:

- **Ingest** customer, order, and event data by wiring up Connections (warehouses,

cloud storage, SaaS sources, hosted CSVs) and Datasets that map source columns

into per-person Traits and event Streams.

- **Define populations** as Cohorts from behavioral and demographic predicates,

drawing on Faraday's consumer-data catalog.

- **Model behavior** — train Outcomes (propensity models for churn, conversion,

LTV, lead scoring), discover Persona Sets, and build Recommenders.

- **Deliver** per-person fields and predictions by assembling Scopes (population +

payload) and Targets that send to your destinations (ad platforms, ESPs,

CRMs/CDPs, data warehouses, files, or webhooks).

Every tool operates only within the Faraday account you authenticate as, over

Faraday's own first-party API. Read tools (`list_*`, `get_*`) return

configuration and statistics; write tools (`create_*`, `update_*`, `delete_*`)

change your account. Catalog and configuration reads return field metadata and

counts, not raw consumer records.

Authentication is OAuth 2.0 — on first use Claude opens a browser to sign in to

Faraday and authorize access. No API keys are stored in Claude.

Requires a Faraday account. Learn more at https://faraday.ai.

Tools

  • archive_resource
  • archive_use_case
  • create_account
  • create_attribute
  • create_cohort
  • create_connection
  • create_dataset
  • create_market_opportunity_analysis
  • create_outcome
  • create_persona_set
  • create_place
  • create_recommender
  • create_scope
  • create_stream
  • create_target
  • create_trait
  • create_upload
  • create_use_case
  • create_webhook_endpoint
  • delete_resource
  • delete_upload
  • delete_webhook_endpoint
  • force_update_resource
  • get_account

Only use plugins from developers you trust. Anthropic does not control which tools developers make available and cannot verify that they will work as intended or that they won’t change.

View all plugins

Supabase

Auto-connect

Manage databases, authentication, and storage

By Supabase

Add Supabase in Claude (opens in new tab)

Cloudflare

Build websites and applications, and manage your Cloudflare account

By Cloudflare

Add Cloudflare in Claude (opens in new tab)

Google Cloud BigQuery

BigQuery: Advanced analytical insights for agents

By Google

Add Google Cloud BigQuery in Claude (opens in new tab)

Notion

Auto-connect

Connect your Notion workspace to search, update, and power workflows across tools

By Notion

Add Notion in Claude (opens in new tab)

Atlassian

Auto-connect

Search, read and update Jira, Confluence, Bitbucket, Loom and other Atlassian apps with your existing Atlassian permissions.

By Atlassian

Add Atlassian in Claude (opens in new tab)

Vercel

Auto-connect

Analyze, debug, and manage projects and deployments

By Vercel

Add Vercel in Claude (opens in new tab)