Fastly Agent Toolkit

Fastly development tools and platform skills

  • Install in
  • Made by Fastly
  • Installs 3,141

A collection of six specialized skills that give your coding agent deep knowledge of the Fastly edge cloud platform. Covers the full Fastly development lifecycle — from writing and linting VCL, to running Compute applications locally, to managing services, caching, security, and deployment via the Fastly CLI and API.

The toolkit includes skills for: Fastly platform knowledge (services, caching, WAF, TLS, DDoS, purging, and API usage), Fastly CLI operations, Falco (VCL linting, testing, simulation, and formatting), Viceroy (local WASM-based Compute execution and testing for Rust projects), Fastlike (Go-based local Compute execution), and XVCL (a VCL transpiler with metaprogramming features like loops, constants, and macros).

Each skill provides curated reference documentation that the agent consults when working on Fastly projects, helping it avoid common pitfalls like VCL scope violations, incorrect Vary header placement, missing local_server configuration, and deprecated syntax.

How to use

Install individual skills based on your workflow — for example, add the falco and viceroy skills if you're developing Fastly Compute apps in Rust. Once installed, skills activate automatically based on context. Try prompts like: "Lint my VCL files and fix any errors", "Set up a local Viceroy dev server for this Compute app", "Configure a new Fastly service with caching and WAF rules", "Transpile my XVCL files to VCL and test them with Falco", or "Help me set up logging endpoints and purge strategies for this Fastly service".

View all plugins

Google Drive

Search, read, and upload files instantly

Add Google Drive in Claude (opens in new tab)

Gmail

Draft replies, summarize threads, & search your inbox

Add Gmail in Claude (opens in new tab)

Google Calendar

Manage your schedule and coordinate meetings effortlessly

Add Google Calendar in Claude (opens in new tab)

Microsoft 365

Access SharePoint, OneDrive, Outlook, and Teams directly in Claude

Add Microsoft 365 in Claude (opens in new tab)

Canva

Auto-connect

Search, create, autofill, and export Canva designs

Add Canva in Claude (opens in new tab)

Slack

Auto-connect

Send messages, create canvases, and fetch Slack data

Add Slack in Claude (opens in new tab)