Fastmail

An MCP server for Fastmail customers and accounts

Add to Claude
(opens in new tab)

MCP is an open standard, not tied to any one AI provider, for how AI clients talk to external data and tools. Think of it as another API sitting alongside IMAP, CalDAV, and CardDAV, except instead of being designed for mail apps or calendar clients, it’s designed for AI models to use directly.

If you point Claude at our MCP server, you can ask it things like “what’s on my calendar tomorrow?”, “draft a reply to Sarah’s email about the Q3 budget”, or “find my dentist’s address in my contacts” and it will do them against your real Fastmail account.

Tools

  • add_to_note
  • archive_email
  • compose_event
  • create_contact
  • create_event
  • create_note
  • delete_contact
  • delete_email
  • delete_event
  • delete_note
  • draft_email
  • list_calendars
  • list_folders
  • list_identities
  • read_email
  • read_note
  • read_thread
  • rsvp_event
  • search_contacts
  • search_email
  • search_events
  • search_notes
  • search_org_contacts
  • set_memo

Only use plugins from developers you trust. Anthropic does not control which tools developers make available and cannot verify that they will work as intended or that they won’t change.

View all plugins

ClickUp

Auto-connect

Project management & collaboration for teams & agents

By ClickUp

Add ClickUp in Claude (opens in new tab)

Wispr Flow

Auto-connect

Your meetings, notes, and tasks from Wispr Flow — now native context for Claude.

By Wispr Flow

Add Wispr Flow in Claude (opens in new tab)

Gmail

Draft replies, summarize threads, & search your inbox

By Google

Add Gmail in Claude (opens in new tab)

Microsoft 365

Access SharePoint, OneDrive, Outlook, and Teams directly in Claude

By Anthropic

Add Microsoft 365 in Claude (opens in new tab)

Slack

Auto-connect

Send messages, create canvases, and fetch Slack data

By Slack

Add Slack in Claude (opens in new tab)

Notion

Auto-connect

Connect your Notion workspace to search, update, and power workflows across tools

By Notion

Add Notion in Claude (opens in new tab)