Fathom – Your Meeting Intelligence Layer

Your meeting notes, transcripts, and context – now part of every Claude conversation

Add to Claude
(opens in new tab)

Access your meeting summaries, transcripts, and action items so you can ask questions and build deliverables grounded in what was actually said on your calls. No copy-pasting summaries. No context switching. Just better outputs, faster.

Tools

  • get_identity
  • list_teams
  • list_meetings
  • get_meeting_summary
  • get_meeting_transcript
  • find_person
  • search_meetings

Only use plugins from developers you trust. Anthropic does not control which tools developers make available and cannot verify that they will work as intended or that they won’t change.

View all plugins

Notion

Auto-connect

Connect your Notion workspace to search, update, and power workflows across tools

By Notion

Add Notion in Claude (opens in new tab)

Granola

Auto-connect

The AI notepad for meetings, now in Claude. Ask about your notes, transcripts and meeting context.

By Granola

Add Granola in Claude (opens in new tab)

Zoom for Claude

Auto-connect

Search, recap, and act on your Zoom meetings

By Zoom

Add Zoom for Claude in Claude (opens in new tab)

Wispr Flow

Auto-connect

Your meetings, notes, and tasks from Wispr Flow — now native context for Claude.

By Wispr Flow

Add Wispr Flow in Claude (opens in new tab)

Plaud

Search and extract insights from your Plaud recordings.

By Plaud

Add Plaud in Claude (opens in new tab)

Fireflies

Search, summarize and act on your Fireflies meetings, and send Fred, the Fireflies AI assistant, to work across every call.

By Fireflies AI Corp

Add Fireflies in Claude (opens in new tab)