Fax.Plus

Send and receive faxes securely from Claude

Add to Claude
(opens in new tab)

Fax.Plus brings secure, cloud-based fax to Claude. Send faxes with attachments, check delivery status, and view received faxes, all through natural conversation. Trusted by healthcare, legal, and financial teams in 180+ countries, Fax.Plus handles compliant document transmission without a fax machine. Whether you're sending a signed contract, a patient referral, or an insurance form, Fax.Plus lets you manage your fax communications directly from Claude without switching apps.

Tools

  • bulk-update-faxes
  • bulk-update-outbox-faxes
  • create-contact
  • create-contact-group
  • delete-contact
  • delete-contact-group
  • delete-fax
  • delete-outbox-fax
  • get-fax
  • get-fax-report
  • get-fax-thumbnail
  • get-file
  • get-file-page
  • get-member-details
  • get-number
  • get-outbox-fax
  • get-token-info
  • get-user
  • list-contact-groups
  • list-contacts
  • list-faxes
  • list-members
  • list-numbers
  • list-outbox-faxes

Only use plugins from developers you trust. Anthropic does not control which tools developers make available and cannot verify that they will work as intended or that they won’t change.

View all plugins

Wispr Flow

Auto-connect

Your meetings, notes, and tasks from Wispr Flow — now native context for Claude.

By Wispr Flow

Add Wispr Flow in Claude (opens in new tab)

Notion

Auto-connect

Connect your Notion workspace to search, update, and power workflows across tools

By Notion

Add Notion in Claude (opens in new tab)

Atlassian

Auto-connect

Search, read and update Jira, Confluence, Bitbucket, Loom and other Atlassian apps with your existing Atlassian permissions.

By Atlassian

Add Atlassian in Claude (opens in new tab)

HubSpot

Auto-connect

CRM context for every answer, insight, and action

By HubSpot

Add HubSpot in Claude (opens in new tab)

Linear

Auto-connect

Manage issues, projects & team workflows in Linear

By Linear (Linear Orbit, Inc.)

Add Linear in Claude (opens in new tab)

Granola

Auto-connect

The AI notepad for meetings, now in Claude. Ask about your notes, transcripts and meeting context.

By Granola

Add Granola in Claude (opens in new tab)