FeatPaper
Anthropic verifiedMake documents and reports as desktop and mobile PDFs and register them on FeatPaper. Creating documents and downloading files works without login; registering uploads requires login.
- Made by FeatPaper
Other plugins
Frontend Design
Anthropic verifiedFrontend design skill for UI/UX implementation
Superpowers
Anthropic verifiedCore skills library for Claude Code: TDD, debugging, collaboration patterns, and proven techniques
Code Review
Anthropic verifiedAutomated code review for pull requests using multiple specialized agents with confidence-based scoring
Context7
Anthropic verifiedUpstash Context7 MCP server for up-to-date documentation lookup. Connects to Context7's hosted remote MCP server (https://mcp.context7.com/mcp) — no local Node.js or npx required — to pull version-specific documentation and code examples directly from source repositories into your LLM context. Authenticate with Context7 when prompted.
Code Simplifier
Anthropic verifiedAgent that simplifies and refines code for clarity, consistency, and maintainability while preserving functionality
Playwright
Anthropic verifiedBrowser automation and end-to-end testing MCP server by Microsoft. Enables Claude to interact with web pages, take screenshots, fill forms, click elements, and perform automated browser testing workflows.