Feature Dev

Comprehensive feature development workflow with specialized agents for codebase exploration, architecture design, and quality review

  • Install in
  • Plugin source View source
  • Installs 256,017

A structured 7-phase workflow for building features systematically. Rather than jumping into code, this plugin guides you through understanding the existing codebase, clarifying requirements, designing architecture thoughtfully, and conducting quality reviews before and after implementation.

The plugin deploys three specialized agents: code-explorer traces execution paths and maps architecture layers to understand existing patterns; code-architect proposes multiple implementation approaches with clear trade-offs; and code-reviewer catches bugs, security issues, and convention violations with confidence-scored findings.

How to use: Run /feature-dev followed by a description of what you want to build. For example: /feature-dev Add user authentication with OAuth or simply /feature-dev to start the guided workflow. The plugin will walk you through discovery, codebase exploration, clarifying questions, architecture design, implementation, quality review, and a final summary.

Other plugins

Frontend Design

Frontend design skill for UI/UX implementation

Superpowers

Core skills library for Claude Code: TDD, debugging, collaboration patterns, and proven techniques

Code Review

Automated code review for pull requests using multiple specialized agents with confidence-based scoring

Context7

Upstash Context7 MCP server for up-to-date documentation lookup. Connects to Context7's hosted remote MCP server (https://mcp.context7.com/mcp) — no local Node.js or npx required — to pull version-specific documentation and code examples directly from source repositories into your LLM context. Authenticate with Context7 when prompted.

Code Simplifier

Agent that simplifies and refines code for clarity, consistency, and maintainability while preserving functionality

Playwright

Browser automation and end-to-end testing MCP server by Microsoft. Enables Claude to interact with web pages, take screenshots, fill forms, click elements, and perform automated browser testing workflows.