Featurebase

Connect Claude to Featurebase for customer support, feedback, CRM, tickets, and help center workflows.

Add to Claude
(opens in new tab)

What’s included

FeaturebaseConnects to mcp.featurebase.appConnector
View all plugins

Small Business

Pre-built small business workflows to help you run and grow your business. Supports a majority of the tools you already use. You approve every step that touches money or customers. Install and then ask Claude to help you get onboarded.

Add Small Business in Claude (opens in new tab)

HubSpot

Auto-connect

CRM context for every answer, insight, and action

Add HubSpot in Claude (opens in new tab)

ClickUp

Auto-connect

Project management & collaboration for teams & agents

Add ClickUp in Claude (opens in new tab)

monday.com

Auto-connect

monday.com project management & CRM for projects, tasks, portfolios, boards, workflows, milestones, dependencies, forms, dashboards, cross-project portfolio status, and critical paths.

Add monday.com in Claude (opens in new tab)

Gmail

Draft replies, summarize threads, & search your inbox

Add Gmail in Claude (opens in new tab)

Microsoft 365

Access SharePoint, OneDrive, Outlook, and Teams directly in Claude

Add Microsoft 365 in Claude (opens in new tab)