Fellow.ai

Chat with your meetings to uncover actionable insights

Add to Claude
(opens in new tab)

Access your meeting knowledge instantly. Fellow connects Claude to your meeting ecosystem, letting you search transcripts, pull key insights from summaries, and track action items with natural-language queries.

Tools

  • get_action_items
  • get_meeting_participants
  • get_meeting_summary
  • get_meeting_transcript
  • search_meetings

Only use plugins from developers you trust. Anthropic does not control which tools developers make available and cannot verify that they will work as intended or that they won’t change.

View all plugins

Wispr Flow

Auto-connect

Your meetings, notes, and tasks from Wispr Flow — now native context for Claude.

By Wispr Flow

Add Wispr Flow in Claude (opens in new tab)

Notion

Auto-connect

Connect your Notion workspace to search, update, and power workflows across tools

By Notion

Add Notion in Claude (opens in new tab)

Atlassian

Auto-connect

Search, read and update Jira, Confluence, Bitbucket, Loom and other Atlassian apps with your existing Atlassian permissions.

By Atlassian

Add Atlassian in Claude (opens in new tab)

HubSpot

Auto-connect

CRM context for every answer, insight, and action

By HubSpot

Add HubSpot in Claude (opens in new tab)

Linear

Auto-connect

Manage issues, projects & team workflows in Linear

By Linear (Linear Orbit, Inc.)

Add Linear in Claude (opens in new tab)

Granola

Auto-connect

The AI notepad for meetings, now in Claude. Ask about your notes, transcripts and meeting context.

By Granola

Add Granola in Claude (opens in new tab)