Felt Maps

Map and analyze your geospatial data

Add to Claude
(opens in new tab)

Felt is a modern GIS platform for creating, analyzing, and sharing interactive maps. The Felt MCP server lets Claude run geospatial analysis end-to-end: query connected databases and storage (Databricks, Snowflake, BigQuery, PostgreSQL, S3) with spatial SQL, build and style map layers with Felt Style Language (FSL), upload files, manage annotations like pins and polygons, share maps, and tap into Felt's curated library of public datasets covering boundaries, demographics, infrastructure, and climate.

Tools

  • who_am_i
  • create_map
  • get_map
  • update_map
  • delete_map
  • list_maps
  • share_map
  • get_map_layers
  • get_layer_properties
  • update_layer_properties
  • delete_layer
  • duplicate_layer_to_map
  • inspect_layer_columns
  • poll_layer_processing_status
  • upload_contents_to_map
  • prepare_file_upload
  • import_layer_from_url
  • refresh_url_layer
  • browse_data_sources
  • browse_data_source_tables
  • inspect_data_source_table_columns
  • get_tabular_data_from_data_source
  • add_data_source_table_to_map
  • create_layer_from_data_source

Only use plugins from developers you trust. Anthropic does not control which tools developers make available and cannot verify that they will work as intended or that they won’t change.

View all plugins

Notion

Auto-connect

Connect your Notion workspace to search, update, and power workflows across tools

By Notion

Add Notion in Claude (opens in new tab)

Supabase

Auto-connect

Manage databases, authentication, and storage

By Supabase

Add Supabase in Claude (opens in new tab)

Airtable

Bring your structured data to Claude

By Airtable

Add Airtable in Claude (opens in new tab)

Cloudflare

Build websites and applications, and manage your Cloudflare account

By Cloudflare

Add Cloudflare in Claude (opens in new tab)

Lovable

Auto-connect

Build, iterate, inspect, and deploy Lovable apps

By Lovable

Add Lovable in Claude (opens in new tab)

Google Cloud BigQuery

BigQuery: Advanced analytical insights for agents

By Google

Add Google Cloud BigQuery in Claude (opens in new tab)