Fever Event Discovery

Discover live entertainment events worldwide

Add to Claude
(opens in new tab)

Discover and explore live entertainment experiences worldwide through Fever. Search events by city, date, location, or keyword across concerts, shows, festivals, immersive experiences, and more. Filter by popularity, price, rating, or proximity. Get event details including schedules, venues, ratings, and pricing.

Tools

  • search_cities
  • search_events

Only use plugins from developers you trust. Anthropic does not control which tools developers make available and cannot verify that they will work as intended or that they won’t change.

View all plugins

Wispr Flow

Auto-connect

Your meetings, notes, and tasks from Wispr Flow — now native context for Claude.

By Wispr Flow

Add Wispr Flow in Claude (opens in new tab)

Notion

Auto-connect

Connect your Notion workspace to search, update, and power workflows across tools

By Notion

Add Notion in Claude (opens in new tab)

Atlassian

Auto-connect

Search, read and update Jira, Confluence, Bitbucket, Loom and other Atlassian apps with your existing Atlassian permissions.

By Atlassian

Add Atlassian in Claude (opens in new tab)

HubSpot

Auto-connect

CRM context for every answer, insight, and action

By HubSpot

Add HubSpot in Claude (opens in new tab)

Linear

Auto-connect

Manage issues, projects & team workflows in Linear

By Linear (Linear Orbit, Inc.)

Add Linear in Claude (opens in new tab)

Granola

Auto-connect

The AI notepad for meetings, now in Claude. Ask about your notes, transcripts and meeting context.

By Granola

Add Granola in Claude (opens in new tab)