Fibery

Describe how your company, team, shop or club works and get it running in Fibery, from sales and OKRs to repair orders, production queues and volunteer programs. Also audits your workspace.

Add to Claude
(opens in new tab)

What’s included

  • fibery-architectDesign and build a ready-to-run Fibery Space for any process, directly in the connected workspace, or change one the team already runs: databases and fields, links to existing databases, workflows, fo…
  • fibery-healthCheck the health of a Fibery workspace or Space: how it is built (copied, test and empty Spaces and databases, missing descriptions, status kept in selects, wrong state types, twin select options, for…
View all plugins

Supabase

Auto-connect

Manage databases, authentication, and storage

Add Supabase in Claude (opens in new tab)

Small Business

Pre-built small business workflows to help you run and grow your business. Supports a majority of the tools you already use. You approve every step that touches money or customers. Install and then ask Claude to help you get onboarded.

Add Small Business in Claude (opens in new tab)

Lovable

Auto-connect

Build, iterate, inspect, and deploy Lovable apps

Add Lovable in Claude (opens in new tab)

Notion

Auto-connect

Connect your Notion workspace to search, update, and power workflows across tools

Add Notion in Claude (opens in new tab)

Atlassian

Auto-connect

Search, read and update Jira, Confluence, Bitbucket, Loom and other Atlassian apps with your existing Atlassian permissions.

Add Atlassian in Claude (opens in new tab)

Vercel

Auto-connect

Analyze, debug, and manage projects and deployments

Add Vercel in Claude (opens in new tab)