Fibery

Build your modular workspace with Claude: describe any process, from roadmaps and CRM to hiring and OKRs, and get it set up in Fibery, a work platform for orgs run by nerds

Add to Claude
(opens in new tab)

Fibery is an operating system for orgs run by nerds: a modular work platform where you build the tools your team runs on. Startups, agencies, enterprises and non-profits use it for everything from product roadmaps and customer feedback to sales CRM, hiring, OKRs and client projects. Everything can link to everything else, so work never gets lost between teams.

This plugin connects Claude to your workspace and teaches it how to build in Fibery.

Describe how your team works, and Claude builds it.

Sprints and bug tracking, a content calendar, a company wiki, or a process no template covers: explain it in your own words, or start from a process doc or a ready-made recipe like Shape Up. Claude asks what it needs to know, then sets up the databases, workflows, views and automations, with sample data to try it on. Want a priority field or a board grouped by stage? Just ask. Happy with the result? Save it as a recipe for the next team.

When views aren’t enough, ask for an app.

Claude can build a custom app on your Fibery data, like a step-by-step intake form or a dashboard your CEO actually reads. Your data stays in Fibery, with its permissions and history intact.

Ask the way you’d ask a colleague.

“Which customers asked for the features we shipped last month?” “What happened with the Acme deal this week?” “Who’s still waiting on interview feedback?” Claude searches records, documents, comments and activity history to answer, and turns the answers worth keeping into live reports.

Let routine work run itself.

Set up rules and buttons in plain words: when a deal is won, create the onboarding project; when a bug turns critical, assign it and set a due date.

Put your data to work.

Draft release notes from what shipped this month, write a client update from open tasks, turn meeting notes into assigned tasks, or update a hundred records at once.

Tools

  • add_chart_tab
  • add_comment
  • add_file_from_url
  • add_inline_comments
  • add_metric_tab
  • add_suggestion_comments
  • add_table_tab
  • attach_files
  • convert_date_fields
  • convert_formula_field
  • convert_number_fields
  • convert_relation_fields
  • convert_select_fields
  • create_automation
  • create_custom_app
  • create_custom_app_dev_token
  • create_databases
  • create_entities
  • create_files_fields
  • create_formula_field
  • create_multi_select_fields
  • create_primitive_fields
  • create_relation_fields
  • create_report

Only use plugins from developers you trust. Anthropic does not control which tools developers make available and cannot verify that they will work as intended or that they won’t change.

View all plugins

Small Business

Pre-built small business workflows to help you run and grow your business. Supports a majority of the tools you already use. You approve every step that touches money or customers. Install and then ask Claude to help you get onboarded.

Skills · anthropics/knowledge-work-plugins

Add Small Business in Claude (opens in new tab)

Notion

Auto-connect

Connect your Notion workspace to search, update, and power workflows across tools

By Notion

Add Notion in Claude (opens in new tab)

Atlassian

Auto-connect

Search, read and update Jira, Confluence, Bitbucket, Loom and other Atlassian apps with your existing Atlassian permissions.

By Atlassian

Add Atlassian in Claude (opens in new tab)

Linear

Auto-connect

Manage issues, projects & team workflows in Linear

By Linear (Linear Orbit, Inc.)

Add Linear in Claude (opens in new tab)

ClickUp

Auto-connect

Project management & collaboration for teams & agents

By ClickUp

Add ClickUp in Claude (opens in new tab)

monday.com

Auto-connect

monday.com project management & CRM for projects, tasks, portfolios, boards, workflows, milestones, dependencies, forms, dashboards, cross-project portfolio status, and critical paths.

By monday.com

Add monday.com in Claude (opens in new tab)