Fibtec DocuGen

Check your DocuGen credit and the status and delivery facts of your documentation sessions from Claude Code. Read-only: it cannot upload, start, spend or download. DocuGen is in pilot: access is by request.

Other plugins

Frontend Design

Frontend design skill for UI/UX implementation

Superpowers

Core skills library for Claude Code: TDD, debugging, collaboration patterns, and proven techniques

Code Review

Automated code review for pull requests using multiple specialized agents with confidence-based scoring

Context7

Upstash Context7 MCP server for up-to-date documentation lookup. Connects to Context7's hosted remote MCP server (https://mcp.context7.com/mcp) — no local Node.js or npx required — to pull version-specific documentation and code examples directly from source repositories into your LLM context. Authenticate with Context7 when prompted.

Code Simplifier

Agent that simplifies and refines code for clarity, consistency, and maintainability while preserving functionality

Playwright

Browser automation and end-to-end testing MCP server by Microsoft. Enables Claude to interact with web pages, take screenshots, fill forms, click elements, and perform automated browser testing workflows.