FiftyOne

Build high-quality datasets and computer vision models. Visualize datasets, analyze models, find duplicates, run infe...

Build high-quality datasets and computer vision models with FiftyOne, the open-source platform by Voxel51. This plugin provides 13 specialized skills that connect to the FiftyOne MCP Server, enabling you to manage datasets, run model inference, evaluate predictions, find duplicates, visualize embeddings, and develop custom plugins — all through natural language.

Core data skills let you import datasets from local directories or Hugging Face Hub (supporting COCO, YOLO, VOC, KITTI, and more), export to popular formats, run an 8-phase dataset curation pipeline covering quality checks, duplicate removal, class balance analysis, annotation audits, and train/val/test splitting. Model skills handle running Zoo models for detection, classification, and segmentation, then evaluate results with mAP, precision, recall, and confusion matrices.

Development skills help you scaffold custom FiftyOne plugins with operators and panels, build UIs with the VOODO design system, generate Jupyter notebooks, enforce FiftyOne code style conventions, and troubleshoot common issues like persistence, connections, and performance.

How to use: After installing, ask naturally for what you need. Try prompts like: "Import my dataset from /path/to/data into FiftyOne", "Find and remove duplicate images in my dataset", "Run object detection on my dataset using a Zoo model", "Evaluate my model predictions against ground truth", "Curate my dataset for training", "Create an embeddings visualization of my dataset", or "Scaffold a new FiftyOne plugin". The plugin requires the FiftyOne MCP Server (fiftyone-mcp) to be running for dataset operations.

Other plugins

Frontend Design

Frontend design skill for UI/UX implementation

Superpowers

Core skills library for Claude Code: TDD, debugging, collaboration patterns, and proven techniques

Code Review

Automated code review for pull requests using multiple specialized agents with confidence-based scoring

Context7

Upstash Context7 MCP server for up-to-date documentation lookup. Connects to Context7's hosted remote MCP server (https://mcp.context7.com/mcp) — no local Node.js or npx required — to pull version-specific documentation and code examples directly from source repositories into your LLM context. Authenticate with Context7 when prompted.

Code Simplifier

Agent that simplifies and refines code for clarity, consistency, and maintainability while preserving functionality

Playwright

Browser automation and end-to-end testing MCP server by Microsoft. Enables Claude to interact with web pages, take screenshots, fill forms, click elements, and perform automated browser testing workflows.