Figma

Figma integration: access design files, extract components, read tokens, translate to code. Bridge design-development gap.

The Figma plugin bridges the gap between design and development by connecting Claude Code directly to your Figma design files. Access design context, extract component information, retrieve design tokens, and translate designs into production-ready code with pixel-perfect fidelity.

Key features include extracting structured design data (layout, typography, colors) from Figma frames, fetching design variables and tokens, mapping Figma components to your existing codebase via Code Connect, and capturing visual references for validation. The plugin works with both Figma's cloud server and the desktop app.

How to use: Share a Figma URL and ask Claude to implement the design. Use /implement-design to translate Figma frames into code using your project's design system. Use /create-design-system-rules to generate custom guidelines that encode your team's development conventions. Use /code-connect-components to establish mappings between Figma components and your codebase implementations.

Example prompts: "Implement this Figma design: [paste Figma URL]", "Create design system rules for my React project", "Connect my Button component to its Figma counterpart", "Extract the color variables from this design file".

Other plugins

Frontend Design

Frontend design skill for UI/UX implementation

Superpowers

Core skills library for Claude Code: TDD, debugging, collaboration patterns, and proven techniques

Code Review

Automated code review for pull requests using multiple specialized agents with confidence-based scoring

Context7

Upstash Context7 MCP server for up-to-date documentation lookup. Connects to Context7's hosted remote MCP server (https://mcp.context7.com/mcp) — no local Node.js or npx required — to pull version-specific documentation and code examples directly from source repositories into your LLM context. Authenticate with Context7 when prompted.

Code Simplifier

Agent that simplifies and refines code for clarity, consistency, and maintainability while preserving functionality

Playwright

Browser automation and end-to-end testing MCP server by Microsoft. Enables Claude to interact with web pages, take screenshots, fill forms, click elements, and perform automated browser testing workflows.