Figma

Generate diagrams and better code from Figma context

Add to Claude
(opens in new tab)

The Figma MCP server helps you pull in Figma context and generate high-quality code that aligns with your codebase and design intent. Use the MCP server to retrieve code resources from Figma Design or Make files, and turn your ideas into production apps.

**Key features:**

• **Generate code from selected frames or nodes** - Select a frame in Figma or provide a node URL to have an AI agent turn your design into code.

• **Extract design context from layers** - Pull out variables, components, and layouts from a design to ensure builds adhere to design patterns.

• **Code smarter with Code Connect** - Boost output quality by reusing your actual components, the MCP server informs AI agents about existing components derived from Code Connect information.

• **Map your flows with diagrams** - The Figma MCP server can turn your Claude prompts into flow charts, Gantt charts, or other diagrams in FigJam.

**Note:** The get_screenshot tool is currently limited to returning a descripton of screenshots in Figma when called in Claude and Claude Code. See developer term [here](https://www.figma.com/legal/developer-terms/)

Tools

  • generate_diagram
  • get_design_context
  • get_screenshot
  • get_metadata
  • create_design_system_rules
  • get_variable_defs
  • get_code_connect_map
  • get_figjam
  • whoami

Only use plugins from developers you trust. Anthropic does not control which tools developers make available and cannot verify that they will work as intended or that they won’t change.

View all plugins

Canva

Auto-connect

Search, create, autofill, and export Canva designs

By Canva

Add Canva in Claude (opens in new tab)

Adobe

Design, combine, and edit with Adobe pro tools

By Adobe Inc.

Add Adobe in Claude (opens in new tab)

Supabase

Auto-connect

Manage databases, authentication, and storage

By Supabase

Add Supabase in Claude (opens in new tab)

vidIQ

Research and create for YouTube, Instagram & TikTok

By vidIQ

Add vidIQ in Claude (opens in new tab)

Miro

Access and create new content on Miro boards

By Miro

Add Miro in Claude (opens in new tab)

Cloudflare

Build websites and applications, and manage your Cloudflare account

By Cloudflare

Add Cloudflare in Claude (opens in new tab)