Files.com

The Secure File Orchestration Platform

Add to Claude
(opens in new tab)

The Files.com MCP connector brings your Files.com site into Claude, making it easy to find, access, upload, organize, and share business-critical files directly from your AI workflow. It uses your existing Files.com permissions and access controls, so Claude can only work with the files and folders your connected account is authorized to use.

Tools

  • Copy_File
  • Create_Bundle
  • Create_Bundle_Notification
  • Create_Bundle_Recipient
  • Create_Folder
  • Create_Group
  • Create_Permission
  • Create_User
  • Delete_Bundle
  • Delete_Bundle_Notification
  • Delete_File
  • Delete_Group
  • Delete_Permission
  • Delete_User
  • Find_Automation
  • Find_Bundle
  • Find_Bundle_Notification
  • Find_File
  • Find_Group
  • Find_Remote_Server
  • Find_User
  • List_Action_Log
  • List_Api_Request_Log
  • List_Automation

Only use plugins from developers you trust. Anthropic does not control which tools developers make available and cannot verify that they will work as intended or that they won’t change.

View all plugins

Google Drive

Search, read, and upload files instantly

By Google

Add Google Drive in Claude (opens in new tab)

Microsoft 365

Access SharePoint, OneDrive, Outlook, and Teams directly in Claude

By Anthropic

Add Microsoft 365 in Claude (opens in new tab)

Slack

Auto-connect

Send messages, create canvases, and fetch Slack data

By Slack

Add Slack in Claude (opens in new tab)

Notion

Auto-connect

Connect your Notion workspace to search, update, and power workflows across tools

By Notion

Add Notion in Claude (opens in new tab)

Atlassian

Auto-connect

Search, read and update Jira, Confluence, Bitbucket, Loom and other Atlassian apps with your existing Atlassian permissions.

By Atlassian

Add Atlassian in Claude (opens in new tab)

Linear

Auto-connect

Manage issues, projects & team workflows in Linear

By Linear (Linear Orbit, Inc.)

Add Linear in Claude (opens in new tab)