Filesystem

Let Claude access your filesystem to read and write files.

Add to Claude
(opens in new tab)

This extension allows Claude to interact with your local filesystem, enabling it to read and write files directly. This can be useful for tasks such as file management, data processing, and automation of repetitive tasks. The extension provides a set of tools that can be used to navigate directories, read file contents, and write new files or modify existing ones.

Underneath the hood, it uses @modelcontextprotocol/server-filesystem v2026.7.4.

Tools

  • read_file
  • read_text_file
  • read_media_file
  • read_multiple_files
  • write_file
  • edit_file
  • create_directory
  • list_directory
  • list_directory_with_sizes
  • directory_tree
  • move_file
  • search_files
  • get_file_info
  • list_allowed_directories

Only use plugins from developers you trust. Anthropic does not control which tools developers make available and cannot verify that they will work as intended or that they won’t change.

View all plugins

Google Drive

Search, read, and upload files instantly

By Google

Add Google Drive in Claude (opens in new tab)

Gmail

Draft replies, summarize threads, & search your inbox

By Google

Add Gmail in Claude (opens in new tab)

Google Calendar

Manage your schedule and coordinate meetings effortlessly

By Google

Add Google Calendar in Claude (opens in new tab)

Microsoft 365

Access SharePoint, OneDrive, Outlook, and Teams directly in Claude

By Anthropic

Add Microsoft 365 in Claude (opens in new tab)

Canva

Auto-connect

Search, create, autofill, and export Canva designs

By Canva

Add Canva in Claude (opens in new tab)

Slack

Auto-connect

Send messages, create canvases, and fetch Slack data

By Slack

Add Slack in Claude (opens in new tab)