Filevine

Connect Claude to Filevine through the Filevine API to securely access and work with Filevine data and functionality.

Add to Claude
(opens in new tab)

The Filevine API Connector gives Claude access to the Filevine API through an MCP server, enabling users to interact with Filevine directly from Claude. Use it to retrieve and work with Filevine data, including projects, contacts, documents, notes, tasks, and other supported Filevine resources and workflows.

The connector uses the Filevine API as its underlying interface, allowing Claude to perform supported Filevine API operations while respecting the permissions and access available to the connected user.

Tools

  • delete_Collections_TaskflowButtons
  • delete_Projects_Forms_TaskflowButtons
  • delete_fv_app_tasks
  • get_Projects_Collections_TaskflowButtons
  • get_Projects_Forms_TaskflowButtons
  • get_deadlines_timely_calculations
  • get_fv_app_Appointments
  • get_fv_app_Contacts
  • get_fv_app_Contacts_2
  • get_fv_app_Contacts_Countries
  • get_fv_app_Contacts_PrimaryLanguages
  • get_fv_app_Contacts_addresses
  • get_fv_app_Contacts_emailaddresses
  • get_fv_app_Contacts_phones
  • get_fv_app_Contacts_projects
  • get_fv_app_DocumentSearch
  • get_fv_app_DocumentSeries
  • get_fv_app_Documents
  • get_fv_app_Documents_2
  • get_fv_app_Folders
  • get_fv_app_Folders_2
  • get_fv_app_Folders_children
  • get_fv_app_Folders_list
  • get_fv_app_Notes

Only use plugins from developers you trust. Anthropic does not control which tools developers make available and cannot verify that they will work as intended or that they won’t change.

View all plugins

monday.com

Auto-connect

monday.com project management & CRM for projects, tasks, portfolios, boards, workflows, milestones, dependencies, forms, dashboards, cross-project portfolio status, and critical paths.

By monday.com

Add monday.com in Claude (opens in new tab)

Notion

Auto-connect

Connect your Notion workspace to search, update, and power workflows across tools

By Notion

Add Notion in Claude (opens in new tab)

Atlassian

Auto-connect

Search, read and update Jira, Confluence, Bitbucket, Loom and other Atlassian apps with your existing Atlassian permissions.

By Atlassian

Add Atlassian in Claude (opens in new tab)

HubSpot

Auto-connect

CRM context for every answer, insight, and action

By HubSpot

Add HubSpot in Claude (opens in new tab)

Linear

Auto-connect

Manage issues, projects & team workflows in Linear

By Linear (Linear Orbit, Inc.)

Add Linear in Claude (opens in new tab)

ClickUp

Auto-connect

Project management & collaboration for teams & agents

By ClickUp

Add ClickUp in Claude (opens in new tab)