Finaloop
Anthropic verifiedWork with your Finaloop books and business data from your AI assistant.
- Made byFinaloop
- Plugin sourceView source
Other plugins
Frontend Design
Anthropic verifiedFrontend design skill for UI/UX implementation
Superpowers
Anthropic verifiedCore skills library for Claude Code: TDD, debugging, collaboration patterns, and proven techniques
Code Review
Anthropic verifiedAutomated code review for pull requests using multiple specialized agents with confidence-based scoring
Context7
Anthropic verifiedUpstash Context7 MCP server for up-to-date documentation lookup. Connects to Context7's hosted remote MCP server (https://mcp.context7.com/mcp) — no local Node.js or npx required — to pull version-specific documentation and code examples directly from source repositories into your LLM context. Authenticate with Context7 when prompted.
Code Simplifier
Anthropic verifiedAgent that simplifies and refines code for clarity, consistency, and maintainability while preserving functionality
Playwright
Anthropic verifiedBrowser automation and end-to-end testing MCP server by Microsoft. Enables Claude to interact with web pages, take screenshots, fill forms, click elements, and perform automated browser testing workflows.