Finance

Streamline finance and accounting workflows, from journal entries and reconciliation to financial statements and variance analysis. Speed up audit prep, month-end close, and keeping your books clean.

Add to Claude
(opens in new tab)
  • Developer tierVerified plugins come from developers whose identity Anthropic has verified. Learn more. Verified
  • Install in Claude
  • Categories Finance, Finances
  • Installs 0

Finance supports month-end close, journal entry preparation, account reconciliation, financial statement generation, variance analysis, and SOX audit workflows. It assists with the full close cycle from booking accruals to generating the P&L.

Use /journal-entry to prepare accruals, fixed asset entries, prepaids, and payroll with proper debits/credits. Use /reconciliation to compare GL balances to subledger, bank, or third-party balances and identify reconciling items.

Generate income statements with period-over-period comparison via /income-statement, decompose variances into drivers with waterfall analysis using /variance-analysis, and create SOX compliance testing workpapers with /sox-testing.

Connect your ERP, data warehouse, and spreadsheet tools via MCP for direct data access, or paste data and upload files for analysis. All outputs should be reviewed by qualified financial professionals before use in reporting or filings.

What’s included

  • audit-supportSupport SOX 404 compliance with control testing methodology, sample selection, and documentation standards. Use when generating testing workpapers, selecting audit samples, classifying control deficie…
  • close-managementManage the month-end close process with task sequencing, dependencies, and status tracking. Use when planning the close calendar, tracking close progress, identifying blockers, or sequencing close act…
  • financial-statementsGenerate financial statements (income statement, balance sheet, cash flow) with period-over-period comparison and variance analysis. Use when preparing a monthly or quarterly P&L, closing the books an…
  • journal-entryPrepare journal entries with proper debits, credits, and supporting detail. Use when booking month-end accruals (AP, payroll, prepaid), recording depreciation or amortization, posting revenue recognit…
  • journal-entry-prepPrepare journal entries with proper debits, credits, and supporting documentation for month-end close. Use when booking accruals, prepaid amortization, fixed asset depreciation, payroll entries, reven…
  • reconciliationReconcile accounts by comparing GL balances to subledgers, bank statements, or third-party data. Use when performing bank reconciliations, GL-to-subledger recs, intercompany reconciliations, or identi…
  • sox-testingGenerate SOX sample selections, testing workpapers, and control assessments. Use when planning quarterly or annual SOX 404 testing, pulling a sample for a control (revenue, P2P, ITGC, close), building…
  • variance-analysisDecompose financial variances into drivers with narrative explanations and waterfall analysis. Use when analyzing budget vs. actual, period-over-period changes, revenue or expense variances, or prepar…
View all plugins

Stripe

Payment processing and financial infrastructure tools

Add Stripe in Claude (opens in new tab)

Retiring January 2027. Send QuickBooks invoices, estimates, payment links; get reports, bills, customers, leads, payroll, benchmarks and loans. Move to Intuit QuickBooks to keep working in Claude.

Add [Retiring] Intuit QuickBooks in Claude (opens in new tab)

Small Business

Pre-built small business workflows to help you run and grow your business. Supports a majority of the tools you already use. You approve every step that touches money or customers. Install and then ask Claude to help you get onboarded.

Add Small Business in Claude (opens in new tab)

Xero

Access your Xero financials from any conversation

Add Xero in Claude (opens in new tab)

NetSuite

Connect Claude to NetSuite data for analysis & insights

Add NetSuite in Claude (opens in new tab)

freee

freeeの各種プロダクトへのデータ下書作成、自動登録、登録済みデータの分析 / Draft, register, and analyze data across freee products

Add freee in Claude (opens in new tab)