Finance Toolkit

Give AI assistants access to 200+ financial metrics calculated transparently from raw financial statements, not pulled from third-party endpoints.

Add to Claude
(opens in new tab)

The Finance Toolkit gives AI assistants access to 200+ financial metrics calculated transparently from raw financial statements. This includes financial statements, historical prices, analyst estimates, 80+ fundamental ratios, 30+ technical indicators, 20+ risk and performance metrics, and 50+ macro and fixed income indicators.

A Financial Modeling Prep API key is required to access 30+ years of financial data. Obtain one at [jeroenbouma.com/fmp](https://jeroenbouma.com/fmp). Authenticate once via OAuth, no key is stored on the server. Rate limit fallback to Yahoo Finance is built in, and macro databases from OECD and GMDB are accessed independently.

Tools

  • efficiency
  • liquidity
  • profitability
  • solvency
  • valuation
  • breadth
  • momentum
  • overlap
  • volatility
  • models
  • performance
  • risk
  • options
  • government
  • macroeconomics
  • environment
  • jobs
  • rates
  • fixed_income
  • discovery
  • market_data
  • search_categories
  • search_by_category
  • search_metrics

Only use plugins from developers you trust. Anthropic does not control which tools developers make available and cannot verify that they will work as intended or that they won’t change.

View all plugins

Google Drive

Search, read, and upload files instantly

Add Google Drive in Claude (opens in new tab)

Gmail

Draft replies, summarize threads, & search your inbox

Add Gmail in Claude (opens in new tab)

Google Calendar

Manage your schedule and coordinate meetings effortlessly

Add Google Calendar in Claude (opens in new tab)

Microsoft 365

Access SharePoint, OneDrive, Outlook, and Teams directly in Claude

Add Microsoft 365 in Claude (opens in new tab)

Canva

Auto-connect

Search, create, autofill, and export Canva designs

Add Canva in Claude (opens in new tab)

Slack

Auto-connect

Send messages, create canvases, and fetch Slack data

Add Slack in Claude (opens in new tab)