Financial Advisors

Prep for client meetings, handle follow-up, and pull briefs together from the tools you already use.

  • Works with Claude, Claude Code

Prepare for client meetings, draft follow-ups, review portfolios for rebalancing, build estate and tax briefs, and run compliance checks using data from your custodian, CRM, and planning platforms.

You can use Financial Advisors for:

‍Pre-Meeting Prep: "Prep me for my 2pm review with the Nguyen family"

‍Post-Meeting Follow-Up: "Draft the recap email and CRM notes from today's meeting with Sarah Chen"

‍Portfolio Rebalance Review: "Show me which households have drifted from their target allocation this quarter"

‍Estate Brief: "Summarize the Johnson family's estate documents before their annual review"

‍Tax Brief: "Put together a year-end tax brief for the Martin household"

‍Compliance Check: "Review this client email for compliance issues before I send it"

View all plugins

Google Drive

Search, read, and upload files instantly

Add Google Drive in Claude (opens in new tab)

Gmail

Draft replies, summarize threads, & search your inbox

Add Gmail in Claude (opens in new tab)

Google Calendar

Manage your schedule and coordinate meetings effortlessly

Add Google Calendar in Claude (opens in new tab)

Microsoft 365

Access SharePoint, OneDrive, Outlook, and Teams directly in Claude

Add Microsoft 365 in Claude (opens in new tab)

Canva

Auto-connect

Search, create, autofill, and export Canva designs

Add Canva in Claude (opens in new tab)

Slack

Auto-connect

Send messages, create canvases, and fetch Slack data

Add Slack in Claude (opens in new tab)