Financial Analysis

Core financial modeling and analysis tools: DCF, comps, LBO, 3-statement models, competitive analysis, and deck QC

Add to Claude
(opens in new tab)

Build DCF models, run comparable company analysis, structure LBOs, and review financial models and pitch decks.

You can use Financial Analysis to:

DCF Model:
"Build a discounted cash flow model for Tesla with a 5-year projection"

Comps Analysis:
"Run a comparable company analysis for Stripe against public fintech peers"

LBO Model:
"Structure an LBO for a $2B enterprise software company at 6x EBITDA"

Deck Review:
"Review this pitch deck for errors, inconsistencies, and missing data"

Other plugins

Slack

Slack AI tools for users and developers: interact with your workspace via the Slack MCP server and use skills to develop Slack apps.

Data

Write SQL, explore datasets, and generate insights faster. Build visualizations and dashboards, and turn raw data into clear stories for stakeholders.

Adobe

Brings together Adobe Creative Cloud tools for images, vectors, design, and video. Edit multiple assets at once, adapt for different platforms, and complete multi-step creative workflows for polished results.

ZoomInfo

Search companies and contacts, enrich leads, find lookalikes, and get AI-ranked contact recommendations. Pre-built skills chain multiple ZoomInfo tools into complete B2B sales workflows.

Apollo

Prospect, enrich leads, load outreach sequences, and query sales analytics with Apollo.io — one-click MCP server integration for Claude Code and Cowork.

BigQuery

Connect, query, and generate data insights for BigQuery datasets and data.