Financial Datasets

Access stock market data

Add to Claude
(opens in new tab)

Financial Datasets gives Claude access to structured, real-time stock market data for 27,000+ active and delisted U.S. tickers. Research companies and markets with real-time and historical prices, primary-source SEC filings, financial statements and metrics, earnings, operating KPIs, news, insider and institutional ownership, index fund holdings, interest rates, and stock screening.

Tools

  • get_balance_sheet
  • get_beneficial_owners
  • get_beneficial_ownership
  • get_cash_flow_statement
  • get_company_facts
  • get_earnings
  • get_filing_items
  • get_filings
  • get_financial_metrics
  • get_financial_metrics_snapshot
  • get_income_statement
  • get_index_fund
  • get_insider_ownership
  • get_insider_trades
  • get_institutional_holdings
  • get_institutional_investors
  • get_interest_rates
  • get_kpi_guidance
  • get_kpi_metrics
  • get_kpi_non_gaap
  • get_macro_data
  • get_news
  • get_segmented_financials
  • get_stock_price

Only use plugins from developers you trust. Anthropic does not control which tools developers make available and cannot verify that they will work as intended or that they won’t change.

View all plugins

Stripe

Payment processing and financial infrastructure tools

By Stripe

Add Stripe in Claude (opens in new tab)

Retiring January 2027. Send QuickBooks invoices, estimates, payment links; get reports, bills, customers, leads, payroll, benchmarks and loans. Move to Intuit QuickBooks to keep working in Claude.

By Intuit QuickBooks

Add [Retiring] Intuit QuickBooks in Claude (opens in new tab)

Bigdata.com

Financial news, SEC filings, earnings call transcripts, fundamentals, sentiment, market data and stock research for AI, with every answer cited. The sources that move markets.

By RavenPack

Add Bigdata.com in Claude (opens in new tab)

PitchBook Premium

PitchBook data, embedded in the way you work.

By PitchBook

Add PitchBook Premium in Claude (opens in new tab)

Quartr

Financial data and AI infrastructure for company research.

By Quartr

Add Quartr in Claude (opens in new tab)

Pinegap

AI-powered Equity Research Platform

By PineGap

Add Pinegap in Claude (opens in new tab)