Find Your Great

Understand your work impact — ask about what you actually did, decided, and changed.

Add to Claude
(opens in new tab)

Find Your Great turns the work you already do into a record of what you have actually accomplished. It connects to Slack, GitHub, Linear and your meetings, then works out what you worked on, what you decided, and what changed as a result.

This connector gives Claude read-only access to that record, so you can ask about your own work in plain language instead of reconstructing it from memory.

Ask things like:

- "What did I work on this week?"

- "How are my evaluation scores trending?"

- "Draft an impact update for my manager covering the last two weeks."

- "What decisions did I make on the authentication project, and why?"

- "Where did my time actually go last quarter?"

What Claude can read — you choose which scopes to grant on the consent screen:

• Work Activity — activities, projects, decisions and meetings, including message content and meeting transcripts

• Career Signals — evaluations, scores against your level, the reasoning behind them, written day/week/month summaries, and the dated evidence each score rests on

• Patterns — recurring strengths, growth areas, reputational traits, and the dated moments that evidence them

• Plans & Goals — team goals, development plans and personal narratives

• Impact Updates — stakeholder updates about your work, and their status

• Team — members, teams, and how work connects to business outcomes

All 44 tools are read-only — the connector never writes to your account on behalf of an AI client. Every tool is scoped to the account that authorized the connection, so it can never read another member's data. You can revoke access at any time from Settings → Connections.

You will need a Find Your Great account and at least one connected work integration; the tools read the activity those integrations capture.

Tools

  • get_activity_detail
  • get_company_research
  • get_decision_detail
  • get_episode_detail
  • get_evaluation_detail
  • get_feature_detail
  • get_great_detail
  • get_impact_feed_detail
  • get_impact_model
  • get_impact_stats
  • get_impact_summary
  • get_meeting_detail
  • get_meeting_feedback
  • get_member_detail
  • get_member_impact_chain
  • get_member_scores
  • get_plan_detail
  • get_project_detail
  • get_score_history
  • get_team_detail
  • get_team_goal_detail
  • get_value_barrier_detail
  • get_what_you_do_summary
  • list_activities

Only use plugins from developers you trust. Anthropic does not control which tools developers make available and cannot verify that they will work as intended or that they won’t change.

View all plugins

Notion

Auto-connect

Connect your Notion workspace to search, update, and power workflows across tools

By Notion

Add Notion in Claude (opens in new tab)

Wispr Flow

Auto-connect

Your meetings, notes, and tasks from Wispr Flow — now native context for Claude.

By Wispr Flow

Add Wispr Flow in Claude (opens in new tab)

Google Cloud BigQuery

BigQuery: Advanced analytical insights for agents

By Google

Add Google Cloud BigQuery in Claude (opens in new tab)

Atlassian

Auto-connect

Search, read and update Jira, Confluence, Bitbucket, Loom and other Atlassian apps with your existing Atlassian permissions.

By Atlassian

Add Atlassian in Claude (opens in new tab)

Supabase

Auto-connect

Manage databases, authentication, and storage

By Supabase

Add Supabase in Claude (opens in new tab)

HubSpot

Auto-connect

CRM context for every answer, insight, and action

By HubSpot

Add HubSpot in Claude (opens in new tab)