Fingerprint

Fingerprint Device Intelligence

Add to Claude
(opens in new tab)
  • Developer tierVerified plugins come from developers whose identity Anthropic has verified. Learn more. Verified

What’s included

View all plugins

Google Drive

Search, read, and upload files instantly

Add Google Drive in Claude (opens in new tab)

Gmail

Draft replies, summarize threads, & search your inbox

Add Gmail in Claude (opens in new tab)

Google Calendar

Manage your schedule and coordinate meetings effortlessly

Add Google Calendar in Claude (opens in new tab)

Microsoft 365

Access SharePoint, OneDrive, Outlook, and Teams directly in Claude

Add Microsoft 365 in Claude (opens in new tab)

Canva

Auto-connect

Search, create, autofill, and export Canva designs

Add Canva in Claude (opens in new tab)

Slack

Auto-connect

Send messages, create canvases, and fetch Slack data

Add Slack in Claude (opens in new tab)