FINNY

Your FINNY campaigns, website visitor tracking, and prospect uploads in Claude.

Add to Claude
(opens in new tab)

The FINNY connector lets FINNY users work with their FINNY account by asking in plain language. With the connector, you can:

* See your campaigns, newest first, with each one’s status, channels, and launch date. You can also search campaigns by name.

* Review a campaign’s results as FINNY’s campaign page shows them: people contacted or scheduled, plus messages sent, opens, replies, clicks, and social connections, with rates by channel and by step.

* Upload prospects to FINNY. Claude previews the list first and shows which rows FINNY can use and which it can’t. Nothing is uploaded until you approve.

* Follow the progress of your recent uploads.

* Search the FINNY help center and read full articles.

Tools

  • get_campaign_performance
  • get_help_article
  • get_upload_status
  • list_campaigns
  • preview_prospect_upload
  • search_help_center
  • upload_prospects

Only use plugins from developers you trust. Anthropic does not control which tools developers make available and cannot verify that they will work as intended or that they won’t change.

View all plugins

HubSpot

Auto-connect

CRM context for every answer, insight, and action

Add HubSpot in Claude (opens in new tab)

Schedule posts, analyze, and manage social media with AI

Add Metricool Social Media Management in Claude (opens in new tab)

Windsor.ai

Instagram, Meta Ads, Google Ads, Google Analytics, Google Search Console, Google Business Profile, YouTube, TikTok, LinkedIn & 350+ sources. Report on them and manage ads and posts.

Add Windsor.ai in Claude (opens in new tab)

Windsor.ai for Social Media

Analyze and post organic social content across Instagram, Facebook, TikTok, YouTube, LinkedIn, Threads and Google Business Profile. Reply to comments and reviews, update videos and listings.

Add Windsor.ai for Social Media in Claude (opens in new tab)

AnythingMCP

Connect Claude to SAP, weclapp, DATEV, Odoo, Etsy, Shopware, Billbee, Sendcloud, Deutsche Bahn, Telegram, Bundesbank & 180+ business APIs — or turn any REST, SOAP, GraphQL or SQL API into MCP tools.

Add AnythingMCP in Claude (opens in new tab)

Zoho CRM

Connect Claude to Zoho CRM, the cloud sales and customer platform. Query, create, update, and delete records, customize modules and fields, and manage workflow rules in plain language

Add Zoho CRM in Claude (opens in new tab)