Firebase

Google Firebase MCP integration. Manage Firestore databases, authentication, cloud functions, hosting, and storage. Build and manage your Firebase backend directly from your development workflow.

  • Install in
  • Plugin source View source
  • Installs 26,168

Connect Claude Code directly to Google Firebase for seamless backend management. This plugin enables you to work with Firestore databases, manage authentication users, deploy cloud functions, configure hosting, and access storage—all without leaving your development environment.

Key capabilities include Firestore document operations (get, delete, query), user authentication management, Cloud Functions log retrieval, Cloud Messaging for sending notifications, Remote Config template management, Crashlytics issue tracking, and Realtime Database read/write operations. The plugin also provides security rules validation and project configuration tools.

How to use: Once installed, Claude Code gains access to Firebase tools automatically. Try prompts like "Query all users from my Firestore collection", "Show me the latest Cloud Functions logs", "Send a test notification via Cloud Messaging", "Get the Crashlytics issues from the last 24 hours", or "Deploy my Firebase hosting configuration". You can also use built-in prompts like firebase:deploy to deploy resources, firebase:init to set up services, and crashlytics:connect to access crash data.

Other plugins

Frontend Design

Frontend design skill for UI/UX implementation

Superpowers

Core skills library for Claude Code: TDD, debugging, collaboration patterns, and proven techniques

Code Review

Automated code review for pull requests using multiple specialized agents with confidence-based scoring

Context7

Upstash Context7 MCP server for up-to-date documentation lookup. Connects to Context7's hosted remote MCP server (https://mcp.context7.com/mcp) — no local Node.js or npx required — to pull version-specific documentation and code examples directly from source repositories into your LLM context. Authenticate with Context7 when prompted.

Code Simplifier

Agent that simplifies and refines code for clarity, consistency, and maintainability while preserving functionality

Playwright

Browser automation and end-to-end testing MCP server by Microsoft. Enables Claude to interact with web pages, take screenshots, fill forms, click elements, and perform automated browser testing workflows.