Firecrawl

Scrape, search, crawl, and map the web with a single command.

  • Install in
  • Plugin sourceView source
  • Installs39,279

Turn any website into clean, LLM-ready markdown or structured data. Firecrawl integrates powerful web scraping, crawling, and search capabilities directly into Claude Code. Scrape single pages, crawl entire sites, map site structures, and search the web — all with automatic JavaScript rendering, anti-bot handling, and proxy rotation built in.

The plugin includes an AI agent for autonomous multi-source data gathering. Just describe the data you need in plain language and the agent finds, navigates, and extracts it across multiple websites — no URLs required. Results can be returned as markdown, HTML, screenshots, links, or structured data matching a custom schema.

How to use: After installing, run /mcp to sign in to Firecrawl in your browser. Then use these commands to get started:

/firecrawl:scrape — Extract a single webpage as clean markdown.
/firecrawl:crawl — Crawl and extract content from an entire website.
/firecrawl:search — Search the web and get scraped results.
/firecrawl:map — Discover all URLs on a site.
/firecrawl:agent — Describe what data you need and let the AI agent autonomously find and extract it.

You can also use Firecrawl's tools directly in conversation: ask Claude to scrape a URL, search the web for information, or gather competitive research across multiple sites. Supports self-hosted Firecrawl instances via custom API endpoint configuration.

Other plugins

Frontend Design

Frontend design skill for UI/UX implementation

Superpowers

Core skills library for Claude Code: TDD, debugging, collaboration patterns, and proven techniques

Code Review

Automated code review for pull requests using multiple specialized agents with confidence-based scoring

Context7

Upstash Context7 MCP server for up-to-date documentation lookup. Connects to Context7's hosted remote MCP server (https://mcp.context7.com/mcp) — no local Node.js or npx required — to pull version-specific documentation and code examples directly from source repositories into your LLM context. Authenticate with Context7 when prompted.

Code Simplifier

Agent that simplifies and refines code for clarity, consistency, and maintainability while preserving functionality

Playwright

Browser automation and end-to-end testing MCP server by Microsoft. Enables Claude to interact with web pages, take screenshots, fill forms, click elements, and perform automated browser testing workflows.