Firecrawl

Search and extract web data

Add to Claude
(opens in new tab)

Firecrawl helps users search the web, extract page and document content, discover structured data providers, and research developer documentation and scientific papers. It also supports browser interactions, multi-page crawls, structured research jobs, website change monitoring, and account credit-usage checks.

Tools

  • firecrawl_developer_search
  • firecrawl_research_inspect_paper
  • firecrawl_research_read_paper
  • firecrawl_research_related_papers
  • firecrawl_research_search_papers
  • firecrawl_search
  • firecrawl_find_tools
  • firecrawl_scrape
  • firecrawl_search_feedback
  • firecrawl_gov_search
  • firecrawl_agent
  • firecrawl_agent_status
  • firecrawl_agent_activity

Only use plugins from developers you trust. Anthropic does not control which tools developers make available and cannot verify that they will work as intended or that they won’t change.

View all plugins

Shopify

Build, manage, and analyze your Shopify store

By Shopify

Add Shopify in Claude (opens in new tab)

HubSpot

Auto-connect

CRM context for every answer, insight, and action

By HubSpot

Add HubSpot in Claude (opens in new tab)

PubMed

Search biomedical literature from PubMed

By Anthropic

Add PubMed in Claude (opens in new tab)

Netlify

Create, deploy, manage, and secure websites on Netlify.

By Netlify

Add Netlify in Claude (opens in new tab)

Lovable

Auto-connect

Build, iterate, inspect, and deploy Lovable apps

By Lovable

Add Lovable in Claude (opens in new tab)

Consensus

Explore scientific research

By Consensus

Add Consensus in Claude (opens in new tab)