Fireflies

Search, summarize and act on your Fireflies meetings, and send Fred, the Fireflies AI assistant, to work across every call.

Add to Claude
(opens in new tab)

Give Claude your Fireflies meetings from Zoom, Google Meet, Microsoft Teams and more: full transcripts with speakers and timestamps, AI summaries, action items, soundbites and meeting analytics, including meetings still in progress.

Claude can search by keyword, person, date or channel and pull exact quotes with the moment they were said. It can also act on your meetings: share one or remove access, move it to a channel, change its privacy or title, clip a soundbite, or bring in a transcript from another app.

For bigger jobs, Claude can hand the work to Fred, the Fireflies AI assistant, which comes with the connector. Give Fred a question or a task and it does the work itself:

- Reads dozens of meetings at a time and compares what was said across them.

- Pulls in the apps you have connected, such as Slack, Gmail and Notion, plus your calendar and the web.

- Returns finished work: an answer, a report, a brief, a follow-up draft or a PDF.

- Works in the background, so Claude can run several Fred sessions at once, ask follow-ups in the same session, and pick up a session you started in the Fred app.

- Acts when you ask it to: send a message, book a meeting or update a record in a connected app.

Try asking:

- "What did we decide about pricing in yesterday's call with Acme?"

- "Catch me up on the standup I missed this morning."

- "Clip the part where the customer describes their onboarding problem."

- "What are the top objections across our sales calls this quarter? Give me a report."

- "Prepare me for tomorrow's call with Acme from our past meetings and Slack threads."

- "Go through this month's customer calls and list every feature request and who asked."

Claude works with your existing Fireflies permissions and only sees meetings you can already access. Keep the Fred permissions checked when you connect to use Fred. Some tools depend on your Fireflies plan, and Fred sessions can use your AI credits.

Tools

  • fireflies_get_transcript
  • fireflies_get_summary
  • fireflies_get_transcripts
  • fireflies_get_active_meetings
  • fireflies_get_user
  • fireflies_get_usergroups
  • fireflies_get_user_contacts
  • fireflies_share_meeting
  • fireflies_revoke_meeting_access
  • fireflies_move_meeting
  • fireflies_update_meeting_privacy
  • fireflies_list_channels
  • fireflies_get_channel
  • fireflies_get_analytics
  • fireflies_get_rule_executions
  • fireflies_create_soundbite
  • fireflies_update_meeting_title
  • fireflies_get_soundbites
  • fireflies_search
  • fireflies_fetch
  • fireflies_create_meeting_from_transcript
  • fireflies_add_transcript_part
  • fireflies_get_transcript_parts
  • fred_session_create

Only use plugins from developers you trust. Anthropic does not control which tools developers make available and cannot verify that they will work as intended or that they won’t change.

View all plugins

Notion

Auto-connect

Connect your Notion workspace to search, update, and power workflows across tools

By Notion

Add Notion in Claude (opens in new tab)

Granola

Auto-connect

The AI notepad for meetings, now in Claude. Ask about your notes, transcripts and meeting context.

By Granola

Add Granola in Claude (opens in new tab)

Zoom for Claude

Auto-connect

Search, recap, and act on your Zoom meetings

By Zoom

Add Zoom for Claude in Claude (opens in new tab)

Wispr Flow

Auto-connect

Your meetings, notes, and tasks from Wispr Flow — now native context for Claude.

By Wispr Flow

Add Wispr Flow in Claude (opens in new tab)

Your meeting notes, transcripts, and context – now part of every Claude conversation

By Fathom

Add Fathom – Your Meeting Intelligence Layer in Claude (opens in new tab)

Plaud

Search and extract insights from your Plaud recordings.

By Plaud

Add Plaud in Claude (opens in new tab)