Firefox Control

Control Mozilla Firefox: tabs, history and web content (privacy aware)

Add to Claude
(opens in new tab)

This MCP server provides AI assistants with access to the browser's tab management, browsing history, page search, and webpage text content through a local MCP (Model Context Protocol) connection.

Before accessing any webpage content, explicit user consent is required for each domain through browser-side permissions.

**Note:** This extension requires a separate Firefox add-on component, which is available at [https://addons.mozilla.org/en-US/firefox/addon/browser-control-mcp/](https://addons.mozilla.org/en-US/firefox/addon/browser-control-mcp/). Start by installing the Firefox add-on, then copy the secret key from the add-on settings page (it will open automatically) and paste it into this extension's configuration.

Tools

  • open-browser-tab
  • close-browser-tabs
  • get-list-of-open-tabs
  • get-recent-browser-history
  • get-tab-web-content
  • reorder-browser-tabs
  • group-browser-tabs
  • find-highlight-in-browser-tab

Only use plugins from developers you trust. Anthropic does not control which tools developers make available and cannot verify that they will work as intended or that they won’t change.

View all plugins

Google Drive

Search, read, and upload files instantly

By Google

Add Google Drive in Claude (opens in new tab)

Gmail

Draft replies, summarize threads, & search your inbox

By Google

Add Gmail in Claude (opens in new tab)

Google Calendar

Manage your schedule and coordinate meetings effortlessly

By Google

Add Google Calendar in Claude (opens in new tab)

Microsoft 365

Access SharePoint, OneDrive, Outlook, and Teams directly in Claude

By Anthropic

Add Microsoft 365 in Claude (opens in new tab)

Canva

Auto-connect

Search, create, autofill, and export Canva designs

By Canva

Add Canva in Claude (opens in new tab)

Slack

Auto-connect

Send messages, create canvases, and fetch Slack data

By Slack

Add Slack in Claude (opens in new tab)