Firestore Native
Anthropic verifiedConnect and interact with Firestore databases, collections, and documents.
- Install in
- Installs 409
Connect and interact with Firestore databases, collections, and documents.
Other plugins
Frontend Design
Anthropic verifiedFrontend design skill for UI/UX implementation
Superpowers
Anthropic verifiedCore skills library for Claude Code: TDD, debugging, collaboration patterns, and proven techniques
Code Review
Anthropic verifiedAutomated code review for pull requests using multiple specialized agents with confidence-based scoring
Context7
Anthropic verifiedUpstash Context7 MCP server for up-to-date documentation lookup. Connects to Context7's hosted remote MCP server (https://mcp.context7.com/mcp) — no local Node.js or npx required — to pull version-specific documentation and code examples directly from source repositories into your LLM context. Authenticate with Context7 when prompted.
Code Simplifier
Anthropic verifiedAgent that simplifies and refines code for clarity, consistency, and maintainability while preserving functionality
Playwright
Anthropic verifiedBrowser automation and end-to-end testing MCP server by Microsoft. Enables Claude to interact with web pages, take screenshots, fill forms, click elements, and perform automated browser testing workflows.