Firetiger

Claude Code plugin for Firetiger observability workflows and MCP-powered investigations.

Firetiger brings autonomous observability workflows directly into Claude Code. Connect to Firetiger's MCP-powered platform to monitor your applications, investigate production issues, and query telemetry data — all without leaving your editor. The plugin provides six slash commands covering the full observability lifecycle from setup and instrumentation to active monitoring and incident investigation.

Get started quickly with /firetiger:setup, which auto-detects your stack (Vercel, AWS, GCP, Cloudflare), connects integrations, instruments your code with OpenTelemetry, and creates a monitoring agent — all in one guided flow. Use /firetiger:instrument to add OpenTelemetry instrumentation to Node.js, Python, Go, or Rust projects with framework-specific templates and automatic credential management.

Create autonomous monitoring agents with /firetiger:create-agent using plain English goals like "monitor API routes for errors and slow responses" or "watch for authentication failures." Track deployments by commenting @firetiger on PRs with /firetiger:monitor-deploy — the agent monitors health from 10 minutes to 72 hours post-deploy and reports issues directly on the PR.

How to use: Run /firetiger:setup to onboard your project. Query your traces, logs, and metrics with SQL using /firetiger:query (e.g., "show me the slowest API calls in the last hour"). Start a structured diagnosis session with /firetiger:investigate to systematically track down error spikes, latency regressions, or missing data. Use /firetiger:create-agent to spin up always-on monitoring for any part of your system.

Other plugins

Frontend Design

Frontend design skill for UI/UX implementation

Superpowers

Core skills library for Claude Code: TDD, debugging, collaboration patterns, and proven techniques

Code Review

Automated code review for pull requests using multiple specialized agents with confidence-based scoring

Context7

Upstash Context7 MCP server for up-to-date documentation lookup. Connects to Context7's hosted remote MCP server (https://mcp.context7.com/mcp) — no local Node.js or npx required — to pull version-specific documentation and code examples directly from source repositories into your LLM context. Authenticate with Context7 when prompted.

Code Simplifier

Agent that simplifies and refines code for clarity, consistency, and maintainability while preserving functionality

Playwright

Browser automation and end-to-end testing MCP server by Microsoft. Enables Claude to interact with web pages, take screenshots, fill forms, click elements, and perform automated browser testing workflows.