Fiscal.ai

Source-linked public-company financial data and research through the production Fiscal.ai MCP.

Add to Claude
(opens in new tab)

What’s included

  • fiscalUses the production Fiscal.ai MCP for source-linked public-company data and research, including company discovery, filings, financial statements, segments and KPIs, prices, capitalization, ratios, new…
View all plugins

Stripe

Payment processing and financial infrastructure tools

Add Stripe in Claude (opens in new tab)

Vercel

Auto-connect

Analyze, debug, and manage projects and deployments

Add Vercel in Claude (opens in new tab)

Context7

Up-to-date docs for LLMs and AI code editors

Add Context7 in Claude (opens in new tab)

Small Business

Pre-built small business workflows to help you run and grow your business. Supports a majority of the tools you already use. You approve every step that touches money or customers. Install and then ask Claude to help you get onboarded.

Add Small Business in Claude (opens in new tab)

Equibles

Stock research on live market data: prices, options, financials, filings with line citations, earnings calls, 13F and insider ownership, screens and valuations, every figure dated and sourced.

Add Equibles in Claude (opens in new tab)

S&P Global

S&P Global - Financial data and analytics skills including company tearsheets, earnings previews, and transaction summaries

Add S&P Global in Claude (opens in new tab)