Fiscal.ai

Clean Public Equity Fundamental Data

Add to Claude
(opens in new tab)

Access institutional-grade financial data directly within Claude. Fiscal.ai delivers fundamental metrics and ratios minutes after earnings are reported, with every figure verifiable via direct links to the source filing. Beyond core financials, the server provides company-specific KPIs, revenue segments, and adjusted metrics. Combined with historical and current market quotes, it enables grounded, audit-ready equity research with unmatched speed.

Tools

  • api_docs
  • execute_code

Only use plugins from developers you trust. Anthropic does not control which tools developers make available and cannot verify that they will work as intended or that they won’t change.

View all plugins

Small Business

Pre-built small business workflows to help you run and grow your business. Supports a majority of the tools you already use. You approve every step that touches money or customers. Install and then ask Claude to help you get onboarded.

Add Small Business in Claude (opens in new tab)

Stripe

Payment processing and financial infrastructure tools

Add Stripe in Claude (opens in new tab)

Retiring January 2027. Send QuickBooks invoices, estimates, payment links; get reports, bills, customers, leads, payroll, benchmarks and loans. Move to Intuit QuickBooks to keep working in Claude.

Add [Retiring] Intuit QuickBooks in Claude (opens in new tab)

Bigdata.com

Financial news, SEC filings, earnings call transcripts, fundamentals, sentiment, market data and stock research for AI, with every answer cited. The sources that move markets.

Add Bigdata.com in Claude (opens in new tab)

Intuit QuickBooks

Do your QuickBooks Online bookkeeping in Claude. New to QuickBooks? Create your company right in Claude and connect your bank to get started. Categorize and match transactions, reconcile accounts, and run reports like P&L, balance sheet, cash flow and A/R and A/P aging. Create and send invoices, estimates and payment links, and record bills, expenses and payments, always with a preview and your confirmation first. Switch between companies in one conversation.

Add Intuit QuickBooks in Claude (opens in new tab)

PitchBook Premium

PitchBook data, embedded in the way you work.

Add PitchBook Premium in Claude (opens in new tab)