Fitch Solutions

Fitch credit intelligence, inside your AI workflow

Add to Claude
(opens in new tab)

Access trusted Fitch Ratings credit research and data, CreditSights intelligence, and BMI country and sector risk analysis — all through a single, governed MCP connection. Query ratings, financials, key rating drivers, research, and deal insights directly inside your AI workflows. Built for regulated environments with enterprise-grade authentication and entitlement controls. Fitch intelligence, where you work.

Tools

  • rdr-ask-research
  • rdr-get-financial
  • rdr-get-krd
  • rdr-get-peers
  • rdr-get-ratings
  • cs-get-article-headlines
  • cs-get-articles-content
  • cs-get-business-profile
  • cs-get-companies
  • cs-get-core-scores
  • cs-get-credit-views
  • cs-get-cs-views
  • cs-get-deals-and-tranches
  • cs-get-event-risk
  • cs-get-key-metrics
  • rdr-get-entities
  • rdr-get-issues
  • rdr-get-research-list

Only use plugins from developers you trust. Anthropic does not control which tools developers make available and cannot verify that they will work as intended or that they won’t change.

View all plugins

PubMed

Search biomedical literature from PubMed

By Anthropic

Add PubMed in Claude (opens in new tab)

Firecrawl

Search and extract web data

By Firecrawl

Add Firecrawl in Claude (opens in new tab)

Stripe

Payment processing and financial infrastructure tools

By Stripe

Add Stripe in Claude (opens in new tab)

Retiring January 2027. Send QuickBooks invoices, estimates, payment links; get reports, bills, customers, leads, payroll, benchmarks and loans. Move to Intuit QuickBooks to keep working in Claude.

By Intuit QuickBooks

Add [Retiring] Intuit QuickBooks in Claude (opens in new tab)

Consensus

Explore scientific research

By Consensus

Add Consensus in Claude (opens in new tab)

Bigdata.com

Financial news, SEC filings, earnings call transcripts, fundamentals, sentiment, market data and stock research for AI, with every answer cited. The sources that move markets.

By RavenPack

Add Bigdata.com in Claude (opens in new tab)