Fiverr

Find and hire freelancers

Add to Claude
(opens in new tab)

Fiverr's MCP helps you find and hire freelancers for any project, directly from the conversation. Search talents by skill or project type, check their ratings, read reviews, and browse their gigs and pricing before you commit. For more complex or ambiguous projects, hand a brief to Mira, Fiverr's AI headhunter, and she'll match you with suitable freelancers or teams. Browsing, evaluating talents, and talking to Mira are available to everyone; submitting a brief through Mira may require signing in to a Fiverr account. All payments and project checkout happen on fiverr.com, not inside this MCP.

Tools

  • find_freelancers
  • get_seller_profile
  • get_seller_reviews_summary
  • list_seller_gigs
  • list_seller_reviews
  • take_brief_to_mira
  • talk_to_mira

Only use plugins from developers you trust. Anthropic does not control which tools developers make available and cannot verify that they will work as intended or that they won’t change.

View all plugins

Wispr Flow

Auto-connect

Your meetings, notes, and tasks from Wispr Flow — now native context for Claude.

By Wispr Flow

Add Wispr Flow in Claude (opens in new tab)

Notion

Auto-connect

Connect your Notion workspace to search, update, and power workflows across tools

By Notion

Add Notion in Claude (opens in new tab)

Atlassian

Auto-connect

Search, read and update Jira, Confluence, Bitbucket, Loom and other Atlassian apps with your existing Atlassian permissions.

By Atlassian

Add Atlassian in Claude (opens in new tab)

HubSpot

Auto-connect

CRM context for every answer, insight, and action

By HubSpot

Add HubSpot in Claude (opens in new tab)

Linear

Auto-connect

Manage issues, projects & team workflows in Linear

By Linear (Linear Orbit, Inc.)

Add Linear in Claude (opens in new tab)

Granola

Auto-connect

The AI notepad for meetings, now in Claude. Ask about your notes, transcripts and meeting context.

By Granola

Add Granola in Claude (opens in new tab)