Flai Google

Free, open-source Google Analytics and Google Ads analysis.

Add to Claude
(opens in new tab)
  • Developer tierVerified plugins come from developers whose identity Anthropic has verified. Learn more. Verified
  • Made by FlaiData
  • Categories Marketing, APIs

What’s included

  • AdsRuns on your computer
  • AnalyticsRuns on your computer

  • google-reportingAnalyze Google Analytics and Google Ads, compare campaign performance, and explain trends using the connected read-only tools.
View all plugins

Schedule posts, analyze, and manage social media with AI

Add Metricool Social Media Management in Claude (opens in new tab)

Windsor.ai

Instagram, Meta Ads, Google Ads, Google Analytics, Google Search Console, Google Business Profile, YouTube, TikTok, LinkedIn & 350+ sources. Report on them and manage ads and posts.

Add Windsor.ai in Claude (opens in new tab)

Small Business

Pre-built small business workflows to help you run and grow your business. Supports a majority of the tools you already use. You approve every step that touches money or customers. Install and then ask Claude to help you get onboarded.

Add Small Business in Claude (opens in new tab)

Windsor.ai for Social Media

Analyze and post organic social content across Instagram, Facebook, TikTok, YouTube, LinkedIn, Threads and Google Business Profile. Reply to comments and reviews, update videos and listings.

Add Windsor.ai for Social Media in Claude (opens in new tab)

Analyze Instagram, Meta Ads (Facebook Ads), Google Ads, Google Analytics 4, YouTube, Search Console, TikTok, Google Business Profile and Facebook Pages in Claude, Cowork and Claude Code through Windsor.ai, along with LinkedIn, Shopify, Google Merchant Center, Amazon, Threads, Microsoft Ads, GoHighLevel, HubSpot, Salesforce, Stripe and the rest of Windsor.ai's 350+ sources, and make changes on many of them. Report on campaigns, keywords, search terms, quality score, impression share, ROAS and

Add Windsor.ai Ads and Marketing Data in Claude (opens in new tab)

Adspirer

Cross-platform ad management for Google Ads, Meta Ads, TikTok Ads, and LinkedIn Ads. 91 tools for keyword research, campaign creation, performance analysis, and budget optimization.

Add Adspirer in Claude (opens in new tab)