Flexpa

All your health records, from your doctor's office to your health insurance, in one place

Add to Claude
(opens in new tab)

Bring your health records into one place and ask questions about your care in plain language. After you authorize access, Flexpa retrieves your record directly from the source and returns it as one normalized FHIR record.

Ask about:

- Coverage: your plans, member IDs, group numbers, and plan type.

- Claims and costs: your medical and pharmacy claims, what you paid, and a spending summary.

- Clinical history: your conditions, medications and prescriptions, allergies, immunizations, procedures, visits, care plans, and care team.

- Results: your lab panels and individual observations, with reference ranges and abnormal flags.

- Documents: your clinical notes and other documents, with full text search across your whole record.

Flexpa never writes to your record, and you can revoke access at any time. Your records come from major payers, provider organizations, and health information networks, and are normalized so the same questions work across sources.

Flexpa is a health data interoperability company. This connector is for reviewing your own records. It is not a clinical decision-making tool and does not provide medical advice.

Tools

  • fhir_read
  • find_in_record
  • get_allergies
  • get_care_team
  • get_claims
  • get_coverage
  • get_document_content
  • get_documents
  • get_financial_summary
  • get_health_summary
  • get_immunizations
  • get_labs
  • get_medications
  • get_patient
  • get_problems
  • get_procedures
  • get_visits
  • get_vitalsigns

Only use plugins from developers you trust. Anthropic does not control which tools developers make available and cannot verify that they will work as intended or that they won’t change.

View all plugins

PubMed

Search biomedical literature from PubMed

By Anthropic

Add PubMed in Claude (opens in new tab)

Strava

Analyze, summarize, and explore your Strava data

By Strava, Inc.

Add Strava in Claude (opens in new tab)

athletedata

Connect Garmin, WHOOP, Oura, Apple Health and 40+ apps so Claude can analyse your training, sleep and HRV and send workouts straight to your watch.

By HealthspanOS AG

Add athletedata in Claude (opens in new tab)

Hevy

Hevy is a mobile app for tracking gym workouts. Analyse your workouts, build programs and save them to Hevy.

By Hevy Studios S.L.

Add Hevy in Claude (opens in new tab)

Levels

Use your Levels glucose, meals and lab data in Claude, and log from the chat.

By Levels

Add Levels in Claude (opens in new tab)

Vital Care Finder

Find and compare US doctors by specialty, medical need, location, and insurance plan.

By Vital Software Inc.

Add Vital Care Finder in Claude (opens in new tab)