Flexport

Make global trade so easy that there will be more of it.

Add to Claude
(opens in new tab)

Flexport helps users search logistics reference data, track and browse shipments, review quote requests and pricing, request rates, and create freight bookings through Anthropic.

Tools

  • browse_shipments
  • list_active_company_users
  • network_search_addresses
  • network_search_company_entities
  • network_search_google_addresses
  • network_search_hs_codes
  • network_search_ports
  • rates_book_without_rate
  • rates_browse_quote_requests
  • rates_evaluate_total_price_from_instant_price_search
  • rates_get_quote_details
  • rates_get_quote_request_details
  • rates_instant_book
  • rates_request_rate
  • rates_search_instant_price
  • track_shipment

Only use plugins from developers you trust. Anthropic does not control which tools developers make available and cannot verify that they will work as intended or that they won’t change.

View all plugins

Notion

Auto-connect

Connect your Notion workspace to search, update, and power workflows across tools

By Notion

Add Notion in Claude (opens in new tab)

ClickUp

Auto-connect

Project management & collaboration for teams & agents

By ClickUp

Add ClickUp in Claude (opens in new tab)

Wispr Flow

Auto-connect

Your meetings, notes, and tasks from Wispr Flow — now native context for Claude.

By Wispr Flow

Add Wispr Flow in Claude (opens in new tab)

Google Cloud BigQuery

BigQuery: Advanced analytical insights for agents

By Google

Add Google Cloud BigQuery in Claude (opens in new tab)

Gmail

Draft replies, summarize threads, & search your inbox

By Google

Add Gmail in Claude (opens in new tab)

Microsoft 365

Access SharePoint, OneDrive, Outlook, and Teams directly in Claude

By Anthropic

Add Microsoft 365 in Claude (opens in new tab)