Flint

Build and manage websites with Flint's AI website builder through natural conversation.

Build and manage websites through natural conversation using Flint's AI website builder. This plugin connects to Flint's platform via MCP, letting you create pages, update content, redesign sections, and publish sites — all without leaving your terminal. Describe what you want in plain language and Flint handles the design and implementation.

The plugin runs background agents that make changes to your Flint-managed sites, monitors their progress, and returns preview links when edits are complete. You can view sites across multiple connected organizations, queue up several changes at once, and deploy to production when you're ready.

How to use: After installing, authenticate via /mcp and select "Authenticate" for Flint. Then make requests conversationally or use the skill directly:

/flint:edit-site Add a pricing page with three tiers to my site
Update the hero section to say 'Welcome to the Future'
Add a contact form with name, email, and message fields
Publish my site

For best results, describe your goals and intent rather than technical specifics — Flint excels when given creative freedom. You can also provide code examples or reference materials, and state specific constraints when you have them like colors or layout preferences.

Other plugins

Frontend Design

Frontend design skill for UI/UX implementation

Superpowers

Core skills library for Claude Code: TDD, debugging, collaboration patterns, and proven techniques

Code Review

Automated code review for pull requests using multiple specialized agents with confidence-based scoring

Context7

Upstash Context7 MCP server for up-to-date documentation lookup. Connects to Context7's hosted remote MCP server (https://mcp.context7.com/mcp) — no local Node.js or npx required — to pull version-specific documentation and code examples directly from source repositories into your LLM context. Authenticate with Context7 when prompted.

Code Simplifier

Agent that simplifies and refines code for clarity, consistency, and maintainability while preserving functionality

Playwright

Browser automation and end-to-end testing MCP server by Microsoft. Enables Claude to interact with web pages, take screenshots, fill forms, click elements, and perform automated browser testing workflows.