Flipsnack

Find, create, update, share, embed, and get analytics for the flipbooks in your Flipsnack account.

Add to Claude
(opens in new tab)

Flipsnack is a platform for creating, publishing, and sharing digital flipbooks such as catalogs, magazines, brochures, and reports. This connector lets you work with the flipbook collections in your Flipsnack account from Claude.

What you can do:

- List and search your collections by status, folder, or keyword, and open the full details of any collection, including its direct link

- Create a new collection by importing a PDF from a public URL

- Update a collection's title, description, visibility, and display settings such as player look and feel, controls, background color, auto-flip, and password

- Control who can read a private collection: view or replace its list of allowed readers

- Share a published collection by email, using your workspace's brand settings

- Move a collection to the Flipsnack trash, from where it can be restored

- Generate the HTML embed code for a collection, with fixed or responsive dimensions and a starting page

- Read analytics for one collection (impressions, views, time spent, downloads, with an optional date range and per-page breakdown), for one reader of a collection, or totals for your whole account

The connector uses Flipsnack's own API. You sign in with your Flipsnack account through OAuth, and every call is limited to the account you signed in with. Updating a collection, replacing its reader permissions, and deleting it are marked as destructive, so Claude asks before running them.

Requires admin access to a Flipsnack workspace on a paid plan.

Tools

  • collection_create
  • collection_delete
  • collection_get_collection
  • collection_get_embed
  • collection_get_list
  • collection_get_permissions
  • collection_get_reader_stats
  • collection_get_stats
  • collection_send_email
  • collection_set_permissions
  • collection_update
  • user_get_stats

Only use plugins from developers you trust. Anthropic does not control which tools developers make available and cannot verify that they will work as intended or that they won’t change.

View all plugins

Canva

Auto-connect

Search, create, autofill, and export Canva designs

Add Canva in Claude (opens in new tab)

Figma

Auto-connect

Generate diagrams and better code from Figma context

Add Figma in Claude (opens in new tab)

Frontend Design

Frontend design skill for UI/UX implementation

Add Frontend Design in Claude (opens in new tab)

vidIQ

Research and create for YouTube, Instagram & TikTok

Add vidIQ in Claude (opens in new tab)

Adobe

Design, combine, and edit with Adobe pro tools

Add Adobe in Claude (opens in new tab)

Design

Accelerate design workflows — critique, design system management, UX writing, accessibility audits, research synthesis, and dev handoff. From exploration to pixel-perfect specs.

Add Design in Claude (opens in new tab)