FlitIQ — FMCSA Carrier Intelligence

Look up U.S. motor carriers, check CSA safety scores, verify insurance, and save carriers to your FlitIQ pipeline — all inside Claude. Requires a FlitIQ Pro or Team subscription.

Add to Claude
(opens in new tab)

FlitIQ is an FMCSA carrier intelligence tool used by brokers, shippers, and 3PLs to vet motor carriers before they book a load. This MCP plugin gives Claude access to the same data the FlitIQ web and iOS apps use: carrier identity, CSA BASIC scores, real insurance carrier names and policy detail (BIPD primary/excess, cargo, trust), recent inspections, recent crashes, and per-docket operating authority. Pro and Team subscribers can also save carriers to their pipeline directly from a Claude conversation. Per-carrier lookups only — no bulk export or list-all-carriers operation.

Tools

  • flitiq_search_carrier
  • flitiq_get_safety
  • flitiq_get_insurance
  • flitiq_get_inspections
  • flitiq_get_crashes
  • flitiq_get_authority
  • flitiq_save_carrier

Only use plugins from developers you trust. Anthropic does not control which tools developers make available and cannot verify that they will work as intended or that they won’t change.

View all plugins

Google Drive

Search, read, and upload files instantly

Add Google Drive in Claude (opens in new tab)

Gmail

Draft replies, summarize threads, & search your inbox

Add Gmail in Claude (opens in new tab)

Google Calendar

Manage your schedule and coordinate meetings effortlessly

Add Google Calendar in Claude (opens in new tab)

Microsoft 365

Access SharePoint, OneDrive, Outlook, and Teams directly in Claude

Add Microsoft 365 in Claude (opens in new tab)

Canva

Auto-connect

Search, create, autofill, and export Canva designs

Add Canva in Claude (opens in new tab)

Slack

Auto-connect

Send messages, create canvases, and fetch Slack data

Add Slack in Claude (opens in new tab)