Floot

Build and host websites and mobile apps using your own Claude subscription.

Add to Claude
(opens in new tab)

Build and launch real apps from Claude. Describe what you want, and Claude writes the code in a Floot project and puts it online as a web app at its own address. It can also ship it as an iOS and Android app to the App Store and Google Play.

Every project comes with a database, user sign-in, file storage, email and push notifications, so you don't need to set up any servers. A live preview updates while Claude works, and you publish when it looks right.

Claude does the building with your existing Claude subscription, so you don't buy any AI credits from Floot. Works in Claude, Claude Code and Cowork.

Tools

  • add_dependency
  • apply_patch
  • cancel_request
  • copy_file
  • create_project
  • delete_file
  • edit_file
  • execute_sql
  • fetch
  • generate_image
  • get_current_context
  • get_guide
  • get_guides
  • get_job_status
  • get_logs
  • get_preview_url
  • get_publish_status
  • list_files
  • list_projects
  • navigate_preview
  • provision_resource
  • publish_app
  • pull_database_schema
  • query_database

Only use plugins from developers you trust. Anthropic does not control which tools developers make available and cannot verify that they will work as intended or that they won’t change.

View all plugins

Supabase

Auto-connect

Manage databases, authentication, and storage

By Supabase

Add Supabase in Claude (opens in new tab)

Cloudflare

Build websites and applications, and manage your Cloudflare account

By Cloudflare

Add Cloudflare in Claude (opens in new tab)

Lovable

Auto-connect

Build, iterate, inspect, and deploy Lovable apps

By Lovable

Add Lovable in Claude (opens in new tab)

Vercel

Auto-connect

Analyze, debug, and manage projects and deployments

By Vercel

Add Vercel in Claude (opens in new tab)

Netlify

Create, deploy, manage, and secure websites on Netlify.

By Netlify

Add Netlify in Claude (opens in new tab)

Notion

Auto-connect

Connect your Notion workspace to search, update, and power workflows across tools

By Notion

Add Notion in Claude (opens in new tab)