Flourish Financial

Securely access and analyze Flourish client data from Claude

Add to Claude
(opens in new tab)

The Flourish MCP Server empowers financial advisors to securely explore client data and unlock insights directly within Claude. Access client details, manage invitations, and review account information. By connecting Flourish with Claude, you can accelerate routine analysis, streamline client meeting prep, and support recurring tasks. Permission-based access ensures that client information is protected while giving firms the power of AI-driven discovery.

Tools

  • flourish_get_me
  • flourish_get_pending_invitations
  • flourish_get_rates
  • flourish_get_user
  • flourish_invite_user
  • flourish_list_users
  • flourish_search_users_by_email
  • flourish_search_users_by_id
  • flourish_search_users_by_name

Only use plugins from developers you trust. Anthropic does not control which tools developers make available and cannot verify that they will work as intended or that they won’t change.

View all plugins

Retiring January 2027. Send QuickBooks invoices, estimates, payment links; get reports, bills, customers, leads, payroll, benchmarks and loans. Move to Intuit QuickBooks to keep working in Claude.

By Intuit QuickBooks

Add [Retiring] Intuit QuickBooks in Claude (opens in new tab)

Shopify

Build, manage, and analyze your Shopify store

By Shopify

Add Shopify in Claude (opens in new tab)

HubSpot

Auto-connect

CRM context for every answer, insight, and action

By HubSpot

Add HubSpot in Claude (opens in new tab)

monday.com

Auto-connect

monday.com project management & CRM for projects, tasks, portfolios, boards, workflows, milestones, dependencies, forms, dashboards, cross-project portfolio status, and critical paths.

By monday.com

Add monday.com in Claude (opens in new tab)

Stripe

Payment processing and financial infrastructure tools

By Stripe

Add Stripe in Claude (opens in new tab)

Apollo.io

Auto-connect

Find leads by hiring and funding signals, enrich contacts, and manage outreach sequences

By Apollo.io

Add Apollo.io in Claude (opens in new tab)