Flourish

Turn data into interactive charts you can edit

Add to Claude
(opens in new tab)

Flourish Connector turns Claude into a chart-making assistant for real Flourish projects. Give it data and describe the insight you want to highlight or the story you want to tell. It chooses a suitable template, prepares the data, creates the visualization in your Flourish account, and gives you an edit link. You stay in control of the final polish and publishing in Flourish. No screenshots or throwaway code. Just interactive, editable charts with the access, collaboration, branding, and publishing features your plan includes.

Tools

  • flourish_list_templates
  • flourish_list_visualisations
  • flourish_get_template_details
  • flourish_get_visualisation_data
  • flourish_get_visualisation_settings
  • flourish_create_visualisation
  • flourish_duplicate_visualisation
  • flourish_update_visualisation_data_bindings
  • flourish_update_visualisation_data
  • flourish_update_visualisation_settings

Only use plugins from developers you trust. Anthropic does not control which tools developers make available and cannot verify that they will work as intended or that they won’t change.

View all plugins

Canva

Auto-connect

Search, create, autofill, and export Canva designs

By Canva

Add Canva in Claude (opens in new tab)

Figma

Auto-connect

Generate diagrams and better code from Figma context

By Figma

Add Figma in Claude (opens in new tab)

vidIQ

Research and create for YouTube, Instagram & TikTok

By vidIQ

Add vidIQ in Claude (opens in new tab)

Adobe

Design, combine, and edit with Adobe pro tools

By Adobe Inc.

Add Adobe in Claude (opens in new tab)

Miro

Access and create new content on Miro boards

By Miro

Add Miro in Claude (opens in new tab)

HyperFrames by HeyGen

Edit videos, build motion effects, hooks and captions with Claude.

By HeyGen Technologies

Add HyperFrames by HeyGen in Claude (opens in new tab)