Flume

Find and price ceramic and porcelain floor and wall tile and vinyl flooring for projects in the US: products that look like a photo, the tiles in a room photo, alternatives to a pasted product link or a product name, shortlists, product specs, where each product can go and instant quotes to ZIP codes in the contiguous US. Price whole spec lists, finish schedules and bid packages, save products and instant quotes to Flume projects, and send pricing requests and messages to Flume's sales team.

Add to Claude
(opens in new tab)

What’s included

  • FlumeConnects to mcp.tryflume.ai

  • flume-searchUse when someone wants to buy, source or price ceramic or porcelain floor and wall tile or vinyl flooring (LVT, LVP, SPC, WPC) for any project in the US, including tile or vinyl like a photo ("like th…
View all plugins

Small Business

Pre-built small business workflows to help you run and grow your business. Supports a majority of the tools you already use. You approve every step that touches money or customers. Install and then ask Claude to help you get onboarded.

Add Small Business in Claude (opens in new tab)

Adobe

Design, combine, and edit with Adobe pro tools

Add Adobe in Claude (opens in new tab)

Miro

Access and create new content on Miro boards

Add Miro in Claude (opens in new tab)

Google Drive

Search, read, and upload files instantly

Add Google Drive in Claude (opens in new tab)

Microsoft 365

Access SharePoint, OneDrive, Outlook, and Teams directly in Claude

Add Microsoft 365 in Claude (opens in new tab)

Canva

Auto-connect

Search, create, autofill, and export Canva designs

Add Canva in Claude (opens in new tab)