FlyBest Hotels — AI Travel Booking

Search and book hotels for your trip. Compare live public and travel advisor rates at luxury hotels, with totals, cancellation terms and Advisor Exclusive Benefits such as breakfast for two or a hotel credit. Free to use.

Other plugins

Frontend Design

Frontend design skill for UI/UX implementation

Superpowers

Core skills library for Claude Code: TDD, debugging, collaboration patterns, and proven techniques

Code Review

Automated code review for pull requests using multiple specialized agents with confidence-based scoring

Context7

Upstash Context7 MCP server for up-to-date documentation lookup. Connects to Context7's hosted remote MCP server (https://mcp.context7.com/mcp) — no local Node.js or npx required — to pull version-specific documentation and code examples directly from source repositories into your LLM context. Authenticate with Context7 when prompted.

Code Simplifier

Agent that simplifies and refines code for clarity, consistency, and maintainability while preserving functionality

Playwright

Browser automation and end-to-end testing MCP server by Microsoft. Enables Claude to interact with web pages, take screenshots, fill forms, click elements, and perform automated browser testing workflows.