FMP

Comprehensive financial market data

Add to Claude
(opens in new tab)

Real-time and historical financial data through a suite of tools covering stocks, ETFs, crypto, forex, commodities, SEC filings, economic indicators, and more. Users can look up company fundamentals, pull financial statements, screen stocks, read earnings transcripts, track insider and congressional trades, and more. Elevate your financial analysis and investment research with trusted, institutional-quality data.

Tools

  • ESG
  • Fundraisers
  • analyst
  • calendar
  • chart
  • commitmentOfTraders
  • commodity
  • company
  • crypto
  • directory
  • discountedCashFlow
  • earningsTranscript
  • economics
  • etfAndMutualFunds
  • forex
  • form13F
  • indexes
  • insiderTrades
  • marketHours
  • marketPerformance
  • news
  • quote
  • search
  • secFilings

Only use plugins from developers you trust. Anthropic does not control which tools developers make available and cannot verify that they will work as intended or that they won’t change.

View all plugins

Stripe

Payment processing and financial infrastructure tools

By Stripe

Add Stripe in Claude (opens in new tab)

Retiring January 2027. Send QuickBooks invoices, estimates, payment links; get reports, bills, customers, leads, payroll, benchmarks and loans. Move to Intuit QuickBooks to keep working in Claude.

By Intuit QuickBooks

Add [Retiring] Intuit QuickBooks in Claude (opens in new tab)

Xero

Access your Xero financials from any conversation

By Xero Limited

Add Xero in Claude (opens in new tab)

Hostinger Connector

Manage your Hostinger services via Claude — deploy websites, launch eCommerce stores, configure domains and DNS, control VPS servers, run email marketing campaigns, and manage your subscriptions.

By Hostinger

Add Hostinger Connector in Claude (opens in new tab)

Interactive Brokers (IBKR)

Trade, invest, analyze, and manage global markets

By Interactive Brokers

Add Interactive Brokers (IBKR) in Claude (opens in new tab)

NetSuite

Connect Claude to NetSuite data for analysis & insights

By Oracle NetSuite

Add NetSuite in Claude (opens in new tab)