Folder

Find, read, save and edit files in your Folder folders.

Add to Claude
(opens in new tab)

What’s included

  • FolderConnects to mcp.folder.dev

  • folder-artifactsPublish a page you wrote to Folder as an artifact, share it, read the notes people leave on it, and change it with a new version. Use when the person asks to publish, keep or share a page you made, or…
  • folder-filesFind, read, save and edit files in Folder, bring in a file from a link or the computer, see a file's history and put a version back. Use when the person asks about one of their files, or asks to save,…
  • folder-onboardingStart with Folder: the folders this connection reaches, reading or changing, connecting again, guest folders, the apps, and undo. Use when the person first uses Folder here, asks what Folder can reach…
  • folder-sellingSell or give away files and folders from Folder: connect Stripe, what can be sold, prices, free downloads and emails, previews, changes, and how a product did. Use when the person asks to sell or give…
  • folder-sharingShare a file or a folder from Folder with a link: anyone with the link, a password, anyone, an end date; stop a link; and where company sharing and invites are set. Use when the person asks for a link…
  • folder-websitesPut a folder from Folder online as a website, at a free name on folder.dev or at a domain the person owns, and take it down. Use when the person asks to put a site, a portfolio or a folder of pages on…
View all plugins

Google Drive

Search, read, and upload files instantly

Add Google Drive in Claude (opens in new tab)

Microsoft 365

Access SharePoint, OneDrive, Outlook, and Teams directly in Claude

Add Microsoft 365 in Claude (opens in new tab)

Slack

Auto-connect

Send messages, create canvases, and fetch Slack data

Add Slack in Claude (opens in new tab)

Notion

Auto-connect

Connect your Notion workspace to search, update, and power workflows across tools

Add Notion in Claude (opens in new tab)

Atlassian

Auto-connect

Search, read and update Jira, Confluence, Bitbucket, Loom and other Atlassian apps with your existing Atlassian permissions.

Add Atlassian in Claude (opens in new tab)

Shopify

Build, manage, and analyze your Shopify store

Add Shopify in Claude (opens in new tab)