Followrabbit

GCP cost optimization: review changes for impact and auto-apply savings using followrabbit CLI.

  • Install in
  • Installs 1,313

Cloud cost optimization for GCP infrastructure. Review changes for cost impact and auto-apply savings recommendations using the followrabbit CLI.

View all plugins

Google Drive

Search, read, and upload files instantly

Add Google Drive in Claude (opens in new tab)

Gmail

Draft replies, summarize threads, & search your inbox

Add Gmail in Claude (opens in new tab)

Google Calendar

Manage your schedule and coordinate meetings effortlessly

Add Google Calendar in Claude (opens in new tab)

Microsoft 365

Access SharePoint, OneDrive, Outlook, and Teams directly in Claude

Add Microsoft 365 in Claude (opens in new tab)

Canva

Auto-connect

Search, create, autofill, and export Canva designs

Add Canva in Claude (opens in new tab)

Slack

Auto-connect

Send messages, create canvases, and fetch Slack data

Add Slack in Claude (opens in new tab)