Form Creator

Create Jotform forms and graded quizzes from a description or a file. Find an existing form, preview it, edit fields or notifications, and get a share link or embed code. Review responses, compare answers, and export selected submissions to CSV or Excel. Connect your Jotform account to work with forms you can access.

Add to Claude
(opens in new tab)

What’s included

  • analyze-submissionsAnswer questions about what people answered on a form, such as counts, averages, ratings, trends, common themes or a summary, including this week's responses. Use when the user asks how many, how ofte…
  • create-formCreate a new form, survey, registration, RSVP, feedback or order form, or a quiz, from a description, an uploaded file or a web page, or copy or import an existing form. Use when the user wants a new…
  • display-formShow an existing form so the user can see or try it. Use when the user asks to see, show, open, preview or view a specific form. Not for finding or listing forms (list-forms) or for sharing its link (…
  • edit-formChange an existing form, such as adding, removing or rewording questions and fields, or changing its conditions, design, settings or notifications, also from an uploaded file. Use when the user wants…
  • list-formsFind or list the user's forms by name, topic or date, or answer which forms they have. Use when the user asks what forms they have or looks for a form. Not for showing one form (display-form) or its r…
  • list-submissionsShow the responses a form received, such as the latest entries or the ones from a date range. Use when the user wants to see or read individual submissions. For counts, averages, trends or a summary o…
View all plugins

Atlassian

Auto-connect

Search, read and update Jira, Confluence, Bitbucket, Loom and other Atlassian apps with your existing Atlassian permissions.

Add Atlassian in Claude (opens in new tab)

Linear

Auto-connect

Manage issues, projects & team workflows in Linear

Add Linear in Claude (opens in new tab)

ClickUp

Auto-connect

Project management & collaboration for teams & agents

Add ClickUp in Claude (opens in new tab)

monday.com

Auto-connect

monday.com project management & CRM for projects, tasks, portfolios, boards, workflows, milestones, dependencies, forms, dashboards, cross-project portfolio status, and critical paths.

Add monday.com in Claude (opens in new tab)

Small Business

Pre-built small business workflows to help you run and grow your business. Supports a majority of the tools you already use. You approve every step that touches money or customers. Install and then ask Claude to help you get onboarded.

Add Small Business in Claude (opens in new tab)

Google Drive

Search, read, and upload files instantly

Add Google Drive in Claude (opens in new tab)