Form Design & Copy - Automations.app

Design website forms and write conversion-focused form copy with 12 skills. Use your website URL and optional brand kit to draft lead capture, email signup, contact, quote request, demo, booking, and event registration forms. Write field labels, CTAs, consent copy, validation errors, and thank-you messages. Create responsive HTML form previews, design multi-step flows, improve mobile accessibility, and plan A/B tests for more qualified leads. Includes optional Poptin embedded-form guidance.

Other plugins

Frontend Design

Frontend design skill for UI/UX implementation

Superpowers

Core skills library for Claude Code: TDD, debugging, collaboration patterns, and proven techniques

Code Review

Automated code review for pull requests using multiple specialized agents with confidence-based scoring

Context7

Upstash Context7 MCP server for up-to-date documentation lookup. Connects to Context7's hosted remote MCP server (https://mcp.context7.com/mcp) — no local Node.js or npx required — to pull version-specific documentation and code examples directly from source repositories into your LLM context. Authenticate with Context7 when prompted.

Code Simplifier

Agent that simplifies and refines code for clarity, consistency, and maintainability while preserving functionality

Playwright

Browser automation and end-to-end testing MCP server by Microsoft. Enables Claude to interact with web pages, take screenshots, fill forms, click elements, and perform automated browser testing workflows.