Form.io

Form.io MCP server + skill library. Bundles the Form.io MCP server and a skill library covering every endpoint in the Form.io API, plus form JSON schema guidance for generating and editing Form.io forms and resources.

Add to Claude
(opens in new tab)

What’s included

  • Formio MCPRuns on your computer

  • formio-actionsDeep reference for configuring Form.io actions — the server-side behavior layer that powers email notifications, authentication, webhooks, role assignment, and form-to-form saves. Use this skill whene…
  • formio-angularAngular framework implementor for the Form.io skill library — a router over two branches: build or extend an Angular application around a Form.io project with `@formio/angular` (a five-phase gated flo…
  • formio-angular-formEmbed a Form.io form in an Angular application with `@formio/angular`'s `<formio>` component — mounting, the event surface, the live `Webform` instance, change detection under zone.js and zoneless, pr…
  • formio-angular-resourcesAngular-explicit extension sub-skill for the Form.io skill library — adds, regenerates, or repairs one resource NgModule in an Angular workspace whose `AppModule` already has `FormioAppConfig` wired.
  • formio-apiComprehensive Form.io API reference — every endpoint in the Form.io API Postman collection across platform admin, project admin, runtime/end-user, and PDF scopes. Use when the user asks to call, scrip…
  • formio-applicationDefault "build me an app" orchestrator — builds a new application backed by a Form.io project from a plain-language idea, or extends an existing app with a new feature; the user never needs framework…
View all plugins

Small Business

Pre-built small business workflows to help you run and grow your business. Supports a majority of the tools you already use. You approve every step that touches money or customers. Install and then ask Claude to help you get onboarded.

Add Small Business in Claude (opens in new tab)

Google Drive

Search, read, and upload files instantly

Add Google Drive in Claude (opens in new tab)

Microsoft 365

Access SharePoint, OneDrive, Outlook, and Teams directly in Claude

Add Microsoft 365 in Claude (opens in new tab)

Slack

Auto-connect

Send messages, create canvases, and fetch Slack data

Add Slack in Claude (opens in new tab)

Notion

Auto-connect

Connect your Notion workspace to search, update, and power workflows across tools

Add Notion in Claude (opens in new tab)

Atlassian

Auto-connect

Search, read and update Jira, Confluence, Bitbucket, Loom and other Atlassian apps with your existing Atlassian permissions.

Add Atlassian in Claude (opens in new tab)