Fourthwall

Make custom merch & streetwear

Add to Claude
(opens in new tab)

Make custom apparel, merch, and streetwear with Fourthwall, right inside Claude. Turn a logo or image into real products: t-shirts, hoodies, hats, mugs, stickers, plushies, or whatever swag / apparel you can dream up. Type your ideas and get live previews for different colors and design placements. Once you're happy, you can place an order. No minimums required.

You can also sell your products online or run a campaign with Fourthwall: manage promotions, track orders, and see what's selling without leaving the chat. Fourthwall handles the hard parts: manufacturing, fulfillment, shipping, customer support, and sales tax. No upfront costs, no inventory, no monthly fees.

Tools

  • analyze-image
  • brand_analyze
  • brand_analyze_start
  • brand_analyze_status
  • brand_extract_assets
  • brand_extract_assets_start
  • brand_extract_assets_status
  • checkout_session
  • checkout_session_add_product
  • checkout_session_blanks
  • checkout_session_checkout
  • checkout_session_colors_save
  • checkout_session_detail_previews
  • checkout_session_editor_init
  • checkout_session_editor_save
  • checkout_session_payment_status
  • checkout_session_retry
  • checkout_session_status
  • confirm-image-upload
  • ecommerce_activate-promotion
  • ecommerce_add-design-region
  • ecommerce_add-draft-colors
  • ecommerce_add-draft-sizes
  • ecommerce_apply-draft-to-product

Only use plugins from developers you trust. Anthropic does not control which tools developers make available and cannot verify that they will work as intended or that they won’t change.

View all plugins

Canva

Auto-connect

Search, create, autofill, and export Canva designs

By Canva

Add Canva in Claude (opens in new tab)

Figma

Auto-connect

Generate diagrams and better code from Figma context

By Figma

Add Figma in Claude (opens in new tab)

vidIQ

Research and create for YouTube, Instagram & TikTok

By vidIQ

Add vidIQ in Claude (opens in new tab)

HubSpot

Auto-connect

CRM context for every answer, insight, and action

By HubSpot

Add HubSpot in Claude (opens in new tab)

Adobe

Design, combine, and edit with Adobe pro tools

By Adobe Inc.

Add Adobe in Claude (opens in new tab)

Wispr Flow

Auto-connect

Your meetings, notes, and tasks from Wispr Flow — now native context for Claude.

By Wispr Flow

Add Wispr Flow in Claude (opens in new tab)