Fragua Data Spain

Spanish real estate insights from Fragua by Atlas Real Estate Analytics.

Add to Claude
(opens in new tab)

What’s included

  • Fragua Data SpainConnects to apiv2.atlas-reanalytics.com

  • fragua-data-spain-governanceGuides Spanish real-estate analyses using Fragua Data Spain, including valuations, comparables, cadastre, market metrics, demographics, demand, land developments, senior living, flex living, PBSA, and…
  • get-startedHow to ask Fragua Data Spain for Spanish real estate market data, listings and demographics.
View all plugins

Vercel

Auto-connect

Analyze, debug, and manage projects and deployments

Add Vercel in Claude (opens in new tab)

HubSpot

Auto-connect

CRM context for every answer, insight, and action

Add HubSpot in Claude (opens in new tab)

Context7

Up-to-date docs for LLMs and AI code editors

Add Context7 in Claude (opens in new tab)

Stripe

Payment processing and financial infrastructure tools

Add Stripe in Claude (opens in new tab)

Fragua Data USA

New

U.S. real estate market data from Fragua by Atlas Real Estate Analytics.

Add Fragua Data USA in Claude (opens in new tab)

Equity Research

Equity research tools: earnings analysis, initiating coverage reports, and research workflows

Add Equity Research in Claude (opens in new tab)