Fragua Data USA

U.S. real estate market data from Fragua by Atlas Real Estate Analytics.

Add to Claude
(opens in new tab)

What’s included

  • Fragua Data UsaConnects to apiv2.atlas-reanalytics.com

  • fragua-data-usaAnswer questions about U.S. real estate markets and demographics with the Fragua Data USA connector. Use when the user asks about home prices, price per square foot, supply, listings or comparables, a…
View all plugins

Vercel

Auto-connect

Analyze, debug, and manage projects and deployments

Add Vercel in Claude (opens in new tab)

HubSpot

Auto-connect

CRM context for every answer, insight, and action

Add HubSpot in Claude (opens in new tab)

Context7

Up-to-date docs for LLMs and AI code editors

Add Context7 in Claude (opens in new tab)

Stripe

Payment processing and financial infrastructure tools

Add Stripe in Claude (opens in new tab)

Fragua Data Spain

New

Spanish real estate insights from Fragua by Atlas Real Estate Analytics.

Add Fragua Data Spain in Claude (opens in new tab)

Equity Research

Equity research tools: earnings analysis, initiating coverage reports, and research workflows

Add Equity Research in Claude (opens in new tab)