Framer

Design, update, and publish websites with Framer

Add to Claude
(opens in new tab)

Design, update, and publish Framer websites from your chat. Connect your Framer account, share a project link, and describe what you want to build or change. Create pages using your existing styles and components, adjust layouts, update copy, and manage CMS collections.

Keep iterating with your agent, or open Framer to review and refine the result in the visual editor. When you’re ready, publish your changes yourself or ask your agent to publish them for you.

Tools

  • exec
  • open_project
  • read_docs
  • view_image
  • list_workspaces
  • list_projects
  • create_upload_url
  • create_project
  • submit_feedback

Only use plugins from developers you trust. Anthropic does not control which tools developers make available and cannot verify that they will work as intended or that they won’t change.

View all plugins

Canva

Auto-connect

Search, create, autofill, and export Canva designs

Add Canva in Claude (opens in new tab)

Figma

Auto-connect

Generate diagrams and better code from Figma context

Add Figma in Claude (opens in new tab)

Frontend Design

Frontend design skill for UI/UX implementation

Add Frontend Design in Claude (opens in new tab)

Adobe

Design, combine, and edit with Adobe pro tools

Add Adobe in Claude (opens in new tab)

Design

Accelerate design workflows — critique, design system management, UX writing, accessibility audits, research synthesis, and dev handoff. From exploration to pixel-perfect specs.

Add Design in Claude (opens in new tab)

Atlassian

Auto-connect

Search, read and update Jira, Confluence, Bitbucket, Loom and other Atlassian apps with your existing Atlassian permissions.

Add Atlassian in Claude (opens in new tab)