Franklin Templeton Funds and Insights

Explore public Franklin Templeton fund information, document links and published investment insights.

Add to Claude
(opens in new tab)

Access public Franklin Templeton fund information, fund document links and published investment insights through two read-only tools. Ask about a fund or product, find available documents, or search recent investment research. If a fund name is ambiguous, the connector returns candidates so you can select the intended fund and share class before continuing. Responses provide available source links, dates and disclosures. Insights coverage is currently focused on the last three months. The connector does not access client accounts, holdings or transactions and does not execute trades. Content is informational and is not personalized investment advice.

Tools

  • get_ft_query_funds
  • get_ft_search_insights

Only use plugins from developers you trust. Anthropic does not control which tools developers make available and cannot verify that they will work as intended or that they won’t change.

View all plugins

Intuit Accountant Suite

Beta

Categorize, reconcile, close and report on QuickBooks client books, built for accounting and bookkeeping firms.

Add Intuit Accountant Suite in Claude (opens in new tab)

Intuit QuickBooks

Categorize bank transactions, reconcile accounts, send invoices, and run reports with QuickBooks in Claude.

Add Intuit QuickBooks in Claude (opens in new tab)

Pennylane

Ask Claude about your Pennylane data: invoices, bank transactions, ledger, financial statements and VAT, read-only.

Add Pennylane in Claude (opens in new tab)

Gemini

Connect AI assistants to live crypto markets, prediction markets, your trading accounts, all through our secure read-only plugin

Add Gemini in Claude (opens in new tab)

AnythingMCP

Connect Claude to SAP, weclapp, DATEV, Odoo, Etsy, Shopware, Billbee, Sendcloud, Deutsche Bahn, Telegram, Bundesbank & 180+ business APIs — or turn any REST, SOAP, GraphQL or SQL API into MCP tools.

Add AnythingMCP in Claude (opens in new tab)

etoro

etoro. Where Our Collective Intelligence Meets Your Claude

Add etoro in Claude (opens in new tab)