freee

Official freee plugin to work with freee Accounting, HR, Invoice and other freee products through the freee Remote MCP server, with API references and task recipes. freee API を MCP 経由で操作するためのスキル。詳細なAPIリファレンスと freee-mcp を使用した API 呼び出しガイドを提供。

Add to Claude
(opens in new tab)

What’s included

  • freee-api-skillfreee-mcp / freee-sign-mcp と連携するスキル。会計・人事労務・請求書・工数管理・販売・IT管理・固定資産・債権管理・アカウント・業務委託管理・サーベイ・開業・人事評価・従業員マスタ・申告・サイン(電子契約)の詳細APIリファレンスと使い方ガイドを提供。freee の経費精算・取引登録・勤怠打刻・給与明細・見積書・試算表・仕訳・従業員管理・工数登録・売上管理・SaaSアカウ…
View all plugins

Small Business

Pre-built small business workflows to help you run and grow your business. Supports a majority of the tools you already use. You approve every step that touches money or customers. Install and then ask Claude to help you get onboarded.

Add Small Business in Claude (opens in new tab)

monday.com

Auto-connect

monday.com project management & CRM for projects, tasks, portfolios, boards, workflows, milestones, dependencies, forms, dashboards, cross-project portfolio status, and critical paths.

Add monday.com in Claude (opens in new tab)

Atlassian

Auto-connect

Search, read and update Jira, Confluence, Bitbucket, Loom and other Atlassian apps with your existing Atlassian permissions.

Add Atlassian in Claude (opens in new tab)

HubSpot

Auto-connect

CRM context for every answer, insight, and action

Add HubSpot in Claude (opens in new tab)

Linear

Auto-connect

Manage issues, projects & team workflows in Linear

Add Linear in Claude (opens in new tab)

ClickUp

Auto-connect

Project management & collaboration for teams & agents

Add ClickUp in Claude (opens in new tab)