freee
freeeの各種プロダクトへのデータ下書作成、自動登録、登録済みデータの分析 / Draft, register, and analyze data across freee products
Add to Claude (opens in new tab)freee会計、人事労務、請求書、工数管理、販売、IT管理、サインなど、freeeの様々なプロダクトをclaudeに接続して、データの登録や分析を行いましょう。claudeに話しかけるだけで、やりたかったfreeeの操作が完了し、あなたの見たい形でデータを見たり、アドバイスを得ることができます。
Access freee's full product suite—Accounting, HR, Invoicing, Sales, and Project Management—through natural conversation. Draft journal entries, automate data registration, and get instant analysis of your business data. Generate financial reports in freee Accounting, calculate complex payroll allowances in freee HR, import spreadsheet-based estimates into freee Invoicing, compute client margins in freee Sales, or log work hours in freee Project Management—all by simply describing what you need. Turn everyday back-office tasks into effortless conversations.
Tools
- freee_api_delete
- freee_api_get
- freee_api_list_paths
- freee_api_patch
- freee_api_post
- freee_api_put
- freee_auth_status
- freee_clear_auth
- freee_current_user
- freee_get_current_company
- freee_list_companies
- freee_server_info
- freee_set_current_company
Only use plugins from developers you trust. Anthropic does not control which tools developers make available and cannot verify that they will work as intended or that they won’t change.

