Freshservice

Manage tickets, assets, changes, and IT requests

Add to Claude
(opens in new tab)

Manage IT service requests, incidents, and assets directly from Claude. Browse, create, and update tickets, incidents, and service requests in Freshservice without leaving your conversation. Fetch asset details, check ticket statuses, assign agents, and automate routine IT workflows using natural language. Make Freshservice a native part of your AI workflow—an intelligent IT service management agent that helps your team resolve issues faster and keep operations running smoothly.

Tools

  • fetchSolutionCategories
  • fetchSolutionCategory
  • updateSolutionArticle
  • createOnboardingRequest
  • fetchOnboardingRequests
  • fetchOnboardingRequestForm
  • createOffboardingRequest
  • fetchOffboardingRequestTickets
  • placeRequestServiceCatalogItem
  • fetchServiceCatalogItemSearch
  • fetchServiceCatalogCategories
  • fetchOffboardingRequests
  • fetchSolutionArticles
  • createSolutionArticle
  • fetchSolutionArticleSearch
  • fetchServiceCatalogItem
  • fetchServiceCatalogItems
  • createTicket
  • fetchTicket
  • updateTicket
  • fetchTickets
  • fetchAgent
  • fetchAgents
  • fetchAssets

Only use plugins from developers you trust. Anthropic does not control which tools developers make available and cannot verify that they will work as intended or that they won’t change.

View all plugins

Atlassian

Auto-connect

Search, read and update Jira, Confluence, Bitbucket, Loom and other Atlassian apps with your existing Atlassian permissions.

Add Atlassian in Claude (opens in new tab)

HubSpot

Auto-connect

CRM context for every answer, insight, and action

Add HubSpot in Claude (opens in new tab)

Linear

Auto-connect

Manage issues, projects & team workflows in Linear

Add Linear in Claude (opens in new tab)

Asana

Auto-connect

Connect to Asana to coordinate tasks, projects, and goals

Add Asana in Claude (opens in new tab)

ClickUp

Auto-connect

Project management & collaboration for teams & agents

Add ClickUp in Claude (opens in new tab)

monday.com

Auto-connect

monday.com project management & CRM for projects, tasks, portfolios, boards, workflows, milestones, dependencies, forms, dashboards, cross-project portfolio status, and critical paths.

Add monday.com in Claude (opens in new tab)