Frontend Design

Frontend design skill for UI/UX implementation

  • Install in
  • Plugin sourceView source
  • Installs1,134,112

Generate distinctive, production-grade frontend interfaces that stand out from generic AI-generated designs. This plugin enables Claude to create polished code with bold aesthetic choices, distinctive typography and color palettes, high-impact animations, and context-aware visual details.

The plugin establishes a design framework before coding—identifying purpose, audience, and a specific aesthetic direction (brutalist, maximalist, retro-futuristic, luxury, playful, etc.). It intentionally avoids common patterns like generic system fonts, predictable purple gradients, and cookie-cutter components.

Key design areas include thoughtful typography with unexpected font pairings, orchestrated motion and scroll-triggered interactions, spatial composition with asymmetry and grid-breaking elements, and visual depth through gradients, textures, and layered effects.

How to use: Simply ask Claude to build frontend interfaces and this skill activates automatically. Try prompts like "Create a dashboard for a music streaming app", "Build a landing page for an AI security startup", or "Design a settings panel with dark mode support".

Other plugins

Superpowers

Core skills library for Claude Code: TDD, debugging, collaboration patterns, and proven techniques

Code Review

Automated code review for pull requests using multiple specialized agents with confidence-based scoring

Context7

Upstash Context7 MCP server for up-to-date documentation lookup. Connects to Context7's hosted remote MCP server (https://mcp.context7.com/mcp) — no local Node.js or npx required — to pull version-specific documentation and code examples directly from source repositories into your LLM context. Authenticate with Context7 when prompted.

Code Simplifier

Agent that simplifies and refines code for clarity, consistency, and maintainability while preserving functionality

Playwright

Browser automation and end-to-end testing MCP server by Microsoft. Enables Claude to interact with web pages, take screenshots, fill forms, click elements, and perform automated browser testing workflows.

GitHub

Official GitHub MCP server for repository management. Create issues, manage pull requests, review code, search repositories, and interact with GitHub's full API directly from Claude Code.