Frontify

Access your brand guidelines, assets and creative templates

Add to Claude
(opens in new tab)

Your brand knowledge, stored in Frontify, travels wherever you're working in Claude. Ask in plain language to search brand guidelines, assets, and templates. Generate on-brand creative from approved templates. Upload files, sort them into folders or collections, and apply metadata. Route assets straight through review workflows. A faster, more governed way to create and manage your brand content.

Tools

  • frontify_add_asset_revision
  • frontify_add_asset_revision_from_url
  • frontify_add_asset_tags
  • frontify_add_asset_targets
  • frontify_add_collection_assets
  • frontify_add_custom_metadata
  • frontify_add_workflow_checklist_item
  • frontify_cancel_creative_exports
  • frontify_create_asset
  • frontify_create_asset_comment
  • frontify_create_asset_from_url
  • frontify_create_collection
  • frontify_create_custom_metadata_property
  • frontify_create_folder
  • frontify_create_project
  • frontify_create_workflow_task
  • frontify_delete_workflow_task
  • frontify_display_assets
  • frontify_display_templates
  • frontify_export_creative
  • frontify_generate_url
  • frontify_get_asset_comments
  • frontify_get_assets_data
  • frontify_get_brand

Only use plugins from developers you trust. Anthropic does not control which tools developers make available and cannot verify that they will work as intended or that they won’t change.

View all plugins

Canva

Auto-connect

Search, create, autofill, and export Canva designs

By Canva

Add Canva in Claude (opens in new tab)

Figma

Auto-connect

Generate diagrams and better code from Figma context

By Figma

Add Figma in Claude (opens in new tab)

vidIQ

Research and create for YouTube, Instagram & TikTok

By vidIQ

Add vidIQ in Claude (opens in new tab)

Schedule posts, analyze, and manage social media with AI

By Metricool

Add Metricool Social Media Management in Claude (opens in new tab)

Adobe

Design, combine, and edit with Adobe pro tools

By Adobe Inc.

Add Adobe in Claude (opens in new tab)

Windsor.ai

Instagram, Meta Ads, Google Ads, Google Analytics, Google Search Console, Google Business Profile, YouTube, TikTok, LinkedIn & 350+ sources. Report on them and manage ads and posts.

By Windsor.ai

Add Windsor.ai in Claude (opens in new tab)