Fulfil

Ask questions and get work done in Fulfil, the ERP for growing e-commerce brands: orders, inventory, fulfillment, EDI and accounting.

Add to Claude
(opens in new tab)

Fulfil is the ERP for growing e-commerce brands. Orders from Shopify, marketplaces, wholesale and retail, inventory across warehouses, fulfillment, EDI, purchasing and accounting run in one system, so the operational record and the financial record are the same record.

This connector lets Claude work from those records. Some of what you can ask:

• Inventory: "How many units of SKU-1042 are on hand in each warehouse, and how many are already allocated?"

• Orders: "Why hasn't order SO-8891 shipped?"

• Purchasing: "Which purchase orders are past their expected delivery date?"

• Reports: "Run the inventory valuation report as of month end and summarize the biggest movers." Claude can run any built-in Fulfil report and page through long results.

• Analysis: read-only SQL against the data warehouse for questions the standard reports don't answer, like gross margin by channel over the last four quarters.

• Integrations: model schemas and REST and JSON-RPC API docs, so Claude can help write and debug integrations against your own instance.

Claude can also do the work. It can confirm a sale, create or update a record, or move a document through its workflow. Writes follow the same permissions and workflow rules as the Fulfil app.

Access is scoped to the person asking. Each request runs as the signed-in user over OAuth, with that user's permissions, model access and record rules. Claude can't see or change anything that user couldn't already see or change in Fulfil.

Each merchant connects to their own Fulfil subdomain.

Tools

  • discover_tables
  • execute_report
  • fetch
  • get_model_jsonrpc_api_docs
  • get_model_rest_api_docs
  • get_model_schema
  • get_report_page
  • get_report_schema
  • get_table_schema
  • list_models
  • list_reports
  • query_data_warehouse
  • rpc
  • search
  • search_fulfil_docs

Only use plugins from developers you trust. Anthropic does not control which tools developers make available and cannot verify that they will work as intended or that they won’t change.

View all plugins

Notion

Auto-connect

Connect your Notion workspace to search, update, and power workflows across tools

By Notion

Add Notion in Claude (opens in new tab)

Wispr Flow

Auto-connect

Your meetings, notes, and tasks from Wispr Flow — now native context for Claude.

By Wispr Flow

Add Wispr Flow in Claude (opens in new tab)

Google Cloud BigQuery

BigQuery: Advanced analytical insights for agents

By Google

Add Google Cloud BigQuery in Claude (opens in new tab)

Atlassian

Auto-connect

Search, read and update Jira, Confluence, Bitbucket, Loom and other Atlassian apps with your existing Atlassian permissions.

By Atlassian

Add Atlassian in Claude (opens in new tab)

Supabase

Auto-connect

Manage databases, authentication, and storage

By Supabase

Add Supabase in Claude (opens in new tab)

Shopify

Build, manage, and analyze your Shopify store

By Shopify

Add Shopify in Claude (opens in new tab)