FullEnrich

FullEnrich MCP search, enrichment, and CSV/JSON export for AI agents. Find prospects, enrich verified emails and phone numbers via waterfall enrichment (25+ data providers), and export results. Includes 9 guided skills for prospecting, CSV enrichment, outreach, sequences, meeting prep, talent sourcing, lookalikes, org charts, and optional orchestration of a separately connected CRM MCP.

Other plugins

Frontend Design

Frontend design skill for UI/UX implementation

Superpowers

Core skills library for Claude Code: TDD, debugging, collaboration patterns, and proven techniques

Code Review

Automated code review for pull requests using multiple specialized agents with confidence-based scoring

Context7

Upstash Context7 MCP server for up-to-date documentation lookup. Connects to Context7's hosted remote MCP server (https://mcp.context7.com/mcp) — no local Node.js or npx required — to pull version-specific documentation and code examples directly from source repositories into your LLM context. Authenticate with Context7 when prompted.

Code Simplifier

Agent that simplifies and refines code for clarity, consistency, and maintainability while preserving functionality

Playwright

Browser automation and end-to-end testing MCP server by Microsoft. Enables Claude to interact with web pages, take screenshots, fill forms, click elements, and perform automated browser testing workflows.