FullEnrich

Find B2B prospects and companies, enrich work emails and phone numbers, and export results.

Add to Claude
(opens in new tab)

Find B2B contacts and companies in Claude, enrich selected contacts with work emails and phone numbers, and export results as CSV or JSON. Phone results can include personal mobile numbers associated with business professionals.

Data sources and roles

Waterfall Enrichment queries third-party contact-data providers in sequence, using the customer's configured provider selection. Published provider examples include ContactOut, Wiza and Hunter. FullEnrich processes these lookups on the customer's instructions under its DPA; the customer determines the purpose and appropriate legal basis.

Search and Reverse Email Lookup use professional profile data obtained from data providers. For these services, FullEnrich acts as an independent controller and relies on legitimate interests under GDPR, as described in its Privacy Policy. Customers remain responsible for their own lawful use of results.

For Waterfall Enrichment, CCPA commitments are set out in DPA section 3.

Terms: https://fullenrich.com/tos

DPA: https://fullenrich.com/data-processing-agreement

Privacy Policy: https://fullenrich.com/privacy-policy

Your data rights

Individuals can request opt-out or deletion through our Do Not Sell My Information page at https://fullenrich.com/optout or contact support@fullenrich.com. No FullEnrich customer account is required. FullEnrich handles requests directly and removes the personal data it holds in response to deletion requests.

Credits

A FullEnrich account is required. Search previews are free; enrichment, reverse email lookup and search exports consume credits. Use get_credits to check your balance before a paid action. It returns a balance, not a cost estimate. The MCP tools do not enforce a separate pre-spend confirmation gate; review the scope and requested fields with your assistant before execution.

Tools

  • enrich_bulk
  • enrich_search_contact
  • export_companies
  • export_contacts
  • export_enrichment_results
  • get_credits
  • get_enrichment_results
  • list_functions_subfunctions
  • list_industries
  • list_seniorities
  • search_companies
  • search_contact_by_email
  • search_people

Only use plugins from developers you trust. Anthropic does not control which tools developers make available and cannot verify that they will work as intended or that they won’t change.

View all plugins

Notion

Auto-connect

Connect your Notion workspace to search, update, and power workflows across tools

By Notion

Add Notion in Claude (opens in new tab)

HubSpot

Auto-connect

CRM context for every answer, insight, and action

By HubSpot

Add HubSpot in Claude (opens in new tab)

Wispr Flow

Auto-connect

Your meetings, notes, and tasks from Wispr Flow — now native context for Claude.

By Wispr Flow

Add Wispr Flow in Claude (opens in new tab)

Google Cloud BigQuery

BigQuery: Advanced analytical insights for agents

By Google

Add Google Cloud BigQuery in Claude (opens in new tab)

Atlassian

Auto-connect

Search, read and update Jira, Confluence, Bitbucket, Loom and other Atlassian apps with your existing Atlassian permissions.

By Atlassian

Add Atlassian in Claude (opens in new tab)

Supabase

Auto-connect

Manage databases, authentication, and storage

By Supabase

Add Supabase in Claude (opens in new tab)