Fullstory

Connect Claude to Fullstory to query behavioral analytics, session replays, and customer experience insights.

  • Install in
  • Plugin source View source
  • Installs 266

Connect Claude to Fullstory to query behavioral analytics, session replays, and customer experience insights.

Other plugins

Frontend Design

Frontend design skill for UI/UX implementation

Superpowers

Core skills library for Claude Code: TDD, debugging, collaboration patterns, and proven techniques

Code Review

Automated code review for pull requests using multiple specialized agents with confidence-based scoring

Context7

Upstash Context7 MCP server for up-to-date documentation lookup. Connects to Context7's hosted remote MCP server (https://mcp.context7.com/mcp) — no local Node.js or npx required — to pull version-specific documentation and code examples directly from source repositories into your LLM context. Authenticate with Context7 when prompted.

Code Simplifier

Agent that simplifies and refines code for clarity, consistency, and maintainability while preserving functionality

Playwright

Browser automation and end-to-end testing MCP server by Microsoft. Enables Claude to interact with web pages, take screenshots, fill forms, click elements, and perform automated browser testing workflows.