Fullstory

Product analytics with receipts. Build segments, compute metrics, and analyze conversions from your Fullstory behavioral data. Then pull the real sessions to back it up.

Add to Claude
(opens in new tab)

See what actually happened behind every number.

Fullstory MCP gives Claude both halves of product investigation: (1) analytics to size a problem and (2) session replay to see why it happened.

Ask where checkout is leaking, why a metric moved, or how to reproduce a bug. Claude discovers your pages and elements, computes the metric or funnel, and opens the sessions behind the drop. Every answer links to Fullstory, so you can check the work in 1 click.

Analytics tools give you numbers; error logs only catch code exceptions.

Fullstory shows what users actually experienced - including silent failures that never threw an error - so "conversion dropped 12%" becomes "the coupon field fails 5x more for logged-out users."

Because every answer links to the proof, you can give Claude a standing job as a scheduled task:

(1) Silent-failure watch.

Checks key flows hourly for frustration without a logged error and flags anything new.

(2) Bug scoping.

Opens the session behind a new ticket, diffs the screen when it broke, and counts who else hit it.

(3) Opportunity engine.

Compares converters with drop-offs every Monday and ranks fixes by users recovered.

What Claude can do:

(1) Map a session, then zoom to the moment. Read a compact timeline first, then jump to the timestamp where it broke to pull the screenshot, DOM, and before/after screen diff - keeping context light.

(2) Review sessions at scale. Because sessions load as compact structured data, read dozens of replays in 1 run and surface why users gave up.

(3) Build segments, metrics, & funnels in your own words. Discover your pages, elements, and events so questions map to your product.

(4) Compute on demand. Run counts, rates, trends, funnels, journeys, dashboards, and friction breakdowns by device, browser, geography, or user property.

Fullstory autocaptures clicks, page views, form inputs, console & network errors, and frustration signals (rage and dead clicks), so many questions need no instrumentation at all.

Tools

  • build_dashboard
  • build_funnel
  • build_journey
  • build_metric
  • build_multi_metric
  • build_segment
  • compute_dashboard
  • compute_funnel
  • compute_journey
  • compute_metric
  • discover_groups
  • discover_org_context
  • get_dashboard
  • get_funnel
  • get_funnel_sessions
  • get_journey
  • get_managed_funnels
  • get_metric
  • get_multi_metric_sessions
  • get_opportunities
  • get_opportunity
  • get_opportunity_stats
  • get_pages
  • get_segment

Only use plugins from developers you trust. Anthropic does not control which tools developers make available and cannot verify that they will work as intended or that they won’t change.

View all plugins

PostHog

Auto-connect

Query, analyze, and manage your PostHog insights

By PostHog

Add PostHog in Claude (opens in new tab)

Product Management

Write feature specs, plan roadmaps, and synthesize user research faster. Keep stakeholders updated and stay ahead of the competitive landscape.

Commands and skills · anthropics/knowledge-work-plugins

Add Product Management in Claude (opens in new tab)

Amplitude

Auto-connect

Search, access, and get insights on your Amplitude data

By Amplitude

Add Amplitude in Claude (opens in new tab)

Mixpanel

Auto-connect

Analyze, query, and manage your Mixpanel data

By Mixpanel

Add Mixpanel in Claude (opens in new tab)

PostHog

Access PostHog analytics, feature flags, experiments, error tracking, and insights directly from your AI coding tool. Optionally capture Claude Code sessions to PostHog LLM Analytics.

Commands, agents, and hooks · posthog/ai-plugin

Add PostHog in Claude (opens in new tab)

Pendo

Auto-connect

Connect to Pendo for product and user insights

By Pendo

Add Pendo in Claude (opens in new tab)