Function Health

Lab test insights, health answers, nutrition plans

Add to Claude
(opens in new tab)

Function members can securely view lab test results, ask health questions, and get nutrition plans. Function includes 160+ lab tests per year to monitor 1,000+ diseases, help uncover possible causes of unexplained symptoms, and create a roadmap for feeling your best. Test your heart, hormones, thyroid, liver, kidneys, toxins, nutrients, inflammation, autoimmunity, immunity and more.

Tools

  • Health Summary
  • Biomarkers
  • Health Action Plan / Meal Plan

Only use plugins from developers you trust. Anthropic does not control which tools developers make available and cannot verify that they will work as intended or that they won’t change.

View all plugins

Strava

Analyze, summarize, and explore your Strava data

Add Strava in Claude (opens in new tab)

Alma

Your nutrition data, inside every Claude conversation.

Add Alma in Claude (opens in new tab)

HealthEx

Connect your health records for personalized insights

Add HealthEx in Claude (opens in new tab)

Health Data Avatar (HDA)

Your complete health history structured for Claude

Add Health Data Avatar (HDA) in Claude (opens in new tab)

Beckett

Save what you work on with Claude as projects, checklists, reminders, and more. Plan your week, organize notes, save recipes, build meal plans and grocery lists, or track your workouts. Open everything in beckett on your phone or computer and keep working on it with Claude.

Add Beckett in Claude (opens in new tab)

Elfcare

Explore your Elfcare test results

Add Elfcare in Claude (opens in new tab)