Functionize MCP

Connects Claude to the hosted Functionize MCP server and bundles skills for driving it well: test authoring, session management, and agent-orchestration workflows.

Add to Claude
(opens in new tab)

What’s included

  • FunctionizeConnects to mcp.functionize.com

  • functionizeOperate and reference the Functionize Agentic Studio test platform and its conversational agent session. Activate whenever the user mentions Functionize, the Functionize agent session, the agent-sessi…
  • functionize-prompting
View all plugins

Atlassian

Auto-connect

Search, read and update Jira, Confluence, Bitbucket, Loom and other Atlassian apps with your existing Atlassian permissions.

Add Atlassian in Claude (opens in new tab)

Supabase

Auto-connect

Manage databases, authentication, and storage

Add Supabase in Claude (opens in new tab)

Vercel

Auto-connect

Analyze, debug, and manage projects and deployments

Add Vercel in Claude (opens in new tab)

Linear

Auto-connect

Manage issues, projects & team workflows in Linear

Add Linear in Claude (opens in new tab)

Netlify

Create, deploy, manage, and secure websites on Netlify.

Add Netlify in Claude (opens in new tab)

Superpowers

Core skills library for Claude Code: TDD, debugging, collaboration patterns, and proven techniques

Add Superpowers in Claude (opens in new tab)