Fund Admin

Fund administration and finance ops skills: GL reconciliation, break tracing, accruals, roll-forwards, variance commentary, NAV tie-out

Add to Claude
(opens in new tab)

What’s included

  • accrual-scheduleBuild the period-end accrual schedule — for each accrual, compute the entry, cite the support, and draft the JE. Use during month-end close; the JE is a draft for controller approval, not a posting.
  • break-traceRoot-cause a reconciliation break to its source transaction or posting — follow the audit trail from the break row back to the originating entry on each side and state what differs and why. Use after…
  • gl-reconReconcile general ledger to subledger for a trade date or period — match at the position or transaction level, surface breaks, and classify each break by likely cause. Use for daily or month-end recon…
  • nav-tieoutTie an LP statement to the fund's NAV pack — recompute the LP's capital account from the NAV components and flag any line that doesn't agree. Use before LP statements are distributed.
  • roll-forwardBuild a roll-forward schedule for a balance-sheet account — beginning balance plus activity less reversals equals ending balance, with each component tied to GL. Use for month-end close packages and a…
  • variance-commentaryWrite flux commentary for every P&L and balance-sheet line over threshold — current vs prior period and vs budget, with the driver explained from underlying activity. Use for the month-end close packa…
View all plugins

Small Business

Pre-built small business workflows to help you run and grow your business. Supports a majority of the tools you already use. You approve every step that touches money or customers. Install and then ask Claude to help you get onboarded.

Add Small Business in Claude (opens in new tab)

Stripe

Payment processing and financial infrastructure tools

Add Stripe in Claude (opens in new tab)

Notion

Auto-connect

Connect your Notion workspace to search, update, and power workflows across tools

Add Notion in Claude (opens in new tab)

Supabase

Auto-connect

Manage databases, authentication, and storage

Add Supabase in Claude (opens in new tab)

Cloudflare

Build websites and applications, and manage your Cloudflare account

Add Cloudflare in Claude (opens in new tab)

Airtable

Bring your structured data to Claude

Add Airtable in Claude (opens in new tab)