Fundraise Up for Donors
Give to a nonprofit without leaving the conversation
Add to Claude (opens in new tab)Fundraise Up for Donors gives your AI assistant access to nonprofits on the Fundraise Up platform. Name an organization or describe a cause. The assistant finds the nonprofit, lists its active campaigns, and initiates a donation through the nonprofit's own Fundraise Up checkout.
Tools
- confirm_donation_session
- create_donation_session
- get_campaigns
- get_donation_session_status
- get_organizations
- search_campaigns_by_intent
- update_donation_session
Only use plugins from developers you trust. Anthropic does not control which tools developers make available and cannot verify that they will work as intended or that they won’t change.



