Fundraise Up for Organizations

Turn your fundraising data into actionable insights, right in your AI chat

Add to Claude
(opens in new tab)

Bring your fundraising into the conversation. Fundraise Up connects your AI assistant to your organization's fundraising data, so you can explore results, understand your donors, and spot opportunities without exporting spreadsheets or switching between dashboards.

Get a quick fundraising pulse check or dig into the details. Compare giving across periods, discover your top supporters, track recurring giving and retention, and see which campaigns, countries, and traffic sources drive donations. Explore fundraising results, measure the contribution of Fundraise Up's AI features, and follow donations made or referred by AI assistants. From a leadership briefing to a closer look at a single donation, start with a question and build from there.

Tools

  • get_campaign
  • get_company_info
  • get_donation
  • get_donations
  • get_donations_stats
  • get_insights_agentic_giving
  • get_insights_breakdown
  • get_insights_day_time
  • get_insights_elements
  • get_insights_fundraisers
  • get_insights_performance
  • get_insights_retention
  • get_insights_timeseries
  • get_insights_url
  • get_insights_utm
  • get_recurring_plan
  • get_recurring_plans
  • get_recurring_plans_stats
  • get_supporter
  • get_supporters
  • get_supporters_stats
  • search_campaigns
  • search_designations
  • search_subaccounts

Only use plugins from developers you trust. Anthropic does not control which tools developers make available and cannot verify that they will work as intended or that they won’t change.

View all plugins

Jotform

Create forms, surveys, quizzes & analyze submissions

Add Jotform in Claude (opens in new tab)

Jotform App Builder

Build and manage no-code apps with AI. Create CRM apps, event apps, school apps, and internal tools. Customize layouts, automate workflows, and publish and share apps.

Add Jotform App Builder in Claude (opens in new tab)

An assistant to help military and veteran families find and access resources.

Add Military and Veteran Family Assistant in Claude (opens in new tab)

Salesforce

New

Sell, serve, and operate at scale with Salesforce.

Add Salesforce in Claude (opens in new tab)

Blackthorn's MCP server for Salesforce events: create, query, and report on events, attendees, tickets, sessions, forms, and email campaigns, over 100 available tools, live against your org.

Add Blackthorn Forge MCP for Native Salesforce Event Management in Claude (opens in new tab)

Community Funding NZ

Search 380+ New Zealand community grant funders, with deadlines, priorities and application questions, so your AI can find funders and draft applications.

Add Community Funding NZ in Claude (opens in new tab)