Funnel

Cross-channel marketing analytics across 600+ connectors

Add to Claude
(opens in new tab)

Funnel brings all your marketing data, semantics, and business context to Claude in one trusted integration covering Google Ads, Facebook Ads (Meta), TikTok Ads, LinkedIn Ads, Google Analytics, Microsoft Advertising (Bing Ads), Shopify, HubSpot and 600+ other platforms. Ask questions like "Compare my spend, CPA, ROAS, and revenue across all my marketing channels in the last 6 months", "How am I pacing towards my budget and revenue target?", or "Which campaigns generated the most HubSpot pipeline?" and get the answers right where you do your work.

Tools

  • get_dimension_values
  • get_workspace_context
  • list_workspaces
  • load_workspace
  • prepare_data
  • query_data
  • mutate_fields
  • apply_field_mutation
  • list_guides
  • search_fields
  • search_tools
  • measurement_list_accounts_and_partitions
  • measurement_get_performance_report
  • measurement_list_performance_channels_and_sources
  • measurement_get_source_saturation_curve
  • measurement_get_forecast_model_accuracy
  • measurement_list_forecast_channels
  • measurement_run_forecast_what_if
  • measurement_list_media_plans
  • measurement_get_media_plan
  • measurement_get_media_plan_run_status
  • measurement_get_media_plan_projected_results
  • measurement_compare_media_plans
  • measurement_create_media_plan

Only use plugins from developers you trust. Anthropic does not control which tools developers make available and cannot verify that they will work as intended or that they won’t change.

View all plugins

Schedule posts, analyze, and manage social media with AI

By Metricool

Add Metricool Social Media Management in Claude (opens in new tab)

Windsor.ai

Instagram, Meta Ads, Google Ads, Google Analytics, Google Search Console, Google Business Profile, YouTube, TikTok, LinkedIn & 350+ sources. Report on them and manage ads and posts.

By Windsor.ai

Add Windsor.ai in Claude (opens in new tab)

Windsor.ai for Social Media

Analyze and post organic social content across Instagram, Facebook, TikTok, YouTube, LinkedIn, Threads and Google Business Profile. Reply to comments and reviews, update videos and listings.

By Windsor.ai

Add Windsor.ai for Social Media in Claude (opens in new tab)

Analyze & manage ad campaigns & social. PPC, SEO, ecommerce & social media analytics. Google Ads, Meta Ads, Facebook Ads, TikTok Ads, LinkedIn Ads, Instagram, Google Analytics, Search Console & more

By Supermetrics

Add Supermetrics Marketing Analytics in Claude (opens in new tab)

Buffer

Plan, schedule and analyze your social media posts

By Buffer

Add Buffer in Claude (opens in new tab)

Klaviyo

Report, strategize & create with real-time Klaviyo data

By Klaviyo

Add Klaviyo in Claude (opens in new tab)