FXMacroData

Official economic data, release calendars and actual release times, with source-linked charts, release replays and FX backtests.

Add to Claude
(opens in new tab)

What’s included

  • FxmacrodataConnects to mcp.fxmacrodata.com

  • fxmacrodataUse FXMacroData tools for currency pairs, FX spot rates, central-bank policy rates, CPI/inflation, GDP, jobs data, bond yields, commodities, COT positioning, FX sessions and economic release calendars…
  • macro-evidenceResearch macro releases, currency drivers, policy curves and positioning using FXMacroData tools and explicit source evidence. Use for macro briefs, release context and comparative currency research.
  • research-provenancePreserve source, revision and publication-time evidence in macroeconomic research. Use when comparing releases, reviewing forecasts, studying historical availability or producing sourced research tabl…

  • /connection-checkCheck the hosted FXMacroData connection and no-key USD catalogue
  • /currency-contextResearch currency history alongside policy, curves, positioning and commodity context
  • /macro-briefBuild a sourced macro brief from available releases and indicator history
  • /macro-researchRoute a macro research question through available FXMacroData tools with provenance
  • /pair-briefMacro view of an FX pair - rate differential, inflation gap, spot and upcoming event risk
  • /release-contextReview scheduled macro releases and recent publication or revision changes
View all plugins

Stripe

Payment processing and financial infrastructure tools

Add Stripe in Claude (opens in new tab)

Small Business

Pre-built small business workflows to help you run and grow your business. Supports a majority of the tools you already use. You approve every step that touches money or customers. Install and then ask Claude to help you get onboarded.

Add Small Business in Claude (opens in new tab)

Vercel

Auto-connect

Analyze, debug, and manage projects and deployments

Add Vercel in Claude (opens in new tab)

Context7

Up-to-date docs for LLMs and AI code editors

Add Context7 in Claude (opens in new tab)

Equibles

Stock research on live market data: prices, options, financials, filings with line citations, earnings calls, 13F and insider ownership, screens and valuations, every figure dated and sourced.

Add Equibles in Claude (opens in new tab)

LSEG

Price bonds, analyze yield curves, evaluate FX carry trades, value options, and build macro dashboards using LSEG financial data and analytics.

Add LSEG in Claude (opens in new tab)