Fysigo

18+ only. Run your Fysigo coaching practice from Claude: training programs, clients and assignments, member-entered peptide and supplement logs and schedules, sleep and recovery, workout logs, recipes and products, through the Fysigo MCP connector. You sign in to Fysigo once; Claude only sees what you can see in the app.

Add to Claude
(opens in new tab)

What’s included

  • FysigoConnects to app.fysigo.com

  • fysigo-mcp18+ only. Run a Fysigo coaching practice through the Fysigo MCP server. Use when the Fysigo tools are connected and a coach or member asks to build, change, assign, review or log a training program, f…
View all plugins

Notion

Auto-connect

Connect your Notion workspace to search, update, and power workflows across tools

Add Notion in Claude (opens in new tab)

Granola

Auto-connect

The AI notepad for meetings, now in Claude. Ask about your notes, transcripts and meeting context.

Add Granola in Claude (opens in new tab)

Zoom for Claude

Auto-connect

Search, recap, and act on your Zoom meetings

Add Zoom for Claude in Claude (opens in new tab)

Strava

Analyze, summarize, and explore your Strava data

Add Strava in Claude (opens in new tab)

Small Business

Pre-built small business workflows to help you run and grow your business. Supports a majority of the tools you already use. You approve every step that touches money or customers. Install and then ask Claude to help you get onboarded.

Add Small Business in Claude (opens in new tab)

Wispr Flow

Auto-connect

Your meetings, notes, and tasks from Wispr Flow — now native context for Claude.

Add Wispr Flow in Claude (opens in new tab)