Fyxer

Search your inbox, and draft replies in your voice

Add to Claude
(opens in new tab)

Ask questions across your inbox and meeting notes to surface action items, decisions, and key discussions. Pull up meeting summaries and transcripts. Describe what you want to say and get a reply drafted in your voice, ready to send.

Tools

  • search_context
  • find_recordings
  • search_meetings
  • get_recording
  • get_meeting
  • get_transcript
  • draft_email
  • resolve_person

Only use plugins from developers you trust. Anthropic does not control which tools developers make available and cannot verify that they will work as intended or that they won’t change.

View all plugins

Gmail

Draft replies, summarize threads, & search your inbox

By Google

Add Gmail in Claude (opens in new tab)

Microsoft 365

Access SharePoint, OneDrive, Outlook, and Teams directly in Claude

By Anthropic

Add Microsoft 365 in Claude (opens in new tab)

Slack

Auto-connect

Send messages, create canvases, and fetch Slack data

By Slack

Add Slack in Claude (opens in new tab)

Notion

Auto-connect

Connect your Notion workspace to search, update, and power workflows across tools

By Notion

Add Notion in Claude (opens in new tab)

Granola

Auto-connect

The AI notepad for meetings, now in Claude. Ask about your notes, transcripts and meeting context.

By Granola

Add Granola in Claude (opens in new tab)

ClickUp

Auto-connect

Project management & collaboration for teams & agents

By ClickUp

Add ClickUp in Claude (opens in new tab)