G2

Bring real buyer signals into AI workflows

Add to Claude
(opens in new tab)

The G2 MCP server brings real-time Buyer Intent and review insights into AI workflows. It lets AI summarize in-market buyer research, competitive interest, and customer sentiment from the G2 platform. Teams can automatically prioritize accounts, personalize outreach, inform messaging, and uncover market trends—turning trusted, first-party buyer data into action.

Tools

  • browse_competitive_intelligence
  • browse_product_buyer_intent
  • list_categories
  • list_my_products
  • list_product_reviews
  • list_products
  • show_category
  • show_product
  • show_product_review

Only use plugins from developers you trust. Anthropic does not control which tools developers make available and cannot verify that they will work as intended or that they won’t change.

View all plugins

Ample Computer

Website and app hosting that Claude runs for you: deploy websites, web apps and APIs, publish them online with a live URL, and add databases, file storage and servers.

By Ample Computer

Add Ample Computer in Claude (opens in new tab)

ChartMogul

Analyze subscribers, recurring revenue, and churn

By ChartMogul

Add ChartMogul in Claude (opens in new tab)

Google Drive

Search, read, and upload files instantly

By Google

Add Google Drive in Claude (opens in new tab)

Gmail

Draft replies, summarize threads, & search your inbox

By Google

Add Gmail in Claude (opens in new tab)

Google Calendar

Manage your schedule and coordinate meetings effortlessly

By Google

Add Google Calendar in Claude (opens in new tab)

Microsoft 365

Access SharePoint, OneDrive, Outlook, and Teams directly in Claude

By Anthropic

Add Microsoft 365 in Claude (opens in new tab)