GA4 Audit by Markifact

Audit Google Analytics 4 in Claude. Markifact's GA4 Audit runs 58 checks on a GA4 property, from settings, retention, attribution and data streams to traffic quality, events, key events, ecommerce, integrations and personal data in URLs, scores each one Pass, Evaluate or Fail, and fixes what it can after your approval.

Other plugins

Frontend Design

Frontend design skill for UI/UX implementation

Superpowers

Core skills library for Claude Code: TDD, debugging, collaboration patterns, and proven techniques

Code Review

Automated code review for pull requests using multiple specialized agents with confidence-based scoring

Context7

Upstash Context7 MCP server for up-to-date documentation lookup. Connects to Context7's hosted remote MCP server (https://mcp.context7.com/mcp) — no local Node.js or npx required — to pull version-specific documentation and code examples directly from source repositories into your LLM context. Authenticate with Context7 when prompted.

Code Simplifier

Agent that simplifies and refines code for clarity, consistency, and maintainability while preserving functionality

Playwright

Browser automation and end-to-end testing MCP server by Microsoft. Enables Claude to interact with web pages, take screenshots, fill forms, click elements, and perform automated browser testing workflows.