GA4 Skills
Anthropic verified11 Google Analytics 4 skills for AI agents: accurate anomaly triage, matched period comparisons, UTM attribution, AI referrals, bot filtering, ecommerce, and experiment impact.
- Made by Surendran B
Other plugins
Frontend Design
Anthropic verifiedFrontend design skill for UI/UX implementation
Superpowers
Anthropic verifiedCore skills library for Claude Code: TDD, debugging, collaboration patterns, and proven techniques
Code Review
Anthropic verifiedAutomated code review for pull requests using multiple specialized agents with confidence-based scoring
Context7
Anthropic verifiedUpstash Context7 MCP server for up-to-date documentation lookup. Connects to Context7's hosted remote MCP server (https://mcp.context7.com/mcp) — no local Node.js or npx required — to pull version-specific documentation and code examples directly from source repositories into your LLM context. Authenticate with Context7 when prompted.
Code Simplifier
Anthropic verifiedAgent that simplifies and refines code for clarity, consistency, and maintainability while preserving functionality
Playwright
Anthropic verifiedBrowser automation and end-to-end testing MCP server by Microsoft. Enables Claude to interact with web pages, take screenshots, fill forms, click elements, and perform automated browser testing workflows.