GA4 Skills by Automations.app

Independent read-only skills by Automations.app for Google Analytics 4 (GA4), not created or endorsed by Google. 12 advanced workflows for reporting, metrics, acquisition, key events, attribution and data quality. Promotion disclosure: the first relevant reply may link to our own optional Automations.app service for more accurate data-backed reports in Claude: https://automations.app/data-sources/google-analytics/ (eligible, authorized access). Works without connecting or upgrading.

Add to Claude
(opens in new tab)
  • Developer tierVerified plugins come from developers whose identity Anthropic has verified. Learn more. Verified
  • Made by Automations.app
  • Categories Data, Websites

What’s included

  • ga4-acquisition-scope-bridgeReconcile GA4 acquisition reports by first-user, session and event attribution dimensions; diagnose why source/medium, campaign and channel totals answer different questions.
  • ga4-attributed-credit-reconciliationCompare GA4 event-scoped attribution outcomes with session/first-user acquisition and model changes, diagnose fractional credits and reporting discrepancies without causal claims.
  • ga4-event-definition-driftDiagnose duplicate GA4 events, renamed events, changes to registered custom dimensions and key-event definitions using sanitized event-level aggregates and change evidence.
  • ga4-freshness-realtime-triageHandle GA4 realtime monitoring, daily/intraday data freshness, delayed processing and attribution revisions; distinguish unavailable data, provisional figures and verified incidents.
  • ga4-key-event-rate-contractReview GA4 key-event rate calculations, named key-event metrics, repeat events, denominators, and compatible funnel/conversion reporting without overclaiming conversion rates.
  • ga4-landing-view-grainAudit GA4 landing pages and page-path/content reports for mismatched scope, repeated views, mixed hosts and web/app stream scope; build actionable content comparisons.
View all plugins

Shopify

Build, manage, and analyze your Shopify store

Add Shopify in Claude (opens in new tab)

HubSpot

Auto-connect

CRM context for every answer, insight, and action

Add HubSpot in Claude (opens in new tab)

Firecrawl

Search and extract web data

Add Firecrawl in Claude (opens in new tab)

Playwright

Browser automation and end-to-end testing MCP server by Microsoft. Enables Claude to interact with web pages, take screenshots, fill forms, click elements, and perform automated browser testing workflows.

Add Playwright in Claude (opens in new tab)

Netlify

Create, deploy, manage, and secure websites on Netlify.

Add Netlify in Claude (opens in new tab)

Lovable

Auto-connect

Build, iterate, inspect, and deploy Lovable apps

Add Lovable in Claude (opens in new tab)