Gabbiere

What the AI is doing, in plain words, under every action · Cosa fa l'AI, in parole semplici, sotto ogni azione

Add to Claude
(opens in new tab)
  • Developer tierVerified plugins come from developers whose identity Anthropic has verified. Learn more. Verified
  • Made by GLP Labs
  • Categories Claude history

What’s included

register.tsxHook
View all plugins

Productivity

Manage tasks, plan your day, and build up memory of important context about your work. Syncs with your calendar, email, and chat to keep everything organized and on track.

Add Productivity in Claude (opens in new tab)

Enterprise Search

Search across all of your company's tools in one place. Find anything across email, chat, documents, and wikis without switching between apps.

Add Enterprise Search in Claude (opens in new tab)

Lovable

Build, run and grow real apps from Claude with Lovable. Bundles the official Lovable MCP server (remote, OAuth 2.1) with 13 skills: launch pages, a CRM filled with lookalike customers, research and hiring trackers, plain-language answers from an app's live database, a workspace security review, root-cause fixes shipped live, and idea, spreadsheet or Claude Design to a working app. Every skill asks before spending credits and before publishing.

Add Lovable in Claude (opens in new tab)

Ralph Loop

Continuous self-referential AI loops for interactive iterative development, implementing the Ralph Wiggum technique. Run Claude in a while-true loop with the same prompt until task completion.

Add Ralph Loop in Claude (opens in new tab)

Session Report

Generate an explorable HTML report of Claude Code session usage — tokens, cache efficiency, subagents, skills, and the most expensive prompts — from local ~/.claude/projects transcripts.

Add Session Report in Claude (opens in new tab)

Project Artifact

Generate and publish a project status artifact — an opinionated, tabbed status page (overview & success criteria, the workstream sequence, next steps, plus background / plan / risks & open questions / decisions-FAQ when they earn a tab) published via the built-in Artifact tool to a default-private claude.ai page the user can share with teammates. Each artifact is backed by a per-project config, so 'refresh the artifact' re-gathers live state, redeploys the same URL, and reports only the delta.

Add Project Artifact in Claude (opens in new tab)