Gadget Flow

Find gadgets and gifts for anyone on any budget. Filter by category, brand or use case, compare top picks side by side, share them, and read the latest from the Gadget Flow blog.

Add to Claude
(opens in new tab)

What’s included

  • GadgetflowConnects to thegadgetflow.com

  • compare-gadgetsCompare two to five Gadget Flow products side by side on price, availability, brand, site score and specifications. Use when someone asks to compare gadgets, asks "which is better", "X vs Y", or wants…
  • filter-gadgetsNarrow Gadget Flow products by budget, price range, category, brand, collection, use case, must-have features, availability, or current discount. Use when a shopper adds a budget, says "under", "betwe…
  • find-gadgetsFind gadgets, products or gift ideas on Gadget Flow, or read a Gadget Flow product page, review or blog guide. Use when someone asks to find a gadget or gift, asks what Gadget Flow has, asks about a p…
  • share-gadgetsPut Gadget Flow products, a comparison or a blog guide into a short list with Gadget Flow links that someone can copy and share with another person. Use when someone asks to share, send, forward or sa…
View all plugins

Google Drive

Search, read, and upload files instantly

Add Google Drive in Claude (opens in new tab)

Microsoft 365

Access SharePoint, OneDrive, Outlook, and Teams directly in Claude

Add Microsoft 365 in Claude (opens in new tab)

Slack

Auto-connect

Send messages, create canvases, and fetch Slack data

Add Slack in Claude (opens in new tab)

Notion

Auto-connect

Connect your Notion workspace to search, update, and power workflows across tools

Add Notion in Claude (opens in new tab)

Atlassian

Auto-connect

Search, read and update Jira, Confluence, Bitbucket, Loom and other Atlassian apps with your existing Atlassian permissions.

Add Atlassian in Claude (opens in new tab)

Linear

Auto-connect

Manage issues, projects & team workflows in Linear

Add Linear in Claude (opens in new tab)