Gainsight (CS)

Query, write back and automate with real-time CS data

Add to Claude
(opens in new tab)

Connect Claude directly to Gainsight CS to query customer health scores, renewal timelines, and product usage in natural language. Take action by updating records, managing CTAs, logging activities, and building success plans with write back to Gainsight. Power autonomous, multi-step workflows for risk escalation, renewal playbooks, QBR prep, and expansion plays. With unified, real-time context from Gainsight CS, your AI workflows can identify and execute actions across your entire customer book of business.

Tools

  • manage_cockpit_actions
  • manage_success_plan_actions
  • resolve_user
  • resolve_company
  • resolve_relationship
  • get_records
  • create_timeline_activity
  • fetch_timeline_activity_list
  • get_activity_types_config
  • get_object_metadata
  • get_picklist_values
  • fetch_cta_list
  • fetch_success_plan_list
  • run_query

Only use plugins from developers you trust. Anthropic does not control which tools developers make available and cannot verify that they will work as intended or that they won’t change.

View all plugins

HubSpot

Auto-connect

CRM context for every answer, insight, and action

Add HubSpot in Claude (opens in new tab)

monday.com

Auto-connect

monday.com project management & CRM for projects, tasks, portfolios, boards, workflows, milestones, dependencies, forms, dashboards, cross-project portfolio status, and critical paths.

Add monday.com in Claude (opens in new tab)

Small Business

Pre-built small business workflows to help you run and grow your business. Supports a majority of the tools you already use. You approve every step that touches money or customers. Install and then ask Claude to help you get onboarded.

Add Small Business in Claude (opens in new tab)

Atlassian

Auto-connect

Search, read and update Jira, Confluence, Bitbucket, Loom and other Atlassian apps with your existing Atlassian permissions.

Add Atlassian in Claude (opens in new tab)

Shopify

Build, manage, and analyze your Shopify store

Add Shopify in Claude (opens in new tab)

Linear

Auto-connect

Manage issues, projects & team workflows in Linear

Add Linear in Claude (opens in new tab)