Gainsight (Customer Communities)

Ask your AI for the community insights you need

Add to Claude
(opens in new tab)

The Gainsight Community MCP connects your Customer Community to Claude. Surface unanswered questions, identify content gaps, and pull engagement trends through natural language. Review moderation queues, browse leaderboards, and audit community structure without waiting on a custom export. Purpose-built for community managers who'd rather ask their AI than navigate multiple dashboards.

Tools

  • admin_community_structure
  • admin_moderation_overview
  • admin_recognition_overview
  • admin_user_overview
  • analytics_audience
  • analytics_community_health
  • analytics_content_performance
  • analytics_individual_user_profile
  • analytics_product_ideas
  • analytics_user_trends
  • search_analytics
  • search_discussions
  • search_unified

Only use plugins from developers you trust. Anthropic does not control which tools developers make available and cannot verify that they will work as intended or that they won’t change.

View all plugins

Google Cloud BigQuery

BigQuery: Advanced analytical insights for agents

By Google

Add Google Cloud BigQuery in Claude (opens in new tab)

Notion

Auto-connect

Connect your Notion workspace to search, update, and power workflows across tools

By Notion

Add Notion in Claude (opens in new tab)

Supabase

Auto-connect

Manage databases, authentication, and storage

By Supabase

Add Supabase in Claude (opens in new tab)

Airtable

Bring your structured data to Claude

By Airtable

Add Airtable in Claude (opens in new tab)

Cloudflare

Build websites and applications, and manage your Cloudflare account

By Cloudflare

Add Cloudflare in Claude (opens in new tab)

Lovable

Auto-connect

Build, iterate, inspect, and deploy Lovable apps

By Lovable

Add Lovable in Claude (opens in new tab)