Gainsight (Staircase AI)

Power AI Workflows with Customer Context

Add to Claude
(opens in new tab)

Bring in live customer intelligence from Gainsight's Staircase AI including customer sentiment, risk, engagement and insights - so every answer, insight, and recommendation is grounded in real customer context.

Tools

  • staircase_query
  • staircase_fetch_evidence

Only use plugins from developers you trust. Anthropic does not control which tools developers make available and cannot verify that they will work as intended or that they won’t change.

View all plugins

Intercom

Access to Intercom data for better customer insights

Add Intercom in Claude (opens in new tab)

Zoho Desk

Zoho Desk MCP for Customer Support Automation

Add Zoho Desk in Claude (opens in new tab)

Pylon

Search and manage Pylon support issues

Add Pylon in Claude (opens in new tab)

Gainsight (CS)

Query, write back and automate with real-time CS data

Add Gainsight (CS) in Claude (opens in new tab)

Customer Support

Triage tickets, draft responses, escalate issues, and build your knowledge base. Research customer context and turn resolved issues into self-service content.

Add Customer Support in Claude (opens in new tab)

Intercom

Intercom integration for Claude Code. Search conversations, analyze customer support patterns, look up contacts and companies, and install the Intercom Messenger. Connect your Intercom workspace to get real-time insights from customer data.

Add Intercom in Claude (opens in new tab)