Gamma

Create presentations, docs, socials, and sites with AI

Add to Claude
(opens in new tab)

Transform ideas into presentations, documents, social media posts, and websites directly from Claude. Gamma generates beautifully designed content from prompts or notes, with smart layouts, customizable themes, and AI visuals. Work in 60+ languages, control tone and detail level, and export to PDF or PPTX — all without leaving your workflow in Claude.

Tools

  • generate
  • get_themes
  • get_folders

Only use plugins from developers you trust. Anthropic does not control which tools developers make available and cannot verify that they will work as intended or that they won’t change.

View all plugins

Adobe

Design, combine, and edit with Adobe pro tools

By Adobe Inc.

Add Adobe in Claude (opens in new tab)

Miro

Access and create new content on Miro boards

By Miro

Add Miro in Claude (opens in new tab)

Google Drive

Search, read, and upload files instantly

By Google

Add Google Drive in Claude (opens in new tab)

Microsoft 365

Access SharePoint, OneDrive, Outlook, and Teams directly in Claude

By Anthropic

Add Microsoft 365 in Claude (opens in new tab)

Canva

Auto-connect

Search, create, autofill, and export Canva designs

By Canva

Add Canva in Claude (opens in new tab)

Slack

Auto-connect

Send messages, create canvases, and fetch Slack data

By Slack

Add Slack in Claude (opens in new tab)