GC AI

Work in your GC AI legal knowledge base from Claude: upload documents, run review playbooks, and ask questions grounded in your own files, all as you.

Add to Claude
(opens in new tab)

Work in your GC AI legal knowledge base from Claude: upload documents, run review playbooks, and ask questions grounded in your own files, all as you.

What’s included

  • Gc AIConnects to app.gc.ai

  • askAsk a legal question grounded in the user's GC AI knowledge base, optionally against specific documents. Use for legal research, summarization, or Q&A over the user's own files, playbooks, and skills…
  • organize-matterGroup documents into a GC AI project (matter) so later review and questions are scoped to it. Use when the user is starting a new matter, deal, or case, or wants a set of files kept and worked on toge…
  • review-documentReview one or more documents against a GC AI playbook and summarize the findings. Use when the user wants a contract or document checked, redlined, or run through a review playbook in their GC AI know…

  • gc-ai-analystAutonomously runs a complete GC AI legal task end to end (upload documents, run a review playbook, or ask grounded questions) and reports back with cited findings. Use to delegate a full document-revi…
View all plugins

Google Drive

Search, read, and upload files instantly

Add Google Drive in Claude (opens in new tab)

Microsoft 365

Access SharePoint, OneDrive, Outlook, and Teams directly in Claude

Add Microsoft 365 in Claude (opens in new tab)

Slack

Auto-connect

Send messages, create canvases, and fetch Slack data

Add Slack in Claude (opens in new tab)

Notion

Auto-connect

Connect your Notion workspace to search, update, and power workflows across tools

Add Notion in Claude (opens in new tab)

Atlassian

Auto-connect

Search, read and update Jira, Confluence, Bitbucket, Loom and other Atlassian apps with your existing Atlassian permissions.

Add Atlassian in Claude (opens in new tab)

Vercel

Auto-connect

Analyze, debug, and manage projects and deployments

Add Vercel in Claude (opens in new tab)