Geekbot

Run standups and polls

Add to Claude
(opens in new tab)

Run async standups, team updates, check-ins, polls, surveys, and get progress summaries in Slack and Microsoft Teams.

Geekbot is an assistant for Slack and Microsoft Teams that helps remote and hybrid teams automate standups, daily updates, team check-ins, status reports and any kind of polls or surveys (eg employee feedback, developer pulse, leadership trust and more).

Connect Geekbot to Claude to submit standup reports, answer daily check-ins, create polls and surveys, review team updates, read status reports and summarize weekly recaps.

Geekbot helps engineering managers, people/HR managers, team leads, and remote teams ask questions like 'Collect team blockers', 'Monitor employee engagement', 'Run a pulse survey', 'Submit my daily update' and more.

This feature requires a Geekbot paid plan.

Tools

  • create_out_of_office
  • create_poll
  • create_standup
  • delete_out_of_office
  • delete_report
  • edit_out_of_office
  • edit_report
  • get_current_user
  • get_poll_participation
  • get_poll_results
  • get_standup_participation
  • list_out_of_office
  • list_polls
  • list_reports
  • list_standups
  • list_team_members
  • post_report

Only use plugins from developers you trust. Anthropic does not control which tools developers make available and cannot verify that they will work as intended or that they won’t change.

View all plugins

ClickUp

Auto-connect

Project management & collaboration for teams & agents

By ClickUp

Add ClickUp in Claude (opens in new tab)

Wispr Flow

Auto-connect

Your meetings, notes, and tasks from Wispr Flow — now native context for Claude.

By Wispr Flow

Add Wispr Flow in Claude (opens in new tab)

Gmail

Draft replies, summarize threads, & search your inbox

By Google

Add Gmail in Claude (opens in new tab)

Microsoft 365

Access SharePoint, OneDrive, Outlook, and Teams directly in Claude

By Anthropic

Add Microsoft 365 in Claude (opens in new tab)

Slack

Auto-connect

Send messages, create canvases, and fetch Slack data

By Slack

Add Slack in Claude (opens in new tab)

Notion

Auto-connect

Connect your Notion workspace to search, update, and power workflows across tools

By Notion

Add Notion in Claude (opens in new tab)