Gem

Access, analyze, and manage your Gem data in Claude

Add to Claude
(opens in new tab)

Connect Gem with Claude to bring your recruiting data to where you work. With the Gem MCP, you can query hiring analytics, pull applications, rediscover past talent, and take bulk actions in natural language.

Tools

  • add_note_to_person
  • archive_project
  • archive_sequence
  • delete_widget
  • edit_project_enrollment
  • edit_sequence_enrollment
  • edit_sequence_stages
  • get_application
  • get_dashboard
  • get_job
  • get_metrics_catalog
  • get_opening
  • get_person
  • get_project
  • get_saved_report
  • get_sequence
  • get_sequence_tokens
  • get_tasks
  • get_widget
  • query_metrics
  • save_dashboard
  • save_project
  • save_sequence
  • save_widget

Only use plugins from developers you trust. Anthropic does not control which tools developers make available and cannot verify that they will work as intended or that they won’t change.

View all plugins

Shopify

Build, manage, and analyze your Shopify store

By Shopify

Add Shopify in Claude (opens in new tab)

HubSpot

Auto-connect

CRM context for every answer, insight, and action

By HubSpot

Add HubSpot in Claude (opens in new tab)

monday.com

Auto-connect

monday.com project management & CRM for projects, tasks, portfolios, boards, workflows, milestones, dependencies, forms, dashboards, cross-project portfolio status, and critical paths.

By monday.com

Add monday.com in Claude (opens in new tab)

Retiring January 2027. Send QuickBooks invoices, estimates, payment links; get reports, bills, customers, leads, payroll, benchmarks and loans. Move to Intuit QuickBooks to keep working in Claude.

By Intuit QuickBooks

Add [Retiring] Intuit QuickBooks in Claude (opens in new tab)

Apollo.io

Auto-connect

Find leads by hiring and funding signals, enrich contacts, and manage outreach sequences

By Apollo.io

Add Apollo.io in Claude (opens in new tab)

Metaview

The AI platform for recruiting.

By Metaview

Add Metaview in Claude (opens in new tab)