Gemini

Connect AI assistants to live crypto markets, prediction markets, your trading accounts, all through our secure read-only plugin

Add to Claude
(opens in new tab)

Gemini MCP brings the Gemini digital-asset exchange directly into Claude. Through a single connection, your assistant gains real-time access to Gemini's public market data — live prices, tickers, order books, candles, and trade history across spot and derivatives — as well as prediction-market events and their tradable contracts. Ask a natural-language question and get grounded, answers drawn straight from Gemini's APIs, with no copy-pasting, custom scripts, or manual data wrangling.

For account-level insight, Gemini MCP adds secure, read-only access to your own trading data including balances, positions, open and historical orders, account summaries, and your trades. The server never stores your credentials or moves funds. The result is a safe, transparent bridge that lets AI assistants reason over both the market and your portfolio while keeping you firmly in control.

Tools

  • gemini_auth_status
  • gemini_get_assets_for_network
  • gemini_get_network
  • gemini_get_order_book
  • gemini_get_order_status
  • gemini_get_prediction_event
  • gemini_get_symbol_details
  • gemini_get_ticker
  • gemini_get_ticker_v1
  • gemini_list_balances
  • gemini_list_candles
  • gemini_list_derivative_candles
  • gemini_list_derivative_positions
  • gemini_list_market_trades
  • gemini_list_orders
  • gemini_list_prediction_events
  • gemini_list_prices
  • gemini_list_symbols
  • gemini_list_trades

Only use plugins from developers you trust. Anthropic does not control which tools developers make available and cannot verify that they will work as intended or that they won’t change.

View all plugins

Notion

Auto-connect

Connect your Notion workspace to search, update, and power workflows across tools

Add Notion in Claude (opens in new tab)

Supabase

Auto-connect

Manage databases, authentication, and storage

Add Supabase in Claude (opens in new tab)

Small Business

Pre-built small business workflows to help you run and grow your business. Supports a majority of the tools you already use. You approve every step that touches money or customers. Install and then ask Claude to help you get onboarded.

Add Small Business in Claude (opens in new tab)

Cloudflare

Build websites and applications, and manage your Cloudflare account

Add Cloudflare in Claude (opens in new tab)

Airtable

Bring your structured data to Claude

Add Airtable in Claude (opens in new tab)

Lovable

Auto-connect

Build, iterate, inspect, and deploy Lovable apps

Add Lovable in Claude (opens in new tab)