Gen Sage
Anthropic verifiedSafety for Agents - Agent Detection & Response (ADR) for AI agents
Other plugins
Frontend Design
Anthropic verifiedFrontend design skill for UI/UX implementation
Superpowers
Anthropic verifiedCore skills library for Claude Code: TDD, debugging, collaboration patterns, and proven techniques
Code Review
Anthropic verifiedAutomated code review for pull requests using multiple specialized agents with confidence-based scoring
Context7
Anthropic verifiedUpstash Context7 MCP server for up-to-date documentation lookup. Connects to Context7's hosted remote MCP server (https://mcp.context7.com/mcp) — no local Node.js or npx required — to pull version-specific documentation and code examples directly from source repositories into your LLM context. Authenticate with Context7 when prompted.
Code Simplifier
Anthropic verifiedAgent that simplifies and refines code for clarity, consistency, and maintainability while preserving functionality
Playwright
Anthropic verifiedBrowser automation and end-to-end testing MCP server by Microsoft. Enables Claude to interact with web pages, take screenshots, fill forms, click elements, and perform automated browser testing workflows.