General Legal

Submit contracts for attorney review, answer their questions, and get redlined documents back — without leaving Claude.

Add to Claude
(opens in new tab)

General Legal is a law firm that combines world-class attorneys with AI-native execution. With the General Legal connector, you can kick off new legal projects right from the conversations and workflows you're already in--leveraging the same elite counsel in a new, seamless package. Open matters, ask questions, respond to your attorney's comments, and download the redlined document, all through Claude.

You can:

• Start a matter from a question or a document

• Securely upload contracts and documents

• Track review status across your matters

• Message your attorney in the matter thread

• Download reviewed, released versions

Sign in with your General Legal account or create one while connecting. Your documents are only visible to your own organization.

Tools

  • confirm_upload
  • download_contract
  • list_contracts
  • list_deals
  • list_thread_messages
  • reply_to_thread
  • start_deal
  • upload_document

Only use plugins from developers you trust. Anthropic does not control which tools developers make available and cannot verify that they will work as intended or that they won’t change.

View all plugins

Microsoft 365

Access SharePoint, OneDrive, Outlook, and Teams directly in Claude

Add Microsoft 365 in Claude (opens in new tab)

Slack

Auto-connect

Send messages, create canvases, and fetch Slack data

Add Slack in Claude (opens in new tab)

ClickUp

Auto-connect

Project management & collaboration for teams & agents

Add ClickUp in Claude (opens in new tab)

Small Business

Pre-built small business workflows to help you run and grow your business. Supports a majority of the tools you already use. You approve every step that touches money or customers. Install and then ask Claude to help you get onboarded.

Add Small Business in Claude (opens in new tab)

Google Drive

Search, read, and upload files instantly

Add Google Drive in Claude (opens in new tab)

Gmail

Draft replies, summarize threads, & search your inbox

Add Gmail in Claude (opens in new tab)