General Translation

Translate and localize your app, docs and files with General Translation: upload content, run translations, manage glossaries and publish to the CDN.

Add to Claude
(opens in new tab)

General Translation is an AI localization platform for software teams. This connector lets Claude work with your General Translation projects directly from a conversation.

With it, Claude can:

- Translate text on the spot, or upload source files and queue translations into your project's locales

- Check translation progress and download or review translated files

- Manage branches, file versions and tags in a project

- Build and edit context that guides translations: glossaries, term translations and custom instructions

- Publish or unpublish translations on the General Translation CDN

- Translate Google Docs, Slides and Sheets through the Google Drive integration

You sign in with your General Translation account and approve the access Claude gets. Claude can only reach the organizations and projects your account can, and tools that publish content or change files ask for confirmation before they run.

Tools

  • assign_context_group
  • create_asset_uploads
  • create_branch
  • create_context_group
  • create_file_uploads
  • create_project
  • delete_context_custom_prompt
  • delete_context_glossary_entry
  • delete_context_glossary_translation
  • delete_context_group
  • export_context_content
  • generate_project_context
  • get_context_glossary_entry
  • get_context_group
  • get_file_content
  • get_file_status
  • get_google_drive_context
  • get_google_drive_translation_status
  • get_job
  • get_project
  • get_project_context_group
  • import_context_content
  • list_branch_files
  • list_branches

Only use plugins from developers you trust. Anthropic does not control which tools developers make available and cannot verify that they will work as intended or that they won’t change.

View all plugins

Atlassian

Auto-connect

Search, read and update Jira, Confluence, Bitbucket, Loom and other Atlassian apps with your existing Atlassian permissions.

By Atlassian

Add Atlassian in Claude (opens in new tab)

Linear

Auto-connect

Manage issues, projects & team workflows in Linear

By Linear (Linear Orbit, Inc.)

Add Linear in Claude (opens in new tab)

Wispr Flow

Auto-connect

Your meetings, notes, and tasks from Wispr Flow — now native context for Claude.

By Wispr Flow

Add Wispr Flow in Claude (opens in new tab)

Notion

Auto-connect

Connect your Notion workspace to search, update, and power workflows across tools

By Notion

Add Notion in Claude (opens in new tab)

Supabase

Auto-connect

Manage databases, authentication, and storage

By Supabase

Add Supabase in Claude (opens in new tab)

Vercel

Auto-connect

Analyze, debug, and manage projects and deployments

By Vercel

Add Vercel in Claude (opens in new tab)