Genius Council

Put a real decision to ten named problem-solving habits and get one call: only the members whose habit changes the answer are seated, each take is built on the supplied numbers, one member argues the other side, the disagreements come with what would settle them, and the answer ends with one recommendation, its first step and a tripwire. By Lex from SigmaStudioz.

Add to Claude
(opens in new tab)

What’s included

genius-councilWeigh a real decision through ten named problem-solving habits at once - seat only the members whose way of working changes the answer on the supplied facts, give each seated member a take built on th…Skill
View all plugins

PostHog

Auto-connect

Query, analyze, and manage your PostHog insights

Add PostHog in Claude (opens in new tab)

Product Management

Write feature specs, plan roadmaps, and synthesize user research faster. Keep stakeholders updated and stay ahead of the competitive landscape.

Add Product Management in Claude (opens in new tab)

Amplitude

Auto-connect

Search, access, and get insights on your Amplitude data

Add Amplitude in Claude (opens in new tab)

Mixpanel

Auto-connect

Analyze, query, and manage your Mixpanel data

Add Mixpanel in Claude (opens in new tab)

Pendo

Auto-connect

Connect to Pendo for product and user insights

Add Pendo in Claude (opens in new tab)

Fullstory

Product analytics with receipts. Build segments, compute metrics, and analyze conversions from your Fullstory behavioral data. Then pull the real sessions to back it up.

Add Fullstory in Claude (opens in new tab)