GetSearchablePDF
Anthropic verifiedTurn scanned PDFs and images into searchable PDFs with selectable, copyable text.
- Made by Superdocs
Other plugins
Frontend Design
Anthropic verifiedFrontend design skill for UI/UX implementation
Superpowers
Anthropic verifiedCore skills library for Claude Code: TDD, debugging, collaboration patterns, and proven techniques
Code Review
Anthropic verifiedAutomated code review for pull requests using multiple specialized agents with confidence-based scoring
Context7
Anthropic verifiedUpstash Context7 MCP server for up-to-date documentation lookup. Connects to Context7's hosted remote MCP server (https://mcp.context7.com/mcp) — no local Node.js or npx required — to pull version-specific documentation and code examples directly from source repositories into your LLM context. Authenticate with Context7 when prompted.
Code Simplifier
Anthropic verifiedAgent that simplifies and refines code for clarity, consistency, and maintainability while preserving functionality
Playwright
Anthropic verifiedBrowser automation and end-to-end testing MCP server by Microsoft. Enables Claude to interact with web pages, take screenshots, fill forms, click elements, and perform automated browser testing workflows.