GetSearchablePDF

Turn scanned PDFs into searchable PDFs, within the chat.

Add to Claude
(opens in new tab)

GetSearchablePDF adds a text layer to scanned PDFs and images (PNG, JPEG), so their text can be searched, selected and copied.

Attach a PDF and ask Claude to make it searchable. A panel in the conversation shows progress and then a Download button for each file, up to 10 at a time.

Files and their searchable versions are deleted after 60 minutes and are never used for training.

Tools

  • searchable_pdf_convert
  • searchable_pdf_pages_left
  • searchable_pdf_prepare_upload
  • searchable_pdf_redo_with_ocr
  • searchable_pdf_status

Only use plugins from developers you trust. Anthropic does not control which tools developers make available and cannot verify that they will work as intended or that they won’t change.

View all plugins

Wispr Flow

Auto-connect

Your meetings, notes, and tasks from Wispr Flow — now native context for Claude.

By Wispr Flow

Add Wispr Flow in Claude (opens in new tab)

Notion

Auto-connect

Connect your Notion workspace to search, update, and power workflows across tools

By Notion

Add Notion in Claude (opens in new tab)

Atlassian

Auto-connect

Search, read and update Jira, Confluence, Bitbucket, Loom and other Atlassian apps with your existing Atlassian permissions.

By Atlassian

Add Atlassian in Claude (opens in new tab)

HubSpot

Auto-connect

CRM context for every answer, insight, and action

By HubSpot

Add HubSpot in Claude (opens in new tab)

Linear

Auto-connect

Manage issues, projects & team workflows in Linear

By Linear (Linear Orbit, Inc.)

Add Linear in Claude (opens in new tab)

Granola

Auto-connect

The AI notepad for meetings, now in Claude. Ask about your notes, transcripts and meeting context.

By Granola

Add Granola in Claude (opens in new tab)