Getty Images

Search, license, and use premium visuals with ease.

Add to Claude
(opens in new tab)

The Getty Images MCP server helps you find the perfect creative or editorial image or video for your project, confirm usage rights, and license premium, non-AI generated, production-ready visual content - directly from your Claude conversation.

Key features:

- Search editorial and creative content - Query Getty Images’ full library of photography, illustrations, and footage by keyword, event, date, or person to find imagery that matches real-world moments or brand-driven creative work.

- Match visuals to your brand - Share your brand guidelines and quickly find options that fit your palette, style, and tone.

- Review licensing before you commit - See usage rights and restrictions for any image or video directly in the conversation, so you know what’s cleared to use before you download.

- License and download in one step - Authenticate with your Getty Images account, then download a fully licensed file straight into your workflow - no separate trip to gettyimages.com is necessary.

An existing Premium Access subscription or Editorial Subscription permission is required—contact your Getty Images representative with any questions.

Tools

  • asset_grid_by_ids
  • build_brief
  • confirm_curated_set
  • get_available_download_sizes
  • get_comp_image
  • get_comp_video
  • get_images_details
  • get_rights_faq_answer
  • get_videos_details
  • license_image
  • license_video
  • list_my_products
  • search_for_creative_images_by_phrase
  • search_for_creative_videos_by_phrase
  • search_for_editorial_images_by_phrase
  • search_for_editorial_videos_by_phrase
  • show_selection

Only use plugins from developers you trust. Anthropic does not control which tools developers make available and cannot verify that they will work as intended or that they won’t change.

View all plugins

Canva

Auto-connect

Search, create, autofill, and export Canva designs

By Canva

Add Canva in Claude (opens in new tab)

Figma

Auto-connect

Generate diagrams and better code from Figma context

By Figma

Add Figma in Claude (opens in new tab)

vidIQ

Research and create for YouTube, Instagram & TikTok

By vidIQ

Add vidIQ in Claude (opens in new tab)

HubSpot

Auto-connect

CRM context for every answer, insight, and action

By HubSpot

Add HubSpot in Claude (opens in new tab)

Adobe

Design, combine, and edit with Adobe pro tools

By Adobe Inc.

Add Adobe in Claude (opens in new tab)

Wispr Flow

Auto-connect

Your meetings, notes, and tasks from Wispr Flow — now native context for Claude.

By Wispr Flow

Add Wispr Flow in Claude (opens in new tab)