GetWhys

Ground marketing, sales, and go-to-market work in what real buyers said, using your GetWhys interviews, personas, and messaging frameworks.

Add to Claude
(opens in new tab)

What’s included

  • GetwhysConnects to api.getwhys.io

  • validate-gtm-outputGround go-to-market work in real buyer interviews, personas, brand voice, and messaging frameworks (GetWhys). Use for ANY GTM task or question — marketing, sales, product, or customer-facing — even if…
View all plugins

Shopify

Build, manage, and analyze your Shopify store

Add Shopify in Claude (opens in new tab)

Vercel

Auto-connect

Analyze, debug, and manage projects and deployments

Add Vercel in Claude (opens in new tab)

HubSpot

Auto-connect

CRM context for every answer, insight, and action

Add HubSpot in Claude (opens in new tab)

Schedule posts, analyze, and manage social media with AI

Add Metricool Social Media Management in Claude (opens in new tab)

Context7

Up-to-date docs for LLMs and AI code editors

Add Context7 in Claude (opens in new tab)

monday.com

Auto-connect

monday.com project management & CRM for projects, tasks, portfolios, boards, workflows, milestones, dependencies, forms, dashboards, cross-project portfolio status, and critical paths.

Add monday.com in Claude (opens in new tab)