GetYourGuide

Book Tours & Activities

Add to Claude
(opens in new tab)

Plan your trip with ease—build your itinerary, find inspiration, and organize everything in one place. Whether you’re booking ahead or looking for last-minute ideas, explore experiences across culture, food, adventure, nature, and more.

From iconic landmarks like the Colosseum and Eiffel Tower to hidden local gems, we help you make the most of every destination. Enjoy expert-guided tours in cities like Paris, Dubai, New York, Berlin, and beyond—with insider access and flexible booking options.

Tools

  • search_activities

Only use plugins from developers you trust. Anthropic does not control which tools developers make available and cannot verify that they will work as intended or that they won’t change.

View all plugins

Booking.com

Find hotels, homes and more

By Booking BV

Add Booking.com in Claude (opens in new tab)

Expedia

Plan travel: search flights and hotels with real-time prices and maps

By Expedia Group

Add Expedia in Claude (opens in new tab)

Kiwi.com

Search flights in Claude

By Kiwi.com

Add Kiwi.com in Claude (opens in new tab)

AccuWeather®

Hyper-local forecasts & alerts

By AccuWeather Inc.

Add AccuWeather® in Claude (opens in new tab)

lastminute.com

Search, compare and book flights, dynamic packages (flight + hotel) and hotels across global airlines and hotel suppliers.

By lastminute.com

Add lastminute.com in Claude (opens in new tab)

SlickTrip

Search flights, hotels and seats, then get alerted the moment a price drops.

By SlickTrip

Add SlickTrip in Claude (opens in new tab)