Gift Finder by Supraise

Find the right gift for anyone: describe the person and budget and get real products from major retailers, then send it once or set up a recurring surprise. You review and pay on Supraise.

Other plugins

Frontend Design

Frontend design skill for UI/UX implementation

Superpowers

Core skills library for Claude Code: TDD, debugging, collaboration patterns, and proven techniques

Code Review

Automated code review for pull requests using multiple specialized agents with confidence-based scoring

Context7

Upstash Context7 MCP server for up-to-date documentation lookup. Connects to Context7's hosted remote MCP server (https://mcp.context7.com/mcp) — no local Node.js or npx required — to pull version-specific documentation and code examples directly from source repositories into your LLM context. Authenticate with Context7 when prompted.

Code Simplifier

Agent that simplifies and refines code for clarity, consistency, and maintainability while preserving functionality

Playwright

Browser automation and end-to-end testing MCP server by Microsoft. Enables Claude to interact with web pages, take screenshots, fill forms, click elements, and perform automated browser testing workflows.