GIS Cloud

Run your entire GIS workflow in plain language: maps, data, analysis, field apps, and reports

Add to Claude
(opens in new tab)

GIS Cloud is an AI-native, cloud GIS platform. Instead of clicking through a desktop GIS, you describe what you want and Claude does it across your whole account, covering the full lifecycle from field data capture to maps, analysis, apps, and reports.

The GIS Cloud MCP server lets Claude create and style maps and layers, add, edit, and query features, run spatial analysis and structured SQL over your data, build Mobile Data Collection forms for field teams, import files into PostGIS tables, manage tables, datasources, and bookmarks, render live interactive maps, and generate PDF and Excel reports.

It works through a propose-confirm model, so you approve every write and destructive actions are clearly flagged, with account-scoped OAuth access. ISO 27001 certified, serving organizations in 60+ countries.

Where GIS Cloud fits your workflow:

In the field: "Create a Mobile Data Collection form for pothole inspections with severity, surface type, and photo fields, then bind it to a new layer so my crew can start collecting today."

On the map: "Import this CSV of asset locations, put it on a new layer, and color the points by condition rating."

Through analysis: "Find every parcel within 200 meters of the flood zone, then list the ten largest by area."

End to end, in one ask: "Map last month's bridge inspections, flag anything rated poor, and generate a PDF report with the inspector photos and notes."

Tools

  • add_table_columns
  • bind_form_to_layer
  • bulk_update_features
  • create_bookmark
  • create_feature
  • create_form
  • create_layer
  • create_map
  • create_table
  • create_table_row
  • delete_bookmark
  • delete_feature
  • delete_file
  • delete_form
  • delete_layer
  • delete_map
  • delete_table
  • delete_table_row
  • get_attribute_stats
  • get_bookmark
  • get_current_user
  • get_datasource
  • get_feature
  • get_form

Only use plugins from developers you trust. Anthropic does not control which tools developers make available and cannot verify that they will work as intended or that they won’t change.

View all plugins

Notion

Auto-connect

Connect your Notion workspace to search, update, and power workflows across tools

By Notion

Add Notion in Claude (opens in new tab)

Google Drive

Search, read, and upload files instantly

By Google

Add Google Drive in Claude (opens in new tab)

Microsoft 365

Access SharePoint, OneDrive, Outlook, and Teams directly in Claude

By Anthropic

Add Microsoft 365 in Claude (opens in new tab)

Slack

Auto-connect

Send messages, create canvases, and fetch Slack data

By Slack

Add Slack in Claude (opens in new tab)

Atlassian

Auto-connect

Search, read and update Jira, Confluence, Bitbucket, Loom and other Atlassian apps with your existing Atlassian permissions.

By Atlassian

Add Atlassian in Claude (opens in new tab)

Supabase

Auto-connect

Manage databases, authentication, and storage

By Supabase

Add Supabase in Claude (opens in new tab)