GitBook

Comprehensive skill for GitBook documentation — create, manage, and author GitBook sites end-to-end via the GitBook MCP, REST API and Git Sync, plus OpenAPI reference docs and integrations.

Add to Claude
(opens in new tab)

What’s included

  • GitbookConnects to mcp.gitbook.com

  • build-integrationBuild, develop, and publish GitBook integrations — apps that run inside GitBook to add custom blocks, react to events, connect external services via OAuth, and extend the editor. Use this skill whenev…
  • configure-siteCreate and maintain GitBook documentation sites end-to-end — design structure from source content, scaffold a Git monorepo, set up the GitHub/GitLab remote, drive the GitBook API (REST or MCP) to crea…
  • cr-createDrive an end-to-end GitBook docs review flow from the agent through the GitBook MCP server — create a change request, push content (update an existing page AND create a new page), request reviewers, n…
  • cr-reviewReview GitBook change requests from the agent through the GitBook MCP server — the reviewer-side companion to cr-create (the authoring side over the same operations). Discover the change requests that…
  • document-code-changeAutomatically document a change in your product's code. Point it at a ticket, pull request, thread, pasted context, or an existing docs draft, and it finds everything else in the GitBook site that has…
  • write-docsWrite, author, edit, and format GitBook documentation pages in Git-synced repos, IDEs, or any text editor. Use whenever a task involves creating or editing a GitBook markdown page, writing or updating…
  • write-openapiAuthor, configure, structure, and troubleshoot OpenAPI/Swagger API reference documentation in GitBook. Use this whenever a task involves a GitBook OpenAPI block or `{% openapi %}` block, adding or upd…
View all plugins

Atlassian

Auto-connect

Search, read and update Jira, Confluence, Bitbucket, Loom and other Atlassian apps with your existing Atlassian permissions.

Add Atlassian in Claude (opens in new tab)

Superpowers

Core skills library for Claude Code: TDD, debugging, collaboration patterns, and proven techniques

Add Superpowers in Claude (opens in new tab)

Supabase

Auto-connect

Manage databases, authentication, and storage

Add Supabase in Claude (opens in new tab)

Vercel

Auto-connect

Analyze, debug, and manage projects and deployments

Add Vercel in Claude (opens in new tab)

Linear

Auto-connect

Manage issues, projects & team workflows in Linear

Add Linear in Claude (opens in new tab)

Context7

Up-to-date docs for LLMs and AI code editors

Add Context7 in Claude (opens in new tab)