GitHub

Official GitHub MCP server for repository management. Create issues, manage pull requests, review code, search repositories, and interact with GitHub's full API directly from Claude Code.

  • Install in
  • Plugin source View source
  • Installs 319,381

The GitHub plugin connects Claude Code directly to GitHub's platform through the official GitHub MCP server. Manage repositories, issues, pull requests, and workflows without leaving your development environment. Browse code, analyze commits, and understand project structure across all your accessible repositories.

Key capabilities include creating and updating issues and pull requests, reviewing code with AI assistance, monitoring GitHub Actions workflows, analyzing build failures, and managing releases. The plugin also provides security features like examining code scanning findings and reviewing Dependabot alerts.

How to use: After connecting your GitHub account, interact naturally with your repositories. Try prompts like "Create an issue for the login bug in my-app repo", "Review the latest PR on my project", "Show me failed GitHub Actions runs", "Search for repositories about machine learning", or "List open issues assigned to me". The plugin handles authentication and API calls automatically.

Other plugins

Frontend Design

Frontend design skill for UI/UX implementation

Superpowers

Core skills library for Claude Code: TDD, debugging, collaboration patterns, and proven techniques

Code Review

Automated code review for pull requests using multiple specialized agents with confidence-based scoring

Context7

Upstash Context7 MCP server for up-to-date documentation lookup. Connects to Context7's hosted remote MCP server (https://mcp.context7.com/mcp) — no local Node.js or npx required — to pull version-specific documentation and code examples directly from source repositories into your LLM context. Authenticate with Context7 when prompted.

Code Simplifier

Agent that simplifies and refines code for clarity, consistency, and maintainability while preserving functionality

Playwright

Browser automation and end-to-end testing MCP server by Microsoft. Enables Claude to interact with web pages, take screenshots, fill forms, click elements, and perform automated browser testing workflows.