GitHub CLI Health Check

Dual-path daily GitHub CLI health check. Runs as both a Claude Code cloud Routine (native gh access) and a Cowork scheduled task via Desktop Commander (Mac host gh) — redundant on purpose so either path catches a failure in the other. Works around Cowork sandbox api.github.com block (claude-code#37970).

Add to Claude
(opens in new tab)

What’s included

github-cli-health-checkRun a GitHub CLI (gh) health check — verify installation, authentication, list repos, and check API rate limit. Runtime-aware: on the cloud Routine path it uses native `gh`; in Cowork it routes throug…Skill
View all plugins

Supabase

Auto-connect

Manage databases, authentication, and storage

Add Supabase in Claude (opens in new tab)

Vercel

Auto-connect

Analyze, debug, and manage projects and deployments

Add Vercel in Claude (opens in new tab)

Datadog

Auto-connect

Debug and resolve issues using Datadog telemetry

Add Datadog in Claude (opens in new tab)

Sentry

Search, query, and debug errors intelligently

Add Sentry in Claude (opens in new tab)

Atlassian

Auto-connect

Search, read and update Jira, Confluence, Bitbucket, Loom and other Atlassian apps with your existing Atlassian permissions.

Add Atlassian in Claude (opens in new tab)

Superpowers

Core skills library for Claude Code: TDD, debugging, collaboration patterns, and proven techniques

Add Superpowers in Claude (opens in new tab)