GitHub SEO Skill by Devkind
Anthropic verifiedAgent Skill for GitHub SEO: repo audit, search-ready README, pre-publish secret scan, launch order and MCP registry submissions.
- Made by Devkind
Other plugins
Frontend Design
Anthropic verifiedFrontend design skill for UI/UX implementation
Superpowers
Anthropic verifiedCore skills library for Claude Code: TDD, debugging, collaboration patterns, and proven techniques
Code Review
Anthropic verifiedAutomated code review for pull requests using multiple specialized agents with confidence-based scoring
Context7
Anthropic verifiedUpstash Context7 MCP server for up-to-date documentation lookup. Connects to Context7's hosted remote MCP server (https://mcp.context7.com/mcp) — no local Node.js or npx required — to pull version-specific documentation and code examples directly from source repositories into your LLM context. Authenticate with Context7 when prompted.
Code Simplifier
Anthropic verifiedAgent that simplifies and refines code for clarity, consistency, and maintainability while preserving functionality
Playwright
Anthropic verifiedBrowser automation and end-to-end testing MCP server by Microsoft. Enables Claude to interact with web pages, take screenshots, fill forms, click elements, and perform automated browser testing workflows.