GitKraken

This plugin gives Claude access to your real Git and project context: commits, branches, pull requests, and issues across every repo you work in. Ask the agent a question about your work, and it answers from what's actually in your history and your trackers, not what it can guess from the open file. Works with GitHub, GitLab, Azure DevOps, Bitbucket, and Jira.

  • Install in
  • Plugin source View source
  • Installs 98

The GitKraken plugin connects Claude to your real Git and project management context — commits, branches, pull requests, and issues — across every repository you work in. Instead of guessing from the currently open file, Claude can answer questions using your actual history and issue trackers. It works with GitHub, GitLab, Azure DevOps, Bitbucket, and Jira.

Powered by the GitKraken MCP server, the plugin gives Claude access to cross-platform Git data so you can query project status, review history, and track work items without switching tools. It's built by the team behind GitKraken Desktop, GitLens, and the GitKraken CLI — trusted by over 50 million developers.

How to use: Once installed, ask Claude questions about your repositories and project management data. Try prompts like:

  • "Show me issues assigned to me"
  • "Show me pull requests in progress"
  • "Who last modified this file?"
  • "Summarize recent commits on the main branch"
  • "What's the status of my open pull requests across all repos?"

Other plugins

Frontend Design

Frontend design skill for UI/UX implementation

Superpowers

Core skills library for Claude Code: TDD, debugging, collaboration patterns, and proven techniques

Code Review

Automated code review for pull requests using multiple specialized agents with confidence-based scoring

Context7

Upstash Context7 MCP server for up-to-date documentation lookup. Connects to Context7's hosted remote MCP server (https://mcp.context7.com/mcp) — no local Node.js or npx required — to pull version-specific documentation and code examples directly from source repositories into your LLM context. Authenticate with Context7 when prompted.

Code Simplifier

Agent that simplifies and refines code for clarity, consistency, and maintainability while preserving functionality

Playwright

Browser automation and end-to-end testing MCP server by Microsoft. Enables Claude to interact with web pages, take screenshots, fill forms, click elements, and perform automated browser testing workflows.