GitLab

GitLab DevOps platform integration. Manage repositories, merge requests, CI/CD pipelines, issues, and wikis. Full access to GitLab's comprehensive DevOps lifecycle tools.

  • Install in
  • Plugin source View source
  • Installs 40,805

Connect Claude Code directly to your GitLab instance for seamless DevOps integration. This plugin provides full access to GitLab's comprehensive platform, enabling you to manage repositories, work with merge requests, monitor CI/CD pipelines, track issues, and edit wiki documentation—all from within your Claude Code workflow.

Key capabilities include browsing and managing Git repositories, creating and reviewing merge requests, viewing pipeline status and job logs, managing project issues and milestones, and working with project wikis. The integration uses GitLab's official MCP API for reliable, native access to the platform.

How to use: Once installed and authenticated with your GitLab account, you can interact with your GitLab projects naturally. Try prompts like "show me open merge requests in my project," "what's the status of the latest pipeline," "create an issue for the authentication bug," or "list recent commits on the main branch." The plugin works with both GitLab.com and self-managed GitLab instances.

Other plugins

Frontend Design

Frontend design skill for UI/UX implementation

Superpowers

Core skills library for Claude Code: TDD, debugging, collaboration patterns, and proven techniques

Code Review

Automated code review for pull requests using multiple specialized agents with confidence-based scoring

Context7

Upstash Context7 MCP server for up-to-date documentation lookup. Connects to Context7's hosted remote MCP server (https://mcp.context7.com/mcp) — no local Node.js or npx required — to pull version-specific documentation and code examples directly from source repositories into your LLM context. Authenticate with Context7 when prompted.

Code Simplifier

Agent that simplifies and refines code for clarity, consistency, and maintainability while preserving functionality

Playwright

Browser automation and end-to-end testing MCP server by Microsoft. Enables Claude to interact with web pages, take screenshots, fill forms, click elements, and perform automated browser testing workflows.