Givebutter

Manage your fundraising

Add to Claude
(opens in new tab)

Givebutter is the fundraising and donor management platform trusted by tens of thousands of nonprofits. This app connects your Givebutter account to Claude so your team can work with your fundraising data conversationally — no exports, no dashboards, no switching tabs.

Use it to:

- Look up donations, transactions, and payout activity across your campaigns

- Find and summarize donor and contact records, giving history, and engagement

- Check how a campaign, event, or fundraising page is performing

- Pull the numbers you need for board updates, grant reports, and end-of-month reconciliation

Ask things like:

- "How much did we raise in our spring appeal?"

- "Who are our top recurring donors this year?"

- "Summarize new donors from last week."

Claude retrieves the answer directly from your live Givebutter data and respects your existing account permissions — it can only access what your connected account can see.

Built and maintained by Givebutter. Authentication is handled securely through OAuth; you stay in control of access and can disconnect at any time.

Tools

  • givebutter_help_center
  • givebutter_load_entity_context
  • givebutter_query
  • givebutter_who_am_i
  • givebutter_widget_helper

Only use plugins from developers you trust. Anthropic does not control which tools developers make available and cannot verify that they will work as intended or that they won’t change.

View all plugins

Jotform

Create forms, surveys, quizzes & analyze submissions

By Jotform

Add Jotform in Claude (opens in new tab)

Jotform App Builder

Build and manage no-code apps with AI. Create CRM apps, event apps, school apps, and internal tools. Customize layouts, automate workflows, and publish and share apps.

By Jotform Inc.

Add Jotform App Builder in Claude (opens in new tab)

Candid

Research nonprofits and funders using Candid's data

By Candid

Add Candid in Claude (opens in new tab)

Blackbaud

Search, explore, and query Blackbaud data

By Blackbaud

Add Blackbaud in Claude (opens in new tab)

Granted

Discover every grant opportunity in existence.

By Granted AI

Add Granted in Claude (opens in new tab)

Instrumentl

Find, evaluate, and manage your grants

By Instrumentl

Add Instrumentl in Claude (opens in new tab)