GL Reconciler

Finds breaks, traces root cause, routes for sign-off

Add to Claude
(opens in new tab)

What’s included

  • audit-xlsAudit a spreadsheet for formula accuracy, errors, and common mistakes. Scopes to a selected range, a single sheet, or the entire model (including financial-model integrity checks like BS balance, cash…
  • break-traceRoot-cause a reconciliation break to its source transaction or posting — follow the audit trail from the break row back to the originating entry on each side and state what differs and why. Use after…
  • gl-reconReconcile general ledger to subledger for a trade date or period — match at the position or transaction level, surface breaks, and classify each break by likely cause. Use for daily or month-end recon…
  • xlsx-authorProduce a .xlsx file on disk (headless) instead of driving a live Excel workbook — for managed-agent sessions with no open Office app.

  • gl-reconcilerReconciles general ledger to subledger across asset classes for a trade date — finds breaks, traces root cause, and routes the exception report for sign-off. Use for daily or month-end recon runs; not…
View all plugins

Small Business

Pre-built small business workflows to help you run and grow your business. Supports a majority of the tools you already use. You approve every step that touches money or customers. Install and then ask Claude to help you get onboarded.

Add Small Business in Claude (opens in new tab)

Notion

Auto-connect

Connect your Notion workspace to search, update, and power workflows across tools

Add Notion in Claude (opens in new tab)

Stripe

Payment processing and financial infrastructure tools

Add Stripe in Claude (opens in new tab)

Retiring January 2027. Send QuickBooks invoices, estimates, payment links; get reports, bills, customers, leads, payroll, benchmarks and loans. Move to Intuit QuickBooks to keep working in Claude.

Add [Retiring] Intuit QuickBooks in Claude (opens in new tab)

Google Drive

Search, read, and upload files instantly

Add Google Drive in Claude (opens in new tab)

Microsoft 365

Access SharePoint, OneDrive, Outlook, and Teams directly in Claude

Add Microsoft 365 in Claude (opens in new tab)