Glean

Use Glean to search your company's knowledge, chat with Glean Assistant, and discover and use the skills and connected tools available to your organization.

Add to Claude
(opens in new tab)

What’s included

  • Glean PluginRuns on your computer

  • catch-upCatch up on what you missed while away — meetings, decisions, action items, mentions, and important threads from a defined time window. Trigger phrases include "what did I miss", "catch me up", "I was…
  • code-ownersIdentify who owns, maintains, or has expertise in a specific code area — use when asked who to talk to about a system, who to request a code review from, or who has been actively working in a codebase…
  • codebase-contextGather architectural context about an internal system from code and documentation across the organization — use when asked to understand a system's architecture, find its repos, or get an overview bef…
  • find-examplesFind usage examples of an API, library, or code pattern across internal repositories — use when looking for how other teams use an internal API, library, or pattern before implementing something new.
  • find-expertFind subject matter experts on a topic, technology, or internal system by combining real expertise signals (code contributions, document authorship, and meeting or discussion activity) rather than rel…
  • glean_runDiscover and run Glean skills for enterprise app tasks

  • activity-analyzerAnalyzes user activity data to categorize by priority, identify patterns, and extract accomplishments
  • codebase-navigatorNavigates internal code repositories to find implementations, understand patterns, and trace dependencies across systems via Glean code search
  • doc-readerReads and analyzes enterprise documents to extract key information, requirements, or structured summaries
  • enterprise-searcherSearches enterprise knowledge across documents, Slack, email, and other sources to find relevant information on a topic
  • meeting-analyzerSearches and analyzes meeting transcripts to extract decisions, action items, and key discussion points
  • people-finderFinds people by role, expertise, activity, or organizational relationship using employee search and activity signals

  • PreToolUseRuns before a tool call
  • SessionStartRuns when a session starts
View all plugins

Superpowers

Core skills library for Claude Code: TDD, debugging, collaboration patterns, and proven techniques

Add Superpowers in Claude (opens in new tab)

Supabase

Auto-connect

Manage databases, authentication, and storage

Add Supabase in Claude (opens in new tab)

Vercel

Auto-connect

Analyze, debug, and manage projects and deployments

Add Vercel in Claude (opens in new tab)

Context7

Up-to-date docs for LLMs and AI code editors

Add Context7 in Claude (opens in new tab)

Cloudflare

Build websites and applications, and manage your Cloudflare account

Add Cloudflare in Claude (opens in new tab)

Playwright

Browser automation and end-to-end testing MCP server by Microsoft. Enables Claude to interact with web pages, take screenshots, fill forms, click elements, and perform automated browser testing workflows.

Add Playwright in Claude (opens in new tab)