Glean

Bring enterprise context to Claude and your AI tools

Add to Claude
(opens in new tab)

Bring enterprise context to Claude and your AI tools with Glean's Remote MCP server. Search across all your organization's connected data sources—documents, wikis, code repositories, and more. Find employees by name, role, or expertise. Read specific documents, access Gmail and Outlook emails, and lookup meeting details. Custom agent workflows enable powerful automation tailored to your organization. Make Glean your AI assistant's enterprise memory—ensuring Claude and other MCP-enabled applications have deep knowledge of your company's context wherever you work.

Tools

  • search
  • code_search
  • employee_search
  • chat
  • gmail_search
  • outlook_search
  • meeting_lookup
  • read_document

Only use plugins from developers you trust. Anthropic does not control which tools developers make available and cannot verify that they will work as intended or that they won’t change.

View all plugins

Wispr Flow

Auto-connect

Your meetings, notes, and tasks from Wispr Flow — now native context for Claude.

By Wispr Flow

Add Wispr Flow in Claude (opens in new tab)

Notion

Auto-connect

Connect your Notion workspace to search, update, and power workflows across tools

By Notion

Add Notion in Claude (opens in new tab)

Atlassian

Auto-connect

Search, read and update Jira, Confluence, Bitbucket, Loom and other Atlassian apps with your existing Atlassian permissions.

By Atlassian

Add Atlassian in Claude (opens in new tab)

HubSpot

Auto-connect

CRM context for every answer, insight, and action

By HubSpot

Add HubSpot in Claude (opens in new tab)

Linear

Auto-connect

Manage issues, projects & team workflows in Linear

By Linear (Linear Orbit, Inc.)

Add Linear in Claude (opens in new tab)

Granola

Auto-connect

The AI notepad for meetings, now in Claude. Ask about your notes, transcripts and meeting context.

By Granola

Add Granola in Claude (opens in new tab)