Glean Dev Docs
Anthropic verifiedSearch the public Glean developer documentation — APIs, SDKs, MCP, and integration guides for building with Glean.
Other plugins
Frontend Design
Anthropic verifiedFrontend design skill for UI/UX implementation
Superpowers
Anthropic verifiedCore skills library for Claude Code: TDD, debugging, collaboration patterns, and proven techniques
Code Review
Anthropic verifiedAutomated code review for pull requests using multiple specialized agents with confidence-based scoring
Context7
Anthropic verifiedUpstash Context7 MCP server for up-to-date documentation lookup. Connects to Context7's hosted remote MCP server (https://mcp.context7.com/mcp) — no local Node.js or npx required — to pull version-specific documentation and code examples directly from source repositories into your LLM context. Authenticate with Context7 when prompted.
Code Simplifier
Anthropic verifiedAgent that simplifies and refines code for clarity, consistency, and maintainability while preserving functionality
Playwright
Anthropic verifiedBrowser automation and end-to-end testing MCP server by Microsoft. Enables Claude to interact with web pages, take screenshots, fill forms, click elements, and perform automated browser testing workflows.