GleanMark

Live USPTO trademark search, conflict screening, and TTAB and office-action research across 14M records.

Add to Claude
(opens in new tab)

GleanMark gives Claude live access to the U.S. trademark record: over 14 million USPTO filings, plus TTAB (Trademark Trial and Appeal Board) proceedings and Board opinions. Ask whether a name is already taken in a category, who owns a mark, how often an owner opposes other applications, why an application was refused, how many applications were filed in a year, or who the top filers are in a class. Results cite real USPTO serial and registration numbers and link back to gleanmark.com. Public research needs no account. Signed in with a GleanMark account, Claude can also run knockout searches and read the user's own portfolios, clients and deadlines, within the user's plan. Nothing is filed, edited, deleted or paid for; four research tools (prosecution history analysis, TTAB proceeding analysis, Office Action research and TTAB pleading research) save their analysis to the user's GleanMark account so it can be reopened. Every other tool only reads. Built for trademark attorneys, paralegals, brand owners and researchers.

Tools

  • analyze_portfolio_risk
  • analyze_prosecution_history
  • analyze_ttab_proceeding
  • check_brand_availability
  • check_domain_availability
  • compare_marks
  • count_filings_by_period
  • count_trademarks_by_attributes
  • fetch
  • get_chain_of_title
  • get_cited_mark_history
  • get_class_relationships
  • get_client_portfolios
  • get_client_ttab_activity
  • get_coexistence_evidence
  • get_cohort_event_intervals
  • get_correspondent_marks
  • get_correspondent_specialization
  • get_crowded_field_evidence
  • get_deadline_satisfaction_mapping
  • get_disclaimer_evidence
  • get_event_code_reference
  • get_event_status_mapping
  • get_fame_profile

Only use plugins from developers you trust. Anthropic does not control which tools developers make available and cannot verify that they will work as intended or that they won’t change.

View all plugins

Notion

Auto-connect

Connect your Notion workspace to search, update, and power workflows across tools

By Notion

Add Notion in Claude (opens in new tab)

Wispr Flow

Auto-connect

Your meetings, notes, and tasks from Wispr Flow — now native context for Claude.

By Wispr Flow

Add Wispr Flow in Claude (opens in new tab)

Google Cloud BigQuery

BigQuery: Advanced analytical insights for agents

By Google

Add Google Cloud BigQuery in Claude (opens in new tab)

Atlassian

Auto-connect

Search, read and update Jira, Confluence, Bitbucket, Loom and other Atlassian apps with your existing Atlassian permissions.

By Atlassian

Add Atlassian in Claude (opens in new tab)

Supabase

Auto-connect

Manage databases, authentication, and storage

By Supabase

Add Supabase in Claude (opens in new tab)

HubSpot

Auto-connect

CRM context for every answer, insight, and action

By HubSpot

Add HubSpot in Claude (opens in new tab)