Gleap

Work your Gleap support queue from Claude: triage the inbox and draft grounded replies to tickets, sent only after you approve them.

Add to Claude
(opens in new tab)

What’s included

  • GleapConnects to mcp.gleap.ai

  • draft-support-replyDraft a reply to a Gleap support ticket, grounded in the help center and the customer's history. Use when asked to answer, reply to, or respond to a ticket, or to write a customer response.
  • triage-inboxTriage the Gleap support inbox — find what needs attention now, group it by theme, and propose an assignment and priority for each ticket. Use when asked to triage, review the queue, check what's wait…
View all plugins

Atlassian

Auto-connect

Search, read and update Jira, Confluence, Bitbucket, Loom and other Atlassian apps with your existing Atlassian permissions.

Add Atlassian in Claude (opens in new tab)

HubSpot

Auto-connect

CRM context for every answer, insight, and action

Add HubSpot in Claude (opens in new tab)

Linear

Auto-connect

Manage issues, projects & team workflows in Linear

Add Linear in Claude (opens in new tab)

Asana

Auto-connect

Connect to Asana to coordinate tasks, projects, and goals

Add Asana in Claude (opens in new tab)

ClickUp

Auto-connect

Project management & collaboration for teams & agents

Add ClickUp in Claude (opens in new tab)

monday.com

Auto-connect

monday.com project management & CRM for projects, tasks, portfolios, boards, workflows, milestones, dependencies, forms, dashboards, cross-project portfolio status, and critical paths.

Add monday.com in Claude (opens in new tab)