GLG

Expert intelligence, instantly in your workflow

Add to Claude
(opens in new tab)

GLG gives you instant access to the world's largest expert network directly in Claude. Search thousands of expert transcripts, explore insights across industries, and review content from your own research calls — all without leaving your workflow. Every response is grounded in named, verified experts from moderated GLG-hosted conversations, giving you the primary intelligence you need to make faster, more confident decisions.

Tools

  • Download Call Transcript
  • Download Library Transcript
  • RSVP to Event
  • Expert Profile
  • Search Experts
  • Get Call Transcript
  • Library Event Details
  • Library Transcript
  • My Calls
  • Search Library
  • My Projects
  • Search My Calls
  • My Account

Only use plugins from developers you trust. Anthropic does not control which tools developers make available and cannot verify that they will work as intended or that they won’t change.

View all plugins

Google Drive

Search, read, and upload files instantly

By Google

Add Google Drive in Claude (opens in new tab)

Microsoft 365

Access SharePoint, OneDrive, Outlook, and Teams directly in Claude

By Anthropic

Add Microsoft 365 in Claude (opens in new tab)

Slack

Auto-connect

Send messages, create canvases, and fetch Slack data

By Slack

Add Slack in Claude (opens in new tab)

Notion

Auto-connect

Connect your Notion workspace to search, update, and power workflows across tools

By Notion

Add Notion in Claude (opens in new tab)

Atlassian

Auto-connect

Search, read and update Jira, Confluence, Bitbucket, Loom and other Atlassian apps with your existing Atlassian permissions.

By Atlassian

Add Atlassian in Claude (opens in new tab)

Linear

Auto-connect

Manage issues, projects & team workflows in Linear

By Linear (Linear Orbit, Inc.)

Add Linear in Claude (opens in new tab)