Glovo

Anything delivered in minutes

Add to Claude
(opens in new tab)

Glovo in Claude helps you find anything you need in your city and get it delivered wherever you are in just minutes. Just ask in your own words for what you need: skincare, gifts, clothes, electronics, pet supplies, supermarkets, or even flowers.

You can also refine results by budget, brand, features, ratings, and your preferred stores, and view live availability, prices, and store details.

When you're ready to order, Claude takes you directly to the Glovo app or website to complete your purchase. As easy as that.

Tools

  • search_products
  • render_products_carousel

Only use plugins from developers you trust. Anthropic does not control which tools developers make available and cannot verify that they will work as intended or that they won’t change.

View all plugins

Zillow

Search homes, rentals, neighborhoods, and affordability

By Zillow Inc.

Add Zillow in Claude (opens in new tab)

Squarespace

Find a domain name for your next idea, and run your Squarespace store's orders, products and customers, all from Claude.

By Squarespace

Add Squarespace in Claude (opens in new tab)

SlickTrip

Search flights, hotels and seats, then get alerted the moment a price drops.

By SlickTrip

Add SlickTrip in Claude (opens in new tab)

Kajabi

Build and grow your Kajabi business with Claude

By Kajabi

Add Kajabi in Claude (opens in new tab)

Bling MCP

Access and manage your Bling directly in Claude.

By Bling

Add Bling MCP in Claude (opens in new tab)

Adspirer Search Ads

PPC and paid search agent for Google Ads and Microsoft Advertising (Bing Ads) — does competitor ads research, plans, launches, and autonomously runs your search advertising campaigns.

By Adspirer

Add Adspirer Search Ads in Claude (opens in new tab)