Gmail

Draft replies, summarize threads, & search your inbox

Add to Claude
(opens in new tab)

Connect Gmail to Claude to quickly find important emails and understand long conversations. Claude can search through your messages, read entire email threads to give you context, and help you stay on top of your inbox. Perfect for finding that message you remember sending, catching up on email chains you missed, or preparing for meetings.

Tools

  • apply_sensitive_message_label
  • apply_sensitive_thread_label
  • create_draft
  • create_filter
  • create_label
  • delete_label
  • forward
  • get_message
  • get_thread
  • label_message
  • label_thread
  • list_drafts
  • list_filters
  • list_labels
  • mark_message_spam
  • mark_thread_spam
  • reply
  • search_threads
  • send_message
  • trash_message
  • trash_thread
  • unlabel_message
  • unlabel_thread
  • unmark_message_spam

Only use plugins from developers you trust. Anthropic does not control which tools developers make available and cannot verify that they will work as intended or that they won’t change.

View all plugins

Microsoft 365

Access SharePoint, OneDrive, Outlook, and Teams directly in Claude

By Anthropic

Add Microsoft 365 in Claude (opens in new tab)

Granola

The AI notepad for meetings, now in Claude. Ask about your notes, transcripts and meeting context.

By Granola

Add Granola in Claude (opens in new tab)

Wispr Flow

Your meetings, notes, and tasks from Wispr Flow — now native context for Claude.

By Wispr Flow

Add Wispr Flow in Claude (opens in new tab)

ClickUp

Project management & collaboration for teams & agents

By ClickUp

Add ClickUp in Claude (opens in new tab)

Schedule posts, analyze, and manage social media with AI

By Metricool

Add Metricool Social Media Management in Claude (opens in new tab)

PlaceCall

Make phone calls to US businesses with an AI caller: book a table, an appointment or a restaurant reservation, or ask a question. You confirm each call and get back what they said.

By VOYGR

Add PlaceCall in Claude (opens in new tab)