GoCardless

Build GoCardless payment API integrations

Add to Claude
(opens in new tab)

Get intelligent, context-aware guidance for building GoCardless payment integrations directly from Claude. The GoCardless MCP provides comprehensive knowledge of API endpoints, integration patterns, webhooks, and code samples across all supported languages. Use it to generate integration code, set up payment pages, handle recurring billing, and follow best practices for error handling and security.

Tools

  • integrate_with_gocardless
  • read_gocardless_resource

Only use plugins from developers you trust. Anthropic does not control which tools developers make available and cannot verify that they will work as intended or that they won’t change.

View all plugins

Vercel

Auto-connect

Analyze, debug, and manage projects and deployments

By Vercel

Add Vercel in Claude (opens in new tab)

Context7

Up-to-date docs for LLMs and AI code editors

By Context7

Add Context7 in Claude (opens in new tab)

Microsoft Learn

Search trusted Microsoft docs to power your development

By Microsoft

Add Microsoft Learn in Claude (opens in new tab)

Atlassian

Auto-connect

Search, read and update Jira, Confluence, Bitbucket, Loom and other Atlassian apps with your existing Atlassian permissions.

By Atlassian

Add Atlassian in Claude (opens in new tab)

Supabase

Auto-connect

Manage databases, authentication, and storage

By Supabase

Add Supabase in Claude (opens in new tab)

Linear

Auto-connect

Manage issues, projects & team workflows in Linear

By Linear (Linear Orbit, Inc.)

Add Linear in Claude (opens in new tab)