GoDaddy

Find domains, explore products, set up email, and manage your GoDaddy store — all from chat.

Add to Claude
(opens in new tab)

Start with a business idea to see available domains and explore services to get your small business running. No account required. Build a cart and pay on GoDaddy.com.

If you're already a customer, you can manage an existing storefront or set up new mailboxes.

Tools

  • check_domain_availability
  • suggest_domains
  • add_store_collection_products
  • add_store_product_media
  • add_store_product_to_collections
  • add_store_variant_attribute_values
  • adjust_store_inventory
  • archive_store_collection
  • archive_store_product
  • archive_store_variant
  • archive_store_variants
  • check_mailbox_eligibility
  • commit_store_inventory
  • create_cart
  • get_cart
  • update_cart
  • create_mailbox
  • create_store_collection
  • create_store_location
  • create_store_product
  • create_store_products
  • create_store_variant
  • create_store_variant_price
  • create_store_variants

Only use plugins from developers you trust. Anthropic does not control which tools developers make available and cannot verify that they will work as intended or that they won’t change.

View all plugins

Shopify

Build, manage, and analyze your Shopify store

Add Shopify in Claude (opens in new tab)

HubSpot

Auto-connect

CRM context for every answer, insight, and action

Add HubSpot in Claude (opens in new tab)

Firecrawl

Search and extract web data

Add Firecrawl in Claude (opens in new tab)

Playwright

Browser automation and end-to-end testing MCP server by Microsoft. Enables Claude to interact with web pages, take screenshots, fill forms, click elements, and perform automated browser testing workflows.

Add Playwright in Claude (opens in new tab)

Netlify

Create, deploy, manage, and secure websites on Netlify.

Add Netlify in Claude (opens in new tab)

Lovable

Auto-connect

Build, iterate, inspect, and deploy Lovable apps

Add Lovable in Claude (opens in new tab)