Godot Game Design

Describe a game and get it finished in Godot: a Windows program, an Android app or a web page you can send to friends.

Add to Claude
(opens in new tab)

What’s included

  • Pagespool Game Builder for GodotConnects to api.pagespool.com

  • godot-game-designUse when someone wants a game, a mechanic or a script made with Godot or GDScript, asks how to do or fix something in a Godot project, or pastes GDScript or a Godot error, also with C# or an add-on. A…
View all plugins

Figma

Auto-connect

Generate diagrams and better code from Figma context

Add Figma in Claude (opens in new tab)

Design

Accelerate design workflows — critique, design system management, UX writing, accessibility audits, research synthesis, and dev handoff. From exploration to pixel-perfect specs.

Add Design in Claude (opens in new tab)

Canva

Auto-connect

Search, create, autofill, and export Canva designs

Add Canva in Claude (opens in new tab)

Superpowers

Core skills library for Claude Code: TDD, debugging, collaboration patterns, and proven techniques

Add Superpowers in Claude (opens in new tab)

Supabase

Auto-connect

Manage databases, authentication, and storage

Add Supabase in Claude (opens in new tab)

Frontend Design

Frontend design skill for UI/UX implementation

Add Frontend Design in Claude (opens in new tab)