GoMarble

GoMarble's paid media agent inside Claude. Connect Meta, Google, TikTok, LinkedIn and Microsoft Ads with GA4, Shopify, Klaviyo and Search Console, then ask what changed and why. Diagnose performance, analyze winning creative, research competitor ads, write creative briefs, cut wasted spend, shift budget, launch and edit Meta and Google campaigns, build reports, and set up agents that watch your accounts on a schedule. Changes are proposed first and applied only after you approve them, within

Other plugins

Frontend Design

Frontend design skill for UI/UX implementation

Superpowers

Core skills library for Claude Code: TDD, debugging, collaboration patterns, and proven techniques

Code Review

Automated code review for pull requests using multiple specialized agents with confidence-based scoring

Context7

Upstash Context7 MCP server for up-to-date documentation lookup. Connects to Context7's hosted remote MCP server (https://mcp.context7.com/mcp) — no local Node.js or npx required — to pull version-specific documentation and code examples directly from source repositories into your LLM context. Authenticate with Context7 when prompted.

Code Simplifier

Agent that simplifies and refines code for clarity, consistency, and maintainability while preserving functionality

Playwright

Browser automation and end-to-end testing MCP server by Microsoft. Enables Claude to interact with web pages, take screenshots, fill forms, click elements, and perform automated browser testing workflows.