Gong brings deep revenue insights into your Claude workflows, helping teams ask questions, generate briefs, and surface risks, objections, next steps, and stakeholder context from Gong AI OS data.

Tools

  • ask_account
  • ask_deal
  • generate_brief

Only use plugins from developers you trust. Anthropic does not control which tools developers make available and cannot verify that they will work as intended or that they won’t change.

View all plugins

HubSpot

Auto-connect

CRM context for every answer, insight, and action

By HubSpot

Add HubSpot in Claude (opens in new tab)

Apollo.io

Auto-connect

Find leads by hiring and funding signals, enrich contacts, and manage outreach sequences

By Apollo.io

Add Apollo.io in Claude (opens in new tab)

Shopify

Build, manage, and analyze your Shopify store

By Shopify

Add Shopify in Claude (opens in new tab)

monday.com

Auto-connect

monday.com project management & CRM for projects, tasks, portfolios, boards, workflows, milestones, dependencies, forms, dashboards, cross-project portfolio status, and critical paths.

By monday.com

Add monday.com in Claude (opens in new tab)

Retiring January 2027. Send QuickBooks invoices, estimates, payment links; get reports, bills, customers, leads, payroll, benchmarks and loans. Move to Intuit QuickBooks to keep working in Claude.

By Intuit QuickBooks

Add [Retiring] Intuit QuickBooks in Claude (opens in new tab)

Salesforce - Beta

Sell, serve, and operate at scale with Salesforce.

By Salesforce

Add Salesforce - Beta in Claude (opens in new tab)