GoodMem

GoodMem: AI memory infrastructure. Python SDK and MCP tools manage embedders, spaces, memories via natural language.

GoodMem provides memory infrastructure for AI agents, enabling storage, retrieval, and semantic search over vector embeddings. The plugin exposes 41 MCP tools across 10 functional namespaces — covering embedder management, memory spaces, semantic retrieval, LLM and reranker registration, OCR, and administration. A built-in registry of 79 models (29 embedders, 34 LLMs, 16 rerankers) auto-infers provider types, endpoints, and dimensionality from a model identifier, reducing manual setup.

The plugin supports two usage modes. You can perform GoodMem operations directly through natural language — Claude will invoke the underlying MCP tools to create embedders, manage memory spaces, store documents, and run semantic searches. Alternatively, you can ask Claude to generate Python scripts using the GoodMem SDK for building complete RAG pipelines and retrieval applications.

Supported providers include OpenAI, Cohere, Voyage, Google, Jina, Anthropic, and Mistral for embeddings, language models, and rerankers. SaaS provider credentials are validated before API calls, with clear error messages for missing keys. Configuration can be done via environment variables or interactively in chat.

How to use: After installing, configure your GoodMem credentials by setting GOODMEM_BASE_URL and GOODMEM_API_KEY environment variables, or say "configure GoodMem" to set them interactively. Then try prompts like: "Create an embedder using OpenAI text-embedding-3-small", "Create a memory space called 'project-docs' and ingest this file", "Search my memories for authentication error handling", or "Write a Python RAG pipeline using the GoodMem SDK". Use /goodmem:help for setup guidance, /goodmem:mcp for the full MCP tools reference, and /goodmem:python for Python SDK documentation.

Other plugins

Frontend Design

Frontend design skill for UI/UX implementation

Superpowers

Core skills library for Claude Code: TDD, debugging, collaboration patterns, and proven techniques

Code Review

Automated code review for pull requests using multiple specialized agents with confidence-based scoring

Context7

Upstash Context7 MCP server for up-to-date documentation lookup. Connects to Context7's hosted remote MCP server (https://mcp.context7.com/mcp) — no local Node.js or npx required — to pull version-specific documentation and code examples directly from source repositories into your LLM context. Authenticate with Context7 when prompted.

Code Simplifier

Agent that simplifies and refines code for clarity, consistency, and maintainability while preserving functionality

Playwright

Browser automation and end-to-end testing MCP server by Microsoft. Enables Claude to interact with web pages, take screenshots, fill forms, click elements, and perform automated browser testing workflows.