Goodnotes

Turn AI insights into documents

Add to Claude
(opens in new tab)

Goodnotes instantly converts AI conversations into editable Goodnotes files. Create custom vector graphics and illustrations from SVG code for freeform drawings, icons, logos, and artistic designs. Generate structured diagrams from Mermaid syntax including flowcharts, mindmaps, and timelines. Render markdown content as beautifully formatted rich text documents. Whether you've got text, flowcharts, or images, move your ideas from the chat to the page to refine, annotate, and share in the Goodnotes app.

Tools

  • draw_svg_image
  • generate_mermaid_diagram
  • create_markdown_text_document

Only use plugins from developers you trust. Anthropic does not control which tools developers make available and cannot verify that they will work as intended or that they won’t change.

View all plugins

Google Calendar

Manage your schedule and coordinate meetings effortlessly

By Google

Add Google Calendar in Claude (opens in new tab)

Google Drive

Search, read, and upload files instantly

By Google

Add Google Drive in Claude (opens in new tab)

Microsoft 365

Access SharePoint, OneDrive, Outlook, and Teams directly in Claude

By Anthropic

Add Microsoft 365 in Claude (opens in new tab)

monday.com

monday.com project management & CRM for projects, tasks, portfolios, boards, workflows, milestones, dependencies, forms, dashboards, cross-project portfolio status, and critical paths.

By monday.com

Add monday.com in Claude (opens in new tab)

Zoom for Claude

Search, recap, and act on your Zoom meetings

By Zoom

Add Zoom for Claude in Claude (opens in new tab)

ElevenLabs

Manage your ElevenAgents voice agents in your chat

By ElevenLabs

Add ElevenLabs in Claude (opens in new tab)