Google Ads by Markifact

Create, manage and report on Google Ads in Claude. Markifact's Google Ads MCP builds Search and Performance Max campaigns and responsive search ads, manages budgets, bids, keywords and negatives, and runs reports and audits. Every change waits for your approval.

Add to Claude
(opens in new tab)
  • Developer tierVerified plugins come from developers whose identity Anthropic has verified. Learn more. Verified
  • Made by Markifact
  • Categories Marketing, APIs

What’s included

  • MarkifactConnects to api.markifact.com

  • getting-startedLearn how to use the Markifact plugin to discover and run marketing operations, select connections and accounts, and work with files. Use for onboarding or guidance on the plugin's workflow.
  • google-adsWork with Google Ads through Markifact. Use for Google Ads reports, account audits, search term and wasted spend reviews, keyword research, and changes to campaigns, ad groups, keywords, budgets, bids…
  • google-ads-auditRun a full Google Ads audit through Markifact. Use when the user asks to audit a Google Ads account. Scores 52 Google Ads audit checks as Pass, Evaluate or Fail across account settings, conversion tra…
View all plugins

Schedule posts, analyze, and manage social media with AI

Add Metricool Social Media Management in Claude (opens in new tab)

Windsor.ai

Instagram, Meta Ads, Google Ads, Google Analytics, Google Search Console, Google Business Profile, YouTube, TikTok, LinkedIn & 350+ sources. Report on them and manage ads and posts.

Add Windsor.ai in Claude (opens in new tab)

Small Business

Pre-built small business workflows to help you run and grow your business. Supports a majority of the tools you already use. You approve every step that touches money or customers. Install and then ask Claude to help you get onboarded.

Add Small Business in Claude (opens in new tab)

Windsor.ai for Social Media

Analyze and post organic social content across Instagram, Facebook, TikTok, YouTube, LinkedIn, Threads and Google Business Profile. Reply to comments and reviews, update videos and listings.

Add Windsor.ai for Social Media in Claude (opens in new tab)

Analyze Instagram, Meta Ads (Facebook Ads), Google Ads, Google Analytics 4, YouTube, Search Console, TikTok, Google Business Profile and Facebook Pages in Claude, Cowork and Claude Code through Windsor.ai, along with LinkedIn, Shopify, Google Merchant Center, Amazon, Threads, Microsoft Ads, GoHighLevel, HubSpot, Salesforce, Stripe and the rest of Windsor.ai's 350+ sources, and make changes on many of them. Report on campaigns, keywords, search terms, quality score, impression share, ROAS and

Add Windsor.ai Ads and Marketing Data in Claude (opens in new tab)

Adspirer

Cross-platform ad management for Google Ads, Meta Ads, TikTok Ads, and LinkedIn Ads. 91 tools for keyword research, campaign creation, performance analysis, and budget optimization.

Add Adspirer in Claude (opens in new tab)