Google Ads Optimizer - Automations.app

Audit Google Ads campaigns, validate conversion tracking, and prioritize profitable improvements from exports or authorized read-only reports. Includes 10 instruction-only skills.

Add to Claude
(opens in new tab)
  • Developer tierVerified plugins come from developers whose identity Anthropic has verified. Learn more. Verified
  • Made by Automations.app
  • Categories Marketing, APIs

What’s included

  • google-ads-action-planTurn a Google Ads audit into a prioritized, review-ready optimization plan with evidence, owners and guardrails.
  • google-ads-auditRun a Google Ads audit or triage an account-wide performance drop and prioritize fixes across campaigns.
  • google-ads-budget-biddingReview Google Ads budget pacing, impression share, bid strategies, target CPA or target ROAS, and reallocation options.
  • google-ads-conversion-qaDiagnose inaccurate or missing Google Ads conversions, duplicate actions, tracking lag, and poor lead quality.
  • google-ads-creative-landing-pagesReview Google Ads Search ad relevance, draft responsive search ad concepts, and diagnose post-click friction.
  • google-ads-experimentsDesign or interpret a Google Ads experiment, including test split, decision threshold, guardrails and conversion lag.
View all plugins

Schedule posts, analyze, and manage social media with AI

Add Metricool Social Media Management in Claude (opens in new tab)

Windsor.ai

Instagram, Meta Ads, Google Ads, Google Analytics, Google Search Console, Google Business Profile, YouTube, TikTok, LinkedIn & 350+ sources. Report on them and manage ads and posts.

Add Windsor.ai in Claude (opens in new tab)

Small Business

Pre-built small business workflows to help you run and grow your business. Supports a majority of the tools you already use. You approve every step that touches money or customers. Install and then ask Claude to help you get onboarded.

Add Small Business in Claude (opens in new tab)

Windsor.ai for Social Media

Analyze and post organic social content across Instagram, Facebook, TikTok, YouTube, LinkedIn, Threads and Google Business Profile. Reply to comments and reviews, update videos and listings.

Add Windsor.ai for Social Media in Claude (opens in new tab)

Analyze Instagram, Meta Ads (Facebook Ads), Google Ads, Google Analytics 4, YouTube, Search Console, TikTok, Google Business Profile and Facebook Pages in Claude, Cowork and Claude Code through Windsor.ai, along with LinkedIn, Shopify, Google Merchant Center, Amazon, Threads, Microsoft Ads, GoHighLevel, HubSpot, Salesforce, Stripe and the rest of Windsor.ai's 350+ sources, and make changes on many of them. Report on campaigns, keywords, search terms, quality score, impression share, ROAS and

Add Windsor.ai Ads and Marketing Data in Claude (opens in new tab)

Adspirer

Cross-platform ad management for Google Ads, Meta Ads, TikTok Ads, and LinkedIn Ads. 91 tools for keyword research, campaign creation, performance analysis, and budget optimization.

Add Adspirer in Claude (opens in new tab)