Google Analytics by Markifact

Report on and configure Google Analytics in Claude. Markifact's Google Analytics MCP pulls GA4 traffic, conversion, funnel and real-time reports, audits tracking, and manages key events, custom dimensions, audiences and property settings. Every change waits for your approval.

Add to Claude
(opens in new tab)
  • Developer tierVerified plugins come from developers whose identity Anthropic has verified. Learn more. Verified
  • Made by Markifact
  • Categories Marketing, Websites

What’s included

  • MarkifactConnects to api.markifact.com

  • getting-startedLearn how to use the Markifact plugin to discover and run marketing operations, select connections and accounts, and work with files. Use for onboarding or guidance on the plugin's workflow.
  • google-analyticsWork with Google Analytics 4 (GA4) through Markifact. Use for GA4 reports, funnels, real-time data, tracking audits, and changes to key events, custom dimensions and metrics, audiences, data streams a…
View all plugins

Shopify

Build, manage, and analyze your Shopify store

Add Shopify in Claude (opens in new tab)

HubSpot

Auto-connect

CRM context for every answer, insight, and action

Add HubSpot in Claude (opens in new tab)

Firecrawl

Search and extract web data

Add Firecrawl in Claude (opens in new tab)

Schedule posts, analyze, and manage social media with AI

Add Metricool Social Media Management in Claude (opens in new tab)

Windsor.ai

Instagram, Meta Ads, Google Ads, Google Analytics, Google Search Console, Google Business Profile, YouTube, TikTok, LinkedIn & 350+ sources. Report on them and manage ads and posts.

Add Windsor.ai in Claude (opens in new tab)

Playwright

Browser automation and end-to-end testing MCP server by Microsoft. Enables Claude to interact with web pages, take screenshots, fill forms, click elements, and perform automated browser testing workflows.

Add Playwright in Claude (opens in new tab)