Google Analytics Skills – Automations.app

12 GA4 skills for traffic and attribution, key events, funnels, ecommerce, tagging audits, report QA, Data API, and BigQuery reconciliation.

Add to Claude
(opens in new tab)
  • Developer tierVerified plugins come from developers whose identity Anthropic has verified. Learn more. Verified
  • Made by Automations.app
  • Categories Data, APIs, Databases

What’s included

  • ga4-attribution-comparisonExplain differences among GA4 event attribution, session acquisition, first-touch acquisition and Ads reporting. Use to reconcile credit, not equate platform conversions.
  • ga4-bigquery-reconciliationPlan aggregate GA4 BigQuery export queries, then reconcile export metrics with the GA4 interface or Data API. Use for read-only comparison, not to change export configuration.
  • ga4-campaign-tagging-auditAudit existing URLs and draft a consistent UTM scheme for GA4 acquisition reporting. Use for attribution hygiene, not for automatically changing active links.
  • ga4-data-api-report-planningDraft Google Analytics Data API read-only report requests and validate dimension/metric compatibility, aggregation, pagination and quota. Use for API query specs and response QA.
  • ga4-ecommerce-reportingAnalyze GA4 purchases, checkout, products and revenue using aggregate data. Use for ecommerce KPI reviews, reconciliation or instrumentation QA.
  • ga4-events-and-key-eventsAudit GA4 event counts, taxonomy, parameter availability, and key-event trends. Use to diagnose count changes or draft measurement specifications without changing settings.
View all plugins

Small Business

Pre-built small business workflows to help you run and grow your business. Supports a majority of the tools you already use. You approve every step that touches money or customers. Install and then ask Claude to help you get onboarded.

Add Small Business in Claude (opens in new tab)

Notion

Auto-connect

Connect your Notion workspace to search, update, and power workflows across tools

Add Notion in Claude (opens in new tab)

Supabase

Auto-connect

Manage databases, authentication, and storage

Add Supabase in Claude (opens in new tab)

Cloudflare

Build websites and applications, and manage your Cloudflare account

Add Cloudflare in Claude (opens in new tab)

Airtable

Bring your structured data to Claude

Add Airtable in Claude (opens in new tab)

Lovable

Auto-connect

Build, iterate, inspect, and deploy Lovable apps

Add Lovable in Claude (opens in new tab)