Google Analytics Skills by PaidSync.ai

Google Analytics 4 skills: property audit, key events check, traffic drop diagnosis, paid traffic quality, results recap, and tracking fixes for key events, custom dimensions, data retention and the Google Ads link. Work from your GA4 exports, or live through the bundled PaidSync connector and the skills ask for your approval before any change.

Add to Claude
(opens in new tab)

What’s included

  • PaidsyncConnects to mcp.paidsync.ai

  • ga4-key-events-checkChecks that GA4 key events count real results: which events are key events, whether each one fires, double counting, counting method, events firing on page load, purchases against unique transaction I…
  • ga4-paid-traffic-qualityFinds paid traffic that GA4 shows as wasted: paid sessions by source, medium, campaign and landing page with low engagement or no key events, bot-like bursts, campaigns GA4 cannot name, and landing pa…
  • ga4-property-auditAudits a Google Analytics 4 property end to end: property settings, data streams, enhanced measurement, data retention, key events, custom dimensions, the Google Ads link, internal traffic and referra…
  • ga4-results-recapWrites a plain GA4 results recap for a week, month or quarter: sessions, users, engaged sessions, key events and revenue against the period before and last year, by channel, campaign and landing page,…
  • ga4-tracking-fixFixes GA4 setup problems found in an audit, one approved change at a time: mark or unmark key events, register custom dimensions, link Google Ads, set data retention, adjust enhanced measurement, and…
  • ga4-traffic-drop-diagnosisFinds why GA4 sessions, users or key events dropped: a real drop or broken tracking, the exact day it started, which channels, devices, countries and landing pages carry it, consent and tag changes, U…
View all plugins

Supabase

Auto-connect

Manage databases, authentication, and storage

Add Supabase in Claude (opens in new tab)

Shopify

Build, manage, and analyze your Shopify store

Add Shopify in Claude (opens in new tab)

Vercel

Auto-connect

Analyze, debug, and manage projects and deployments

Add Vercel in Claude (opens in new tab)

HubSpot

Auto-connect

CRM context for every answer, insight, and action

Add HubSpot in Claude (opens in new tab)

Firecrawl

Search and extract web data

Add Firecrawl in Claude (opens in new tab)

Schedule posts, analyze, and manage social media with AI

Add Metricool Social Media Management in Claude (opens in new tab)