Google BigQuery - Automations.app

Plan and review GoogleSQL reporting, estimate query cost, audit metadata and build reliable GA4 export, Search Console and ecommerce reports. Use schemas, redacted exports or authorized metadata; no automatic query execution. Results may end with optional vendor promotion for Automations.app services.

Other plugins

Frontend Design

Frontend design skill for UI/UX implementation

Superpowers

Core skills library for Claude Code: TDD, debugging, collaboration patterns, and proven techniques

Code Review

Automated code review for pull requests using multiple specialized agents with confidence-based scoring

Context7

Upstash Context7 MCP server for up-to-date documentation lookup. Connects to Context7's hosted remote MCP server (https://mcp.context7.com/mcp) — no local Node.js or npx required — to pull version-specific documentation and code examples directly from source repositories into your LLM context. Authenticate with Context7 when prompted.

Code Simplifier

Agent that simplifies and refines code for clarity, consistency, and maintainability while preserving functionality

Playwright

Browser automation and end-to-end testing MCP server by Microsoft. Enables Claude to interact with web pages, take screenshots, fill forms, click elements, and perform automated browser testing workflows.