Google Business Profile by Markifact

Manage reviews, posts and profiles in Claude. Markifact's Google Business Profile MCP replies to reviews, publishes posts and photos, updates hours and business details, and reports on calls, directions and views per location. Every change waits for your approval.

Other plugins

Frontend Design

Frontend design skill for UI/UX implementation

Superpowers

Core skills library for Claude Code: TDD, debugging, collaboration patterns, and proven techniques

Code Review

Automated code review for pull requests using multiple specialized agents with confidence-based scoring

Context7

Upstash Context7 MCP server for up-to-date documentation lookup. Connects to Context7's hosted remote MCP server (https://mcp.context7.com/mcp) — no local Node.js or npx required — to pull version-specific documentation and code examples directly from source repositories into your LLM context. Authenticate with Context7 when prompted.

Code Simplifier

Agent that simplifies and refines code for clarity, consistency, and maintainability while preserving functionality

Playwright

Browser automation and end-to-end testing MCP server by Microsoft. Enables Claude to interact with web pages, take screenshots, fill forms, click elements, and perform automated browser testing workflows.