Google Calendar

Manage your schedule and coordinate meetings effortlessly

Add to Claude
(opens in new tab)

Connect Google Calendar to Claude to view your schedule, manage events, and coordinate meetings. Claude can search your calendar for events, check your availability, find free time slots, create and update events, respond to invitations, and help you prepare for meetings. Useful for understanding what's coming up, scheduling new meetings by finding mutual availability, managing your calendar by creating or updating events, coordinating schedules across multiple people, or preparing for meetings by reviewing attendee lists and details.

Tools

  • create_event
  • delete_event
  • get_event
  • list_calendars
  • list_events
  • respond_to_event
  • search_events
  • suggest_time
  • update_event

Only use plugins from developers you trust. Anthropic does not control which tools developers make available and cannot verify that they will work as intended or that they won’t change.

View all plugins

Microsoft 365

Access SharePoint, OneDrive, Outlook, and Teams directly in Claude

By Anthropic

Add Microsoft 365 in Claude (opens in new tab)

Wispr Flow

Auto-connect

Your meetings, notes, and tasks from Wispr Flow — now native context for Claude.

By Wispr Flow

Add Wispr Flow in Claude (opens in new tab)

Calendly

Manage scheduling and access meeting recaps

By Calendly

Add Calendly in Claude (opens in new tab)

Superhuman Mail

Auto-connect

The best email & calendar assistant for Gmail & Outlook

By Superhuman Mail

Add Superhuman Mail in Claude (opens in new tab)

Affinity

Search, update, and prep deals without switching tabs.

By Affinity

Add Affinity in Claude (opens in new tab)

Circleback

Search and access context from meetings

By Circleback

Add Circleback in Claude (opens in new tab)