Google Compute Engine

MCP server for Google Compute Engine

Add to Claude
(opens in new tab)

Enables you to agentically manage your cloud compute infrastructure spanning deployment and operations.

Tools

  • create_instance
  • delete_instance
  • start_instance
  • stop_instance
  • reset_instance
  • get_instance_basic_info
  • set_instance_machine_type
  • list_instance_attached_disks
  • list_instances
  • get_instance_group_manager_basic_info
  • list_instance_group_managers
  • list_managed_instances
  • list_instance_templates
  • get_instance_template_basic_info
  • get_instance_template_properties
  • get_disk_basic_info
  • get_disk_performance_config
  • list_disks
  • list_accelerator_types
  • list_machine_types
  • list_images
  • get_zone_operation
  • get_reservation_basic_info
  • get_reservation_details

Only use plugins from developers you trust. Anthropic does not control which tools developers make available and cannot verify that they will work as intended or that they won’t change.

View all plugins

Supabase

Auto-connect

Manage databases, authentication, and storage

By Supabase

Add Supabase in Claude (opens in new tab)

Vercel

Auto-connect

Analyze, debug, and manage projects and deployments

By Vercel

Add Vercel in Claude (opens in new tab)

Cloudflare

Build websites and applications, and manage your Cloudflare account

By Cloudflare

Add Cloudflare in Claude (opens in new tab)

Datadog

Auto-connect

Debug and resolve issues using Datadog telemetry

By Datadog

Add Datadog in Claude (opens in new tab)

Netlify

Create, deploy, manage, and secure websites on Netlify.

By Netlify

Add Netlify in Claude (opens in new tab)

Atlassian

Auto-connect

Search, read and update Jira, Confluence, Bitbucket, Loom and other Atlassian apps with your existing Atlassian permissions.

By Atlassian

Add Atlassian in Claude (opens in new tab)