Google Docs

Edit, comment on, and summarize your documents

Add to Claude
(opens in new tab)

Connect Google Docs to Claude to read and edit your documents. Claude can summarize a document, rewrite or add sections, fix formatting, work with tables, images, headers, and tabs, and leave comments or respond to suggestions. Useful for revising reports, turning rough notes into a polished draft, reviewing a document someone shared with you, or applying feedback across a long document. Claude works on documents you link to. Connect Google Drive as well to find documents by name or create new ones.

View all plugins

Google Drive

Search, read, and upload files instantly

Add Google Drive in Claude (opens in new tab)

Microsoft 365

Access SharePoint, OneDrive, Outlook, and Teams directly in Claude

Add Microsoft 365 in Claude (opens in new tab)

Slack

Auto-connect

Send messages, create canvases, and fetch Slack data

Add Slack in Claude (opens in new tab)

Notion

Auto-connect

Connect your Notion workspace to search, update, and power workflows across tools

Add Notion in Claude (opens in new tab)

Atlassian

Auto-connect

Search, read and update Jira, Confluence, Bitbucket, Loom and other Atlassian apps with your existing Atlassian permissions.

Add Atlassian in Claude (opens in new tab)

Linear

Auto-connect

Manage issues, projects & team workflows in Linear

Add Linear in Claude (opens in new tab)