Google Docs Skills - Automations.app

12 Google Docs skills for briefs, SOPs, templates, meeting notes, client reports, tabs, review, sharing, accessibility, and read-only Docs API planning.

Add to Claude
(opens in new tab)
  • Developer tierVerified plugins come from developers whose identity Anthropic has verified. Learn more. Verified
  • Made by Automations.app

What’s included

  • google-docs-accessibility-and-exportCheck a Google Docs document for readable structure, accessibility and usable PDF or DOCX export.
  • google-docs-api-read-planningPlan or debug authorized Google Docs API reads, including tab traversal, suggestions view and export boundaries.
  • google-docs-brief-builderTurn rough notes into a Google Docs project brief with testable outcomes, boundaries, owners and open decisions.
  • google-docs-client-reportBuild concise Google Docs performance reports from supplied metrics and evidence.
  • google-docs-meeting-decisionsExtract decisions, proposals and follow-up actions from Google Docs meeting notes.
  • google-docs-research-synthesisSynthesize sources into a Google Docs research memo with evidence links and clear uncertainty.
View all plugins

Google Drive

Search, read, and upload files instantly

Add Google Drive in Claude (opens in new tab)

Microsoft 365

Access SharePoint, OneDrive, Outlook, and Teams directly in Claude

Add Microsoft 365 in Claude (opens in new tab)

Slack

Auto-connect

Send messages, create canvases, and fetch Slack data

Add Slack in Claude (opens in new tab)

Notion

Auto-connect

Connect your Notion workspace to search, update, and power workflows across tools

Add Notion in Claude (opens in new tab)

Atlassian

Auto-connect

Search, read and update Jira, Confluence, Bitbucket, Loom and other Atlassian apps with your existing Atlassian permissions.

Add Atlassian in Claude (opens in new tab)

Linear

Auto-connect

Manage issues, projects & team workflows in Linear

Add Linear in Claude (opens in new tab)