Google Drive

Search, read, and upload files instantly

Add to Claude
(opens in new tab)

Connect Google Drive to Claude to search through your documents, read file contents, upload new files, and analyze your data. Claude can find specific documents even when you don't remember the exact name, read and analyze the content of Google Docs, Sheets, Slides, and PDFs, and upload files directly to your Drive. Useful for finding project notes, extracting data from spreadsheets, preparing meeting materials, or organizing files scattered across your Drive.

Tools

  • copy_file
  • create_file
  • download_file_content
  • get_file_metadata
  • get_file_permissions
  • list_recent_files
  • read_file_content
  • search_files
  • share_file
  • trash_file
  • update_file

Only use plugins from developers you trust. Anthropic does not control which tools developers make available and cannot verify that they will work as intended or that they won’t change.

View all plugins

Microsoft 365

Access SharePoint, OneDrive, Outlook, and Teams directly in Claude

By Anthropic

Add Microsoft 365 in Claude (opens in new tab)

Slack

Auto-connect

Send messages, create canvases, and fetch Slack data

By Slack

Add Slack in Claude (opens in new tab)

Notion

Auto-connect

Connect your Notion workspace to search, update, and power workflows across tools

By Notion

Add Notion in Claude (opens in new tab)

Atlassian

Auto-connect

Search, read and update Jira, Confluence, Bitbucket, Loom and other Atlassian apps with your existing Atlassian permissions.

By Atlassian

Add Atlassian in Claude (opens in new tab)

Linear

Auto-connect

Manage issues, projects & team workflows in Linear

By Linear (Linear Orbit, Inc.)

Add Linear in Claude (opens in new tab)

Dropbox

Auto-connect

Search, organize, and take action on your Dropbox content

By Dropbox

Add Dropbox in Claude (opens in new tab)