Google Merchant Center - Automations.app

Audit product feeds, diagnose disapprovals and missing free-listing visibility, and prioritize catalog, shipping and promotion fixes from Merchant Center exports or authorized read-only reports. Includes 9 instruction-only skills.

Other plugins

Frontend Design

Frontend design skill for UI/UX implementation

Superpowers

Core skills library for Claude Code: TDD, debugging, collaboration patterns, and proven techniques

Code Review

Automated code review for pull requests using multiple specialized agents with confidence-based scoring

Context7

Upstash Context7 MCP server for up-to-date documentation lookup. Connects to Context7's hosted remote MCP server (https://mcp.context7.com/mcp) — no local Node.js or npx required — to pull version-specific documentation and code examples directly from source repositories into your LLM context. Authenticate with Context7 when prompted.

Code Simplifier

Agent that simplifies and refines code for clarity, consistency, and maintainability while preserving functionality

Playwright

Browser automation and end-to-end testing MCP server by Microsoft. Enables Claude to interact with web pages, take screenshots, fill forms, click elements, and perform automated browser testing workflows.