Google Merchant Center by Markifact

Fix, manage and report on Merchant Center in Claude. Markifact's Google Merchant Center MCP finds disapproved products, updates products, promotions and shipping, and reports on product performance, price benchmarks and best sellers. Every change waits for your approval.

Add to Claude
(opens in new tab)

What’s included

  • MarkifactConnects to api.markifact.com

  • getting-startedLearn how to use the Markifact plugin to discover and run marketing operations, select connections and accounts, and work with files. Use for onboarding or guidance on the plugin's workflow.
  • google-merchant-centerStart any Google Merchant Center task through Markifact. Use to pick the Merchant Center account and to find the right Google Merchant Center skill for disapprovals, products, promotions and shipping,…
  • google-merchant-center-auditRun a Google Merchant Center audit through Markifact. Use to review a whole Google Merchant Center account at once, covering disapprovals, product data quality, prices against benchmarks, missed best…
  • google-merchant-center-disapprovalsFind and fix Google Merchant Center disapprovals through Markifact. Use for disapproved or limited products, item issues, account-level problems and the countries each Google Merchant Center issue aff…
  • google-merchant-center-productsAdd, update and remove Google Merchant Center products through Markifact. Use for product data such as titles, prices, availability and identifiers, regional and local inventory, and Google Merchant C…
  • google-merchant-center-promotions-shippingManage Google Merchant Center promotions, shipping and returns through Markifact. Use for promotion setup and checks, shipping rates and delivery times, return policies and regions in Google Merchant…
  • google-merchant-center-reportsReport on Google Merchant Center performance through Markifact. Use for product clicks and impressions, price benchmarks and price suggestions, best-selling products and brands, and Google Merchant Ce…
View all plugins

Small Business

Pre-built small business workflows to help you run and grow your business. Supports a majority of the tools you already use. You approve every step that touches money or customers. Install and then ask Claude to help you get onboarded.

Add Small Business in Claude (opens in new tab)

Google Drive

Search, read, and upload files instantly

Add Google Drive in Claude (opens in new tab)

Microsoft 365

Access SharePoint, OneDrive, Outlook, and Teams directly in Claude

Add Microsoft 365 in Claude (opens in new tab)

Slack

Auto-connect

Send messages, create canvases, and fetch Slack data

Add Slack in Claude (opens in new tab)

Notion

Auto-connect

Connect your Notion workspace to search, update, and power workflows across tools

Add Notion in Claude (opens in new tab)

Atlassian

Auto-connect

Search, read and update Jira, Confluence, Bitbucket, Loom and other Atlassian apps with your existing Atlassian permissions.

Add Atlassian in Claude (opens in new tab)