Google Search Console – Automations.app

12 read-only Search Console skills for SEO reporting, click-drop diagnosis, CTR opportunities, URL inspection, indexing and sitemaps.

Add to Claude
(opens in new tab)

What’s included

  • gsc-click-drop-diagnosisInvestigate a Google Search click or impression decline, including post-migration changes, demand, rankings, CTR and coverage changes.
  • gsc-ctr-opportunitiesPrioritize Search Console high-impression, low-CTR pages or query–page pairs and draft testable title or snippet improvements.
  • gsc-device-country-segmentsCompare Search Console device, country and locale performance without misreading traffic-mix shifts or inferring language from country.
  • gsc-page-indexing-triageInterpret Search Console Page indexing report trends and exclusions by template, distinguishing expected exclusions from indexing problems.
  • gsc-page-query-overlapUse Search Console query-by-page evidence to investigate possible keyword cannibalization, URL swaps, or unhelpful duplicate landing pages.
  • gsc-performance-baselineSummarize Search Console clicks, impressions, CTR and average position over comparable periods using a Performance export or authorized report.
View all plugins

Shopify

Build, manage, and analyze your Shopify store

Add Shopify in Claude (opens in new tab)

Vercel

Auto-connect

Analyze, debug, and manage projects and deployments

Add Vercel in Claude (opens in new tab)

HubSpot

Auto-connect

CRM context for every answer, insight, and action

Add HubSpot in Claude (opens in new tab)

Firecrawl

Search and extract web data

Add Firecrawl in Claude (opens in new tab)

Schedule posts, analyze, and manage social media with AI

Add Metricool Social Media Management in Claude (opens in new tab)

Context7

Up-to-date docs for LLMs and AI code editors

Add Context7 in Claude (opens in new tab)