Google Search Console by Markifact

Track rankings, clicks and indexing in Claude. Markifact's Google Search Console MCP pulls queries, pages, clicks and positions, including AI Overviews and AI Mode results, inspects URLs for indexing issues and manages sitemaps. Every change waits for your approval.

Add to Claude
(opens in new tab)
  • Developer tierVerified plugins come from developers whose identity Anthropic has verified. Learn more. Verified
  • Made by Markifact
  • Categories Marketing, APIs, Websites

What’s included

  • MarkifactConnects to api.markifact.com

  • getting-startedLearn how to use the Markifact plugin to discover and run marketing operations, select connections and accounts, and work with files. Use for onboarding or guidance on the plugin's workflow.
  • google-search-consoleWork with Google Search Console through Markifact. Use for search performance reports (queries, pages, clicks, impressions, CTR and position), AI search results, URL indexing checks, and sitemap manag…
View all plugins

Shopify

Build, manage, and analyze your Shopify store

Add Shopify in Claude (opens in new tab)

HubSpot

Auto-connect

CRM context for every answer, insight, and action

Add HubSpot in Claude (opens in new tab)

Firecrawl

Search and extract web data

Add Firecrawl in Claude (opens in new tab)

Schedule posts, analyze, and manage social media with AI

Add Metricool Social Media Management in Claude (opens in new tab)

Windsor.ai

Instagram, Meta Ads, Google Ads, Google Analytics, Google Search Console, Google Business Profile, YouTube, TikTok, LinkedIn & 350+ sources. Report on them and manage ads and posts.

Add Windsor.ai in Claude (opens in new tab)

Small Business

Pre-built small business workflows to help you run and grow your business. Supports a majority of the tools you already use. You approve every step that touches money or customers. Install and then ask Claude to help you get onboarded.

Add Small Business in Claude (opens in new tab)