Google Search Console by PaidSync.ai

Google Search Console skills for site owners and SEOs: why pages are not on Google, which queries and pages are losing clicks, which pages earn too few clicks for their rankings with title and description fixes, and a sitemap and robots.txt check. Work from your Search Console exports, or live through the bundled PaidSync connector. The connector also manages ad accounts, and any change it makes is shown to you first and made only after you approve it.

Other plugins

Frontend Design

Frontend design skill for UI/UX implementation

Superpowers

Core skills library for Claude Code: TDD, debugging, collaboration patterns, and proven techniques

Code Review

Automated code review for pull requests using multiple specialized agents with confidence-based scoring

Context7

Upstash Context7 MCP server for up-to-date documentation lookup. Connects to Context7's hosted remote MCP server (https://mcp.context7.com/mcp) — no local Node.js or npx required — to pull version-specific documentation and code examples directly from source repositories into your LLM context. Authenticate with Context7 when prompted.

Code Simplifier

Agent that simplifies and refines code for clarity, consistency, and maintainability while preserving functionality

Playwright

Browser automation and end-to-end testing MCP server by Microsoft. Enables Claude to interact with web pages, take screenshots, fill forms, click elements, and perform automated browser testing workflows.