Google Sheets

Read, analyze, and update your spreadsheets

Add to Claude
(opens in new tab)

Connect Google Sheets to Claude to read, analyze, and update your spreadsheets. Claude can look up values, summarize and analyze your data, update cells, write formulas, add rows, columns, and tabs, and build charts, filters, and formatting. Useful for analyzing survey results, keeping trackers and planning sheets up to date, pulling numbers into reports, or asking questions about your data in plain language. Claude works on spreadsheets you link to. Connect Google Drive as well to find spreadsheets by name or create new ones.

View all plugins

Notion

Auto-connect

Connect your Notion workspace to search, update, and power workflows across tools

Add Notion in Claude (opens in new tab)

Small Business

Pre-built small business workflows to help you run and grow your business. Supports a majority of the tools you already use. You approve every step that touches money or customers. Install and then ask Claude to help you get onboarded.

Add Small Business in Claude (opens in new tab)

Google Drive

Search, read, and upload files instantly

Add Google Drive in Claude (opens in new tab)

Microsoft 365

Access SharePoint, OneDrive, Outlook, and Teams directly in Claude

Add Microsoft 365 in Claude (opens in new tab)

Slack

Auto-connect

Send messages, create canvases, and fetch Slack data

Add Slack in Claude (opens in new tab)

Atlassian

Auto-connect

Search, read and update Jira, Confluence, Bitbucket, Loom and other Atlassian apps with your existing Atlassian permissions.

Add Atlassian in Claude (opens in new tab)