Google Sheets Skills - Automations.app

12 Google Sheets skills for formulas, QUERY, lookups, cleanup, pivots, dashboards, forecasts, validation, imports, audits, and read-only Sheets API planning.

Add to Claude
(opens in new tab)
  • Developer tierVerified plugins come from developers whose identity Anthropic has verified. Learn more. Verified
  • Made by Automations.app
  • Categories Databases

What’s included

  • google-sheets-api-read-planningPlan Google Sheets API range reads and debug authorized reporting when values, formulas, or ranges differ.
  • google-sheets-array-formulasDesign and troubleshoot spilling formulas in Google Sheets using ARRAYFORMULA, FILTER, MAP or simple scalar formulas.
  • google-sheets-budget-forecastingBuild transparent Google Sheets forecasting, budget pacing, and scenario models.
  • google-sheets-csv-import-and-reconciliationPlan Google Sheets imports and reconcile new and prior exports while keeping an auditable raw snapshot.
  • google-sheets-data-cleaningClean messy Google Sheets exports using reproducible rules for types, dates, blanks and duplicate rows.
  • google-sheets-data-validationDesign Google Sheets trackers with validation rules, dropdowns and conditional formatting.
View all plugins

Notion

Auto-connect

Connect your Notion workspace to search, update, and power workflows across tools

Add Notion in Claude (opens in new tab)

Supabase

Auto-connect

Manage databases, authentication, and storage

Add Supabase in Claude (opens in new tab)

Small Business

Pre-built small business workflows to help you run and grow your business. Supports a majority of the tools you already use. You approve every step that touches money or customers. Install and then ask Claude to help you get onboarded.

Add Small Business in Claude (opens in new tab)

Cloudflare

Build websites and applications, and manage your Cloudflare account

Add Cloudflare in Claude (opens in new tab)

Airtable

Bring your structured data to Claude

Add Airtable in Claude (opens in new tab)

Lovable

Auto-connect

Build, iterate, inspect, and deploy Lovable apps

Add Lovable in Claude (opens in new tab)