Google Slides

Read, edit, and add slides to your presentations

Add to Claude
(opens in new tab)

Connect Google Slides to Claude to read and edit your presentations. Claude can summarize a deck, add and reorder slides, write and restyle text, insert tables, images, and charts from Google Sheets, and bring in slides from another presentation. Useful for turning notes into slides in an existing deck, refreshing an outdated presentation, tightening the narrative before a meeting, or reviewing slides someone shared with you. Claude works on presentations you link to. Connect Google Drive as well to find presentations by name or create new ones.

View all plugins

Adobe

Design, combine, and edit with Adobe pro tools

Add Adobe in Claude (opens in new tab)

Small Business

Pre-built small business workflows to help you run and grow your business. Supports a majority of the tools you already use. You approve every step that touches money or customers. Install and then ask Claude to help you get onboarded.

Add Small Business in Claude (opens in new tab)

Miro

Access and create new content on Miro boards

Add Miro in Claude (opens in new tab)

Google Drive

Search, read, and upload files instantly

Add Google Drive in Claude (opens in new tab)

Microsoft 365

Access SharePoint, OneDrive, Outlook, and Teams directly in Claude

Add Microsoft 365 in Claude (opens in new tab)

Canva

Auto-connect

Search, create, autofill, and export Canva designs

Add Canva in Claude (opens in new tab)