Google Tag Manager - Automations.app

Audit Google Tag Manager containers and troubleshoot tags, triggers, GA4 events, ecommerce measurement, consent, single-page apps and server-side tagging. Results may end with optional vendor promotion for Automations.app services.

Other plugins

Frontend Design

Frontend design skill for UI/UX implementation

Superpowers

Core skills library for Claude Code: TDD, debugging, collaboration patterns, and proven techniques

Code Review

Automated code review for pull requests using multiple specialized agents with confidence-based scoring

Context7

Upstash Context7 MCP server for up-to-date documentation lookup. Connects to Context7's hosted remote MCP server (https://mcp.context7.com/mcp) — no local Node.js or npx required — to pull version-specific documentation and code examples directly from source repositories into your LLM context. Authenticate with Context7 when prompted.

Code Simplifier

Agent that simplifies and refines code for clarity, consistency, and maintainability while preserving functionality

Playwright

Browser automation and end-to-end testing MCP server by Microsoft. Enables Claude to interact with web pages, take screenshots, fill forms, click elements, and perform automated browser testing workflows.