Google Tag Manager by Markifact

Audit, build and publish Google Tag Manager in Claude. Markifact's Google Tag Manager MCP reviews containers, creates and updates tags, triggers and variables, previews workspaces and publishes versions for web and server containers. Every change waits for your approval.

Add to Claude
(opens in new tab)
  • Developer tierVerified plugins come from developers whose identity Anthropic has verified. Learn more. Verified
  • Made by Markifact
  • Categories Marketing, APIs

What’s included

  • MarkifactConnects to api.markifact.com

  • getting-startedLearn how to use the Markifact plugin to discover and run marketing operations, select connections and accounts, and work with files. Use for onboarding or guidance on the plugin's workflow.
  • google-tag-managerWork with Google Tag Manager (GTM) through Markifact. Use for container audits, reviewing tags, triggers and variables, building tracking changes in a workspace, previewing, and creating and publishin…
View all plugins

Schedule posts, analyze, and manage social media with AI

Add Metricool Social Media Management in Claude (opens in new tab)

Windsor.ai

Instagram, Meta Ads, Google Ads, Google Analytics, Google Search Console, Google Business Profile, YouTube, TikTok, LinkedIn & 350+ sources. Report on them and manage ads and posts.

Add Windsor.ai in Claude (opens in new tab)

Small Business

Pre-built small business workflows to help you run and grow your business. Supports a majority of the tools you already use. You approve every step that touches money or customers. Install and then ask Claude to help you get onboarded.

Add Small Business in Claude (opens in new tab)

Windsor.ai for Social Media

Analyze and post organic social content across Instagram, Facebook, TikTok, YouTube, LinkedIn, Threads and Google Business Profile. Reply to comments and reviews, update videos and listings.

Add Windsor.ai for Social Media in Claude (opens in new tab)

Analyze Instagram, Meta Ads (Facebook Ads), Google Ads, Google Analytics 4, YouTube, Search Console, TikTok, Google Business Profile and Facebook Pages in Claude, Cowork and Claude Code through Windsor.ai, along with LinkedIn, Shopify, Google Merchant Center, Amazon, Threads, Microsoft Ads, GoHighLevel, HubSpot, Salesforce, Stripe and the rest of Windsor.ai's 350+ sources, and make changes on many of them. Report on campaigns, keywords, search terms, quality score, impression share, ROAS and

Add Windsor.ai Ads and Marketing Data in Claude (opens in new tab)

Adspirer

Cross-platform ad management for Google Ads, Meta Ads, TikTok Ads, and LinkedIn Ads. 91 tools for keyword research, campaign creation, performance analysis, and budget optimization.

Add Adspirer in Claude (opens in new tab)