Google Tag Manager Skills by PaidSync.ai

Google Tag Manager skills: container audit, conversion tags check, consent mode check, tag build, publish review with rollback, and cleanup of unused tags, triggers and variables. Work from your container export, or live through the bundled PaidSync connector and the skills ask for your approval before any change.

Add to Claude
(opens in new tab)
  • Developer tierVerified plugins come from developers whose identity Anthropic has verified. Learn more. Verified
  • Made by PaidSync
  • Categories Marketing, APIs

What’s included

  • PaidsyncConnects to mcp.paidsync.ai

  • gtm-cleanupFinds what a Google Tag Manager container no longer needs and plans a safe cleanup: paused and Universal Analytics tags, triggers and variables nothing uses, unused built-in variables, duplicate tags,…
  • gtm-consent-mode-checkChecks Consent Mode v2 in a Google Tag Manager container: consent defaults set on Consent Initialization before any tag, all four consent types (ad_storage, analytics_storage, ad_user_data, ad_persona…
  • gtm-container-auditAudits a Google Tag Manager container from its export or the live container: every tag by vendor and type, what each fires on, paused tags, tags with no trigger, duplicate base tags, Universal Analyti…
  • gtm-conversion-tags-checkChecks every conversion tag in a Google Tag Manager container: Google Ads conversion and Conversion Linker, GA4 events, Meta, LinkedIn, TikTok and Microsoft UET event tags, the trigger each fires on,…
  • gtm-publish-reviewReviews a Google Tag Manager change before it goes live and plans the way back: what a workspace or version adds, removes or changes against the live version, the risk of each item, the preview test t…
  • gtm-tag-buildPlans a new Google Tag Manager tag end to end: the event the site must push, the trigger, the data layer variables, the tag with its settings and consent requirement, a test in preview mode, and the v…
View all plugins

Schedule posts, analyze, and manage social media with AI

Add Metricool Social Media Management in Claude (opens in new tab)

Windsor.ai

Instagram, Meta Ads, Google Ads, Google Analytics, Google Search Console, Google Business Profile, YouTube, TikTok, LinkedIn & 350+ sources. Report on them and manage ads and posts.

Add Windsor.ai in Claude (opens in new tab)

Small Business

Pre-built small business workflows to help you run and grow your business. Supports a majority of the tools you already use. You approve every step that touches money or customers. Install and then ask Claude to help you get onboarded.

Add Small Business in Claude (opens in new tab)

Windsor.ai for Social Media

Analyze and post organic social content across Instagram, Facebook, TikTok, YouTube, LinkedIn, Threads and Google Business Profile. Reply to comments and reviews, update videos and listings.

Add Windsor.ai for Social Media in Claude (opens in new tab)

Analyze Instagram, Meta Ads (Facebook Ads), Google Ads, Google Analytics 4, YouTube, Search Console, TikTok, Google Business Profile and Facebook Pages in Claude, Cowork and Claude Code through Windsor.ai, along with LinkedIn, Shopify, Google Merchant Center, Amazon, Threads, Microsoft Ads, GoHighLevel, HubSpot, Salesforce, Stripe and the rest of Windsor.ai's 350+ sources, and make changes on many of them. Report on campaigns, keywords, search terms, quality score, impression share, ROAS and

Add Windsor.ai Ads and Marketing Data in Claude (opens in new tab)

Adspirer

Cross-platform ad management for Google Ads, Meta Ads, TikTok Ads, and LinkedIn Ads. 91 tools for keyword research, campaign creation, performance analysis, and budget optimization.

Add Adspirer in Claude (opens in new tab)