Goony

Plans your whole week (classes, deadlines, gym, shifts, plans with friends) right from your chat with Claude.

Add to Claude
(opens in new tab)

Goony is a weekly planner. Tell Claude what your week looks like, the way you'd text a friend, and Goony builds the plan: it adds your tasks and fixed events, splits big assignments into study sessions, and fits them around classes, work shifts, the gym and plans with friends. Ask "what should I do now?" and it answers from your real calendar. Say "I skipped the gym" or "the pset took an extra hour" and it re-plans the rest of the week. Everything also shows up on goonyai.com, on your phone or laptop.

Tools

  • add_fixed_events
  • add_tasks
  • complete
  • explain_block
  • find_items
  • get_changes
  • get_context
  • get_plan
  • list_tasks
  • manage_categories
  • move_block
  • pin_block
  • update_settings
  • update_task

Only use plugins from developers you trust. Anthropic does not control which tools developers make available and cannot verify that they will work as intended or that they won’t change.

View all plugins

Wispr Flow

Auto-connect

Your meetings, notes, and tasks from Wispr Flow — now native context for Claude.

By Wispr Flow

Add Wispr Flow in Claude (opens in new tab)

Notion

Auto-connect

Connect your Notion workspace to search, update, and power workflows across tools

By Notion

Add Notion in Claude (opens in new tab)

Atlassian

Auto-connect

Search, read and update Jira, Confluence, Bitbucket, Loom and other Atlassian apps with your existing Atlassian permissions.

By Atlassian

Add Atlassian in Claude (opens in new tab)

HubSpot

Auto-connect

CRM context for every answer, insight, and action

By HubSpot

Add HubSpot in Claude (opens in new tab)

Linear

Auto-connect

Manage issues, projects & team workflows in Linear

By Linear (Linear Orbit, Inc.)

Add Linear in Claude (opens in new tab)

Granola

Auto-connect

The AI notepad for meetings, now in Claude. Ask about your notes, transcripts and meeting context.

By Granola

Add Granola in Claude (opens in new tab)