Go LSP (gopls)

Go language server for code intelligence and refactoring

  • Install in
  • Plugin source View source
  • Installs 41,639

Integrates gopls, the official Go language server, into Claude Code for enhanced Go development. This plugin provides intelligent code navigation, real-time diagnostics, code completion, and automated refactoring for Go projects.

Key features include jump-to-definition, find references, comprehensive autocompletion, static code analysis, vulnerability checking, and modernization suggestions. The plugin supports Go modules, multi-module workspaces, and GOPATH modes.

How to use: Once installed, the language server automatically activates for .go files. Claude will leverage gopls to understand your Go codebase, navigate between definitions and references, identify issues, and suggest refactorings. Simply ask Claude to help with Go code tasks like "find all references to this function" or "refactor this struct".

Other plugins

Frontend Design

Frontend design skill for UI/UX implementation

Superpowers

Core skills library for Claude Code: TDD, debugging, collaboration patterns, and proven techniques

Code Review

Automated code review for pull requests using multiple specialized agents with confidence-based scoring

Context7

Upstash Context7 MCP server for up-to-date documentation lookup. Connects to Context7's hosted remote MCP server (https://mcp.context7.com/mcp) — no local Node.js or npx required — to pull version-specific documentation and code examples directly from source repositories into your LLM context. Authenticate with Context7 when prompted.

Code Simplifier

Agent that simplifies and refines code for clarity, consistency, and maintainability while preserving functionality

Playwright

Browser automation and end-to-end testing MCP server by Microsoft. Enables Claude to interact with web pages, take screenshots, fill forms, click elements, and perform automated browser testing workflows.