GoPlus AgentGuard

Security guard for AI agents — blocks malicious skills, prevents data leaks, protects secrets.

Add to Claude
(opens in new tab)

GoPlus AgentGuard is an AI-agent security framework. It exposes MCP tools for scanning skills, looking up and managing a trust registry, evaluating runtime actions against policy, and simulating Web3 transactions. 20+ detection rules cover dangerous commands, secret exfiltration, and risky on-chain actions.

Tools

  • skill_scanner_scan
  • registry_lookup
  • registry_attest
  • registry_revoke
  • registry_list
  • action_scanner_decide
  • action_scanner_simulate_web3

Only use plugins from developers you trust. Anthropic does not control which tools developers make available and cannot verify that they will work as intended or that they won’t change.

View all plugins

Google Drive

Search, read, and upload files instantly

By Google

Add Google Drive in Claude (opens in new tab)

Gmail

Draft replies, summarize threads, & search your inbox

By Google

Add Gmail in Claude (opens in new tab)

Google Calendar

Manage your schedule and coordinate meetings effortlessly

By Google

Add Google Calendar in Claude (opens in new tab)

Microsoft 365

Access SharePoint, OneDrive, Outlook, and Teams directly in Claude

By Anthropic

Add Microsoft 365 in Claude (opens in new tab)

Canva

Auto-connect

Search, create, autofill, and export Canva designs

By Canva

Add Canva in Claude (opens in new tab)

Slack

Auto-connect

Send messages, create canvases, and fetch Slack data

By Slack

Add Slack in Claude (opens in new tab)