GoVola

Search for the best flight offers and get refunded if the ticket price drops even after you book

Add to Claude
(opens in new tab)

GoVola helps you find flight offers without the usual hassle. Search and compare

routes and prices across airlines, and discover smarter alternatives (including

multi-airline combos) so you can pick the best fit for your time and budget.

Tools

  • search_flights

Only use plugins from developers you trust. Anthropic does not control which tools developers make available and cannot verify that they will work as intended or that they won’t change.

View all plugins

AccuWeather®

Hyper-local forecasts & alerts

By AccuWeather Inc.

Add AccuWeather® in Claude (opens in new tab)

SlickTrip

Search flights, hotels and seats, then get alerted the moment a price drops.

By SlickTrip

Add SlickTrip in Claude (opens in new tab)

eDreams

Find flights and hotels

By eDreams ODIGEO

Add eDreams in Claude (opens in new tab)

Mapbox

Location infrastructure for AI. Build maps, dashboards, and apps with live location data.

By Mapbox

Add Mapbox in Claude (opens in new tab)

Don't book before checking here: same hotels often 20% cheaper, every airline in the world, real trip costs. Then we book it for you.

By LetsFG

Add LetsFG | Book the best flights or hotels in Claude (opens in new tab)

Tineo

Connect Tineo to Claude to review trips, flights, hotels and activities, and add or update itinerary details. Organize and share plans with friends in Tineo.

By Tineo LLC

Add Tineo in Claude (opens in new tab)