GovTribe

Search government procurement & spending data

Add to Claude
(opens in new tab)

Search government contracts, awards, and vendors directly from Claude. GovTribe brings U.S. procurement intelligence into your AI workflow — find relevant opportunities across federal, state, and local agencies; analyze vendor competition; explore teaming partners; and track agency spending patterns.

Tools

  • Documentation
  • Search_Federal_Contract_Opportunities
  • Search_Federal_Contract_Awards
  • Search_Federal_Contract_IDVs
  • Search_Federal_Contract_Sub_Awards
  • Search_Federal_Contract_Vehicles
  • Search_Federal_Grant_Opportunities
  • Search_Federal_Grant_Awards
  • Search_Federal_Grant_Sub_Awards
  • Search_Federal_Grant_Programs
  • Search_Federal_Forecasts
  • Search_Federal_Transactions
  • Search_Federal_Agencies
  • Search_State_And_Local_Contract_Opportunities
  • Search_State_And_Local_Contract_Awards
  • Search_State_And_Local_Contract_IDVs
  • Search_State_And_Local_Contract_Vehicles
  • Search_Major_Defense_Programs
  • Search_Vendors
  • Search_Contacts
  • Search_Government_Files
  • Search_Government_Related_News_Articles
  • Search_Naics_Categories
  • Search_Psc_Categories

Only use plugins from developers you trust. Anthropic does not control which tools developers make available and cannot verify that they will work as intended or that they won’t change.

View all plugins

HubSpot

Auto-connect

CRM context for every answer, insight, and action

By HubSpot

Add HubSpot in Claude (opens in new tab)

Apollo.io

Auto-connect

Find leads by hiring and funding signals, enrich contacts, and manage outreach sequences

By Apollo.io

Add Apollo.io in Claude (opens in new tab)

Salesforce - Beta

Sell, serve, and operate at scale with Salesforce.

By Salesforce

Add Salesforce - Beta in Claude (opens in new tab)

Pipedrive

Find deals, update records, manage activities and work with your live CRM data using natural language.

By Pipedrive

Add Pipedrive in Claude (opens in new tab)

Jotform

Create forms, surveys, quizzes & analyze submissions

By Jotform

Add Jotform in Claude (opens in new tab)

Tally

Create beautiful forms

By Tally Forms

Add Tally in Claude (opens in new tab)