GovTribe

Government contracting research, capture, pricing, and proposal workflows using the GovTribe MCP server.

Add to Claude
(opens in new tab)

What’s included

  • govtribe-capture-workflowsAssess government contracting opportunities and pursuit decisions. Use for bid/no-bid recommendations, eligibility and vehicle-access gates, opportunity fit, pipelines, incumbents, competitors, and te…
  • govtribe-deep-diveUse this skill when the user needs an evidence-backed deep dive on one GovCon record, agency, vendor, program, or jurisdiction. Do not use for broad market scans or proposal drafting.
  • govtribe-market-intelligenceUse this skill when the user needs GovCon market sizing, buyer or vendor analysis, forecasts, recompetes, or recurring intelligence. Do not use for pursuit-specific capture or proposal drafting.
  • govtribe-pricing-dataUse this skill when the user needs GovCon labor rates, line items, staffing, pricing models, or price-to-win evidence. Do not use for broad market research or proposal drafting.
  • govtribe-proposal-workflowsTurn government solicitations and amendments into compliance checklists, requirement matrices, annotated outlines, proposal workbooks, and draft responses. Use for proposal compliance even when the us…
View all plugins

HubSpot

Auto-connect

CRM context for every answer, insight, and action

Add HubSpot in Claude (opens in new tab)

Atlassian

Auto-connect

Search, read and update Jira, Confluence, Bitbucket, Loom and other Atlassian apps with your existing Atlassian permissions.

Add Atlassian in Claude (opens in new tab)

Vercel

Auto-connect

Analyze, debug, and manage projects and deployments

Add Vercel in Claude (opens in new tab)

Linear

Auto-connect

Manage issues, projects & team workflows in Linear

Add Linear in Claude (opens in new tab)

Asana

Auto-connect

Connect to Asana to coordinate tasks, projects, and goals

Add Asana in Claude (opens in new tab)

Context7

Up-to-date docs for LLMs and AI code editors

Add Context7 in Claude (opens in new tab)