Grafana Cloud

Query metrics, logs, and traces and manage dashboards and alerts

Add to Claude
(opens in new tab)

Connect Claude directly to your Grafana Cloud stack to query metrics, logs, traces, and profiles, investigate incidents, and act on dashboards and alerts—all through a single hosted MCP endpoint with no self-hosting required.

Requires a Grafana Cloud account. An administrator must accept the Grafana Assistant terms and conditions, and you need the Assistant Cloud MCP User role (Editor or higher has it by default).

Tools

  • add_activity_to_incident
  • alerting_manage_routing
  • alerting_manage_rules
  • ask_assistant
  • create_annotation
  • create_folder
  • create_incident
  • describe_clickhouse_table
  • describe_infrastructure
  • find_error_pattern_logs
  • find_slow_requests
  • generate_deeplink
  • get_alert_group
  • get_annotation_tags
  • get_annotations
  • get_assertions
  • get_current_oncall_users
  • get_dashboard_by_uid
  • get_dashboard_panel_queries
  • get_dashboard_property
  • get_dashboard_summary
  • get_datasource
  • get_incident
  • get_oncall_shift

Only use plugins from developers you trust. Anthropic does not control which tools developers make available and cannot verify that they will work as intended or that they won’t change.

View all plugins

Supabase

Auto-connect

Manage databases, authentication, and storage

By Supabase

Add Supabase in Claude (opens in new tab)

Vercel

Auto-connect

Analyze, debug, and manage projects and deployments

By Vercel

Add Vercel in Claude (opens in new tab)

Datadog

Auto-connect

Debug and resolve issues using Datadog telemetry

By Datadog

Add Datadog in Claude (opens in new tab)

Netlify

Create, deploy, manage, and secure websites on Netlify.

By Netlify

Add Netlify in Claude (opens in new tab)

Cloudflare

Build websites and applications, and manage your Cloudflare account

By Cloudflare

Add Cloudflare in Claude (opens in new tab)

Sentry

Search, query, and debug errors intelligently

By Sentry.io

Add Sentry in Claude (opens in new tab)