Grafana Cloud

Hosted MCP server for AI-assisted Grafana Cloud observability — no local installation required.

Add to Claude
(opens in new tab)

Hosted MCP server for AI-assisted Grafana Cloud observability — no local installation required.

What’s included

  • grafana-cloud-mcp-toolsConnect to and use the Grafana Cloud MCP server effectively, including natural-language Grafana Assistant questions and observability investigations. Covers setup, OAuth authorization, the Read, Query…
View all plugins

Supabase

Auto-connect

Manage databases, authentication, and storage

Add Supabase in Claude (opens in new tab)

Vercel

Auto-connect

Analyze, debug, and manage projects and deployments

Add Vercel in Claude (opens in new tab)

Datadog

Auto-connect

Debug and resolve issues using Datadog telemetry

Add Datadog in Claude (opens in new tab)

Cloudflare

Build websites and applications, and manage your Cloudflare account

Add Cloudflare in Claude (opens in new tab)

Netlify

Create, deploy, manage, and secure websites on Netlify.

Add Netlify in Claude (opens in new tab)

Sentry

Search, query, and debug errors intelligently

Add Sentry in Claude (opens in new tab)