Grafana (self-hosted)

For self-hosted Grafana, or any Grafana with a service-account token: dashboards, Prometheus, Loki, alerting, incidents, and OnCall via the Grafana MCP server, run locally in Docker.

Add to Claude
(opens in new tab)

Connects Claude Code to a live Grafana instance via the official Grafana MCP server, adding 40+ tools for AI-assisted observability workflows. Manage dashboards, datasources, alerting rules, incidents, and on-call schedules directly from your editor. Query Prometheus metrics and Loki logs, create and patch dashboards, manage contact points, and deep-link to specific panels — all through natural language.

The plugin runs the official grafana/mcp-grafana Docker image and covers nine major tool categories: Dashboards (search, summarize, patch), Datasources (list, retrieve), Prometheus (query execution, metric exploration), Loki (log and metric analysis), Alerting (rule and contact point management), Incidents (creation and activity tracking), OnCall (schedule and shift visibility), Navigation (deep linking), and Annotations (CRUD and tag management).

Requires Docker and a Grafana service account token. Viewer role provides read access; Editor role enables write operations. Works with both self-hosted Grafana and Grafana Cloud instances.

How to use: After installing and configuring your Grafana URL and service account token, try prompts like: "Show me all dashboards related to API latency", "Query Prometheus for the p99 request duration over the last hour", "Create an alert rule for when error rate exceeds 5%", "Search Loki logs for errors in the auth service", or "List all active incidents and their current status".

What’s included

  • GrafanaRuns on your computer

  • grafana-mcp-toolsInstall, configure, and use the Grafana MCP server (mcp-grafana) effectively. Covers setup via Docker or binary, environment variables, CLI flags, choosing tools, RBAC, and best practices for context…
View all plugins

Supabase

Auto-connect

Manage databases, authentication, and storage

Add Supabase in Claude (opens in new tab)

Vercel

Auto-connect

Analyze, debug, and manage projects and deployments

Add Vercel in Claude (opens in new tab)

Datadog

Auto-connect

Debug and resolve issues using Datadog telemetry

Add Datadog in Claude (opens in new tab)

Netlify

Create, deploy, manage, and secure websites on Netlify.

Add Netlify in Claude (opens in new tab)

Cloudflare

Build websites and applications, and manage your Cloudflare account

Add Cloudflare in Claude (opens in new tab)

Sentry

Search, query, and debug errors intelligently

Add Sentry in Claude (opens in new tab)