Grafana MCP Server

An MCP server giving access to Grafana dashboards, datasources, alerting, and more

Add to Claude
(opens in new tab)

An MCP server giving access to Grafana dashboards, datasources, alerting, and more

Tools

  • add_activity_to_incident
  • alerting_manage_routing
  • alerting_manage_rules
  • alerting_manage_silences
  • analyze_loki_labels
  • check_datasources_health
  • create_annotation
  • create_datasource
  • create_folder
  • create_incident
  • create_snapshot
  • delete_annotation
  • delete_snapshot
  • diff_tempo_traces
  • find_error_pattern_logs
  • find_slow_requests
  • generate_deeplink
  • get_alert_group
  • get_annotation_tags
  • get_annotations
  • get_assertions
  • get_current_oncall_users
  • get_dashboard_by_uid
  • get_dashboard_panel_queries

Only use plugins from developers you trust. Anthropic does not control which tools developers make available and cannot verify that they will work as intended or that they won’t change.

View all plugins

Google Drive

Search, read, and upload files instantly

By Google

Add Google Drive in Claude (opens in new tab)

Gmail

Draft replies, summarize threads, & search your inbox

By Google

Add Gmail in Claude (opens in new tab)

Google Calendar

Manage your schedule and coordinate meetings effortlessly

By Google

Add Google Calendar in Claude (opens in new tab)

Microsoft 365

Access SharePoint, OneDrive, Outlook, and Teams directly in Claude

By Anthropic

Add Microsoft 365 in Claude (opens in new tab)

Canva

Auto-connect

Search, create, autofill, and export Canva designs

By Canva

Add Canva in Claude (opens in new tab)

Slack

Auto-connect

Send messages, create canvases, and fetch Slack data

By Slack

Add Slack in Claude (opens in new tab)