Grain

Put your meetings to work

Add to Claude
(opens in new tab)

Grain captures and transcribes your meetings where you have them: Meet, Zoom, Teams, Slack, and more. Grain builds an AI Meeting Data Layer of transcripts, notes, and enriched context that Claude uses to power your work. Example prompts: "Draft a proposal for AcmeCo using context from every call we've had with them." "What pain points came up most across our user interviews this month?" "Summarize the team meetings I missed this week and flag anything I should weigh in on." "Find and clip recent moments where customers pushed back on pricing to share with sales." "Create a project for AcmeCo with every meeting we've had with them so I can prep for our QBR."

Tools

  • myself
  • list_meetings
  • list_attended_meetings
  • fetch_meeting
  • fetch_meeting_notes
  • fetch_meeting_transcript
  • search_persons
  • search_companies
  • search_meetings
  • list_workspace_users
  • list_coaching_feedback
  • fetch_meeting_coaching_feedback
  • list_all_deals
  • list_open_deals
  • fetch_deal
  • search
  • fetch
  • search_recording_segments
  • citation_search
  • suggest_calendar_event
  • suggest_email_draft

Only use plugins from developers you trust. Anthropic does not control which tools developers make available and cannot verify that they will work as intended or that they won’t change.

View all plugins

Notion

Auto-connect

Connect your Notion workspace to search, update, and power workflows across tools

By Notion

Add Notion in Claude (opens in new tab)

Granola

Auto-connect

The AI notepad for meetings, now in Claude. Ask about your notes, transcripts and meeting context.

By Granola

Add Granola in Claude (opens in new tab)

Zoom for Claude

Auto-connect

Search, recap, and act on your Zoom meetings

By Zoom

Add Zoom for Claude in Claude (opens in new tab)

Wispr Flow

Auto-connect

Your meetings, notes, and tasks from Wispr Flow — now native context for Claude.

By Wispr Flow

Add Wispr Flow in Claude (opens in new tab)

Your meeting notes, transcripts, and context – now part of every Claude conversation

By Fathom

Add Fathom – Your Meeting Intelligence Layer in Claude (opens in new tab)

Plaud

Search and extract insights from your Plaud recordings.

By Plaud

Add Plaud in Claude (opens in new tab)