Granola

The AI notepad for meetings, now in Claude. Ask about your notes, transcripts and meeting context.

Add to Claude
(opens in new tab)

Give Claude your Granola meeting context - notes, AI summaries and full transcripts. With Snapshots turned on, Claude can also see the slides, charts and designs shared in your meetings.

Ask questions across your meetings and Claude finds the answer, citing the meetings it came from. Search by topic, person, company or date, browse your Granola folders, and pull exact quotes from transcripts.

Try asking:

• “What did we decide about pricing in last week’s meeting?”

• “Where do things stand with Acme across all our calls?”

• “Draft a follow-up email from today’s call with Acme.”

• “What was on the roadmap slide in Tuesday’s planning meeting?”

Claude only sees notes you can already access in Granola. Transcripts and full meeting history need a Business or Enterprise plan.

Tools

  • search_meetings
  • search_transcripts
  • get_meetings
  • get_meeting_transcript
  • get_agent_brief
  • get_meeting_attachment
  • list_meeting_folders
  • create_meeting_note_from_transcript
  • query_granola_meetings
  • generate_summary
  • create_folder
  • update_folder
  • add_note_to_folder
  • remove_note_from_folder
  • list_templates
  • update_private_notes
  • update_meeting_title
  • update_summary
  • get_account_info
  • give_feedback
  • sign_out
  • switch_workspace

Only use plugins from developers you trust. Anthropic does not control which tools developers make available and cannot verify that they will work as intended or that they won’t change.

View all plugins

Notion

Auto-connect

Connect your Notion workspace to search, update, and power workflows across tools

By Notion

Add Notion in Claude (opens in new tab)

Zoom for Claude

Auto-connect

Search, recap, and act on your Zoom meetings

By Zoom

Add Zoom for Claude in Claude (opens in new tab)

Wispr Flow

Auto-connect

Your meetings, notes, and tasks from Wispr Flow — now native context for Claude.

By Wispr Flow

Add Wispr Flow in Claude (opens in new tab)

Your meeting notes, transcripts, and context – now part of every Claude conversation

By Fathom

Add Fathom – Your Meeting Intelligence Layer in Claude (opens in new tab)

Plaud

Search and extract insights from your Plaud recordings.

By Plaud

Add Plaud in Claude (opens in new tab)

Fireflies

Search, summarize and act on your Fireflies meetings, and send Fred, the Fireflies AI assistant, to work across every call.

By Fireflies AI Corp

Add Fireflies in Claude (opens in new tab)