Granted

Discover every grant opportunity in existence.

Add to Claude
(opens in new tab)

Search virtually every grant opportunity in existence - federal, state, and private foundation - using natural language. Most databases cover the big programs. Granted also surfaces the long tail: niche state grants, small family foundations, and hyper-local opportunities that nonprofits never find because no single database indexes them all. Research 133,000 US foundations with IRS 990 financials and key officers. Analyze 7 million federal award records to see who's actually winning.

Tools

  • search_grants
  • get_grant
  • search_funders
  • get_funder
  • get_past_winners

Only use plugins from developers you trust. Anthropic does not control which tools developers make available and cannot verify that they will work as intended or that they won’t change.

View all plugins

Stripe

Payment processing and financial infrastructure tools

By Stripe

Add Stripe in Claude (opens in new tab)

Retiring January 2027. Send QuickBooks invoices, estimates, payment links; get reports, bills, customers, leads, payroll, benchmarks and loans. Move to Intuit QuickBooks to keep working in Claude.

By Intuit QuickBooks

Add [Retiring] Intuit QuickBooks in Claude (opens in new tab)

Chariot

Manage your nonprofit's DAF donations and deposits

By Chariot

Add Chariot in Claude (opens in new tab)

Givebutter

Manage your fundraising

By Givebutter

Add Givebutter in Claude (opens in new tab)

Blackbaud

Search, explore, and query Blackbaud data

By Blackbaud

Add Blackbaud in Claude (opens in new tab)

Xero

Access your Xero financials from any conversation

By Xero Limited

Add Xero in Claude (opens in new tab)