Graph Maker

Turn your numbers into a graph: lines over time with a goal, a normal range and notes, bars that compare amounts, or stacked bars that show what a total is made of. A missing reading stays a gap, and no number is changed.

Add to Claude
(opens in new tab)
  • Developer tierVerified plugins come from developers whose identity Anthropic has verified. Learn more. Verified
  • Made by Pagespool

What’s included

  • Pagespool for Chart.jsConnects to api.pagespool.com

  • graph-makerUse when someone has numbers and wants to see them as a graph or a chart, such as a line graph of temperatures, running times, savings, sales, visitors, prices or the growth of a puppy, a bar chart th…
View all plugins

Canva

Auto-connect

Search, create, autofill, and export Canva designs

Add Canva in Claude (opens in new tab)

Figma

Auto-connect

Generate diagrams and better code from Figma context

Add Figma in Claude (opens in new tab)

Frontend Design

Frontend design skill for UI/UX implementation

Add Frontend Design in Claude (opens in new tab)

vidIQ

Research and create for YouTube, Instagram & TikTok

Add vidIQ in Claude (opens in new tab)

Adobe

Design, combine, and edit with Adobe pro tools

Add Adobe in Claude (opens in new tab)

Design

Accelerate design workflows — critique, design system management, UX writing, accessibility audits, research synthesis, and dev handoff. From exploration to pixel-perfect specs.

Add Design in Claude (opens in new tab)