Graphify

Explore your codebase's structure, trace dependencies, assess change impact, and recall repository knowledge from Graphify inside Claude.

Add to Claude
(opens in new tab)

Connect Claude to your Graphify workspace to explore indexed repositories and their code relationships. Find symbol definitions, inspect callers and callees, trace paths, locate related files and tests, and investigate the likely impact of a change using source locations and graph evidence.

Graphify also provides repository memory: recall saved decisions and constraints, or explicitly save a note for future work. Saved notes may require workspace review before normal recall returns them. Workspace selection can change your account default. When trail capture is enabled, some queries can also save query intent as repository memory.

A Graphify account, access to an indexed workspace, and a repository ready to query are required. Memory features depend on your workspace plan. Connect through OAuth; no API key is needed. Tools do not edit source files. Results reflect the indexed graph's coverage; semantic symbol matches are suggestions, and impact and test results are not guarantees of complete coverage.

Tools

  • graph_stats
  • graphify_callees
  • graphify_callers
  • graphify_expand
  • graphify_file_neighbors
  • graphify_find
  • graphify_find_seeds
  • graphify_impact
  • graphify_imports_exports
  • graphify_node
  • graphify_rank_files
  • graphify_references
  • graphify_render_subgraph
  • graphify_tests_for
  • graphify_trace
  • impact_and_risk
  • list_repositories
  • list_workspaces
  • memories_about
  • query_graph
  • recall
  • remember
  • set_workspace
  • shortest_path

Only use plugins from developers you trust. Anthropic does not control which tools developers make available and cannot verify that they will work as intended or that they won’t change.

View all plugins

monday.com

monday.com project management & CRM for projects, tasks, portfolios, boards, workflows, milestones, dependencies, forms, dashboards, cross-project portfolio status, and critical paths.

By monday.com

Add monday.com in Claude (opens in new tab)

ElevenLabs

Manage your ElevenAgents voice agents in your chat

By ElevenLabs

Add ElevenLabs in Claude (opens in new tab)

Convex

Get Convex setup instructions, integration guidance, and scaling advice directly in Claude.

By Convex

Add Convex in Claude (opens in new tab)

Microsoft Learn

Search trusted Microsoft docs to power your development

By Microsoft

Add Microsoft Learn in Claude (opens in new tab)

WordPress

Build & publish with WordPress

By Automattic (WordPress.com)

Add WordPress in Claude (opens in new tab)

Netlify

Create, deploy, manage, and secure websites on Netlify.

By Netlify

Add Netlify in Claude (opens in new tab)