Graphing Calculator

Type a formula and get its graph, with zeros, high and low points and crossings calculated and marked. Several formulas can share one graph, and a formula in x and y can be drawn as a surface in 3D.

Add to Claude
(opens in new tab)

What’s included

  • Pagespool for gnuplotConnects to api.pagespool.com

  • graphing-calculatorUse when someone wants the graph of a formula, such as a line, a parabola, a sine curve, a circle, an inequality, a polar or parametric curve or a surface in 3D, for a task from physics, engineering o…
View all plugins

Math Olympiad

Solve competition math (IMO, Putnam, USAMO) with adversarial verification that catches what self-verification misses. Fresh-context verifiers attack proofs with specific failure patterns. Calibrated abstention over bluffing.

Add Math Olympiad in Claude (opens in new tab)

Eedi

Access Eedi's high quality math questions

Add Eedi in Claude (opens in new tab)

Wolfram

Inject precise, real-time computation and knowledge

Add Wolfram in Claude (opens in new tab)

Coteach

Create classroom-ready K-12 math diagrams in Claude

Add Coteach in Claude (opens in new tab)

What If Explorer

Discover possibilities you haven't considered: what-if questions and niche assumptions grounded in real-world events.

Add What If Explorer in Claude (opens in new tab)

RPG Maker Helper by oasis-b

Claude explains your RPG Maker MV or MZ project and finds its bugs: events, switches, items, maps and plugins, in the words of the editor. Read only.

Add RPG Maker Helper by oasis-b in Claude (opens in new tab)