GraphOS MCP Tools

Search Apollo docs, specs, and best practices

Add to Claude
(opens in new tab)

Apollo GraphOS Tools is a hosted MCP server that gives AI coding agents direct access to Apollo's official documentation and the Apollo Connectors specification. It provides three tools: Docs Search lets agents query across Apollo's documentation to find relevant guides, examples, and best practices for GraphQL, GraphOS, schema design, and deployment. Docs Read retrieves the full Markdown content of any documentation page so agents can provide complete, detailed guidance. Connectors Spec gives agents access to the official Apollo Connectors specification for creating and modifying REST-to-GraphQL integrations. No authentication or setup is required — just point any MCP-compatible client at the endpoint and start building.

Tools

  • ApolloDocsSearch
  • ApolloDocsRead
  • ApolloConnectorsSpec

Only use plugins from developers you trust. Anthropic does not control which tools developers make available and cannot verify that they will work as intended or that they won’t change.

View all plugins

Vercel

Auto-connect

Analyze, debug, and manage projects and deployments

By Vercel

Add Vercel in Claude (opens in new tab)

Context7

Up-to-date docs for LLMs and AI code editors

By Context7

Add Context7 in Claude (opens in new tab)

Microsoft Learn

Search trusted Microsoft docs to power your development

By Microsoft

Add Microsoft Learn in Claude (opens in new tab)

Atlassian

Auto-connect

Search, read and update Jira, Confluence, Bitbucket, Loom and other Atlassian apps with your existing Atlassian permissions.

By Atlassian

Add Atlassian in Claude (opens in new tab)

Supabase

Auto-connect

Manage databases, authentication, and storage

By Supabase

Add Supabase in Claude (opens in new tab)

Linear

Auto-connect

Manage issues, projects & team workflows in Linear

By Linear (Linear Orbit, Inc.)

Add Linear in Claude (opens in new tab)