Grasp

Deal-work workflows powered by Grasp company lookup, table creation, import, buyer, transaction, table enrichment, contact, and market research tools.

Add to Claude
(opens in new tab)

What’s included

  • company-lookupUse when the current task is to resolve, validate, or analyze one specific company in Grasp: understanding a named target, buyer, reference, or sample company before a list, buyer, transaction, contac…
  • competitive-mappingUse when the user explicitly asks for a competitive map of a market, or chooses one for a broad market request as sizing-markets describes: how an industry in a geography splits into archetypes of pla…
  • creating-tablesUse when the user wants to find, build, generate, source, map, or import a long list/source universe of companies, targets, peers, competitors, buyers, acquirers, investors, or M&A/deal transactions,…
  • finding-contactsUse when the user explicitly asks for person-level outreach contacts for a selected set of Grasp companies or buyers: work emails, phone numbers, person LinkedIn profiles, CEO/CFO/founder/owner contac…
  • monitoringUse for Grasp company monitors and monitored values. Covers what is watched, what changed since a date or during a period, summaries of monitor updates, and starting or stopping a recurring monitor on…
  • screening-and-shortlistingScreens and shortlists Grasp tables/universes into qualified, prioritized, ranked, or top-N outputs across companies, buyers, targets, peers, competitors, acquirers, investors, or deals. Use when the…
View all plugins

Small Business

Pre-built small business workflows to help you run and grow your business. Supports a majority of the tools you already use. You approve every step that touches money or customers. Install and then ask Claude to help you get onboarded.

Add Small Business in Claude (opens in new tab)

Notion

Auto-connect

Connect your Notion workspace to search, update, and power workflows across tools

Add Notion in Claude (opens in new tab)

HubSpot

Auto-connect

CRM context for every answer, insight, and action

Add HubSpot in Claude (opens in new tab)

monday.com

Auto-connect

monday.com project management & CRM for projects, tasks, portfolios, boards, workflows, milestones, dependencies, forms, dashboards, cross-project portfolio status, and critical paths.

Add monday.com in Claude (opens in new tab)

Google Drive

Search, read, and upload files instantly

Add Google Drive in Claude (opens in new tab)

Microsoft 365

Access SharePoint, OneDrive, Outlook, and Teams directly in Claude

Add Microsoft 365 in Claude (opens in new tab)