Grasp

Find, screen and analyse private-market opportunities

Add to Claude
(opens in new tab)

Grasp brings the most exhaustive private-market database into Claude — 100m+ companies, 500k+ buyers and 500k+ deals, with data straight from the source. Run deal research end to end: build target, buyer and transaction lists; refine with structured research; analyse financials and ownership; query and export exhaustive data tables; and pull company profiles or decision-maker contacts. Move from a broad investment thesis to final insights — surfacing the opportunities no one else can.

Tools

  • grasp_create_table
  • grasp_import_table
  • grasp_compose_table
  • grasp_update_table
  • grasp_add_research_column
  • grasp_read_docs
  • grasp_check_job_status
  • grasp_cancel_job
  • grasp_get_table
  • grasp_list_tables
  • grasp_get_table_rows
  • grasp_query_table
  • grasp_describe_table
  • grasp_export_table
  • grasp_search_contacts
  • grasp_get_company

Only use plugins from developers you trust. Anthropic does not control which tools developers make available and cannot verify that they will work as intended or that they won’t change.

View all plugins

Small Business

Pre-built small business workflows to help you run and grow your business. Supports a majority of the tools you already use. You approve every step that touches money or customers. Install and then ask Claude to help you get onboarded.

Skills · anthropics/knowledge-work-plugins

Add Small Business in Claude (opens in new tab)

Retiring January 2027. Send QuickBooks invoices, estimates, payment links; get reports, bills, customers, leads, payroll, benchmarks and loans. Move to Intuit QuickBooks to keep working in Claude.

By Intuit QuickBooks

Add [Retiring] Intuit QuickBooks in Claude (opens in new tab)

Shopify

Build, manage, and analyze your Shopify store

By Shopify

Add Shopify in Claude (opens in new tab)

HubSpot

Auto-connect

CRM context for every answer, insight, and action

By HubSpot

Add HubSpot in Claude (opens in new tab)

monday.com

Auto-connect

monday.com project management & CRM for projects, tasks, portfolios, boards, workflows, milestones, dependencies, forms, dashboards, cross-project portfolio status, and critical paths.

By monday.com

Add monday.com in Claude (opens in new tab)

Stripe

Payment processing and financial infrastructure tools

By Stripe

Add Stripe in Claude (opens in new tab)