Grasshopper Bank

Query and analyze your financial data

Add to Claude
(opens in new tab)

The Grasshopper Bank MCP server connects Claude to your banking data, enabling AI-powered access to account information, transactions, and other insights. Query balances, analyze spending patterns, retrieve transaction history, and surface financial trends — all through natural language. Purpose-built for Grasshopper Bank customers, this connector brings your banking data into Claude workflows without switching tools. Accelerate routine analysis, support financial decisions, and unlock deeper visibility into your banking operations.

Tools

  • accounts_list
  • documents_list
  • external_accounts_list
  • products_list
  • scheduled_transfers_list
  • transactions_list

Only use plugins from developers you trust. Anthropic does not control which tools developers make available and cannot verify that they will work as intended or that they won’t change.

View all plugins

Stripe

Payment processing and financial infrastructure tools

Add Stripe in Claude (opens in new tab)

Retiring January 2027. Send QuickBooks invoices, estimates, payment links; get reports, bills, customers, leads, payroll, benchmarks and loans. Move to Intuit QuickBooks to keep working in Claude.

Add [Retiring] Intuit QuickBooks in Claude (opens in new tab)

Small Business

Pre-built small business workflows to help you run and grow your business. Supports a majority of the tools you already use. You approve every step that touches money or customers. Install and then ask Claude to help you get onboarded.

Add Small Business in Claude (opens in new tab)

Xero

Access your Xero financials from any conversation

Add Xero in Claude (opens in new tab)

NetSuite

Connect Claude to NetSuite data for analysis & insights

Add NetSuite in Claude (opens in new tab)

freee

freeeの各種プロダクトへのデータ下書作成、自動登録、登録済みデータの分析 / Draft, register, and analyze data across freee products

Add freee in Claude (opens in new tab)