Greenhouse

Recruiter workflows on your Greenhouse data: a daily brief, the week's interviews, candidate status, debriefs with confirm-first notes and stage moves, pipeline and source reviews, draft scorecards from your own notes and an access check, most shown as a page, plus Greenhouse's style on other visuals. Reads respect your Greenhouse permissions; skills preview each write or nudge and wait for your yes, and send nudges only through your own chat or email tool. Greenhouse MCP is in open beta.

Add to Claude
(opens in new tab)

What’s included

  • brandGive anything shown beyond plain prose the Greenhouse look: markdown tables, SVG and Mermaid diagrams, charts, HTML pages and artifacts, documents, slide decks and spreadsheets built from Greenhouse d…
  • candidate-debriefCompile an evidence brief for one candidate from Greenhouse scorecards, then record the decision you state as a note or stage move after you confirm. Use when someone says "prep the debrief for Priya"…
  • candidate-statusLocate a candidate across Greenhouse applications: req, status, stage k of n, days since activity, scorecards in and started but not submitted, what is next, whom to ask, plus next interview and offer…
  • configureSet up the Greenhouse plugin: check the connection, match your Greenhouse user, list your open reqs, show which skills your MCP access unlocks and the scopes a Site Admin must add, then pick where to…
  • daily-briefBuild a recruiter's morning brief from Greenhouse applications and scorecards: decisions waiting, scorecards started but not submitted, quiet and new candidates, a status word per req, shown as a page…
  • interview-weekShow a recruiter's or coordinator's interview calendar from Greenhouse: the next 7 days of interviews by day and time with candidate, req, interview and status, who is on each panel, what still needs…
View all plugins

HubSpot

Auto-connect

CRM context for every answer, insight, and action

Add HubSpot in Claude (opens in new tab)

monday.com

Auto-connect

monday.com project management & CRM for projects, tasks, portfolios, boards, workflows, milestones, dependencies, forms, dashboards, cross-project portfolio status, and critical paths.

Add monday.com in Claude (opens in new tab)

Small Business

Pre-built small business workflows to help you run and grow your business. Supports a majority of the tools you already use. You approve every step that touches money or customers. Install and then ask Claude to help you get onboarded.

Add Small Business in Claude (opens in new tab)

Wispr Flow

Auto-connect

Your meetings, notes, and tasks from Wispr Flow — now native context for Claude.

Add Wispr Flow in Claude (opens in new tab)

Notion

Auto-connect

Connect your Notion workspace to search, update, and power workflows across tools

Add Notion in Claude (opens in new tab)

Atlassian

Auto-connect

Search, read and update Jira, Confluence, Bitbucket, Loom and other Atlassian apps with your existing Atlassian permissions.

Add Atlassian in Claude (opens in new tab)