Greenhouse

Connect Claude to Greenhouse. Search, analyze and update candidates, applications, jobs, interviews, scorecards, offers and more in plain language.

Add to Claude
(opens in new tab)

The official Greenhouse MCP server connects Claude to your entire Greenhouse recruiting workspace, with more than 150 tools to search, analyze and update your hiring data in plain language.

Candidates and prospects

Search and update candidates, track education and employment history, manage tags and attachments, add notes, merge duplicates, and work with prospect pools.

Applications and pipeline

See every application by job and stage, move candidates forward, reject or unreject with the right reason, convert prospects, and record hires.

Jobs and job posts

Create and update jobs, openings, hiring teams and job posts, including post locations, and review each job's interview plan and job boards.

Interviews and scorecards

Schedule and update interviews, see interviewers and interview kits, and read or create scorecards and their answers.

Offers and approvals

Create and update offers, run approval flows, and manage approver groups.

Organization setup

Manage users, job permissions, departments, offices and custom fields, and look up roles, sources, referrers, email templates, close and rejection reasons, and pay inputs.

Reporting and compliance

Pull EEOC and demographic data, AI opt-out statuses and rejection details for reporting.

Put it to work: "Which candidates for the backend engineer role have been in Onsite for more than two weeks?", "Summarize the scorecards for Priya's final round", or "Create an opening for the new Design Lead role in our London office."

Tools

  • activate_user
  • add_candidate_note
  • anonymize_candidate
  • bulk_activate_users
  • bulk_create_blocked_spam_sources
  • bulk_create_candidates
  • bulk_create_custom_field_options
  • bulk_create_jobs
  • bulk_create_openings
  • bulk_create_users
  • bulk_deactivate_users
  • bulk_revoke_permissions_users
  • bulk_update_blocked_spam_sources
  • bulk_update_custom_field_options
  • bulk_update_departments
  • bulk_update_offices
  • bulk_update_openings
  • bulk_update_users
  • convert_prospect_to_candidate
  • create_application
  • create_applied_candidate_tag
  • create_approval_flow
  • create_attachment
  • create_blocked_spam_source

Only use plugins from developers you trust. Anthropic does not control which tools developers make available and cannot verify that they will work as intended or that they won’t change.

View all plugins

Small Business

Pre-built small business workflows to help you run and grow your business. Supports a majority of the tools you already use. You approve every step that touches money or customers. Install and then ask Claude to help you get onboarded.

Add Small Business in Claude (opens in new tab)

Notion

Auto-connect

Connect your Notion workspace to search, update, and power workflows across tools

Add Notion in Claude (opens in new tab)

Atlassian

Auto-connect

Search, read and update Jira, Confluence, Bitbucket, Loom and other Atlassian apps with your existing Atlassian permissions.

Add Atlassian in Claude (opens in new tab)

Supabase

Auto-connect

Manage databases, authentication, and storage

Add Supabase in Claude (opens in new tab)

Linear

Auto-connect

Manage issues, projects & team workflows in Linear

Add Linear in Claude (opens in new tab)

ClickUp

Auto-connect

Project management & collaboration for teams & agents

Add ClickUp in Claude (opens in new tab)