Greptile

AI code review agent for GitHub and GitLab. View and resolve Greptile's PR review comments, run reviews on your working branch, and search your organization's knowledge base and coding patterns, directly from Claude Code.

  • Install in
  • Plugin source View source
  • Installs 56,611

Greptile is an AI-powered code review agent that integrates with GitHub and GitLab. View and resolve Greptile's automated PR review comments directly from Claude Code, eliminating context-switching between your terminal and browser.

The plugin provides tools for managing pull requests (list, filter by repository/branch/author/status), accessing detailed code reviews, and searching across all Greptile-generated feedback. You can also define and manage custom coding standards and patterns for your organization.

How to use: After setting up your Greptile API key, try prompts like "list my open pull requests", "show me the Greptile review for PR #42", "search for comments about error handling", or "trigger a new code review on my current branch".

Other plugins

Frontend Design

Frontend design skill for UI/UX implementation

Superpowers

Core skills library for Claude Code: TDD, debugging, collaboration patterns, and proven techniques

Code Review

Automated code review for pull requests using multiple specialized agents with confidence-based scoring

Context7

Upstash Context7 MCP server for up-to-date documentation lookup. Connects to Context7's hosted remote MCP server (https://mcp.context7.com/mcp) — no local Node.js or npx required — to pull version-specific documentation and code examples directly from source repositories into your LLM context. Authenticate with Context7 when prompted.

Code Simplifier

Agent that simplifies and refines code for clarity, consistency, and maintainability while preserving functionality

Playwright

Browser automation and end-to-end testing MCP server by Microsoft. Enables Claude to interact with web pages, take screenshots, fill forms, click elements, and perform automated browser testing workflows.