Griffin31

Work a Griffin31 account: pick where to start, plan what to fix, remediate it in the Microsoft portals, and track the work in Griffin31 cases.

Add to Claude
(opens in new tab)

What’s included

  • Griffin31Connects to api.griffin31.ai

  • get-startedStart here whenever the engineer greets Griffin or Griffin31 (hi, hello, hey Griffin) or starts work on a tenant, before replying. Opens the Griffin31 account and gets to fixing fast, by continuing th…
  • remediateRemediate Griffin31 recommendations in the customer's Microsoft admin portals, one approved change at a time. Use when the engineer asks to fix, apply or remediate one or more recommendation keys.
View all plugins

Atlassian

Auto-connect

Search, read and update Jira, Confluence, Bitbucket, Loom and other Atlassian apps with your existing Atlassian permissions.

Add Atlassian in Claude (opens in new tab)

Supabase

Auto-connect

Manage databases, authentication, and storage

Add Supabase in Claude (opens in new tab)

Vercel

Auto-connect

Analyze, debug, and manage projects and deployments

Add Vercel in Claude (opens in new tab)

HubSpot

Auto-connect

CRM context for every answer, insight, and action

Add HubSpot in Claude (opens in new tab)

Linear

Auto-connect

Manage issues, projects & team workflows in Linear

Add Linear in Claude (opens in new tab)

Asana

Auto-connect

Connect to Asana to coordinate tasks, projects, and goals

Add Asana in Claude (opens in new tab)