groundcover

Investigate production issues with authorized groundcover observability data and compose advanced gcQL queries.

Add to Claude
(opens in new tab)

What’s included

  • groundcoverConnects to mcp.groundcover.com

  • discoveryDiscover groundcover fields, values, entities, metrics, and signal shape before writing a precise read-only query. Use for unfamiliar data, custom attributes, infrastructure-specific telemetry, entity…
  • gcql-advancedCompose non-simple gcQL for groundcover's read-only public query tools. Use for multi-pipe queries, grouped aggregations, multiple aggregations, math, joins or subqueries, post-aggregation filters, co…
View all plugins

Supabase

Auto-connect

Manage databases, authentication, and storage

Add Supabase in Claude (opens in new tab)

Vercel

Auto-connect

Analyze, debug, and manage projects and deployments

Add Vercel in Claude (opens in new tab)

Datadog

Auto-connect

Debug and resolve issues using Datadog telemetry

Add Datadog in Claude (opens in new tab)

Cloudflare

Build websites and applications, and manage your Cloudflare account

Add Cloudflare in Claude (opens in new tab)

Netlify

Create, deploy, manage, and secure websites on Netlify.

Add Netlify in Claude (opens in new tab)

Sentry

Search, query, and debug errors intelligently

Add Sentry in Claude (opens in new tab)