GrowSurf
Build and manage GrowSurf referral and affiliate programs with Claude.
Add to Claude (opens in new tab)Create and manage referral and affiliate programs with GrowSurf. Use Claude to set up a draft program, configure rewards, manage participants, track referrals and affiliate sales, read analytics, and troubleshoot referral tracking. Get installation guidance for web, iOS, and Android.
Connect securely with your GrowSurf account and choose which program to work with.
Tools
- growsurf_add_participant
- growsurf_agent_program_creation_eval
- growsurf_api_library_snippets
- growsurf_bulk_delete_participants
- growsurf_cancel_delayed_referral
- growsurf_capture_referral_flow_screenshots
- growsurf_client_snippets
- growsurf_clone_campaign
- growsurf_create_account
- growsurf_create_campaign
- growsurf_create_campaign_reward
- growsurf_create_campaign_webhook
- growsurf_create_mobile_participant_token
- growsurf_create_program_resource
- growsurf_delete_campaign_reward
- growsurf_delete_campaign_webhook
- growsurf_delete_program_resource
- growsurf_email_participant
- growsurf_embeddable_element_snippet
- growsurf_get_campaign
- growsurf_get_campaign_activation_analytics
- growsurf_get_campaign_analytics
- growsurf_get_campaign_design
- growsurf_get_campaign_emails
Only use plugins from developers you trust. Anthropic does not control which tools developers make available and cannot verify that they will work as intended or that they won’t change.




