GrowthBook Skills

Domain skills for the full GrowthBook feature flag, experimentation, and product analytics lifecycle.

  • Install in
  • Plugin source View source
  • Installs 32

Manage the full GrowthBook feature flag and experimentation lifecycle without leaving your editor. This plugin provides a comprehensive suite of skills that connect directly to the GrowthBook REST API, covering flag creation, targeting, rollouts, experiment design, dependency auditing, and stale flag cleanup — all through natural-language commands.

The flag management skills handle the complete lifecycle: create flags with collision-safe key validation, toggle environments on or off, configure targeting rules and progressive rollouts with metric guardrails, manage draft revisions and approvals, and safely archive or delete stale flags with automated code-reference inlining. A dependency graph skill traces prerequisites, reverse dependencies, and linked experiments to assess blast radius before changes.

For experimentation, dedicated skills walk you through designing statistically rigorous A/B tests — from hypothesis framing and metric selection to sample-size estimation — then hand off a launchable spec. Discovery skills let you search, filter, and audit your flag inventory, surfacing cleanup candidates based on staleness criteria.

How to use: Start with /growthbook:gb-setup to configure your GrowthBook API credentials. Then try commands like /growthbook:flag-create to create a new feature flag, /growthbook:flag-search to find and audit existing flags, /growthbook:experiment-design to plan an A/B test, /growthbook:flag-graph to visualize flag dependencies, or /growthbook:flag-cleanup to safely remove stale flags.

Other plugins

Frontend Design

Frontend design skill for UI/UX implementation

Superpowers

Core skills library for Claude Code: TDD, debugging, collaboration patterns, and proven techniques

Code Review

Automated code review for pull requests using multiple specialized agents with confidence-based scoring

Context7

Upstash Context7 MCP server for up-to-date documentation lookup. Connects to Context7's hosted remote MCP server (https://mcp.context7.com/mcp) — no local Node.js or npx required — to pull version-specific documentation and code examples directly from source repositories into your LLM context. Authenticate with Context7 when prompted.

Code Simplifier

Agent that simplifies and refines code for clarity, consistency, and maintainability while preserving functionality

Playwright

Browser automation and end-to-end testing MCP server by Microsoft. Enables Claude to interact with web pages, take screenshots, fill forms, click elements, and perform automated browser testing workflows.