Growthbook

MCP Server for interacting with GrowthBook - an open source feature flagging and experimentation platform

Add to Claude
(opens in new tab)
  • Developer tierVerified plugins come from developers whose identity Anthropic has verified. Learn more. Verified
  • Made by Ryan Feigenbaum

The GrowthBook MCP Server enables AI assistants to interact with GrowthBook, an open source feature flagging and experimentation platform. Create feature flags, set up A/B tests, analyze experiment results, and manage your experimentation workflow directly from your AI coding assistant.

## Usage Examples

Ask Claude to:

1. Create a feature flag called `new-checkout` that defaults to `false`

2. Summarize my last 20 experiments

3. Create an A/B test comparing two checkout button colors - control with `#007bff` and variation with `#28a745`

4. Search the GrowthBook docs for how to set up a fact metric

Tools

  • get_environments
  • get_projects
  • get_sdk_connections
  • create_sdk_connection
  • create_feature_flag
  • create_force_rule
  • get_feature_flags
  • list_feature_keys
  • get_stale_feature_flags
  • generate_flag_types
  • get_experiments
  • get_attributes
  • create_experiment
  • get_metrics
  • get_defaults
  • set_user_defaults
  • clear_user_defaults
  • search_growthbook_docs

Only use plugins from developers you trust. Anthropic does not control which tools developers make available and cannot verify that they will work as intended or that they won’t change.

View all plugins

Google Drive

Search, read, and upload files instantly

Add Google Drive in Claude (opens in new tab)

Gmail

Draft replies, summarize threads, & search your inbox

Add Gmail in Claude (opens in new tab)

Google Calendar

Manage your schedule and coordinate meetings effortlessly

Add Google Calendar in Claude (opens in new tab)

Microsoft 365

Access SharePoint, OneDrive, Outlook, and Teams directly in Claude

Add Microsoft 365 in Claude (opens in new tab)

Canva

Auto-connect

Search, create, autofill, and export Canva designs

Add Canva in Claude (opens in new tab)

Slack

Auto-connect

Send messages, create canvases, and fetch Slack data

Add Slack in Claude (opens in new tab)