GrowthX

GrowthX for Claude: write and edit briefs and articles, check drafts against the workspace's Learned Rules, keep the Context current, plan the strategy, analyze the site and read reports, through the GrowthX connector.

Other plugins

Frontend Design

Frontend design skill for UI/UX implementation

Superpowers

Core skills library for Claude Code: TDD, debugging, collaboration patterns, and proven techniques

Code Review

Automated code review for pull requests using multiple specialized agents with confidence-based scoring

Context7

Upstash Context7 MCP server for up-to-date documentation lookup. Connects to Context7's hosted remote MCP server (https://mcp.context7.com/mcp) — no local Node.js or npx required — to pull version-specific documentation and code examples directly from source repositories into your LLM context. Authenticate with Context7 when prompted.

Code Simplifier

Agent that simplifies and refines code for clarity, consistency, and maintainability while preserving functionality

Playwright

Browser automation and end-to-end testing MCP server by Microsoft. Enables Claude to interact with web pages, take screenshots, fill forms, click elements, and perform automated browser testing workflows.