grtwo-docs

Publish -docs. from Claude and get a shareable link.

Add to Claude
(opens in new tab)

grtwo-docs lets you publish and manage shareable documents directly from Claude. Publish Markdown or HTML as public or restricted grtwo-docs links without leaving the conversation. List your documents, retrieve content by slug, update titles and body text, or delete documents you no longer need. Each publish returns a URL you can share. Connect with OAuth using your grtwo-docs account. Requires a Pro or Pro Plus subscription.

Tools

  • publish_document
  • get_document
  • list_documents
  • update_document
  • delete_document

Only use plugins from developers you trust. Anthropic does not control which tools developers make available and cannot verify that they will work as intended or that they won’t change.

View all plugins

Google Drive

Search, read, and upload files instantly

By Google

Add Google Drive in Claude (opens in new tab)

Microsoft 365

Access SharePoint, OneDrive, Outlook, and Teams directly in Claude

By Anthropic

Add Microsoft 365 in Claude (opens in new tab)

Slack

Auto-connect

Send messages, create canvases, and fetch Slack data

By Slack

Add Slack in Claude (opens in new tab)

Notion

Auto-connect

Connect your Notion workspace to search, update, and power workflows across tools

By Notion

Add Notion in Claude (opens in new tab)

Atlassian

Auto-connect

Search, read and update Jira, Confluence, Bitbucket, Loom and other Atlassian apps with your existing Atlassian permissions.

By Atlassian

Add Atlassian in Claude (opens in new tab)

Linear

Auto-connect

Manage issues, projects & team workflows in Linear

By Linear (Linear Orbit, Inc.)

Add Linear in Claude (opens in new tab)