GSC (Search Console) Optimizer - Automations.app

12 technical Google Search Console optimizer skills for property mapping, authorized read queries, pagination, data freshness, filters, GA4 alignment, bulk export and report QA.

Add to Claude
(opens in new tab)

What’s included

  • gsc-api-access-and-revocationReview Search Console OAuth scopes, property permissions, grant isolation, revocation and authorized read-operation allowlists. Use when designing or troubleshooting a GSC API or MCP connector, not wh…
  • gsc-api-bounded-paginationPlan a reproducible daily Search Analytics extraction with rowLimit/startRow pagination, request budget, retry and deduplication boundaries. Use for paginated query results or diagnosing incomplete ex…
  • gsc-api-bulk-export-contractAudit an already authorized Search Console bulk-export dataset, its daily partitions, table grain, missing exports and cost-safe query planning. Use for large exports or reconciliation with Search Ana…
  • gsc-api-completeness-reconciliationReconcile Search Console chart totals, aggregate API requests, dimensional rows and CSV exports without confusing privacy omissions, row caps, aggregation or sampling. Use when counts disagree.
  • gsc-api-filter-compatibilityValidate Search Analytics filter operators, dimension grouping, search appearance, branded classification and advanced search scope compatibility. Use to repair invalid API requests without altering t…
  • gsc-api-freshness-windowsDesign date windows and freshness metadata for Search Console final, recent and hourly API results. Use when comparing reports, detecting incomplete days or scheduling authorized incremental retrieval…
View all plugins

Supabase

Auto-connect

Manage databases, authentication, and storage

Add Supabase in Claude (opens in new tab)

Shopify

Build, manage, and analyze your Shopify store

Add Shopify in Claude (opens in new tab)

Vercel

Auto-connect

Analyze, debug, and manage projects and deployments

Add Vercel in Claude (opens in new tab)

HubSpot

Auto-connect

CRM context for every answer, insight, and action

Add HubSpot in Claude (opens in new tab)

Firecrawl

Search and extract web data

Add Firecrawl in Claude (opens in new tab)

Schedule posts, analyze, and manage social media with AI

Add Metricool Social Media Management in Claude (opens in new tab)