Guardz

Prioritize client security risks, investigate incidents and prepare client updates with live Guardz data

Add to Claude
(opens in new tab)

Bring your clients’ Guardz security data into Claude. Review security posture, search and investigate incidents and issues, and explore enrolled devices and affected users across your client portfolio. Identify which clients need attention, spot recurring security risks, and draft client updates, incident recaps and quarterly business reviews using live Guardz findings.

Tools

  • guardz_explain_incident
  • guardz_explain_issue
  • guardz_find_identities
  • guardz_find_tenant
  • guardz_list_devices
  • guardz_report_missing_capability
  • guardz_search_incidents
  • guardz_search_issues
  • guardz_search_tenants

Only use plugins from developers you trust. Anthropic does not control which tools developers make available and cannot verify that they will work as intended or that they won’t change.

View all plugins

Notion

Auto-connect

Connect your Notion workspace to search, update, and power workflows across tools

By Notion

Add Notion in Claude (opens in new tab)

Wispr Flow

Auto-connect

Your meetings, notes, and tasks from Wispr Flow — now native context for Claude.

By Wispr Flow

Add Wispr Flow in Claude (opens in new tab)

Google Cloud BigQuery

BigQuery: Advanced analytical insights for agents

By Google

Add Google Cloud BigQuery in Claude (opens in new tab)

Atlassian

Auto-connect

Search, read and update Jira, Confluence, Bitbucket, Loom and other Atlassian apps with your existing Atlassian permissions.

By Atlassian

Add Atlassian in Claude (opens in new tab)

Supabase

Auto-connect

Manage databases, authentication, and storage

By Supabase

Add Supabase in Claude (opens in new tab)

HubSpot

Auto-connect

CRM context for every answer, insight, and action

By HubSpot

Add HubSpot in Claude (opens in new tab)