Sales Navigator Guide by Khalid Saidi

Independent guide to LinkedIn Sales Navigator: prospecting, lists, messaging, CRM integrations, admin and billing, from paraphrased notes on its help articles. Not affiliated with LinkedIn.

Add to Claude
(opens in new tab)

What’s included

  • Guide for Sales NavigatorConnects to skills.khalidsaidi.com

  • linkedin-sales-navigatorExplain LinkedIn Sales Navigator from the author's paraphrased notes on its public help articles, dated 2026-11-05, and help the user plan prospecting, interpret results they share and draft outreach.…
View all plugins

HubSpot

Auto-connect

CRM context for every answer, insight, and action

Add HubSpot in Claude (opens in new tab)

Shopify

Build, manage, and analyze your Shopify store

Add Shopify in Claude (opens in new tab)

Vercel

Auto-connect

Analyze, debug, and manage projects and deployments

Add Vercel in Claude (opens in new tab)

Context7

Up-to-date docs for LLMs and AI code editors

Add Context7 in Claude (opens in new tab)

monday.com

Auto-connect

monday.com project management & CRM for projects, tasks, portfolios, boards, workflows, milestones, dependencies, forms, dashboards, cross-project portfolio status, and critical paths.

Add monday.com in Claude (opens in new tab)

Small Business

Pre-built small business workflows to help you run and grow your business. Supports a majority of the tools you already use. You approve every step that touches money or customers. Install and then ask Claude to help you get onboarded.

Add Small Business in Claude (opens in new tab)