Guru

Search and interact with your company knowledge

Add to Claude
(opens in new tab)

Guru's MCP Server connects Anthropic's Claude to your company's trusted knowledge layer, so every AI answer is grounded in verified, permission-aware information—not outdated docs or hallucinations. It links Claude to the same governed context your teams use, ensuring consistent, cited, and explainable responses. With built-in verification and lineage, the Guru MCP Server makes it easy for Claude to deliver answers you can trust across every workflow.

Tools

  • answer_generation
  • create_draft
  • search_documents
  • update_card
  • list_knowledge_agents
  • get_card_by_id

Only use plugins from developers you trust. Anthropic does not control which tools developers make available and cannot verify that they will work as intended or that they won’t change.

View all plugins

Vercel

Auto-connect

Analyze, debug, and manage projects and deployments

By Vercel

Add Vercel in Claude (opens in new tab)

Context7

Up-to-date docs for LLMs and AI code editors

By Context7

Add Context7 in Claude (opens in new tab)

Stripe

Payment processing and financial infrastructure tools

By Stripe

Add Stripe in Claude (opens in new tab)

Microsoft Learn

Search trusted Microsoft docs to power your development

By Microsoft

Add Microsoft Learn in Claude (opens in new tab)

Exa

Auto-connect

Web Search + Code Docs Search

By Exa

Add Exa in Claude (opens in new tab)

Clinical Trials

Access ClinicalTrials.gov data

By Anthropic

Add Clinical Trials in Claude (opens in new tab)