Gusto

Query and analyze your Gusto data

Add to Claude
(opens in new tab)

Connect Claude to your Gusto account to query and analyze your payroll and people data. Ask questions in natural language, build custom reports, and create charts to uncover trends and insights—no exports or tool-switching required. Eligible customers can also run payroll in Claude.

Tools

  • get_company_onboarding_status
  • list_employees
  • record_time
  • list_payrolls
  • run_payroll
  • create_company
  • list_time_records
  • list_contractors
  • get_contractor
  • calculate_rd_tax_credit
  • check_rd_credit_qualification
  • get_company
  • get_company_onboarding_package
  • get_compensation
  • list_contractor_payment_groups
  • get_contractor_payment_group
  • list_contractor_payments
  • get_contractor_payment
  • get_departments
  • get_employee
  • get_employee_earnings_summary
  • list_employee_home_addresses
  • get_employee_home_address
  • get_employee_rehire

Only use plugins from developers you trust. Anthropic does not control which tools developers make available and cannot verify that they will work as intended or that they won’t change.

View all plugins

Stripe

Payment processing and financial infrastructure tools

By Stripe

Add Stripe in Claude (opens in new tab)

Retiring January 2027. Send QuickBooks invoices, estimates, payment links; get reports, bills, customers, leads, payroll, benchmarks and loans. Move to Intuit QuickBooks to keep working in Claude.

By Intuit QuickBooks

Add [Retiring] Intuit QuickBooks in Claude (opens in new tab)

Deel

Manage your global workforce, right in Claude.

By Deel

Add Deel in Claude (opens in new tab)

Remote

Connect any AI to your Remote employment infrastructure

By Remote Technology Services, Inc.

Add Remote in Claude (opens in new tab)

Xero

Access your Xero financials from any conversation

By Xero Limited

Add Xero in Claude (opens in new tab)

Hostinger Connector

Manage your Hostinger services via Claude — deploy websites, launch eCommerce stores, configure domains and DNS, control VPS servers, run email marketing campaigns, and manage your subscriptions.

By Hostinger

Add Hostinger Connector in Claude (opens in new tab)