Handsontable Skills

Claude skills for Handsontable DataGrid (JavaScript data grid component) and HyperFormula (headless spreadsheet calculation engine)

Add to Claude
(opens in new tab)
  • Developer tierVerified plugins come from developers whose identity Anthropic has verified. Learn more. Verified
  • Categories Code, Databases

What’s included

  • handsontableUse this skill whenever the user asks about Handsontable DataGrid — a JavaScript data grid with spreadsheet-like UX. Triggers include: mentions of "handsontable", "HotTable", "data grid", "@handsontab…
  • hyperformulaUse this skill when the user works with HyperFormula (HF) — a headless, open-source TypeScript spreadsheet calculation engine. Use it when the user: mentions HyperFormula or HF; wants to integrate Exc…
View all plugins

Supabase

Auto-connect

Manage databases, authentication, and storage

Add Supabase in Claude (opens in new tab)

Cloudflare

Build websites and applications, and manage your Cloudflare account

Add Cloudflare in Claude (opens in new tab)

Lovable

Auto-connect

Build, iterate, inspect, and deploy Lovable apps

Add Lovable in Claude (opens in new tab)

Notion

Auto-connect

Connect your Notion workspace to search, update, and power workflows across tools

Add Notion in Claude (opens in new tab)

Figma

Auto-connect

Generate diagrams and better code from Figma context

Add Figma in Claude (opens in new tab)

Superpowers

Core skills library for Claude Code: TDD, debugging, collaboration patterns, and proven techniques

Add Superpowers in Claude (opens in new tab)