Hanover Park

Run your investment firm in real-time with access to portfolio, accounting, performance and LP data.

Add to Claude
(opens in new tab)

Connect Claude with your data in Hanover Park. View and work with your investment data across funds, specific companies, and LPs. With your data easily reachable in Claude you can run analyses, generate investor reports, quarterly letters, slide decks and more in minutes. Surface insights for your partners that would previously take days to produce by hand.

Tools

  • get_capital_activity
  • get_fund_performance
  • get_investor
  • get_kpi_collection_status
  • get_kpi_values
  • get_portfolio_company
  • get_user_context
  • list_investors
  • list_portfolio_companies
  • get_management_fees
  • get_chart_of_accounts
  • get_profit_and_loss

Only use plugins from developers you trust. Anthropic does not control which tools developers make available and cannot verify that they will work as intended or that they won’t change.

View all plugins

Small Business

Pre-built small business workflows to help you run and grow your business. Supports a majority of the tools you already use. You approve every step that touches money or customers. Install and then ask Claude to help you get onboarded.

Add Small Business in Claude (opens in new tab)

Stripe

Payment processing and financial infrastructure tools

Add Stripe in Claude (opens in new tab)

Retiring January 2027. Send QuickBooks invoices, estimates, payment links; get reports, bills, customers, leads, payroll, benchmarks and loans. Move to Intuit QuickBooks to keep working in Claude.

Add [Retiring] Intuit QuickBooks in Claude (opens in new tab)

Bigdata.com

Financial news, SEC filings, earnings call transcripts, fundamentals, sentiment, market data and stock research for AI, with every answer cited. The sources that move markets.

Add Bigdata.com in Claude (opens in new tab)

Intuit QuickBooks

Do your QuickBooks Online bookkeeping in Claude. New to QuickBooks? Create your company right in Claude and connect your bank to get started. Categorize and match transactions, reconcile accounts, and run reports like P&L, balance sheet, cash flow and A/R and A/P aging. Create and send invoices, estimates and payment links, and record bills, expenses and payments, always with a preview and your confirmation first. Switch between companies in one conversation.

Add Intuit QuickBooks in Claude (opens in new tab)

PitchBook Premium

PitchBook data, embedded in the way you work.

Add PitchBook Premium in Claude (opens in new tab)