Harmonic

Discover, research, and enrich companies and people

Add to Claude
(opens in new tab)

Search, enrich, and research startups and companies using Harmonic's proprietary data on millions of companies and the people behind them. Get detailed company profiles with funding, location, founders, and network connections. Use natural language to find companies matching specific criteria. Create and manage lists of companies and people. Access your team's network mapping and saved searches. Discover startups earlier, research them faster, and act with confidence—an AI-powered research agent built into your workflow.

Tools

  • enrich_company
  • enrich_person
  • get_saved_search_companies_results
  • get_saved_search_companies_net_new
  • get_saved_search_people_results
  • get_saved_search_people_net_new
  • get_saved_search_investors_results
  • get_saved_search_investors_net_new
  • search_companies_natural_language
  • typeahead_company_name
  • get_company_user_connections
  • list_people_in_team_network
  • list_companies_in_team_network
  • get_company_list_entries
  • create_company_list
  • add_companies_to_list
  • get_people_list_entries
  • create_people_list
  • add_people_to_list
  • get_investor_by_canonical
  • get_companies_by_id
  • get_persons_by_id
  • list_saved_searches

Only use plugins from developers you trust. Anthropic does not control which tools developers make available and cannot verify that they will work as intended or that they won’t change.

View all plugins

Shopify

Build, manage, and analyze your Shopify store

By Shopify

Add Shopify in Claude (opens in new tab)

HubSpot

Auto-connect

CRM context for every answer, insight, and action

By HubSpot

Add HubSpot in Claude (opens in new tab)

monday.com

Auto-connect

monday.com project management & CRM for projects, tasks, portfolios, boards, workflows, milestones, dependencies, forms, dashboards, cross-project portfolio status, and critical paths.

By monday.com

Add monday.com in Claude (opens in new tab)

Retiring January 2027. Send QuickBooks invoices, estimates, payment links; get reports, bills, customers, leads, payroll, benchmarks and loans. Move to Intuit QuickBooks to keep working in Claude.

By Intuit QuickBooks

Add [Retiring] Intuit QuickBooks in Claude (opens in new tab)

Apollo.io

Auto-connect

Find leads by hiring and funding signals, enrich contacts, and manage outreach sequences

By Apollo.io

Add Apollo.io in Claude (opens in new tab)

Affinity

Search, update, and prep deals without switching tabs.

By Affinity

Add Affinity in Claude (opens in new tab)