Harness

Build, Ship and Secure your apps on Harness Platform

Add to Claude
(opens in new tab)

Ask Claude to ship a build, trace a failed deployment, toggle a feature flag, or check cloud costs. It acts directly on Harness, no tab switching required. Numerous resource types across CI/CD, GitOps, security, and FinOps, all through conversation.

Tools

  • harness_list
  • harness_get
  • harness_create
  • harness_update
  • harness_delete
  • harness_execute
  • harness_search
  • harness_diagnose
  • harness_describe
  • harness_status
  • harness_schema

Only use plugins from developers you trust. Anthropic does not control which tools developers make available and cannot verify that they will work as intended or that they won’t change.

View all plugins

Supabase

Auto-connect

Manage databases, authentication, and storage

By Supabase

Add Supabase in Claude (opens in new tab)

Vercel

Auto-connect

Analyze, debug, and manage projects and deployments

By Vercel

Add Vercel in Claude (opens in new tab)

Netlify

Create, deploy, manage, and secure websites on Netlify.

By Netlify

Add Netlify in Claude (opens in new tab)

Cloudflare

Build websites and applications, and manage your Cloudflare account

By Cloudflare

Add Cloudflare in Claude (opens in new tab)

Datadog

Auto-connect

Debug and resolve issues using Datadog telemetry

By Datadog

Add Datadog in Claude (opens in new tab)

Atlassian

Auto-connect

Search, read and update Jira, Confluence, Bitbucket, Loom and other Atlassian apps with your existing Atlassian permissions.

By Atlassian

Add Atlassian in Claude (opens in new tab)