Harness Loop by Thinh Le

A portable process for AI coding agents: UI design, technical design, write, review, verify. Five stage skills and five role agents; run `npx @thinhledev/harness init` in a project to record its facts and guardrails (also sets the project up for Codex).

  • Developer tierVerified plugins come from developers whose identity Anthropic has verified. Learn more. Verified
  • Made by Thinh Le

What’s included

  • harness-reviewStage 4 of the Harness loop. Use after implementation and before verification to read the change set for correctness, contract fidelity, duplication and convention drift — reports findings and triages…
  • harness-tech-designStage 2 of the Harness loop. Use before implementing any change that adds or alters an interface, a data shape, stored state, a dependency, or behaviour across more than one area — produces architectu…
  • harness-ui-designStage 1 of the Harness loop (conditional). Use before building or changing a user-facing interface — new screens, visual changes, or a project's first design system — to fix tokens, type scale, layout…
  • harness-verifyStage 5 of the Harness loop. Use after review, and per slice as slices land, to cross-read every seam from both sides and run the project's own checks, ending in a single verdict. Skipped and blocked…
  • harness-writeStage 3 of the Harness loop. Use when implementing slices from a settled technical design — builds against the recorded contracts, one builder per area in parallel, and records the as-built contract f…

  • architectHarness stage 2 owner. Use before implementation to settle architecture, exact contracts, failure modes and acceptance criteria written as checks, and to resolve project facts that are still unknown.
  • builderHarness stage 3 owner. Use to implement one slice of a settled technical design within one area of the codebase; several builders run in parallel, one per area, against the same contracts. Records the…
  • designerHarness stage 1 owner. Use for UI design before any interface component is built — the visual system, tokens, and named screens with their states. Renders and checks its own designs instead of asking…
  • reviewerHarness stage 4 owner. Use after implementation to review the change set for correctness, contract fidelity, duplication, convention drift and guardrail breaches. Reports findings with concrete failur…
  • verifierHarness stage 5 owner. Use after review, and per slice as slices land, to cross-read every seam from producer and consumer in the same pass and run the project's recorded checks. Read-only; returns on…
View all plugins

Google Drive

Search, read, and upload files instantly

Add Google Drive in Claude (opens in new tab)

Gmail

Draft replies, summarize threads, & search your inbox

Add Gmail in Claude (opens in new tab)

Google Calendar

Manage your schedule and coordinate meetings effortlessly

Add Google Calendar in Claude (opens in new tab)

Microsoft 365

Access SharePoint, OneDrive, Outlook, and Teams directly in Claude

Add Microsoft 365 in Claude (opens in new tab)

Canva

Auto-connect

Search, create, autofill, and export Canva designs

Add Canva in Claude (opens in new tab)

Slack

Auto-connect

Send messages, create canvases, and fetch Slack data

Add Slack in Claude (opens in new tab)