Harness MCP Server

Connect AI agents to Harness for CI/CD, code repositories, pull requests, services, environments, and feature flags.

Add to Claude
(opens in new tab)

The Harness MCP Server gives MCP-compatible clients access to Harness platform workflows through consolidated tools, resources, and prompts. It supports local stdio usage and can be bundled as a Node-based MCPB extension.

View all plugins

Google Drive

Search, read, and upload files instantly

By Google

Add Google Drive in Claude (opens in new tab)

Gmail

Draft replies, summarize threads, & search your inbox

By Google

Add Gmail in Claude (opens in new tab)

Google Calendar

Manage your schedule and coordinate meetings effortlessly

By Google

Add Google Calendar in Claude (opens in new tab)

Microsoft 365

Access SharePoint, OneDrive, Outlook, and Teams directly in Claude

By Anthropic

Add Microsoft 365 in Claude (opens in new tab)

Canva

Auto-connect

Search, create, autofill, and export Canva designs

By Canva

Add Canva in Claude (opens in new tab)

Slack

Auto-connect

Send messages, create canvases, and fetch Slack data

By Slack

Add Slack in Claude (opens in new tab)