Harvest

Track time and review projects, budgets and invoices in Harvest without leaving Claude.

Add to Claude
(opens in new tab)

Review the time entries, projects, tasks and invoices your Harvest account already has access to, and track time without leaving Claude. Start and stop a timer, log or correct time, check a project budget or a time report, and list or draft invoices from tracked work.

Harvest acts as the signed-in person and only sees or changes what that person's Harvest role and permissions allow, so a member cannot read another member's time or a money figure their role hides. Financial summaries are based on the invoice line items returned by Harvest; they are not an authoritative statement of project profitability.

Example requests: "what did I work on this week", "start a timer for the Acme redesign", "invoice the tracked time on the rebrand project".

Tools

  • add_task_to_project
  • assign_user_to_project
  • create_client
  • create_expense
  • create_invoice
  • create_invoice_from_tracked_time
  • create_project
  • create_task
  • delete_time_entry
  • get_account_settings
  • get_expense
  • get_invoice
  • get_project_budget
  • get_running_timer
  • get_time_report
  • list_clients
  • list_expense_categories
  • list_expenses
  • list_invoices
  • list_project_assignments
  • list_projects
  • list_tasks
  • list_time_entries
  • list_users

Only use plugins from developers you trust. Anthropic does not control which tools developers make available and cannot verify that they will work as intended or that they won’t change.

View all plugins

Wispr Flow

Auto-connect

Your meetings, notes, and tasks from Wispr Flow — now native context for Claude.

By Wispr Flow

Add Wispr Flow in Claude (opens in new tab)

Notion

Auto-connect

Connect your Notion workspace to search, update, and power workflows across tools

By Notion

Add Notion in Claude (opens in new tab)

Atlassian

Auto-connect

Search, read and update Jira, Confluence, Bitbucket, Loom and other Atlassian apps with your existing Atlassian permissions.

By Atlassian

Add Atlassian in Claude (opens in new tab)

HubSpot

Auto-connect

CRM context for every answer, insight, and action

By HubSpot

Add HubSpot in Claude (opens in new tab)

Linear

Auto-connect

Manage issues, projects & team workflows in Linear

By Linear (Linear Orbit, Inc.)

Add Linear in Claude (opens in new tab)

Granola

Auto-connect

The AI notepad for meetings, now in Claude. Ask about your notes, transcripts and meeting context.

By Granola

Add Granola in Claude (opens in new tab)