Harvey

Answer legal queries, search vaults, and research

Add to Claude
(opens in new tab)

Bring Harvey's legal intelligence into Claude. The Harvey MCP server supports general legal inquiries, analysis over Vault projects, and research questions for select knowledge sources. The server also exposes discovery tools to list available Vault projects and knowledge sources, so you always know what is available for access.

Tools

  • Ask Harvey
  • Ask Harvey About Vault Project
  • Ask Harvey With Knowledge Source
  • List Vault Projects
  • List Knowledge Sources

Only use plugins from developers you trust. Anthropic does not control which tools developers make available and cannot verify that they will work as intended or that they won’t change.

View all plugins

Google Drive

Search, read, and upload files instantly

By Google

Add Google Drive in Claude (opens in new tab)

Microsoft 365

Access SharePoint, OneDrive, Outlook, and Teams directly in Claude

By Anthropic

Add Microsoft 365 in Claude (opens in new tab)

Slack

Auto-connect

Send messages, create canvases, and fetch Slack data

By Slack

Add Slack in Claude (opens in new tab)

Notion

Auto-connect

Connect your Notion workspace to search, update, and power workflows across tools

By Notion

Add Notion in Claude (opens in new tab)

Atlassian

Auto-connect

Search, read and update Jira, Confluence, Bitbucket, Loom and other Atlassian apps with your existing Atlassian permissions.

By Atlassian

Add Atlassian in Claude (opens in new tab)

Linear

Auto-connect

Manage issues, projects & team workflows in Linear

By Linear (Linear Orbit, Inc.)

Add Linear in Claude (opens in new tab)