HD Video Upscaler

HD Video Upscaler: upscales a video from your MegaScenes library 2x or 4x, or to 1080p, 1440p or 2160p, with Topaz or SeedVR2 upscalers that sharpen the existing footage without redrawing it, keeping its length, sound and frame rate. The result is saved back to your library.

Other plugins

Frontend Design

Frontend design skill for UI/UX implementation

Superpowers

Core skills library for Claude Code: TDD, debugging, collaboration patterns, and proven techniques

Code Review

Automated code review for pull requests using multiple specialized agents with confidence-based scoring

Context7

Upstash Context7 MCP server for up-to-date documentation lookup. Connects to Context7's hosted remote MCP server (https://mcp.context7.com/mcp) — no local Node.js or npx required — to pull version-specific documentation and code examples directly from source repositories into your LLM context. Authenticate with Context7 when prompted.

Code Simplifier

Agent that simplifies and refines code for clarity, consistency, and maintainability while preserving functionality

Playwright

Browser automation and end-to-end testing MCP server by Microsoft. Enables Claude to interact with web pages, take screenshots, fill forms, click elements, and perform automated browser testing workflows.