Health Data Avatar (HDA)

Your complete health history structured for Claude

Add to Claude
(opens in new tab)

Connect Claude to your complete longitudinal health history and ensure every important detail is finally visible. Health Data Avatar helps you securely collect, structure, and search your medical data across lab results, handwritten letters, prescriptions, PDFs, scans, clinical notes, health journals, and soon wearables and apps. HDA parses files in multiple languages, summarises them in your preferred language, builds timelines, and turns fragmented records into AI-readable context. Review and edit transcriptions anytime, compare them with originals, and continuously enrich your health history so nothing gets lost.

Tools

  • get_files_manifest
  • get_file_transcript

Only use plugins from developers you trust. Anthropic does not control which tools developers make available and cannot verify that they will work as intended or that they won’t change.

View all plugins

Strava

Analyze, summarize, and explore your Strava data

Add Strava in Claude (opens in new tab)

Function Health

Lab test insights, health answers, nutrition plans

Add Function Health in Claude (opens in new tab)

HealthEx

Connect your health records for personalized insights

Add HealthEx in Claude (opens in new tab)

Alma

Your nutrition data, inside every Claude conversation.

Add Alma in Claude (opens in new tab)

Elfcare

Explore your Elfcare test results

Add Elfcare in Claude (opens in new tab)

Bloodwork

New

Your blood test results in Claude: every value against your lab's own range, how each one moved over time, and the reference for any marker.

Add Bloodwork in Claude (opens in new tab)