HealthEx

Connect your health records for personalized insights

Add to Claude
(opens in new tab)

HealthEx connects Claude to your health records, enabling personalized insights and proactive health management through secure data access.

Tools

  • get_health_records
  • get_medications
  • get_lab_results
  • get_vitals
  • get_allergies
  • get_immunizations
  • get_conditions
  • get_care_plan
  • search_health_data

Only use plugins from developers you trust. Anthropic does not control which tools developers make available and cannot verify that they will work as intended or that they won’t change.

View all plugins

Strava

Analyze, summarize, and explore your Strava data

By Strava, Inc.

Add Strava in Claude (opens in new tab)

Function Health

Lab test insights, health answers, nutrition plans

By Function

Add Function Health in Claude (opens in new tab)

Health Data Avatar (HDA)

Your complete health history structured for Claude

By Health Data Avatar

Add Health Data Avatar (HDA) in Claude (opens in new tab)

Alma

Your nutrition data, inside every Claude conversation.

By Alma

Add Alma in Claude (opens in new tab)

Elfcare

Explore your Elfcare test results

By Elfcare AB

Add Elfcare in Claude (opens in new tab)

athletedata

Connect Garmin, WHOOP, Oura, Apple Health and 40+ apps so Claude can analyse your training, sleep and HRV and send workouts straight to your watch.

By HealthspanOS AG

Add athletedata in Claude (opens in new tab)