Hebbia

AI for financial rigor

Add to Claude
(opens in new tab)

Bring Hebbia's institutional intelligence into Claude. The Hebbia MCP server lets you tap into your firm's knowledge to make better decisions on deals and investments and run financial workflows from research to building reports, slides, and financial models.

Tools

  • list_organizations
  • list_projects
  • list_sources
  • ask_project
  • ask_sources
  • ping

Only use plugins from developers you trust. Anthropic does not control which tools developers make available and cannot verify that they will work as intended or that they won’t change.

View all plugins

Google Drive

Search, read, and upload files instantly

By Google

Add Google Drive in Claude (opens in new tab)

Microsoft 365

Access SharePoint, OneDrive, Outlook, and Teams directly in Claude

By Anthropic

Add Microsoft 365 in Claude (opens in new tab)

Slack

Auto-connect

Send messages, create canvases, and fetch Slack data

By Slack

Add Slack in Claude (opens in new tab)

Notion

Auto-connect

Connect your Notion workspace to search, update, and power workflows across tools

By Notion

Add Notion in Claude (opens in new tab)

Atlassian

Auto-connect

Search, read and update Jira, Confluence, Bitbucket, Loom and other Atlassian apps with your existing Atlassian permissions.

By Atlassian

Add Atlassian in Claude (opens in new tab)

Linear

Auto-connect

Manage issues, projects & team workflows in Linear

By Linear (Linear Orbit, Inc.)

Add Linear in Claude (opens in new tab)