Helena by Enrich Labs

Your AI marketer for paid ads, SEO, email, social, and analytics

Add to Claude
(opens in new tab)

Helena by Enrich Labs connects Claude to an autonomous AI marketing agent that plans and executes growth marketing across connected channels from a single chat.

What Helena does:

- Paid ads: analyzes performance and, when requested, launches, manages, and optimizes campaigns on Google Ads, Meta, and TikTok Ads.

- SEO: researches keywords and drafts or publishes blog posts and landing pages.

- Social media: drafts, schedules, and publishes posts for Instagram, TikTok, LinkedIn, X, and Facebook.

- Analytics: tracks cross-channel performance and reports on traffic, leads, conversions, CPA, and ROAS.

Helena works with the brand and integrations already connected to your Enrich Labs account. Each reply returns the final answer, relevant links, actions and tools used, and a sessionId to continue the conversation.

The connector does not provide AI image, video, or audio generation.

Helena is the default agent. Enterprise plans can also route requests to Angela for email, Kai for social listening, Sam for SEO and content, or Paul for paid advertising.

The connector can also execute arbitrary shell commands in an isolated sandbox with outbound network access.

Tools

  • send_turn

Only use plugins from developers you trust. Anthropic does not control which tools developers make available and cannot verify that they will work as intended or that they won’t change.

View all plugins

Shopify

Build, manage, and analyze your Shopify store

Add Shopify in Claude (opens in new tab)

HubSpot

Auto-connect

CRM context for every answer, insight, and action

Add HubSpot in Claude (opens in new tab)

Firecrawl

Search and extract web data

Add Firecrawl in Claude (opens in new tab)

Schedule posts, analyze, and manage social media with AI

Add Metricool Social Media Management in Claude (opens in new tab)

Windsor.ai

Instagram, Meta Ads, Google Ads, Google Analytics, Google Search Console, Google Business Profile, YouTube, TikTok, LinkedIn & 350+ sources. Report on them and manage ads and posts.

Add Windsor.ai in Claude (opens in new tab)

Playwright

Browser automation and end-to-end testing MCP server by Microsoft. Enables Claude to interact with web pages, take screenshots, fill forms, click elements, and perform automated browser testing workflows.

Add Playwright in Claude (opens in new tab)