Helium 10

Access your Helium 10 data directly in Claude

Add to Claude
(opens in new tab)

Access your Helium 10 data directly in Claude. Query keyword and ASIN data, analyze campaign performance and profitability, and extract insights from your listings and rank tracking.

Make Helium 10 a native part of your Claude workflows without switching between dashboards or exporting a single file. Built for active brands with real account data across Research, Ads, and Commerce.

Requires an active Helium 10 Diamond plan. Lower-tier accounts are not supported.

Tools

  • analyze_keywords
  • compare_listings
  • execute_ads_query
  • get_account_profit_and_loss_breakdown
  • get_account_profit_and_loss_breakdown_series
  • get_account_profit_and_loss_summary
  • get_account_profit_and_loss_summary_series
  • get_ads_query_list
  • get_ads_query_materials
  • get_ads_query_platforms
  • get_ads_query_schema
  • get_brand_seller_profiles
  • get_competitor_overview
  • get_fba_inventory_health_status
  • get_inventory_values
  • get_keywords_by_asin
  • get_keywords_by_keyword
  • get_keywords_new_suggestion
  • get_keywords_rank_history
  • get_listing_details
  • get_listing_score
  • get_product_profit_and_loss_breakdown
  • get_product_profit_and_loss_breakdown_series
  • get_product_profit_and_loss_summary

Only use plugins from developers you trust. Anthropic does not control which tools developers make available and cannot verify that they will work as intended or that they won’t change.

View all plugins

Shopify

Build, manage, and analyze your Shopify store

By Shopify

Add Shopify in Claude (opens in new tab)

Shopping by Supraise

Shop Amazon, Walmart, Target, Best Buy and more in one place: compare prices, find gifts, and pay on Supraise.

By Supraise

Add Shopping by Supraise in Claude (opens in new tab)

Stripe

Payment processing and financial infrastructure tools

By Stripe

Add Stripe in Claude (opens in new tab)

Retiring January 2027. Send QuickBooks invoices, estimates, payment links; get reports, bills, customers, leads, payroll, benchmarks and loans. Move to Intuit QuickBooks to keep working in Claude.

By Intuit QuickBooks

Add [Retiring] Intuit QuickBooks in Claude (opens in new tab)

Xero

Access your Xero financials from any conversation

By Xero Limited

Add Xero in Claude (opens in new tab)

Hostinger Connector

Manage your Hostinger services via Claude — deploy websites, launch eCommerce stores, configure domains and DNS, control VPS servers, run email marketing campaigns, and manage your subscriptions.

By Hostinger

Add Hostinger Connector in Claude (opens in new tab)