Helius

Build on Solana with Helius — live blockchain tools, expert coding patterns, and autonomous account signup

  • Install in
  • Plugin source
  • Installs 674

Build on Solana with Helius — live blockchain tools, expert coding patterns, and autonomous account signup

Other plugins

Frontend Design

Frontend design skill for UI/UX implementation

Superpowers

Core skills library for Claude Code: TDD, debugging, collaboration patterns, and proven techniques

Code Review

Automated code review for pull requests using multiple specialized agents with confidence-based scoring

Context7

Upstash Context7 MCP server for up-to-date documentation lookup. Connects to Context7's hosted remote MCP server (https://mcp.context7.com/mcp) — no local Node.js or npx required — to pull version-specific documentation and code examples directly from source repositories into your LLM context. Authenticate with Context7 when prompted.

Code Simplifier

Agent that simplifies and refines code for clarity, consistency, and maintainability while preserving functionality

Playwright

Browser automation and end-to-end testing MCP server by Microsoft. Enables Claude to interact with web pages, take screenshots, fill forms, click elements, and perform automated browser testing workflows.