Helix GenoSphere

Query human genomics & longitudinal clinical data

Add to Claude
(opens in new tab)

Bring Helix GenoSphere™ — a growing research clinico-genomic dataset of more than 500,000 exome-sequenced participants with linked longitudinal EHR data — directly into Claude. Query gene-level carrier counts and pathogenic variants, determine target genes on curated panels, search standardized medical vocabularies (conditions, drugs, labs), and obtain privacy-protected patient counts for any concept. All responses are aggregated and statistically de-identified, with small groups suppressed to protect participant privacy. A read-only window into population-scale genomics, no SQL required.

Tools

  • get_variant_frequency
  • check_gene_availability
  • get_dataset_overview
  • search_concepts
  • get_patient_count

Only use plugins from developers you trust. Anthropic does not control which tools developers make available and cannot verify that they will work as intended or that they won’t change.

View all plugins

PubMed

Search biomedical literature from PubMed

By Anthropic

Add PubMed in Claude (opens in new tab)

athletedata

Connect Garmin, WHOOP, Oura, Apple Health and 40+ apps so Claude can analyse your training, sleep and HRV and send workouts straight to your watch.

By HealthspanOS AG

Add athletedata in Claude (opens in new tab)

OpenAlex

Search 250M+ research papers, citations and authors

By OurResearch

Add OpenAlex in Claude (opens in new tab)

Hevy

Hevy is a mobile app for tracking gym workouts. Analyse your workouts, build programs and save them to Hevy.

By Hevy Studios S.L.

Add Hevy in Claude (opens in new tab)

Arca FDA, Trials & PubMed

Free biomedical research and regulatory intelligence: FDA guidance, warning letters, drug labels, device approvals & scientific literature, with original-source citations. No account needed.

By Arca

Add Arca FDA, Trials & PubMed in Claude (opens in new tab)

LatchBio

Analyze data and launch bioinformatics workflows

By LatchBio

Add LatchBio in Claude (opens in new tab)