Hermoso

Research the ads already working in any market, report on your own ad accounts and website analytics, build and manage your own Meta, Google Ads and TikTok campaigns, publish and schedule your own posts, run creator campaigns, put your own website live with your domain, email forwarding and payments, and get it found in search engines and AI answers, from Claude. Seven Hermoso connections in one plugin: Ad Research, Ads Reporting, Ads Manager, Social Scheduler, Creator Campaigns, Launch Your

Other plugins

Frontend Design

Frontend design skill for UI/UX implementation

Superpowers

Core skills library for Claude Code: TDD, debugging, collaboration patterns, and proven techniques

Code Review

Automated code review for pull requests using multiple specialized agents with confidence-based scoring

Context7

Upstash Context7 MCP server for up-to-date documentation lookup. Connects to Context7's hosted remote MCP server (https://mcp.context7.com/mcp) — no local Node.js or npx required — to pull version-specific documentation and code examples directly from source repositories into your LLM context. Authenticate with Context7 when prompted.

Code Simplifier

Agent that simplifies and refines code for clarity, consistency, and maintainability while preserving functionality

Playwright

Browser automation and end-to-end testing MCP server by Microsoft. Enables Claude to interact with web pages, take screenshots, fill forms, click elements, and perform automated browser testing workflows.