Hermoso Ad Research

Research the ads and posts already working in any market: find a brand's competitors, read their running ads in the Meta, Google and LinkedIn ad libraries, search organic TikTok, Instagram, YouTube, Reddit and Threads, break down a video ad, and check ad copy against Meta's advertising standards. Read-only. Competitor lists, teardowns, research summaries, video breakdowns and policy verdicts are written by an AI model run by Hermoso AI. Requires a Hermoso account (free to start).

Other plugins

Frontend Design

Frontend design skill for UI/UX implementation

Superpowers

Core skills library for Claude Code: TDD, debugging, collaboration patterns, and proven techniques

Code Review

Automated code review for pull requests using multiple specialized agents with confidence-based scoring

Context7

Upstash Context7 MCP server for up-to-date documentation lookup. Connects to Context7's hosted remote MCP server (https://mcp.context7.com/mcp) — no local Node.js or npx required — to pull version-specific documentation and code examples directly from source repositories into your LLM context. Authenticate with Context7 when prompted.

Code Simplifier

Agent that simplifies and refines code for clarity, consistency, and maintainability while preserving functionality

Playwright

Browser automation and end-to-end testing MCP server by Microsoft. Enables Claude to interact with web pages, take screenshots, fill forms, click elements, and perform automated browser testing workflows.