Hermoso Ads Reporting

Ad reports and website analytics in one answer: read campaign and ad performance from your own connected ad accounts (Meta, Google Ads, LinkedIn, TikTok, Microsoft Advertising, Reddit, Pinterest, X and ChatGPT Ads) and your website traffic (Google Analytics 4 and Search Console), and see what to scale, pause or fix. Read-only. Requires a Hermoso account (free to start).

Add to Claude
(opens in new tab)
  • Developer tierVerified plugins come from developers whose identity Anthropic has verified. Learn more. Verified
  • Made by Hermoso AI
  • Categories Marketing, APIs, Websites

What’s included

  • Hermoso Ads ReportingConnects to app.hermoso.ai

  • ads-reportPull one honest performance report across the user's own connected ad accounts with Hermoso: Meta, Google Ads, LinkedIn, TikTok, Microsoft Advertising, Reddit, Pinterest, X and ChatGPT Ads, side by si…
  • campaign-analystRead a paid-ads account like an analyst with Hermoso: turn the last 14 days of campaign results from the user's connected ad accounts into what to scale, what to pause, what to fix and what to test ne…
  • site-analyticsRead the user's website analytics with Hermoso: Google Analytics 4 traffic and conversions by source, campaign and landing page, Google Search Console queries and pages, and Keyword Planner search vol…
View all plugins

Shopify

Build, manage, and analyze your Shopify store

Add Shopify in Claude (opens in new tab)

HubSpot

Auto-connect

CRM context for every answer, insight, and action

Add HubSpot in Claude (opens in new tab)

Firecrawl

Search and extract web data

Add Firecrawl in Claude (opens in new tab)

Schedule posts, analyze, and manage social media with AI

Add Metricool Social Media Management in Claude (opens in new tab)

Windsor.ai

Instagram, Meta Ads, Google Ads, Google Analytics, Google Search Console, Google Business Profile, YouTube, TikTok, LinkedIn & 350+ sources. Report on them and manage ads and posts.

Add Windsor.ai in Claude (opens in new tab)

Small Business

Pre-built small business workflows to help you run and grow your business. Supports a majority of the tools you already use. You approve every step that touches money or customers. Install and then ask Claude to help you get onboarded.

Add Small Business in Claude (opens in new tab)