Hermoso Creators & Affiliates

Influencer marketing, UGC campaigns and affiliate programs. Creator campaigns pay creators for posts: per 1,000 verified views, per approved post or from a pool. Affiliate programs pay commission on sales: anyone applies on a public page, each approved affiliate gets a code and a tracked link, and commission can keep paying on a customer's later payments for up to 60 months. Find creators who post about your niche, listed alphabetically with their public counts and no rating, keep a shortlist

Add to Claude
(opens in new tab)

What’s included

  • Hermoso Creator CampaignsConnects to app.hermoso.ai

  • find-creatorsFind creators for a brand with Hermoso: search organic TikTok, Instagram Reels and YouTube for a niche, list the creators who post about it alphabetically with their public counts (posts found, median…
  • review-campaign-postsReview what creators submitted to a Hermoso creator campaign: the creators waiting to join, the posts waiting for a decision with the views, likes and comments each platform reports, how many captions…
  • run-creator-campaignSet up and run a creator campaign with Hermoso, where the brand pays creators for posts about it: write the brief, pick the payout model (per 1,000 verified views, per approved post, or a pool), creat…
View all plugins

monday.com

Auto-connect

monday.com project management & CRM for projects, tasks, portfolios, boards, workflows, milestones, dependencies, forms, dashboards, cross-project portfolio status, and critical paths.

Add monday.com in Claude (opens in new tab)

Small Business

Pre-built small business workflows to help you run and grow your business. Supports a majority of the tools you already use. You approve every step that touches money or customers. Install and then ask Claude to help you get onboarded.

Add Small Business in Claude (opens in new tab)

Google Drive

Search, read, and upload files instantly

Add Google Drive in Claude (opens in new tab)

Microsoft 365

Access SharePoint, OneDrive, Outlook, and Teams directly in Claude

Add Microsoft 365 in Claude (opens in new tab)

Slack

Auto-connect

Send messages, create canvases, and fetch Slack data

Add Slack in Claude (opens in new tab)

Notion

Auto-connect

Connect your Notion workspace to search, update, and power workflows across tools

Add Notion in Claude (opens in new tab)