Hermoso SEO & AI Search

Get your website found in search engines and named in AI answers, from Claude: see whether AI assistants name, cite or recommend your brand for the questions your buyers ask, audit any page for search and AI answers, write llms.txt and structured data, research keywords, write briefs and blog posts and publish them after you approve them, and submit pages to Google, Bing and IndexNow. Every publish and change is previewed and runs only after you approve it. Briefs, post drafts and the llms.txt

Other plugins

Frontend Design

Frontend design skill for UI/UX implementation

Superpowers

Core skills library for Claude Code: TDD, debugging, collaboration patterns, and proven techniques

Code Review

Automated code review for pull requests using multiple specialized agents with confidence-based scoring

Context7

Upstash Context7 MCP server for up-to-date documentation lookup. Connects to Context7's hosted remote MCP server (https://mcp.context7.com/mcp) — no local Node.js or npx required — to pull version-specific documentation and code examples directly from source repositories into your LLM context. Authenticate with Context7 when prompted.

Code Simplifier

Agent that simplifies and refines code for clarity, consistency, and maintainability while preserving functionality

Playwright

Browser automation and end-to-end testing MCP server by Microsoft. Enables Claude to interact with web pages, take screenshots, fill forms, click elements, and perform automated browser testing workflows.