Hermoso Social Scheduler

Publish and schedule your own posts to your own connected accounts (Facebook, Instagram, Threads, X, LinkedIn, Pinterest, Bluesky, Telegram, YouTube and TikTok, plus Google Business Profile, WordPress, Webflow, Wix, a Shopify blog, Slack, Discord and Whop where connected), see what is queued, and see which posts performed. Each post and change is shown as a preview and runs only after you approve it. When you ask Hermoso to fit one caption to each channel, that version is written by an AI model

Other plugins

Frontend Design

Frontend design skill for UI/UX implementation

Superpowers

Core skills library for Claude Code: TDD, debugging, collaboration patterns, and proven techniques

Code Review

Automated code review for pull requests using multiple specialized agents with confidence-based scoring

Context7

Upstash Context7 MCP server for up-to-date documentation lookup. Connects to Context7's hosted remote MCP server (https://mcp.context7.com/mcp) — no local Node.js or npx required — to pull version-specific documentation and code examples directly from source repositories into your LLM context. Authenticate with Context7 when prompted.

Code Simplifier

Agent that simplifies and refines code for clarity, consistency, and maintainability while preserving functionality

Playwright

Browser automation and end-to-end testing MCP server by Microsoft. Enables Claude to interact with web pages, take screenshots, fill forms, click elements, and perform automated browser testing workflows.