Hevy

Hevy is a mobile app for tracking gym workouts. Analyse your workouts, build programs and save them to Hevy.

Add to Claude
(opens in new tab)

Hevy is a mobile app for tracking gym workouts. It lets you log exercises, sets, reps, and weights; build workout routines; and track your progress over time.

With Hevy in Claude, you can ask Claude to build routines and training programs and save them directly to your Hevy account. You can also use it to analyse your workout history for personalised feedback. (e.g. "Build me a 4-day split to get jacked this summer in Hevy" or "Based on my past 20 workouts on Hevy, what tips can you give me to improve?").

Tools

  • get_user_preferences
  • get_user_workouts
  • get_user_routines
  • get_hevy_routine_folders
  • create_hevy_plan
  • create_hevy_routine
  • create_hevy_routine_folder
  • create_custom_exercise
  • update_hevy_routine
  • search_hevy_exercises
  • render_hevy_plan
  • render_hevy_routine
  • render_hevy_workouts

Only use plugins from developers you trust. Anthropic does not control which tools developers make available and cannot verify that they will work as intended or that they won’t change.

View all plugins

Notion

Auto-connect

Connect your Notion workspace to search, update, and power workflows across tools

By Notion

Add Notion in Claude (opens in new tab)

Wispr Flow

Auto-connect

Your meetings, notes, and tasks from Wispr Flow — now native context for Claude.

By Wispr Flow

Add Wispr Flow in Claude (opens in new tab)

Google Cloud BigQuery

BigQuery: Advanced analytical insights for agents

By Google

Add Google Cloud BigQuery in Claude (opens in new tab)

Atlassian

Auto-connect

Search, read and update Jira, Confluence, Bitbucket, Loom and other Atlassian apps with your existing Atlassian permissions.

By Atlassian

Add Atlassian in Claude (opens in new tab)

Supabase

Auto-connect

Manage databases, authentication, and storage

By Supabase

Add Supabase in Claude (opens in new tab)

HubSpot

Auto-connect

CRM context for every answer, insight, and action

By HubSpot

Add HubSpot in Claude (opens in new tab)