Hex

Answer questions with the Hex agent

Add to Claude
(opens in new tab)

Connect to your Hex workspace to get data insights directly in Claude. Find Hex projects and answer questions with the Hex agent.

Tools

  • search_projects
  • create_thread
  • get_thread
  • continue_thread

Only use plugins from developers you trust. Anthropic does not control which tools developers make available and cannot verify that they will work as intended or that they won’t change.

View all plugins

Google Cloud BigQuery

BigQuery: Advanced analytical insights for agents

By Google

Add Google Cloud BigQuery in Claude (opens in new tab)

athletedata

Connect Garmin, WHOOP, Oura, Apple Health and 40+ apps so Claude can analyse your training, sleep and HRV and send workouts straight to your watch.

By HealthspanOS AG

Add athletedata in Claude (opens in new tab)

Snowflake

Retrieve both structured and unstructured data

By Snowflake

Add Snowflake in Claude (opens in new tab)

Jotform

Create forms, surveys, quizzes & analyze submissions

By Jotform

Add Jotform in Claude (opens in new tab)

Tally

Create beautiful forms

By Tally Forms

Add Tally in Claude (opens in new tab)

OpenAlex

Search 250M+ research papers, citations and authors

By OurResearch

Add OpenAlex in Claude (opens in new tab)