Highspot by Seismic

Search, share content, and take action to win deals

Add to Claude
(opens in new tab)

Search for content, get answers, see analytics, and take action with personalized guidance from Highspot by Seismic.

Embed Highspot by Seismic tools, insights, and agents directly in your sellers' AI workflows to accelerate sales velocity and increase productivity to win more deals. Part of Seismic, the Go-To-Market Performance company.

Tools

  • search_content
  • get_content_answer
  • get_deal_answer
  • lookup_deal
  • get_content_recommendations
  • get_item_content
  • generate_pitch

Only use plugins from developers you trust. Anthropic does not control which tools developers make available and cannot verify that they will work as intended or that they won’t change.

View all plugins

Google Drive

Search, read, and upload files instantly

By Google

Add Google Drive in Claude (opens in new tab)

Microsoft 365

Access SharePoint, OneDrive, Outlook, and Teams directly in Claude

By Anthropic

Add Microsoft 365 in Claude (opens in new tab)

Slack

Auto-connect

Send messages, create canvases, and fetch Slack data

By Slack

Add Slack in Claude (opens in new tab)

Notion

Auto-connect

Connect your Notion workspace to search, update, and power workflows across tools

By Notion

Add Notion in Claude (opens in new tab)

Atlassian

Auto-connect

Search, read and update Jira, Confluence, Bitbucket, Loom and other Atlassian apps with your existing Atlassian permissions.

By Atlassian

Add Atlassian in Claude (opens in new tab)

HubSpot

Auto-connect

CRM context for every answer, insight, and action

By HubSpot

Add HubSpot in Claude (opens in new tab)