HireOtto Marketing Skills

Marketing workflows for Google Ads, LinkedIn Ads, GA4, Search Console and Google Tag Manager. Review campaign performance, budget pacing, account health, organic rankings and conversion tracking with live authorized data through HireOtto's hosted MCP connectors. Includes nine marketing skills.

Add to Claude
(opens in new tab)
  • Developer tierVerified plugins come from developers whose identity Anthropic has verified. Learn more. Verified
  • Made by HireOtto
  • Categories Marketing, APIs

What’s included

  • Hireotto Ga4Connects to ga4.hireotto.com
  • Hireotto Google AdsConnects to googleads.hireotto.com
  • Hireotto Linkedin AdsConnects to linkedinads.hireotto.com
  • Hireotto Tag ManagerConnects to tagmanager.hireotto.com

  • conversion-tracking-validatorValidate conversion measurement health, compare activity and investigate regressions across relevant available GA4, Google Ads and GTM connections. Works with any one or combination of those servers;…
  • ga4-performance-reviewReview GA4 website and marketing performance across comparable periods, identify acquisition and conversion changes, and investigate meaningful drivers using native batch reporting. Use for weekly or…
  • google-ads-account-healthAudit Google Ads account structure, campaign settings, Quality Score, match types, negative keywords, geography, device performance and Search visibility.
  • google-ads-daily-opsCheck Google Ads delivery interruptions, spend changes, serving diagnostics and shared-budget pacing for daily or short-period operational reviews.
  • google-ads-weekly-optimizationReview mature Google Ads performance, search terms, keyword and ad opportunities, Search visibility and prioritized optimization candidates.
  • gtm-tracking-implementationPlan and implement requested tracking changes in an explicit unpublished GTM workspace using native entity tools, existing configuration, dependency-aware validation and read-back. Use for creating or…
View all plugins

Schedule posts, analyze, and manage social media with AI

Add Metricool Social Media Management in Claude (opens in new tab)

Windsor.ai

Instagram, Meta Ads, Google Ads, Google Analytics, Google Search Console, Google Business Profile, YouTube, TikTok, LinkedIn & 350+ sources. Report on them and manage ads and posts.

Add Windsor.ai in Claude (opens in new tab)

Small Business

Pre-built small business workflows to help you run and grow your business. Supports a majority of the tools you already use. You approve every step that touches money or customers. Install and then ask Claude to help you get onboarded.

Add Small Business in Claude (opens in new tab)

Windsor.ai for Social Media

Analyze and post organic social content across Instagram, Facebook, TikTok, YouTube, LinkedIn, Threads and Google Business Profile. Reply to comments and reviews, update videos and listings.

Add Windsor.ai for Social Media in Claude (opens in new tab)

Analyze Instagram, Meta Ads (Facebook Ads), Google Ads, Google Analytics 4, YouTube, Search Console, TikTok, Google Business Profile and Facebook Pages in Claude, Cowork and Claude Code through Windsor.ai, along with LinkedIn, Shopify, Google Merchant Center, Amazon, Threads, Microsoft Ads, GoHighLevel, HubSpot, Salesforce, Stripe and the rest of Windsor.ai's 350+ sources, and make changes on many of them. Report on campaigns, keywords, search terms, quality score, impression share, ROAS and

Add Windsor.ai Ads and Marketing Data in Claude (opens in new tab)

Adspirer

Cross-platform ad management for Google Ads, Meta Ads, TikTok Ads, and LinkedIn Ads. 91 tools for keyword research, campaign creation, performance analysis, and budget optimization.

Add Adspirer in Claude (opens in new tab)