Hive

Manage projects, tasks, approvals, resources, and customer work in Hive.

Add to Claude
(opens in new tab)

Connect Claude to your Hive workspace to find and update projects, actions, comments, approvals, goals, resources, timesheets, CRM records, and more. Hive respects your existing workspace permissions and authenticates through your Hive account. Use it to answer questions about current work, create or update records, and move workflows forward without switching tools.

Tools

  • accountActivityFeed
  • accountManagementStatus
  • activateFinanceRetainerAgreement
  • activateFinanceSourceConnection
  • activateSequenceVersion
  • addActionActualTime
  • addCampaignCrmColumn
  • addCampaignDeckColumn
  • addCampaignResearchColumn
  • addCreatorComment
  • addDashboardTab
  • addExpenseLine
  • addFilesToFileLibrary
  • addFinanceRecordNote
  • addJournalLine
  • addPostCommentReaction
  • addPostReaction
  • addProjectBudget
  • addProjectOwner
  • addPurchaseOrderLine
  • addStatusToProjectView
  • addWorksheetLine
  • adjustWorksheetLine
  • aggregateRecords

Only use plugins from developers you trust. Anthropic does not control which tools developers make available and cannot verify that they will work as intended or that they won’t change.

View all plugins

Notion

Auto-connect

Connect your Notion workspace to search, update, and power workflows across tools

By Notion

Add Notion in Claude (opens in new tab)

HubSpot

Auto-connect

CRM context for every answer, insight, and action

By HubSpot

Add HubSpot in Claude (opens in new tab)

ClickUp

Auto-connect

Project management & collaboration for teams & agents

By ClickUp

Add ClickUp in Claude (opens in new tab)

Wispr Flow

Auto-connect

Your meetings, notes, and tasks from Wispr Flow — now native context for Claude.

By Wispr Flow

Add Wispr Flow in Claude (opens in new tab)

Google Cloud BigQuery

BigQuery: Advanced analytical insights for agents

By Google

Add Google Cloud BigQuery in Claude (opens in new tab)

Gmail

Draft replies, summarize threads, & search your inbox

By Google

Add Gmail in Claude (opens in new tab)