Honeybadger

Investigate production errors, query logs, and manage dashboards and alarms from your AI assistant

Add to Claude
(opens in new tab)

Honeybadger's official MCP server gives your AI assistant the production context it needs to debug issues. Search errors, inspect stack traces, identify affected users, query logs and events with BadgerQL, and manage dashboards, alarms, and check-ins. Grant read-only or read/write access to your account.

Tools

  • create_alarm
  • create_check_in
  • create_dashboard
  • create_fault_comment
  • create_ingestion_key
  • create_integration
  • create_project
  • create_site
  • delete_alarm
  • delete_check_in
  • delete_dashboard
  • delete_fault_comment
  • delete_ingestion_key
  • delete_integration
  • delete_project
  • delete_site
  • get_alarm
  • get_alarm_history
  • get_check_in
  • get_dashboard
  • get_deploy
  • get_fault
  • get_fault_comment
  • get_fault_counts

Only use plugins from developers you trust. Anthropic does not control which tools developers make available and cannot verify that they will work as intended or that they won’t change.

View all plugins

Supabase

Auto-connect

Manage databases, authentication, and storage

By Supabase

Add Supabase in Claude (opens in new tab)

Cloudflare

Build websites and applications, and manage your Cloudflare account

By Cloudflare

Add Cloudflare in Claude (opens in new tab)

Google Cloud BigQuery

BigQuery: Advanced analytical insights for agents

By Google

Add Google Cloud BigQuery in Claude (opens in new tab)

Notion

Auto-connect

Connect your Notion workspace to search, update, and power workflows across tools

By Notion

Add Notion in Claude (opens in new tab)

Atlassian

Auto-connect

Search, read and update Jira, Confluence, Bitbucket, Loom and other Atlassian apps with your existing Atlassian permissions.

By Atlassian

Add Atlassian in Claude (opens in new tab)

Vercel

Auto-connect

Analyze, debug, and manage projects and deployments

By Vercel

Add Vercel in Claude (opens in new tab)