Honeycomb

Skills, agents, and workflows for Honeycomb observability — query patterns, production investigations, SLOs, OpenTelemetry instrumentation, and Beeline migration. Designed to complement the Honeycomb MCP server.

Add to Claude
(opens in new tab)

Skills, agents, and workflows for Honeycomb observability — query patterns, production investigations, SLOs, OpenTelemetry instrumentation, and Beeline migration. Designed to complement the Honeycomb MCP server.

What’s included

  • beeline-migrationMigrating from Honeycomb Beelines (End of Life) to OpenTelemetry. Trigger phrases: "migrate from Beelines", "upgrade from Beeline to OpenTelemetry", "migrate to OTel", "replace Beelines", "Beeline end…
  • create-honeycomb-boardDesign and create a Honeycomb board (dashboard) with queries and SLOs. Trigger phrases: "make a board", "build a dashboard", "create a Honeycomb board", "make a dashboard in Honeycomb", "set up a boar…
  • metrics-queriesQuerying OpenTelemetry metrics datasets in Honeycomb, whose rules differ from trace/event datasets: bare COUNT, RATE_SUM, RATE_AVG, RATE_MAX and CONCURRENCY are forbidden, temporal aggregation is auto…
  • observability-fundamentalsFirst principles of observability: wide events, high cardinality, the core analysis loop, events vs metrics vs logs, and how instrumentation connects to debugging. Trigger phrases: "what is observabil…
  • otel-genai-instrumentationInstrumenting GenAI/LLM applications with OpenTelemetry for Honeycomb, including content capture and agent failure detection. Trigger phrases: "instrument my GenAI app", "add tracing to LLM calls", "t…
  • otel-instrumentationOpenTelemetry SDK setup, custom instrumentation, and sending data to Honeycomb. Trigger phrases: "instrument my app", "add tracing", "set up OpenTelemetry", "configure OTel", "add custom spans", "add…

  • /honeycomb-setupSet up the Honeycomb MCP server connection for Claude Code

  • honeycomb-investigatorUse this agent when the user needs an autonomous, multi-step investigation of a production issue using Honeycomb. Examples: <example> Context: User received a PagerDuty alert about high latency user:…
  • instrumentation-advisorUse this agent when the user wants to improve their application's observability by analyzing their codebase against what Honeycomb actually receives. This agent autonomously scans code, queries Honeyc…

  • PostToolUseRuns after a tool call
  • PreToolUseRuns before a tool call
View all plugins

Superpowers

Core skills library for Claude Code: TDD, debugging, collaboration patterns, and proven techniques

Add Superpowers in Claude (opens in new tab)

Supabase

Auto-connect

Manage databases, authentication, and storage

Add Supabase in Claude (opens in new tab)

Vercel

Auto-connect

Analyze, debug, and manage projects and deployments

Add Vercel in Claude (opens in new tab)

Playwright

Browser automation and end-to-end testing MCP server by Microsoft. Enables Claude to interact with web pages, take screenshots, fill forms, click elements, and perform automated browser testing workflows.

Add Playwright in Claude (opens in new tab)

Cloudflare

Build websites and applications, and manage your Cloudflare account

Add Cloudflare in Claude (opens in new tab)

Datadog

Auto-connect

Debug and resolve issues using Datadog telemetry

Add Datadog in Claude (opens in new tab)