Honeycomb

Query and explore observability data and SLOs

Add to Claude
(opens in new tab)

Query and explore observability data from OpenTelemetry or dozens of other sources in your honeycomb.io account.

Tools

  • feedback
  • get_dataset
  • get_dataset_columns
  • get_environment
  • get_query_history
  • get_slos
  • get_team_info
  • get_trace
  • get_triggers
  • list_datasets
  • list_environments
  • run_unsaved_query
  • search_columns

Only use plugins from developers you trust. Anthropic does not control which tools developers make available and cannot verify that they will work as intended or that they won’t change.

View all plugins

Supabase

Auto-connect

Manage databases, authentication, and storage

By Supabase

Add Supabase in Claude (opens in new tab)

Vercel

Auto-connect

Analyze, debug, and manage projects and deployments

By Vercel

Add Vercel in Claude (opens in new tab)

Datadog

Auto-connect

Debug and resolve issues using Datadog telemetry

By Datadog

Add Datadog in Claude (opens in new tab)

Sentry

Search, query, and debug errors intelligently

By Sentry.io

Add Sentry in Claude (opens in new tab)

Atlassian

Auto-connect

Search, read and update Jira, Confluence, Bitbucket, Loom and other Atlassian apps with your existing Atlassian permissions.

By Atlassian

Add Atlassian in Claude (opens in new tab)

Superpowers

Core skills library for Claude Code: TDD, debugging, collaboration patterns, and proven techniques

Skills and hooks · obra/superpowers

Add Superpowers in Claude (opens in new tab)