Hookify

Easily create hooks to prevent unwanted behaviors by analyzing conversation patterns

Add to Claude
(opens in new tab)
  • Developer tierVerified plugins come from developers whose identity Anthropic has verified. Learn more. Verified
  • Install in
  • Categories Claude settings
  • Installs 60,376

Hookify lets you create custom behavioral guardrails for Claude using simple markdown files. Define rules to warn about or block unwanted behaviors like dangerous bash commands, debug code in production files, or hardcoded credentials—all without writing any code.

Rules are configured with YAML frontmatter in markdown files, supporting regex pattern matching across different event types: bash commands, file edits, user prompts, and session stops. Changes take effect immediately without restarting Claude.

How to use:

Create rules from natural language: /hookify Warn me when I use rm -rf commands or /hookify Don't use console.log in TypeScript files. Run /hookify without arguments to analyze recent conversation and auto-generate rules from behaviors you've corrected. Use /hookify:list to see active rules and /hookify:configure for interactive management.

What’s included

  • writing-hookify-rulesThis skill should be used when the user asks to "create a hookify rule", "write a hook rule", "configure hookify", "add a hookify rule", or needs guidance on hookify rule syntax and patterns.

  • /configureEnable or disable hookify rules interactively
  • /helpGet help with the hookify plugin
  • /hookifyCreate hooks to prevent unwanted behaviors from conversation analysis or explicit instructions
  • /listList all configured hookify rules

  • conversation-analyzerUse this agent when analyzing conversation transcripts to find behaviors worth preventing with hooks. Typical triggers include the /hookify command being invoked without arguments, or the user explici…

  • PostToolUseRuns after a tool call
  • PreToolUseRuns before a tool call
  • StopRuns when Claude finishes responding
  • UserPromptSubmitRuns when a prompt is submitted
View all plugins

Desktop Commander

MCP server for terminal commands, process management, and file operations across text, code, PDF, DOCX, Excel, images, and structured data.

Add Desktop Commander in Claude (opens in new tab)

Plugin Management

Create, customize, and manage plugins tailored to your organization's tools and workflows. Configure MCP servers, adjust plugin behavior, and adapt templates to match how your team works.

Add Plugin Management in Claude (opens in new tab)

Lawve AI

Discover expert-written skills for legal work

Add Lawve AI in Claude (opens in new tab)

Provision direct cloud access (Vertex AI, Bedrock, Azure AI Foundry, or LLM gateway) for the Claude Office add-in. Generates the customized add-in manifest, walks through Azure admin consent, and writes per-user config via Microsoft Graph extension attributes.

Add Claude for Microsoft 365 Install in Claude (opens in new tab)

pg-aiguide

Search pg and Tiger docs, learn database skills

Add pg-aiguide in Claude (opens in new tab)

Confident AI Client

Skills for managing Confident AI organizations, projects, members, roles, governance policies, and API keys programmatically with the Confident AI Admin SDK (confidentai).

Add Confident AI Client in Claude (opens in new tab)