Horizon3 NodeZero

Run NodeZero pentests, analyze exploits & verify fixes

Add to Claude
(opens in new tab)

Launch NodeZero autonomous pentests, search and analyze previous pentest results, and verify remediations. Access exploitability data and proof-of-exploit context to prioritize what actually matters, then validate fixes by running verification tests.

Rapidly launch assessments and ingest results to fuel agentic verification workflows. Make NodeZero a native part of your Al workflows-launching tests, analyzing findings, and confirming remediation without switching tools.

Tools

  • fetch_h3_graphql_docs
  • get_h3_terminology
  • get_pentest_details
  • get_vulnerability_details
  • run_h3_graphql_query
  • run_h3_graphql_request
  • setup_pentest_scope

Only use plugins from developers you trust. Anthropic does not control which tools developers make available and cannot verify that they will work as intended or that they won’t change.

View all plugins

Notion

Auto-connect

Connect your Notion workspace to search, update, and power workflows across tools

By Notion

Add Notion in Claude (opens in new tab)

Wispr Flow

Auto-connect

Your meetings, notes, and tasks from Wispr Flow — now native context for Claude.

By Wispr Flow

Add Wispr Flow in Claude (opens in new tab)

Google Cloud BigQuery

BigQuery: Advanced analytical insights for agents

By Google

Add Google Cloud BigQuery in Claude (opens in new tab)

Atlassian

Auto-connect

Search, read and update Jira, Confluence, Bitbucket, Loom and other Atlassian apps with your existing Atlassian permissions.

By Atlassian

Add Atlassian in Claude (opens in new tab)

Supabase

Auto-connect

Manage databases, authentication, and storage

By Supabase

Add Supabase in Claude (opens in new tab)

HubSpot

Auto-connect

CRM context for every answer, insight, and action

By HubSpot

Add HubSpot in Claude (opens in new tab)