Hostinger Connector

Deploy, manage and monitor Hostinger services — Websites, Domains & DNS, Ecommerce, Email, Email Marketing, WordPress, Subscriptions & Payments, and VPS. Runs as a remote MCP server with browser (OAuth) sign-in — nothing to install locally.

  • Install in
  • Plugin source View source
  • Installs 345

Deploy, manage and monitor your Hostinger services directly from Claude Code. The plugin connects Claude to Hostinger’s remote MCP server, so you can ship sites and apps, manage domains and DNS, run WordPress and operate VPS servers without leaving your coding environment. There’s nothing to install on your machine: no Node.js, no npm, no local server.

Key features include one-prompt deployments for static sites, Node.js apps (built on Hostinger), full WordPress site imports, and WordPress plugins and themes, plus static and PHP sites on the Agency Plan. Beyond deployments, Claude can search and register domains, edit DNS records and snapshots, check build logs, and manage mailboxes, online stores, email marketing contacts, subscriptions and orders. It can also control VPS firewalls, snapshots and monitoring. Sign in through your browser (OAuth) on first use, or set a HOSTINGER_API_TOKEN from hPanel.

How to use: there are no commands to memorize. Describe what you want and Claude picks the right tool or deployment skill. Try “deploy my static site to Hostinger”, “deploy this Next.js app to example.com”, “create an A record pointing example.com to 1.2.3.4”, or "show VPS metrics for the last 24 hours.

Other plugins

Frontend Design

Frontend design skill for UI/UX implementation

Superpowers

Core skills library for Claude Code: TDD, debugging, collaboration patterns, and proven techniques

Code Review

Automated code review for pull requests using multiple specialized agents with confidence-based scoring

Context7

Upstash Context7 MCP server for up-to-date documentation lookup. Connects to Context7's hosted remote MCP server (https://mcp.context7.com/mcp) — no local Node.js or npx required — to pull version-specific documentation and code examples directly from source repositories into your LLM context. Authenticate with Context7 when prompted.

Code Simplifier

Agent that simplifies and refines code for clarity, consistency, and maintainability while preserving functionality

Playwright

Browser automation and end-to-end testing MCP server by Microsoft. Enables Claude to interact with web pages, take screenshots, fill forms, click elements, and perform automated browser testing workflows.