Hostinger Connector

Deploy, manage and monitor Hostinger services — Websites, Domains & DNS, Ecommerce, Email, Email Marketing, WordPress, Subscriptions & Payments, and VPS. Runs as a remote MCP server with browser (OAuth) sign-in — nothing to install locally.

  • Developer tierVerified plugins come from developers whose identity Anthropic has verified. Learn more. Verified
  • Install in
  • Installs 345

Deploy, manage and monitor your Hostinger services directly from Claude Code. The plugin connects Claude to Hostinger’s remote MCP server, so you can ship sites and apps, manage domains and DNS, run WordPress and operate VPS servers without leaving your coding environment. There’s nothing to install on your machine: no Node.js, no npm, no local server.

Key features include one-prompt deployments for static sites, Node.js apps (built on Hostinger), full WordPress site imports, and WordPress plugins and themes, plus static and PHP sites on the Agency Plan. Beyond deployments, Claude can search and register domains, edit DNS records and snapshots, check build logs, and manage mailboxes, online stores, email marketing contacts, subscriptions and orders. It can also control VPS firewalls, snapshots and monitoring. Sign in through your browser (OAuth) on first use, or set a HOSTINGER_API_TOKEN from hPanel.

How to use: there are no commands to memorize. Describe what you want and Claude picks the right tool or deployment skill. Try “deploy my static site to Hostinger”, “deploy this Next.js app to example.com”, “create an A record pointing example.com to 1.2.3.4”, or "show VPS metrics for the last 24 hours.

View all plugins

Google Drive

Search, read, and upload files instantly

By Google

Add Google Drive in Claude (opens in new tab)

Gmail

Draft replies, summarize threads, & search your inbox

By Google

Add Gmail in Claude (opens in new tab)

Google Calendar

Manage your schedule and coordinate meetings effortlessly

By Google

Add Google Calendar in Claude (opens in new tab)

Microsoft 365

Access SharePoint, OneDrive, Outlook, and Teams directly in Claude

By Anthropic

Add Microsoft 365 in Claude (opens in new tab)

Canva

Auto-connect

Search, create, autofill, and export Canva designs

By Canva

Add Canva in Claude (opens in new tab)

Slack

Auto-connect

Send messages, create canvases, and fetch Slack data

By Slack

Add Slack in Claude (opens in new tab)