House Blueprints for Minecraft

Tell Claude what you want to build in Minecraft, such as a cottage, a castle or a lighthouse, and get a plan to build it from: a picture, the list of blocks and every layer from the ground up, plus a schematic file for Litematica or WorldEdit. NOT AN OFFICIAL MINECRAFT PRODUCT. NOT APPROVED BY OR ASSOCIATED WITH MOJANG OR MICROSOFT.

Add to Claude
(opens in new tab)

What’s included

  • Pagespool for LitemapyConnects to api.pagespool.com

  • house-blueprintsUse when someone wants to build something in Minecraft and needs an idea, a design, a blueprint, a layer-by-layer plan, a block or material list or a schematic for it, such as a starter house, a cotta…
View all plugins

Adobe

Design, combine, and edit with Adobe pro tools

Add Adobe in Claude (opens in new tab)

Small Business

Pre-built small business workflows to help you run and grow your business. Supports a majority of the tools you already use. You approve every step that touches money or customers. Install and then ask Claude to help you get onboarded.

Add Small Business in Claude (opens in new tab)

Miro

Access and create new content on Miro boards

Add Miro in Claude (opens in new tab)

Google Drive

Search, read, and upload files instantly

Add Google Drive in Claude (opens in new tab)

Microsoft 365

Access SharePoint, OneDrive, Outlook, and Teams directly in Claude

Add Microsoft 365 in Claude (opens in new tab)

Canva

Auto-connect

Search, create, autofill, and export Canva designs

Add Canva in Claude (opens in new tab)