HubSpot

CRM context for every answer, insight, and action

Add to Claude
(opens in new tab)

Bring HubSpot customer context into Claude. Search and update contacts, companies, deals, tickets, campaigns, and more - without leaving Claude. Analyze campaign performance across emails, landing pages, and blog posts. Forecast pipeline, qualify leads, and update deal stages in seconds. Useful for pre-call prep, pipeline reviews, campaign attribution, and full account visibility. Permission-aware, real-time, secure.

Tools

  • get_crm_objects
  • manage_crm_objects
  • search_crm_objects
  • query_crm_data
  • search_owners
  • discover_hubspot_schema
  • get_properties
  • search_properties
  • manage_custom_properties
  • manage_custom_pipelines
  • manage_custom_object_types
  • manage_segment
  • query_segments
  • search_communications
  • search_conversations
  • get_conversation_channel_metadata
  • get_social_channels
  • read_social_posts
  • manage_social_posts
  • get_social_post_analytics
  • manage_marketing_email
  • get_marketing_email_analytics
  • manage_website_page
  • manage_landing_page

Only use plugins from developers you trust. Anthropic does not control which tools developers make available and cannot verify that they will work as intended or that they won’t change.

View all plugins

Shopify

Build, manage, and analyze your Shopify store

By Shopify

Add Shopify in Claude (opens in new tab)

monday.com

Auto-connect

monday.com project management & CRM for projects, tasks, portfolios, boards, workflows, milestones, dependencies, forms, dashboards, cross-project portfolio status, and critical paths.

By monday.com

Add monday.com in Claude (opens in new tab)

Apollo.io

Auto-connect

Find leads by hiring and funding signals, enrich contacts, and manage outreach sequences

By Apollo.io

Add Apollo.io in Claude (opens in new tab)

Atlassian

Auto-connect

Search, read and update Jira, Confluence, Bitbucket, Loom and other Atlassian apps with your existing Atlassian permissions.

By Atlassian

Add Atlassian in Claude (opens in new tab)

Linear

Auto-connect

Manage issues, projects & team workflows in Linear

By Linear (Linear Orbit, Inc.)

Add Linear in Claude (opens in new tab)

Firecrawl

Search and extract web data

By Firecrawl

Add Firecrawl in Claude (opens in new tab)