HubSpot Sales

HubSpot sales workflows: contact import, call prep, daily brief, follow-up drafting, call logging, contact lookup, and pipeline overview

Run your HubSpot sales workflow directly from Claude. Adds skills that cover the full sales day: import contacts and deals into HubSpot, get a prioritised morning brief, prep for any call with full CRM context, draft personalised follow-ups grounded in deal history, log calls and update records by describing what happened, and review your pipeline to surface stalling deals. Everything writes back to HubSpot.

Other plugins

Frontend Design

Frontend design skill for UI/UX implementation

Superpowers

Core skills library for Claude Code: TDD, debugging, collaboration patterns, and proven techniques

Code Review

Automated code review for pull requests using multiple specialized agents with confidence-based scoring

Context7

Upstash Context7 MCP server for up-to-date documentation lookup. Connects to Context7's hosted remote MCP server (https://mcp.context7.com/mcp) — no local Node.js or npx required — to pull version-specific documentation and code examples directly from source repositories into your LLM context. Authenticate with Context7 when prompted.

Code Simplifier

Agent that simplifies and refines code for clarity, consistency, and maintainability while preserving functionality

Playwright

Browser automation and end-to-end testing MCP server by Microsoft. Enables Claude to interact with web pages, take screenshots, fill forms, click elements, and perform automated browser testing workflows.