HubSpot Skills - Automations.app

Agent Skills for HubSpot CRM, lifecycle stages, audience segmentation, marketing email, campaigns, workflows, sales pipelines, Service Hub tickets, and revenue reporting.

Add to Claude
(opens in new tab)

What’s included

  • hubspot-campaign-attributionAudit HubSpot campaign attribution, sourced and influenced reporting, and credited pipeline or revenue.
  • hubspot-crm-api-readinessPlan read-only HubSpot CRM API data pulls, object associations, property selection, pagination, and limits.
  • hubspot-crm-data-qualityAudit HubSpot contacts, companies, deal associations, duplicate records, owners, and missing CRM fields.
  • hubspot-deals-and-forecastAnalyze HubSpot deal pipelines, stage aging, win rates, forecast categories, and amount quality.
  • hubspot-email-performanceDiagnose HubSpot marketing email delivery, clicks, unsubscribes, and downstream conversion.
  • hubspot-forms-and-lead-captureAudit HubSpot forms, lead capture conversion, consent fields, and campaign source mapping.
View all plugins

Small Business

Pre-built small business workflows to help you run and grow your business. Supports a majority of the tools you already use. You approve every step that touches money or customers. Install and then ask Claude to help you get onboarded.

Add Small Business in Claude (opens in new tab)

HubSpot

Auto-connect

CRM context for every answer, insight, and action

Add HubSpot in Claude (opens in new tab)

ClickUp

Auto-connect

Project management & collaboration for teams & agents

Add ClickUp in Claude (opens in new tab)

monday.com

Auto-connect

monday.com project management & CRM for projects, tasks, portfolios, boards, workflows, milestones, dependencies, forms, dashboards, cross-project portfolio status, and critical paths.

Add monday.com in Claude (opens in new tab)

Retiring January 2027. Send QuickBooks invoices, estimates, payment links; get reports, bills, customers, leads, payroll, benchmarks and loans. Move to Intuit QuickBooks to keep working in Claude.

Add [Retiring] Intuit QuickBooks in Claude (opens in new tab)

Gmail

Draft replies, summarize threads, & search your inbox

Add Gmail in Claude (opens in new tab)