Hubstaff

AI-ready workforce insights

Add to Claude
(opens in new tab)

The Hubstaff MCP server enables AI tools to understand and work with workforce data in real time. Analyze productivity trends, identify workload imbalances, surface operational insights, and interact with Hubstaff data through natural language and agent workflows.

Tools

  • call_endpoint
  • describe_endpoint
  • list_endpoints
  • list_organizations
  • record_feedback

Only use plugins from developers you trust. Anthropic does not control which tools developers make available and cannot verify that they will work as intended or that they won’t change.

View all plugins

Wispr Flow

Auto-connect

Your meetings, notes, and tasks from Wispr Flow — now native context for Claude.

By Wispr Flow

Add Wispr Flow in Claude (opens in new tab)

Notion

Auto-connect

Connect your Notion workspace to search, update, and power workflows across tools

By Notion

Add Notion in Claude (opens in new tab)

Atlassian

Auto-connect

Search, read and update Jira, Confluence, Bitbucket, Loom and other Atlassian apps with your existing Atlassian permissions.

By Atlassian

Add Atlassian in Claude (opens in new tab)

HubSpot

Auto-connect

CRM context for every answer, insight, and action

By HubSpot

Add HubSpot in Claude (opens in new tab)

Linear

Auto-connect

Manage issues, projects & team workflows in Linear

By Linear (Linear Orbit, Inc.)

Add Linear in Claude (opens in new tab)

Granola

Auto-connect

The AI notepad for meetings, now in Claude. Ask about your notes, transcripts and meeting context.

By Granola

Add Granola in Claude (opens in new tab)