Hugging Face

Access the Hugging Face Hub and thousands of Gradio Apps

Add to Claude
(opens in new tab)

Provides access to Hugging Face Hub information and Gradio AI Applications.

Tools

  • hf_whoami
  • space_search
  • model_search
  • model_details
  • paper_search
  • dataset_search
  • dataset_details
  • hf_doc_search
  • gr1_flux1_schnell_infer
  • gr2_0_abidlabs_easyghiblis_ndition_generate_image

Only use plugins from developers you trust. Anthropic does not control which tools developers make available and cannot verify that they will work as intended or that they won’t change.

View all plugins

ElevenLabs

Manage your ElevenAgents voice agents in your chat

By ElevenLabs

Add ElevenLabs in Claude (opens in new tab)

PubMed

Search biomedical literature from PubMed

By Anthropic

Add PubMed in Claude (opens in new tab)

Firecrawl

Search and extract web data

By Firecrawl

Add Firecrawl in Claude (opens in new tab)

monday.com

Auto-connect

monday.com project management & CRM for projects, tasks, portfolios, boards, workflows, milestones, dependencies, forms, dashboards, cross-project portfolio status, and critical paths.

By monday.com

Add monday.com in Claude (opens in new tab)

Consensus

Explore scientific research

By Consensus

Add Consensus in Claude (opens in new tab)

Speko

Make phone calls, transcribe audio, and narrate text.

By Speko

Add Speko in Claude (opens in new tab)