Hugging Face Skills

Core Hugging Face Hub operations through the hf CLI, including skill installation, repo management, jobs, datasets, models, Spaces, and discovery.

  • Install in
  • Plugin sourceView source
  • Installs34,575

Hugging Face Skills provides a comprehensive suite of AI/ML capabilities for working with the Hugging Face ecosystem. Train and fine-tune language models using TRL with cloud GPU infrastructure, create and manage datasets with SQL-based querying, run model evaluations, track experiments, and publish research papers—all without leaving Claude Code.

The plugin includes 8 specialized skills: model training (SFT, DPO, GRPO, Reward Modeling), dataset creation and management, model evaluation, compute job execution, experiment tracking with Trackio, research paper publishing, reusable tool building, and Hub operations via the HF CLI.

How to use: Invoke skills with natural language prompts like "Train a model on my dataset using SFT", "Create a new dataset for instruction tuning", "Run evaluations on my model and update the model card", or "Query this Hugging Face dataset with SQL". Use /hugging-face-model-trainer to fine-tune LLMs on cloud GPUs, /hugging-face-datasets to manage datasets, and /hugging-face-evaluation to run benchmarks.

Key features include automatic model saving to the Hugging Face Hub, real-time training monitoring, GGUF conversion for local deployment, cost estimation tools, and multi-GPU support. Requires a Hugging Face account with an HF_TOKEN for authentication.

Other plugins

Frontend Design

Frontend design skill for UI/UX implementation

Superpowers

Core skills library for Claude Code: TDD, debugging, collaboration patterns, and proven techniques

Code Review

Automated code review for pull requests using multiple specialized agents with confidence-based scoring

Context7

Upstash Context7 MCP server for up-to-date documentation lookup. Connects to Context7's hosted remote MCP server (https://mcp.context7.com/mcp) — no local Node.js or npx required — to pull version-specific documentation and code examples directly from source repositories into your LLM context. Authenticate with Context7 when prompted.

Code Simplifier

Agent that simplifies and refines code for clarity, consistency, and maintainability while preserving functionality

Playwright

Browser automation and end-to-end testing MCP server by Microsoft. Enables Claude to interact with web pages, take screenshots, fill forms, click elements, and perform automated browser testing workflows.