Human Design

Interfaces that look made by a person for the product, not generated: a design identity per project, colour that fits the business domain, every interaction state, real photographs, scroll motion that costs no speed or SEO, and Chrome renders that measure the result. Sites, web apps, desktop, iOS, Android and stores.

Add to Claude
(opens in new tab)

What’s included

human-designDesign and build interfaces that look made by a person for the product, not generated: marketing sites, web apps, desktop and mobile apps, online stores. It derives a design identity from the subject…Skill
View all plugins

Figma

Auto-connect

Generate diagrams and better code from Figma context

Add Figma in Claude (opens in new tab)

Design

Accelerate design workflows — critique, design system management, UX writing, accessibility audits, research synthesis, and dev handoff. From exploration to pixel-perfect specs.

Add Design in Claude (opens in new tab)

Canva

Auto-connect

Search, create, autofill, and export Canva designs

Add Canva in Claude (opens in new tab)

Frontend Design

Frontend design skill for UI/UX implementation

Add Frontend Design in Claude (opens in new tab)

Adobe

Design, combine, and edit with Adobe pro tools

Add Adobe in Claude (opens in new tab)

Playwright

Browser automation and end-to-end testing MCP server by Microsoft. Enables Claude to interact with web pages, take screenshots, fill forms, click elements, and perform automated browser testing workflows.

Add Playwright in Claude (opens in new tab)