Human Resources

Streamline people operations — recruiting, onboarding, performance reviews, compensation analysis, and policy guidance. Maintain compliance and keep your team running smoothly.

Add to Claude
(opens in new tab)

Streamline people operations — recruiting, onboarding, performance reviews, compensation analysis, and policy guidance.

You can use Human Resources to:

Performance Review:
"Draft a performance review summary based on this quarter's goals and feedback"

Compensation Analysis:
"Benchmark our senior engineer compensation against market data"

Onboarding:
"Create a 30-60-90 day onboarding plan for a new product manager"

Policy Guidance:
"Summarize our PTO policy and how it applies to part-time employees"

Other plugins

Slack

Slack AI tools for users and developers: interact with your workspace via the Slack MCP server and use skills to develop Slack apps.

Data

Write SQL, explore datasets, and generate insights faster. Build visualizations and dashboards, and turn raw data into clear stories for stakeholders.

Adobe

Brings together Adobe Creative Cloud tools for images, vectors, design, and video. Edit multiple assets at once, adapt for different platforms, and complete multi-step creative workflows for polished results.

ZoomInfo

Search companies and contacts, enrich leads, find lookalikes, and get AI-ranked contact recommendations. Pre-built skills chain multiple ZoomInfo tools into complete B2B sales workflows.

Apollo

Prospect, enrich leads, load outreach sequences, and query sales analytics with Apollo.io — one-click MCP server integration for Claude Code and Cowork.

BigQuery

Connect, query, and generate data insights for BigQuery datasets and data.