Humantic AI

Buyer intelligence for sellers. Connects Claude to Humantic AI for account research, people research, buyer signals and personalized email, and adds seven sales skills that use it: buyer read, meeting prep, pursuit plan, prospecting, sales email, buying committee and expansion play.

Add to Claude
(opens in new tab)
  • Developer tierVerified plugins come from developers whose identity Anthropic has verified. Learn more. Verified
  • Made by Humantic AI, Inc.

What’s included

  • Humantic AIConnects to mcp.humantic.ai

  • buyer-readWorks out how one specific person communicates, what drives them and how to approach them before you reach out, call or pitch. Use when a seller says "who is this person", "how should I approach them"…
  • buying-committeeMaps and manages the group of people who decide on a deal, covering how each person thinks, where they will agree and clash, who to approach in what order, how to equip a champion, and who is missing.…
  • expansion-playFinds what else an existing customer should be buying, who to raise it with, and when, after checking the current deployment is demonstrably working. Use when a seller or account manager says "upsell…
  • meeting-prepPrepares a seller for a specific sales meeting around the one outcome it has to produce, covering who is in the room, how each person takes information, what changed at the account, and the ask plus a…
  • prospectingBuilds a short, ranked list of accounts and people to work this week, with a specific reason to reach out attached to every name. Use when a seller says "who should I prospect this week", "build me a…
  • pursuit-planDesigns a pursuit of one named target account before the first touch, covering why now, who has to move, the way in, the first three touches, and when to walk away. Use when a seller says "help me bre…
  • sales-emailWrites or rewrites a sales email matched to the person receiving it, covering first-pitch emails, rewrites of a draft, replies, follow-ups after silence, one message to several stakeholders, and post-…
View all plugins

HubSpot

Auto-connect

CRM context for every answer, insight, and action

Add HubSpot in Claude (opens in new tab)

Shopify

Build, manage, and analyze your Shopify store

Add Shopify in Claude (opens in new tab)

monday.com

Auto-connect

monday.com project management & CRM for projects, tasks, portfolios, boards, workflows, milestones, dependencies, forms, dashboards, cross-project portfolio status, and critical paths.

Add monday.com in Claude (opens in new tab)

Small Business

Pre-built small business workflows to help you run and grow your business. Supports a majority of the tools you already use. You approve every step that touches money or customers. Install and then ask Claude to help you get onboarded.

Add Small Business in Claude (opens in new tab)

Retiring January 2027. Send QuickBooks invoices, estimates, payment links; get reports, bills, customers, leads, payroll, benchmarks and loans. Move to Intuit QuickBooks to keep working in Claude.

Add [Retiring] Intuit QuickBooks in Claude (opens in new tab)

Apollo.io

Auto-connect

Find leads by hiring and funding signals, enrich contacts, and manage outreach sequences

Add Apollo.io in Claude (opens in new tab)