Hunter

Find and verify professional email addresses, search contacts by domain, enrich company and person data, organize leads and lists, run outreach sequences, and push to your CRM -- directly in Claude.

  • Install in
  • Plugin source View source
  • Installs 758

Find and verify professional email addresses, search contacts by domain, and enrich company data -- directly in Claude.

Other plugins

Frontend Design

Frontend design skill for UI/UX implementation

Superpowers

Core skills library for Claude Code: TDD, debugging, collaboration patterns, and proven techniques

Code Review

Automated code review for pull requests using multiple specialized agents with confidence-based scoring

Context7

Upstash Context7 MCP server for up-to-date documentation lookup. Connects to Context7's hosted remote MCP server (https://mcp.context7.com/mcp) — no local Node.js or npx required — to pull version-specific documentation and code examples directly from source repositories into your LLM context. Authenticate with Context7 when prompted.

Code Simplifier

Agent that simplifies and refines code for clarity, consistency, and maintainability while preserving functionality

Playwright

Browser automation and end-to-end testing MCP server by Microsoft. Enables Claude to interact with web pages, take screenshots, fill forms, click elements, and perform automated browser testing workflows.