HyperFrames

HyperFrames by HeyGen. Write HTML, render video. Compositions, GSAP and runtime adapter animations, captions, voiceov...

  • Install in
  • Made byHeyGen
  • Plugin sourceView source
  • Installs2,119

HyperFrames by HeyGen. Write HTML, render video. Compositions, GSAP and runtime adapter animations, captions, voiceovers, audio-reactive visuals, and website-to-video capture for HyperFrames.

Other plugins

Frontend Design

Frontend design skill for UI/UX implementation

Superpowers

Core skills library for Claude Code: TDD, debugging, collaboration patterns, and proven techniques

Code Review

Automated code review for pull requests using multiple specialized agents with confidence-based scoring

Context7

Upstash Context7 MCP server for up-to-date documentation lookup. Connects to Context7's hosted remote MCP server (https://mcp.context7.com/mcp) — no local Node.js or npx required — to pull version-specific documentation and code examples directly from source repositories into your LLM context. Authenticate with Context7 when prompted.

Code Simplifier

Agent that simplifies and refines code for clarity, consistency, and maintainability while preserving functionality

Playwright

Browser automation and end-to-end testing MCP server by Microsoft. Enables Claude to interact with web pages, take screenshots, fill forms, click elements, and perform automated browser testing workflows.