HyperFrames by HeyGen

Edit videos, build motion effects, hooks and captions with Claude.

Add to Claude
(opens in new tab)

Claude now can edit your video with HyperFrames. Bring your footages, let agents cut and trim them, add motion effects, animated titles, hooks, transitions. then view and continue to iterate on the edits through claude or open HyperFrames' studio to fine tune elements and timeline manually.

Tools

  • video_edits_open_panel
  • video_edits_wait
  • video_edits_apply
  • video_edits_list
  • video_comments_read
  • video_share_page
  • compose
  • get_project_status
  • video_edits_auto

Only use plugins from developers you trust. Anthropic does not control which tools developers make available and cannot verify that they will work as intended or that they won’t change.

View all plugins

Canva

Auto-connect

Search, create, autofill, and export Canva designs

By Canva

Add Canva in Claude (opens in new tab)

Figma

Auto-connect

Generate diagrams and better code from Figma context

By Figma

Add Figma in Claude (opens in new tab)

vidIQ

Research and create for YouTube, Instagram & TikTok

By vidIQ

Add vidIQ in Claude (opens in new tab)

Adobe

Design, combine, and edit with Adobe pro tools

By Adobe Inc.

Add Adobe in Claude (opens in new tab)

Miro

Access and create new content on Miro boards

By Miro

Add Miro in Claude (opens in new tab)

Gamma

Create presentations, docs, socials, and sites with AI

By Gamma

Add Gamma in Claude (opens in new tab)