IBISWorld

Financials, risk data and analysis on 50,000 industries

Add to Claude
(opens in new tab)

Turn Claude into your personal industry analyst, powered by IBISWorld's coverage of thousands of industries and 10 million data points. Access revenue and employment statistics, financial ratios, risk scores, cost structures, trade data, analyst-written insights, and other industry statistics. Size markets, forecast trends, and assess risk across banking, consulting, accounting, sales, and other strategic workflows without ever leaving Claude.

Tools

  • fetch_metadata
  • fetch_chapters
  • search_company
  • search_industry
  • search_industry_region
  • search_procurement
  • search_business_environment
  • search_segment_benchmark

Only use plugins from developers you trust. Anthropic does not control which tools developers make available and cannot verify that they will work as intended or that they won’t change.

View all plugins

Intuit QuickBooks

Categorize bank transactions, reconcile accounts, send invoices, and run reports with QuickBooks in Claude.

By Intuit QuickBooks

Add Intuit QuickBooks in Claude (opens in new tab)

Intuit Accountant Suite

Beta

Categorize, reconcile, close and report on QuickBooks client books, built for accounting and bookkeeping firms.

By Intuit QuickBooks

Add Intuit Accountant Suite in Claude (opens in new tab)

Pennylane

Ask Claude about your Pennylane data: invoices, bank transactions, ledger, financial statements and VAT, read-only.

By Pennylane

Add Pennylane in Claude (opens in new tab)

AnythingMCP

Connect Claude to SAP, weclapp, DATEV, Odoo, Etsy, Shopware, Billbee, Sendcloud, Deutsche Bahn, Telegram, Bundesbank & 180+ business APIs — or turn any REST, SOAP, GraphQL or SQL API into MCP tools.

By helpcode.ai

Add AnythingMCP in Claude (opens in new tab)

Gemini

Connect AI assistants to live crypto markets, prediction markets, your trading accounts, all through our secure read-only plugin

By Gemini Space Station, LLC

Add Gemini in Claude (opens in new tab)

etoro

etoro. Where Our Collective Intelligence Meets Your Claude

By etoro

Add etoro in Claude (opens in new tab)