ICD-10 Codes

Access ICD-10-CM and ICD-10-PCS code sets

Add to Claude
(opens in new tab)

The ICD-10 Codes Connector gives Claude access to the complete ICD-10-CM (diagnosis) and ICD-10-PCS (procedure) code sets for medical classification and billing.

Tools

  • get_hierarchy
  • get_by_category
  • get_by_body_system
  • lookup_code
  • search_diagnosis_by_code
  • search_diagnosis_by_description
  • search_procedure_by_code
  • search_procedure_by_description
  • validate_code
View all plugins

Vercel

Auto-connect

Analyze, debug, and manage projects and deployments

By Vercel

Add Vercel in Claude (opens in new tab)

PubMed

Search biomedical literature from PubMed

By Anthropic

Add PubMed in Claude (opens in new tab)

Context7

Up-to-date docs for LLMs and AI code editors

By Context7

Add Context7 in Claude (opens in new tab)

Stripe

Payment processing and financial infrastructure tools

By Stripe

Add Stripe in Claude (opens in new tab)

Microsoft Learn

Search trusted Microsoft docs to power your development

By Microsoft

Add Microsoft Learn in Claude (opens in new tab)

Clinical Trials

Access ClinicalTrials.gov data

By Anthropic

Add Clinical Trials in Claude (opens in new tab)