ICE Data Services

Analyze U.S. fixed income trade and reference data

Add to Claude
(opens in new tab)

Query real-time and historical bond trades across corporate, agency and securitized products reported to FINRA TRACE, and municipal bond trades reported to MSRB RTRS. Look up bond reference data including coupon details and maturity dates.

Tools

  • ids_query_trades
  • ids_get_reference_data
  • ids_describe_concept
  • ids_get_schema
  • ids_classify_trade_size
  • ids_compute

Only use plugins from developers you trust. Anthropic does not control which tools developers make available and cannot verify that they will work as intended or that they won’t change.

View all plugins

Vercel

Auto-connect

Analyze, debug, and manage projects and deployments

By Vercel

Add Vercel in Claude (opens in new tab)

Context7

Up-to-date docs for LLMs and AI code editors

By Context7

Add Context7 in Claude (opens in new tab)

Stripe

Payment processing and financial infrastructure tools

By Stripe

Add Stripe in Claude (opens in new tab)

Microsoft Learn

Search trusted Microsoft docs to power your development

By Microsoft

Add Microsoft Learn in Claude (opens in new tab)

Exa

Auto-connect

Web Search + Code Docs Search

By Exa

Add Exa in Claude (opens in new tab)

Intuit QuickBooks

Categorize bank transactions, reconcile accounts, send invoices, and run reports with QuickBooks in Claude.

By Intuit QuickBooks

Add Intuit QuickBooks in Claude (opens in new tab)