Internet Computer

Ask questions and perform actions across Internet Computer (ICP) apps using your Internet Identity.

Add to Claude
(opens in new tab)

ICP MCP connects Claude to Internet Computer (ICP) applications and Cloud Engines. Discover apps and their services, query app data, make authorized updates, and create and deploy new ICP apps directly from your conversation. Internet Identity lets Claude act on your behalf using your app-specific identity. Existing apps must explicitly enable agent access. Financial transactions are unsupported.

Tools

  • candid_syntax_guide
  • canister_query
  • canister_update_call
  • get_app_principal
  • get_canister_api_doc
  • get_canister_candid
  • get_canister_oql_schema
  • icp_deploy
  • icp_deploy_upload
  • icp_oql_guide
  • list_app_accounts
  • open_app

Only use plugins from developers you trust. Anthropic does not control which tools developers make available and cannot verify that they will work as intended or that they won’t change.

View all plugins

Wispr Flow

Auto-connect

Your meetings, notes, and tasks from Wispr Flow — now native context for Claude.

By Wispr Flow

Add Wispr Flow in Claude (opens in new tab)

Notion

Auto-connect

Connect your Notion workspace to search, update, and power workflows across tools

By Notion

Add Notion in Claude (opens in new tab)

Atlassian

Auto-connect

Search, read and update Jira, Confluence, Bitbucket, Loom and other Atlassian apps with your existing Atlassian permissions.

By Atlassian

Add Atlassian in Claude (opens in new tab)

HubSpot

Auto-connect

CRM context for every answer, insight, and action

By HubSpot

Add HubSpot in Claude (opens in new tab)

Linear

Auto-connect

Manage issues, projects & team workflows in Linear

By Linear (Linear Orbit, Inc.)

Add Linear in Claude (opens in new tab)

Granola

Auto-connect

The AI notepad for meetings, now in Claude. Ask about your notes, transcripts and meeting context.

By Granola

Add Granola in Claude (opens in new tab)