idealista

Find properties to buy or rent

Add to Claude
(opens in new tab)

The easiest way to buy or rent properties is now on Claude 😊

By connecting idealista with Claude, you’ll get access to the largest selection of property listings in Spain, Italy, Portugal and France (beta), including photos, property descriptions, and idealista maps, combined with Claude’s conversational capabilities.

Try asking Claude, by voice or text, things like:

• show me flats with a lift in the Malasaña area of Madrid for under €1,000 a month

• find a motorcycle garage in Lisbon

• any rooms with a private bathroom and terrace in Florence?

You can also refine your search by telling Claude your specific requirements.

Try it now and connect idealista with your Claude.

Tools

  • get_howto
  • guide_idealista_assistant
  • property_detail
  • search_properties

Only use plugins from developers you trust. Anthropic does not control which tools developers make available and cannot verify that they will work as intended or that they won’t change.

View all plugins

Thumbtack

Find and hire local pros in Claude

By Thumbtack

Add Thumbtack in Claude (opens in new tab)

Find & book local Taskrabbit services near you

By Taskrabbit

Add Taskrabbit Booking Assistance in Claude (opens in new tab)

Checkatrade

Find trusted local tradespeople and book fixed-price jobs — without leaving Claude.

By Checkatrade

Add Checkatrade in Claude (opens in new tab)

Google Drive

Search, read, and upload files instantly

By Google

Add Google Drive in Claude (opens in new tab)

Gmail

Draft replies, summarize threads, & search your inbox

By Google

Add Gmail in Claude (opens in new tab)

Google Calendar

Manage your schedule and coordinate meetings effortlessly

By Google

Add Google Calendar in Claude (opens in new tab)