Idiolect

Make Claude write in your real writing voice.

Add to Claude
(opens in new tab)

Idiolect makes Claude write in your real writing voice instead of generic AI. Capture your voice once from a few things you've actually written, and Idiolect builds a portable profile of how you write. After that, every draft or rewrite the connector returns comes back sounding like you — and each is scored on a validated voice-fidelity metric (LUAR), so the match is measured, not guessed. Your writing samples stay private. Free to capture your voice, get your voice card, and score text; Pro unlocks full ghostwriting.

Tools

  • get_my_voice
  • score_voice
  • rewrite_in_voice
  • draft_in_voice

Only use plugins from developers you trust. Anthropic does not control which tools developers make available and cannot verify that they will work as intended or that they won’t change.

View all plugins

Google Drive

Search, read, and upload files instantly

By Google

Add Google Drive in Claude (opens in new tab)

Gmail

Draft replies, summarize threads, & search your inbox

By Google

Add Gmail in Claude (opens in new tab)

Google Calendar

Manage your schedule and coordinate meetings effortlessly

By Google

Add Google Calendar in Claude (opens in new tab)

Microsoft 365

Access SharePoint, OneDrive, Outlook, and Teams directly in Claude

By Anthropic

Add Microsoft 365 in Claude (opens in new tab)

Canva

Auto-connect

Search, create, autofill, and export Canva designs

By Canva

Add Canva in Claude (opens in new tab)

Slack

Auto-connect

Send messages, create canvases, and fetch Slack data

By Slack

Add Slack in Claude (opens in new tab)