IDMP Plugin

TDengine IDMP plugin with packaged skills for discovery, schema inspection, and safe operational workflows.

Add to Claude
(opens in new tab)

TDengine IDMP plugin with packaged skills for discovery, schema inspection, and safe operational workflows.

What’s included

  • idmp-aiIDMP AI skill. Use it to confirm AI availability and usable data, inspect chat sessions, generate recommended questions or panels, create analyses or panels from prompts, and distinguish chat recordin…
  • idmp-analysisIDMP analysis skill for listing, searching, reading, resuming, and preparing analysis create flows with path, trigger type, sub-template, and output-attribute checks.
  • idmp-annotationIDMP annotation skill. Use it to read and write element annotations while keeping element annotations separate from event annotations.
  • idmp-attributeIDMP attribute skill for reading definitions and values, checking history, evaluating expressions, reserving names, and safely writing test data.
  • idmp-dashboardIDMP dashboard skill for listing dashboards, reading details, updating layout and order, templating stable dashboards, and keeping dashboard lifecycle separate from panel lifecycle.
  • idmp-dataIDMP data import/export skill. Use it to inspect exportable root elements, review import/export records, download artifacts, and distinguish package export, artifact download, and import flows.
View all plugins

Supabase

Auto-connect

Manage databases, authentication, and storage

Add Supabase in Claude (opens in new tab)

Small Business

Pre-built small business workflows to help you run and grow your business. Supports a majority of the tools you already use. You approve every step that touches money or customers. Install and then ask Claude to help you get onboarded.

Add Small Business in Claude (opens in new tab)

Vercel

Auto-connect

Analyze, debug, and manage projects and deployments

Add Vercel in Claude (opens in new tab)

Cloudflare

Build websites and applications, and manage your Cloudflare account

Add Cloudflare in Claude (opens in new tab)

Datadog

Auto-connect

Debug and resolve issues using Datadog telemetry

Add Datadog in Claude (opens in new tab)

Canva

Auto-connect

Search, create, autofill, and export Canva designs

Add Canva in Claude (opens in new tab)