IFTTT

Connect, control, and automate 1,000+ apps with IFTTT

Add to Claude
(opens in new tab)

Connect IFTTT to Claude to run actions, query data, and manage your automations across 1,000+ services. Claude can search your apps for info, execute tasks on demand, and create or update Applets for you. Use simple natural language to let Claude save you time by handling repetitive tasks, syncing data between productivity apps, and controlling smart home devices directly from the chat.

Tools

  • get_user_info
  • get_services
  • search_services
  • get_triggers
  • get_actions
  • get_queries
  • run_action
  • run_query
  • search_applets
  • get_applet
  • create_applet
  • enable_applet
  • connect_service
  • geocode

Only use plugins from developers you trust. Anthropic does not control which tools developers make available and cannot verify that they will work as intended or that they won’t change.

View all plugins

Wispr Flow

Auto-connect

Your meetings, notes, and tasks from Wispr Flow — now native context for Claude.

Add Wispr Flow in Claude (opens in new tab)

Notion

Auto-connect

Connect your Notion workspace to search, update, and power workflows across tools

Add Notion in Claude (opens in new tab)

Atlassian

Auto-connect

Search, read and update Jira, Confluence, Bitbucket, Loom and other Atlassian apps with your existing Atlassian permissions.

Add Atlassian in Claude (opens in new tab)

HubSpot

Auto-connect

CRM context for every answer, insight, and action

Add HubSpot in Claude (opens in new tab)

Linear

Auto-connect

Manage issues, projects & team workflows in Linear

Add Linear in Claude (opens in new tab)

Granola

Auto-connect

The AI notepad for meetings, now in Claude. Ask about your notes, transcripts and meeting context.

Add Granola in Claude (opens in new tab)