iHatePosting

Social media automation skill for the iHatePosting CLI, for scheduling posts, managing integrations, uploading media, and tracking analytics across 15 platforms including X, LinkedIn (profiles and pages), Instagram, Facebook, Threads, YouTube, TikTok, Pinterest, Bluesky, Mastodon, Google Business, Discord, Slack, Telegram, and Tumblr

  • Made by Parag Hasmukhbhai Gajera
  • Plugin source View source

Other plugins

Frontend Design

Frontend design skill for UI/UX implementation

Superpowers

Core skills library for Claude Code: TDD, debugging, collaboration patterns, and proven techniques

Code Review

Automated code review for pull requests using multiple specialized agents with confidence-based scoring

Context7

Upstash Context7 MCP server for up-to-date documentation lookup. Connects to Context7's hosted remote MCP server (https://mcp.context7.com/mcp) — no local Node.js or npx required — to pull version-specific documentation and code examples directly from source repositories into your LLM context. Authenticate with Context7 when prompted.

Code Simplifier

Agent that simplifies and refines code for clarity, consistency, and maintainability while preserving functionality

Playwright

Browser automation and end-to-end testing MCP server by Microsoft. Enables Claude to interact with web pages, take screenshots, fill forms, click elements, and perform automated browser testing workflows.