IHME GBD

Explore IHME Global Burden of Disease data: causes of death, disease burden, and risk factors worldwide.

Add to Claude
(opens in new tab)

Ask Claude questions about the Institute for Health Metrics and Evaluation's Global Burden of Disease (GBD) study — the largest and most comprehensive effort to quantify health loss across places and over time — for any country, region, cause, or risk factor. The connector retrieves results directly from the GBD database; it does not model or generate new values.

Query deaths, DALYs, YLLs, and YLDs; risk factor exposures and attributable burden; life expectancy, healthy life expectancy (HALE), child mortality, population, and fertility; and detailed injury, impairment, and pathogen data — with Socio-demographic Index (SDI) context for development comparisons.

Beyond direct queries, five ready-made profiles generate narrative overviews with tables, charts, and maps: Location, Location Comparison, Disease, Sub-cause Comparison, and Risk-Outcome. Ask naturally, then narrow, broaden, or challenge the results through follow-up — no special commands required.

Example questions:

• What are the top causes of death in Nigeria?

• How has life expectancy in China changed over time?

• Which risk factors drive the most cardiovascular disease in Latin America?

• Compare child mortality across India's states.

Think of it as a fast, conversational front-end for exploring GBD data — complementing IHME's GBD Compare and Results Tool rather than replacing them.

Tools

  • build_choropleth_map
  • build_disease_children_profile
  • build_disease_profile
  • build_location_children_profile
  • build_location_profile
  • build_risk_outcome_profile
  • check_profile_cache
  • define_term
  • get_actual_vs_expected
  • get_cause_burden
  • get_cause_trend
  • get_child_mortality_trend
  • get_etiology
  • get_fertility
  • get_hale
  • get_impairment
  • get_injury_burden
  • get_le_decomposition
  • get_life_expectancy
  • get_mmr
  • get_mortality_probability
  • get_multi_location_trend
  • get_percent_change
  • get_population

Only use plugins from developers you trust. Anthropic does not control which tools developers make available and cannot verify that they will work as intended or that they won’t change.

View all plugins

PubMed

Search biomedical literature from PubMed

By Anthropic

Add PubMed in Claude (opens in new tab)

athletedata

Connect Garmin, WHOOP, Oura, Apple Health and 40+ apps so Claude can analyse your training, sleep and HRV and send workouts straight to your watch.

By HealthspanOS AG

Add athletedata in Claude (opens in new tab)

OpenAlex

Search 250M+ research papers, citations and authors

By OurResearch

Add OpenAlex in Claude (opens in new tab)

Hevy

Hevy is a mobile app for tracking gym workouts. Analyse your workouts, build programs and save them to Hevy.

By Hevy Studios S.L.

Add Hevy in Claude (opens in new tab)

LatchBio

Analyze data and launch bioinformatics workflows

By LatchBio

Add LatchBio in Claude (opens in new tab)

Arca FDA, Trials & PubMed

Free biomedical research and regulatory intelligence: FDA guidance, warning letters, drug labels, device approvals & scientific literature, with original-source citations. No account needed.

By Arca

Add Arca FDA, Trials & PubMed in Claude (opens in new tab)