Image Enhancer

Image enhancer: sharpen and restore a blurry, noisy or old photo from your MegaScenes library, with cleaner detail, less grain and restored faces, at a higher resolution.

Add to Claude
(opens in new tab)

What’s included

  • Megascenes Image EnhancerConnects to megascenes.com

  • image-enhancerUse whenever the person asks for a blurry, noisy or old photo to be enhanced, unblurred, restored or sharpened. Delivers it as a finished file with Image Enhancer by MegaScenes; checking the price is…
View all plugins

Canva

Auto-connect

Search, create, autofill, and export Canva designs

Add Canva in Claude (opens in new tab)

Figma

Auto-connect

Generate diagrams and better code from Figma context

Add Figma in Claude (opens in new tab)

Frontend Design

Frontend design skill for UI/UX implementation

Add Frontend Design in Claude (opens in new tab)

vidIQ

Research and create for YouTube, Instagram & TikTok

Add vidIQ in Claude (opens in new tab)

Adobe

Design, combine, and edit with Adobe pro tools

Add Adobe in Claude (opens in new tab)

Design

Accelerate design workflows — critique, design system management, UX writing, accessibility audits, research synthesis, and dev handoff. From exploration to pixel-perfect specs.

Add Design in Claude (opens in new tab)