Image Generator

Shape illustration: assemble a modular pattern tile from explicit shapes, repetitions, layout and palette, saved in your MegaScenes library. Pattern tiles composed without a generative media model.

Add to Claude
(opens in new tab)
  • Developer tierVerified plugins come from developers whose identity Anthropic has verified. Learn more. Verified
  • Made by MegaScenes

What’s included

  • Image Generator MegascenesConnects to megascenes.com

  • shape-composition-megascenesUse when the person wants a modular geometric pattern tile: assemble explicit shapes, repetitions, layout and palette with MegaScenes and give them its file link.
View all plugins

Canva

Auto-connect

Search, create, autofill, and export Canva designs

Add Canva in Claude (opens in new tab)

Figma

Auto-connect

Generate diagrams and better code from Figma context

Add Figma in Claude (opens in new tab)

Frontend Design

Frontend design skill for UI/UX implementation

Add Frontend Design in Claude (opens in new tab)

vidIQ

Research and create for YouTube, Instagram & TikTok

Add vidIQ in Claude (opens in new tab)

Adobe

Design, combine, and edit with Adobe pro tools

Add Adobe in Claude (opens in new tab)

Design

Accelerate design workflows — critique, design system management, UX writing, accessibility audits, research synthesis, and dev handoff. From exploration to pixel-perfect specs.

Add Design in Claude (opens in new tab)