Image Upscaler

Image upscaler: enlarge, enhance and sharpen an image from your MegaScenes library to 2x or 4x for print, wallpapers and 4K screens. The larger file is generated in seconds.

Add to Claude
(opens in new tab)

What’s included

  • Megascenes UpscaleConnects to megascenes.com

  • image-upscalerUse whenever the person asks for an image to be upscaled, enlarged, enhanced, sharpened or made higher resolution, for print or a large screen. Makes it as a finished file with Image Upscaler by MegaS…
View all plugins

Canva

Auto-connect

Search, create, autofill, and export Canva designs

Add Canva in Claude (opens in new tab)

Figma

Auto-connect

Generate diagrams and better code from Figma context

Add Figma in Claude (opens in new tab)

Frontend Design

Frontend design skill for UI/UX implementation

Add Frontend Design in Claude (opens in new tab)

vidIQ

Research and create for YouTube, Instagram & TikTok

Add vidIQ in Claude (opens in new tab)

Adobe

Design, combine, and edit with Adobe pro tools

Add Adobe in Claude (opens in new tab)

Design

Accelerate design workflows — critique, design system management, UX writing, accessibility audits, research synthesis, and dev handoff. From exploration to pixel-perfect specs.

Add Design in Claude (opens in new tab)