iManage Work

Governed knowledge. AI ready.

Add to Claude
(opens in new tab)

iManage Work Connector for MCP securely connects governed iManage content to Claude. Replace custom integrations with one open protocol, keep documents in iManage without bulk exports or replication, and ensure permission-bound, auditable Claude access as your AI strategy evolves.

Tools

  • download_document
  • fetch
  • get_container_children
  • get_document_profile
  • get_document_versions
  • get_libraries
  • get_recent_documents
  • get_recent_workspaces
  • get_rows_from_csv_document
  • get_user_information
  • get_workspace_profile
  • get_workspace_templates
  • search
  • search_workspaces

Only use plugins from developers you trust. Anthropic does not control which tools developers make available and cannot verify that they will work as intended or that they won’t change.

View all plugins

Google Drive

Search, read, and upload files instantly

By Google

Add Google Drive in Claude (opens in new tab)

Microsoft 365

Access SharePoint, OneDrive, Outlook, and Teams directly in Claude

By Anthropic

Add Microsoft 365 in Claude (opens in new tab)

Slack

Auto-connect

Send messages, create canvases, and fetch Slack data

By Slack

Add Slack in Claude (opens in new tab)

Notion

Auto-connect

Connect your Notion workspace to search, update, and power workflows across tools

By Notion

Add Notion in Claude (opens in new tab)

Atlassian

Auto-connect

Search, read and update Jira, Confluence, Bitbucket, Loom and other Atlassian apps with your existing Atlassian permissions.

By Atlassian

Add Atlassian in Claude (opens in new tab)

Linear

Auto-connect

Manage issues, projects & team workflows in Linear

By Linear (Linear Orbit, Inc.)

Add Linear in Claude (opens in new tab)