iMessage

iMessage channel for Claude Code — reads chat.db directly, sends via AppleScript. Built-in access control; manage pairing, allowlists, and policy via /imessage:access.

  • Install in
  • Plugin sourceView source
  • Installs15,728

Bridge Claude Code to iMessage on macOS. This plugin reads your local chat.db directly and sends replies through AppleScript — no external servers, no tokens, fully local. With built-in access control, you decide exactly who can reach your assistant: allowlist specific contacts by phone number or Apple ID, use code-based pairing for approval, or restrict to self-chat only. Group chats are supported with configurable mention patterns so Claude only responds when addressed.

Security is a core design principle. Access control mutations can only happen through direct terminal invocation, never from incoming messages, preventing prompt-injection attacks. File sending blocks config directory paths, pairing codes expire after one hour, and a static mode locks down access at boot for unattended operation.

How to use: After installing, grant your terminal Full Disk Access in macOS System Settings, then run /imessage:configure for guided setup. Use /imessage:access to manage who can message your assistant — for example, /imessage:access allow +15551234567 to allowlist a contact, or /imessage:access policy allowlist to set the access mode. Once configured, send yourself an iMessage to start chatting with Claude through Messages.app.

Other plugins

Frontend Design

Frontend design skill for UI/UX implementation

Superpowers

Core skills library for Claude Code: TDD, debugging, collaboration patterns, and proven techniques

Code Review

Automated code review for pull requests using multiple specialized agents with confidence-based scoring

Context7

Upstash Context7 MCP server for up-to-date documentation lookup. Connects to Context7's hosted remote MCP server (https://mcp.context7.com/mcp) — no local Node.js or npx required — to pull version-specific documentation and code examples directly from source repositories into your LLM context. Authenticate with Context7 when prompted.

Code Simplifier

Agent that simplifies and refines code for clarity, consistency, and maintainability while preserving functionality

Playwright

Browser automation and end-to-end testing MCP server by Microsoft. Enables Claude to interact with web pages, take screenshots, fill forms, click elements, and perform automated browser testing workflows.