incident.io

Makes your agent fluent in incident.io: responding to and investigating incidents, working with on-call schedules and escalations, and authoring the operational content — runbooks, skills, and plugins — that incident.io investigations draw on. Bundles the official incident.io MCP server.

Add to Claude
(opens in new tab)

Work with incident.io from Claude: respond to and investigate incidents, check on-call schedules and escalations, and author the runbooks, skills and architecture docs that incident.io investigations draw on. Bundles the official incident.io MCP server (OAuth on first use).

You can use incident.io to:

Respond to an incident:
"We're seeing elevated 500s on checkout. Open an incident, page the on-call, and start a timeline."

Investigate what happened:
"Summarize incident INC-142: what was the impact window, what did we change, and what's still open?"

Check on-call and escalations:
"Who's on call for payments this week, and what's the escalation path if they don't respond?"

Author response documentation:
"Draft a runbook for database failover based on how we handled the last two incidents."

What’s included

  • architectureAnswer questions about how the organisation's own systems are built and run — what a system is, who owns it, where it runs, what it depends on and what depends on it, and the real names of things (clu…
  • architecture-authorWrite and maintain architecture docs — the documents that say what each system is, where it runs, what it depends on, and the real names of things (cloud projects, clusters, namespaces, hostnames, buc…
  • catalogThe organisation's catalog in incident.io: its types and entries (services, teams, components, customers, users and whatever else it models), their attributes, and the references between them. Use whe…
  • doctorReview the health of your incident.io agent estate — plugins, skills, connections — and say what to fix, without fixing anything itself. Use whenever anyone asks whether their incident.io setup is hea…
  • extensionsSet up, explain and troubleshoot incident.io extensions: the plugins of skills and the connectors (MCP servers, HTTP APIs) that give incident.io's agents an organisation's own knowledge and tools. Use…
  • incidentsReading and changing incidents in incident.io: status, severity, roles, fields, updates, channel messages and the AI investigation. Use whenever you're working with an incident in any way, even a sing…

  • SessionStartRuns when a session starts
View all plugins

Supabase

Auto-connect

Manage databases, authentication, and storage

Add Supabase in Claude (opens in new tab)

Vercel

Auto-connect

Analyze, debug, and manage projects and deployments

Add Vercel in Claude (opens in new tab)

Cloudflare

Build websites and applications, and manage your Cloudflare account

Add Cloudflare in Claude (opens in new tab)

Datadog

Auto-connect

Debug and resolve issues using Datadog telemetry

Add Datadog in Claude (opens in new tab)

Netlify

Create, deploy, manage, and secure websites on Netlify.

Add Netlify in Claude (opens in new tab)

Atlassian

Auto-connect

Search, read and update Jira, Confluence, Bitbucket, Loom and other Atlassian apps with your existing Atlassian permissions.

Add Atlassian in Claude (opens in new tab)