incident.io

See and manage everything in incident.io

Add to Claude
(opens in new tab)

Manage your full incident.io workspace from one place. Declare and triage incidents, ack pages, check who's on call, and track follow-ups - without switching tools. Analyze incident trends, escalation response rates, and alert noise across your organization. Browse your catalog, query telemetry from connected observability tools, and run structured operational reviews. Everything your team needs to stay on top of things, without the tab juggling.

Tools

  • alert_list
  • alert_show
  • alert_source_list
  • alert_stats
  • analysis_start
  • ask
  • ask_incident
  • ask_telemetry
  • catalog_entry_list
  • catalog_entry_show
  • catalog_type_list
  • escalation_list
  • escalation_path_list
  • escalation_path_show
  • escalation_respond
  • escalation_show
  • escalation_stats
  • feedback
  • follow_up_create
  • follow_up_list
  • follow_up_stats
  • follow_up_update
  • incident_create
  • incident_list

Only use plugins from developers you trust. Anthropic does not control which tools developers make available and cannot verify that they will work as intended or that they won’t change.

View all plugins

Atlassian

Auto-connect

Search, read and update Jira, Confluence, Bitbucket, Loom and other Atlassian apps with your existing Atlassian permissions.

Add Atlassian in Claude (opens in new tab)

Supabase

Auto-connect

Manage databases, authentication, and storage

Add Supabase in Claude (opens in new tab)

Vercel

Auto-connect

Analyze, debug, and manage projects and deployments

Add Vercel in Claude (opens in new tab)

Linear

Auto-connect

Manage issues, projects & team workflows in Linear

Add Linear in Claude (opens in new tab)

Datadog

Auto-connect

Debug and resolve issues using Datadog telemetry

Add Datadog in Claude (opens in new tab)

Sentry

Search, query, and debug errors intelligently

Add Sentry in Claude (opens in new tab)