Indeed

Search for jobs on Indeed

Add to Claude
(opens in new tab)

Search and retrieve job listings, access detailed job descriptions and requirements, and provide direct job links to users. This integration streamlines the job search process by bringing Indeed's extensive job database and company information directly into Claude conversations, enabling seamless career exploration, job searching, and employment research capabilities.

Tools

  • search_jobs
  • get_job_details

Only use plugins from developers you trust. Anthropic does not control which tools developers make available and cannot verify that they will work as intended or that they won’t change.

View all plugins

Upwork

Post jobs, hire talent, or find work

By Upwork

Add Upwork in Claude (opens in new tab)

ZipRecruiter

Search ZipRecruiter jobs and apply without leaving Claude. Find remote, part time and full time jobs near you.

By ZipRecruiter Inc.

Add ZipRecruiter in Claude (opens in new tab)

Dice

Find active tech jobs on Dice

By Dice.com

Add Dice in Claude (opens in new tab)

Snagajob

Find your next job.

By JobGet

Add Snagajob in Claude (opens in new tab)

BoardWise

Calm board-defense guidance for licensed pros.

By BoardWise

Add BoardWise in Claude (opens in new tab)

Google Drive

Search, read, and upload files instantly

By Google

Add Google Drive in Claude (opens in new tab)