Inductive Bio

State-of-the-art ADMET prediction models for drug discovery

Add to Claude
(opens in new tab)

Inductive Bio’s absorption, distribution, metabolism, excretion, and toxicity (ADMET) models predict the chemical and pharmacokinetic properties that determine whether a molecule can become a viable drug. When these predictions are surfaced directly in conversation, scientists can evaluate compounds, triage ideas, and prioritize which molecules to synthesize, without leaving their existing workflow.

Through this MCP server, users can access Inductive Bio’s models for the physicochemical properties LogD (lipophilicity) and pKa (acid/base ionization), key drivers of solubility and permeability.

Inductive’s full suite of models spans all tiers of ADMET assays, including microsomal stability, efflux, CYP inhibition, brain penetration, hERG inhibition, and more. Models are fine-tuned to each customer’s chemical space to advance predictive performance. To access the full suite, reach out to Inductive Bio here: https://www.inductive.bio/book-a-demo.

Tools

  • list_available_models
  • predict_properties

Only use plugins from developers you trust. Anthropic does not control which tools developers make available and cannot verify that they will work as intended or that they won’t change.

View all plugins

PubMed

Search biomedical literature from PubMed

By Anthropic

Add PubMed in Claude (opens in new tab)

athletedata

Connect Garmin, WHOOP, Oura, Apple Health and 40+ apps so Claude can analyse your training, sleep and HRV and send workouts straight to your watch.

By HealthspanOS AG

Add athletedata in Claude (opens in new tab)

Clinical Trials

Access ClinicalTrials.gov data

By Anthropic

Add Clinical Trials in Claude (opens in new tab)

OpenAlex

Search 250M+ research papers, citations and authors

By OurResearch

Add OpenAlex in Claude (opens in new tab)

Hevy

Hevy is a mobile app for tracking gym workouts. Analyse your workouts, build programs and save them to Hevy.

By Hevy Studios S.L.

Add Hevy in Claude (opens in new tab)

bioRxiv

Access bioRxiv and medRxiv preprint data

By Anthropic

Add bioRxiv in Claude (opens in new tab)