Infobip Message

Send SMS, RCS, MMS, and Viber messages through Infobip in Claude

Add to Claude
(opens in new tab)

Infobip Message lets your AI agent send messages across SMS, RCS, MMS, and Viber through a single tool call, with possibility to get delivery reports back so your agent knows whether the message landed.

Built for straightforward notification and alerting use cases, like order confirmations, delivery updates, appointment reminders, and one-off customer notices, where you want simple, reliable delivery without managing channel-specific logic.

Tools

  • check_status
  • send

Only use plugins from developers you trust. Anthropic does not control which tools developers make available and cannot verify that they will work as intended or that they won’t change.

View all plugins

Gmail

Draft replies, summarize threads, & search your inbox

By Google

Add Gmail in Claude (opens in new tab)

Microsoft 365

Access SharePoint, OneDrive, Outlook, and Teams directly in Claude

By Anthropic

Add Microsoft 365 in Claude (opens in new tab)

Slack

Auto-connect

Send messages, create canvases, and fetch Slack data

By Slack

Add Slack in Claude (opens in new tab)

ClickUp

Auto-connect

Project management & collaboration for teams & agents

By ClickUp

Add ClickUp in Claude (opens in new tab)

Hostinger Connector

Manage your Hostinger services via Claude — deploy websites, launch eCommerce stores, configure domains and DNS, control VPS servers, run email marketing campaigns, and manage your subscriptions.

By Hostinger

Add Hostinger Connector in Claude (opens in new tab)

Klaviyo

Report, strategize & create with real-time Klaviyo data

By Klaviyo

Add Klaviyo in Claude (opens in new tab)