Infor

Unlock Claude for your Infor apps with Velocity Suite. Get live answers and take action on orders, inventory, production, and finance, all within your own Infor permissions.”

Add to Claude
(opens in new tab)

Connect Claude to Infor CloudSuites. Starting with M3, trace how a purchasing or production issue affects customer and other dependent orders, then take corrective action in the system: create orders, release purchase orders, confirm shipments and adjust inventory.

Tools

  • M3_APS370MI_LstRecByPO
  • M3_APS370MI_Search
  • M3_APS450MI_CheckLineTol
  • M3_ARS200MI_SearchInvoices
  • M3_ARS200MI_ServerTimeZone
  • M3_ARS251MI_LstExtraInfo
  • M3_CMS004MI_LstPrtfVariants
  • M3_CMS005MI_SearchPrtf
  • M3_CMS006MI_LstPrtfStructs
  • M3_CMS007MI_LstPrtfSections
  • M3_CMS009MI_LstElemBySect
  • M3_CMS009MI_LstElemByStruct
  • M3_CMS055MI_LstByCustomer
  • M3_CMS975MI_Get
  • M3_CMS975MI_GetKBURL
  • M3_CMS975MI_Lst
  • M3_CMS975MI_LstToggles
  • M3_CMS975MI_Search
  • M3_CODEXPMI_LstConfigItems_GetKeyFieldNames
  • M3_CODEXPMI_LstConfigItems_GetMenu
  • M3_CODEXPMI_LstConfigItems_GetRecords
  • M3_CODEXPMI_LstConfigItmTyp
  • M3_CODEXPMI_LstConfigItmTyp_GetConfigItemFromMenu
  • M3_CPS100MI_SelTotalLoad

Only use plugins from developers you trust. Anthropic does not control which tools developers make available and cannot verify that they will work as intended or that they won’t change.

View all plugins

Wispr Flow

Auto-connect

Your meetings, notes, and tasks from Wispr Flow — now native context for Claude.

By Wispr Flow

Add Wispr Flow in Claude (opens in new tab)

Notion

Auto-connect

Connect your Notion workspace to search, update, and power workflows across tools

By Notion

Add Notion in Claude (opens in new tab)

Atlassian

Auto-connect

Search, read and update Jira, Confluence, Bitbucket, Loom and other Atlassian apps with your existing Atlassian permissions.

By Atlassian

Add Atlassian in Claude (opens in new tab)

HubSpot

Auto-connect

CRM context for every answer, insight, and action

By HubSpot

Add HubSpot in Claude (opens in new tab)

Linear

Auto-connect

Manage issues, projects & team workflows in Linear

By Linear (Linear Orbit, Inc.)

Add Linear in Claude (opens in new tab)

Granola

Auto-connect

The AI notepad for meetings, now in Claude. Ask about your notes, transcripts and meeting context.

By Granola

Add Granola in Claude (opens in new tab)