Infor Industry AI for Claude

For buyers, production planners and customer service reps in Infor M3: the buyer's morning view and delayed-PO impact analysis, the planner's at-risk manufacturing orders with fixes, and the rep's rush orders, all on live M3 data with every change behind an explicit yes. Requires the M3 connector (M3 BE MCP).

Add to Claude
(opens in new tab)

What’s included

  • m3-buyerRuns the operational buyer's work in Infor M3: the morning view of what needs attention today, ranked by the orders that depend on it; late, unconfirmed, blocked or not-yet-sent purchase orders and wh…
  • m3-customer-service-repRuns the customer service rep's rush or expedited orders in Infor M3 (UC2): capture and create the order; check credit, stock and supply; meet the requested date or say honestly that it cannot be met;…
  • m3-foundationAnswers single Infor M3 questions and actions for any role, and gets new users started with Infor Industry AI: what statuses, action messages, warning codes and credit-stop codes mean; how requested,…
  • m3-production-plannerRuns the production planner's work in Infor M3: which manufacturing orders (MOs) are at risk and why (material, semi-finished goods, competing MOs, capacity), with options to fix each (UC1); the two-w…
View all plugins

Small Business

Pre-built small business workflows to help you run and grow your business. Supports a majority of the tools you already use. You approve every step that touches money or customers. Install and then ask Claude to help you get onboarded.

Add Small Business in Claude (opens in new tab)

Supabase

Auto-connect

Manage databases, authentication, and storage

Add Supabase in Claude (opens in new tab)

Lovable

Auto-connect

Build, iterate, inspect, and deploy Lovable apps

Add Lovable in Claude (opens in new tab)

Notion

Auto-connect

Connect your Notion workspace to search, update, and power workflows across tools

Add Notion in Claude (opens in new tab)

Atlassian

Auto-connect

Search, read and update Jira, Confluence, Bitbucket, Loom and other Atlassian apps with your existing Atlassian permissions.

Add Atlassian in Claude (opens in new tab)

Vercel

Auto-connect

Analyze, debug, and manage projects and deployments

Add Vercel in Claude (opens in new tab)