Informatica Catalog Discovery
The Catalog Discovery MCP server allows your AI agents to discover and explore enterprise data assets in Cloud Data Governance and Catalog
Add to Claude (opens in new tab)This MCP Server is the AI agent's gateway to discovering and exploring enterprise data assets within Cloud Data Governance and Catalog (CDGC). It allows AI agents to search the catalog using natural language or structured keyword queries, retrieve comprehensive asset metadata, and understand relationships between data assets. This enables LLMs to ground their responses in governed, accurate enterprise data context.
Tools
- get_asset_details
- search_assets
Only use plugins from developers you trust. Anthropic does not control which tools developers make available and cannot verify that they will work as intended or that they won’t change.

