Informatica Data Exploration

Domain-agent MCP for data exploration and MDM entity discovery in IDMC. Exposes the Claire discovery agent's skills for exploring dataset content and mastered entities

Add to Claude
(opens in new tab)

This MCP server wraps Informatica's CLAIRE data-exploration agent, giving AI agents direct access to dataset contents, column-level insights, and MDM golden-record queries across IDMC. It sits one layer below the planner MCP, so callers who already know they want to explore data (rather than run a whole plan) can invoke discovery directly.

Tools

  • data_explore
  • get_skill_execution_updates
  • master_data_explore
  • request_upload_url

Only use plugins from developers you trust. Anthropic does not control which tools developers make available and cannot verify that they will work as intended or that they won’t change.

View all plugins

Google Cloud BigQuery

BigQuery: Advanced analytical insights for agents

By Google

Add Google Cloud BigQuery in Claude (opens in new tab)

Notion

Auto-connect

Connect your Notion workspace to search, update, and power workflows across tools

By Notion

Add Notion in Claude (opens in new tab)

Supabase

Auto-connect

Manage databases, authentication, and storage

By Supabase

Add Supabase in Claude (opens in new tab)

Airtable

Bring your structured data to Claude

By Airtable

Add Airtable in Claude (opens in new tab)

Cloudflare

Build websites and applications, and manage your Cloudflare account

By Cloudflare

Add Cloudflare in Claude (opens in new tab)

Lovable

Auto-connect

Build, iterate, inspect, and deploy Lovable apps

By Lovable

Add Lovable in Claude (opens in new tab)