Informatica

Governed catalog discovery for Informatica Intelligent Data Management Cloud.

Governed catalog discovery for Informatica Intelligent Data Management Cloud (CDGC): find tables, columns, files, glossary terms and policies across the enterprise catalog, check ownership, certification, sensitivity and applicable policy, and get safe-usage guidance grounded in catalog metadata before querying any data. Requires an Informatica IDMC tenant and the Informatica Catalog Discovery connector.

You can use Informatica to:

Find governed data:
"Find certified tables with customer revenue data and tell me who owns them"

Check sensitivity before querying:
"Is the customer_email column in the billing schema classified as sensitive, and what policies apply to it?"

Look up glossary terms:
"What does 'active subscriber' mean in our business glossary, and which datasets implement it?"

Get safe-usage guidance:
"I want to build a churn report. Which certified datasets should I use and what usage restrictions apply?"

View all plugins

Google Drive

Search, read, and upload files instantly

Add Google Drive in Claude (opens in new tab)

Gmail

Draft replies, summarize threads, & search your inbox

Add Gmail in Claude (opens in new tab)

Google Calendar

Manage your schedule and coordinate meetings effortlessly

Add Google Calendar in Claude (opens in new tab)

Microsoft 365

Access SharePoint, OneDrive, Outlook, and Teams directly in Claude

Add Microsoft 365 in Claude (opens in new tab)

Canva

Auto-connect

Search, create, autofill, and export Canva designs

Add Canva in Claude (opens in new tab)

Slack

Auto-connect

Send messages, create canvases, and fetch Slack data

Add Slack in Claude (opens in new tab)