InfoTrack

Australian legal, property and compliance searches

Add to Claude
(opens in new tab)

Access Australia's leading legal, property, and compliance search platform through Claude. Perform real-time searches across official government and regulated registries, including company records, property titles, bankruptcy checks, security interests, and more. InfoTrack delivers authoritative, source-of-truth data that powers due diligence, conveyancing, and compliance workflows directly within your Claude.

Tools

  • asic_mcp__fetch_individual_extract_order
  • asic_mcp__fetch_organisation_extract_order
  • asic_mcp__lookup_organisation_name
  • asic_mcp__lookup_organisation_number
  • asic_mcp__order_individual_extract
  • asic_mcp__order_individual_lookup
  • asic_mcp__order_organisation_extract
  • asic_mcp__order_organisation_relational_extract
  • bankruptcy_extract_record
  • bankruptcy_mcp__get_bankruptcy_context
  • bankruptcy_name_search
  • cancel_task
  • clear_client_reference
  • contract_prep__create_nsw_contract_orders
  • contract_prep__get_applicable_certificates
  • contract_prep__order_certificates
  • contract_prep__update_front_pages
  • contract_review__create-contract-review
  • contract_review__get-contract-review-report-link
  • contract_review__get-contract-review-result
  • contract_review__get-contract-review-status
  • contract_review__get-contract-summary
  • get_task
  • list_tasks

Only use plugins from developers you trust. Anthropic does not control which tools developers make available and cannot verify that they will work as intended or that they won’t change.

View all plugins

Wispr Flow

Auto-connect

Your meetings, notes, and tasks from Wispr Flow — now native context for Claude.

By Wispr Flow

Add Wispr Flow in Claude (opens in new tab)

Notion

Auto-connect

Connect your Notion workspace to search, update, and power workflows across tools

By Notion

Add Notion in Claude (opens in new tab)

Atlassian

Auto-connect

Search, read and update Jira, Confluence, Bitbucket, Loom and other Atlassian apps with your existing Atlassian permissions.

By Atlassian

Add Atlassian in Claude (opens in new tab)

HubSpot

Auto-connect

CRM context for every answer, insight, and action

By HubSpot

Add HubSpot in Claude (opens in new tab)

Linear

Auto-connect

Manage issues, projects & team workflows in Linear

By Linear (Linear Orbit, Inc.)

Add Linear in Claude (opens in new tab)

Granola

Auto-connect

The AI notepad for meetings, now in Claude. Ask about your notes, transcripts and meeting context.

By Granola

Add Granola in Claude (opens in new tab)