Infrahub

A Claude Code plugin to support developing on top of Infrahub. Includes skills for schemas, objects, checks, generators, transforms, menus, data analysis, repo auditing, concept teaching, and ecosystem issue reporting.

Other plugins

Frontend Design

Frontend design skill for UI/UX implementation

Superpowers

Core skills library for Claude Code: TDD, debugging, collaboration patterns, and proven techniques

Code Review

Automated code review for pull requests using multiple specialized agents with confidence-based scoring

Context7

Upstash Context7 MCP server for up-to-date documentation lookup. Connects to Context7's hosted remote MCP server (https://mcp.context7.com/mcp) — no local Node.js or npx required — to pull version-specific documentation and code examples directly from source repositories into your LLM context. Authenticate with Context7 when prompted.

Code Simplifier

Agent that simplifies and refines code for clarity, consistency, and maintainability while preserving functionality

Playwright

Browser automation and end-to-end testing MCP server by Microsoft. Enables Claude to interact with web pages, take screenshots, fill forms, click elements, and perform automated browser testing workflows.