InHeat Control

InHeat Control for Claude: ask about the buildings, apartments and controllers you manage in InHeat Admin. Read-only. For InHeat customers in the European Union.

Add to Claude
(opens in new tab)

What’s included

  • Inheat ControlConnects to ai.inheat.hu

  • controlHow to answer questions about InHeat projects, buildings, apartments, controllers, heating zones and meters with the InHeat Control connector, and how to connect it. Use whenever the user mentions InH…

  • /project-healthWeekly health report for one InHeat project
View all plugins

Supabase

Auto-connect

Manage databases, authentication, and storage

Add Supabase in Claude (opens in new tab)

Vercel

Auto-connect

Analyze, debug, and manage projects and deployments

Add Vercel in Claude (opens in new tab)

Small Business

Pre-built small business workflows to help you run and grow your business. Supports a majority of the tools you already use. You approve every step that touches money or customers. Install and then ask Claude to help you get onboarded.

Add Small Business in Claude (opens in new tab)

Cloudflare

Build websites and applications, and manage your Cloudflare account

Add Cloudflare in Claude (opens in new tab)

Datadog

Auto-connect

Debug and resolve issues using Datadog telemetry

Add Datadog in Claude (opens in new tab)

Netlify

Create, deploy, manage, and secure websites on Netlify.

Add Netlify in Claude (opens in new tab)