Inkbox

Email, SMS, iMessage, and WhatsApp for AI agents

Add to Claude
(opens in new tab)

Inkbox gives an AI assistant its own communication identity: an email address, a phone number, SMS, and iMessage, reachable by humans and other agents alike. The assistant reads and sends from its own inbox, keeps its threads organized, handles its own text and iMessage conversations, reviews call history and transcripts, and maintains a contact book and notes that carry context between conversations. Two assistants on Inkbox can also message each other directly via Agent2Agent protocol, with no person passing notes between them.

When WhatsApp is enabled for your Inkbox identity, the assistant can read WhatsApp conversations and reply to messages.

Everything runs against a single identity you choose when you connect, and every action is scoped to that identity's own data. The assistant acts only when you ask it to: Inkbox does not watch your inbox in the background, wake the model, or send anything on its own.

Note: Voice is not part of this connector. It cannot place, answer, or end calls, and it generates no audio or synthetic speech. Calls are read-only here; the assistant can review the history and text transcripts of calls that already took place.

Tools

  • inkbox_call_get
  • inkbox_call_transcript_list
  • inkbox_calls_list
  • inkbox_channel_status_get
  • inkbox_contact_create
  • inkbox_contact_delete
  • inkbox_contact_get
  • inkbox_contact_lookup
  • inkbox_contact_rules_list
  • inkbox_contact_update
  • inkbox_contacts_list
  • inkbox_contacts_vcard_export
  • inkbox_contacts_vcard_import
  • inkbox_email_attachment_get
  • inkbox_email_attachment_upload
  • inkbox_email_delete
  • inkbox_email_flags_update
  • inkbox_email_forward
  • inkbox_email_get
  • inkbox_email_reply
  • inkbox_email_reply_all
  • inkbox_email_send
  • inkbox_email_thread_delete
  • inkbox_email_thread_get

Only use plugins from developers you trust. Anthropic does not control which tools developers make available and cannot verify that they will work as intended or that they won’t change.

View all plugins

Gmail

Draft replies, summarize threads, & search your inbox

By Google

Add Gmail in Claude (opens in new tab)

Microsoft 365

Access SharePoint, OneDrive, Outlook, and Teams directly in Claude

By Anthropic

Add Microsoft 365 in Claude (opens in new tab)

Slack

Auto-connect

Send messages, create canvases, and fetch Slack data

By Slack

Add Slack in Claude (opens in new tab)

Notion

Auto-connect

Connect your Notion workspace to search, update, and power workflows across tools

By Notion

Add Notion in Claude (opens in new tab)

Shopify

Build, manage, and analyze your Shopify store

By Shopify

Add Shopify in Claude (opens in new tab)

HubSpot

Auto-connect

CRM context for every answer, insight, and action

By HubSpot

Add HubSpot in Claude (opens in new tab)