Insider One

Query Insider One CDP and APIs using natural language

Add to Claude
(opens in new tab)

Insider MCP enables AI-powered clients to securely query Insider One CDP and APIs using natural language. It provides controlled, read-only access to Insider CDP and APIs, while fully respecting existing authentication, permission, and governance models.

Designed for enterprise use, Insider MCP allows teams to explore data, retrieve insights, and query platform objects without navigating dashboards or writing custom queries. All requests are permission-based, transparent, and executed through predefined APIs, ensuring security, control, and scalability as capabilities expand over time.

Tools

  • list_email_campaigns
  • get_email_campaign_analytics
  • get_email_overall_analytics

Only use plugins from developers you trust. Anthropic does not control which tools developers make available and cannot verify that they will work as intended or that they won’t change.

View all plugins

Schedule posts, analyze, and manage social media with AI

By Metricool

Add Metricool Social Media Management in Claude (opens in new tab)

Windsor.ai

Instagram, Meta Ads, Google Ads, Google Analytics, Google Search Console, Google Business Profile, YouTube, TikTok, LinkedIn & 350+ sources. Report on them and manage ads and posts.

By Windsor.ai

Add Windsor.ai in Claude (opens in new tab)

Windsor.ai for Social Media

Analyze and post organic social content across Instagram, Facebook, TikTok, YouTube, LinkedIn, Threads and Google Business Profile. Reply to comments and reviews, update videos and listings.

By Windsor.ai

Add Windsor.ai for Social Media in Claude (opens in new tab)

Analyze & manage ad campaigns & social. PPC, SEO, ecommerce & social media analytics. Google Ads, Meta Ads, Facebook Ads, TikTok Ads, LinkedIn Ads, Instagram, Google Analytics, Search Console & more

By Supermetrics

Add Supermetrics Marketing Analytics in Claude (opens in new tab)

Buffer

Plan, schedule and analyze your social media posts

By Buffer

Add Buffer in Claude (opens in new tab)

Klaviyo

Report, strategize & create with real-time Klaviyo data

By Klaviyo

Add Klaviyo in Claude (opens in new tab)