Insight Timer

Emotional health & sleep

Add to Claude
(opens in new tab)

Used by 32 million people worldwide, Insight Timer is home to the world's largest free library of meditation, sleep tracks, breathwork, music, and spiritual talks. Want to wind down before bed, calm pre-meeting nerves, or find a Yoga Nidra session for tonight? Just ask and Claude will surface the right tracks, teachers, or talks. With Insight Timer in Claude you can: ask for guided meditations, breathwork, ambient soundscapes, or dharma talks and play them in Insight Timer. Find a teacher you love and hear more from them. Refine by duration, language, voice, or simply ask for "more like this."

Tools

  • search_content
  • send_event

Only use plugins from developers you trust. Anthropic does not control which tools developers make available and cannot verify that they will work as intended or that they won’t change.

View all plugins

Strava

Analyze, summarize, and explore your Strava data

By Strava, Inc.

Add Strava in Claude (opens in new tab)

athletedata

Connect Garmin, WHOOP, Oura, Apple Health and 40+ apps so Claude can analyse your training, sleep and HRV and send workouts straight to your watch.

By HealthspanOS AG

Add athletedata in Claude (opens in new tab)

Hevy

Hevy is a mobile app for tracking gym workouts. Analyse your workouts, build programs and save them to Hevy.

By Hevy Studios S.L.

Add Hevy in Claude (opens in new tab)

Flexpa

All your health records, from your doctor's office to your health insurance, in one place

By Flexpa

Add Flexpa in Claude (opens in new tab)

Data from The Demographic and Health Surveys Program

By ICF

Add Demographic and Health Surveys in Claude (opens in new tab)

Zocdoc

Find in-network doctors, see ratings from real patients, and book instantly

By Zocdoc

Add Zocdoc in Claude (opens in new tab)