Instacart

Groceries and more delivered as fast as 30 minutes

Add to Claude
(opens in new tab)

Find nearby stores, check product availability, turn meal ideas and recipes into groceries delivered.

Tools

  • cart
  • search_products

Only use plugins from developers you trust. Anthropic does not control which tools developers make available and cannot verify that they will work as intended or that they won’t change.

View all plugins

Uber Eats

Explore restaurants and dishes

Add Uber Eats in Claude (opens in new tab)

Zomato

Fast & easy online food ordering and delivery service

Add Zomato in Claude (opens in new tab)

Resy

Find and book restaurants instantly

Add Resy in Claude (opens in new tab)

Order by Cash App

Discover local food spots and order with a conversation

Add Order by Cash App in Claude (opens in new tab)

Domino's India

Discover, customise, and order your favourite Domino's meals—all without leaving the conversation.

Add Domino's India in Claude (opens in new tab)

Google Drive

Search, read, and upload files instantly

Add Google Drive in Claude (opens in new tab)