Instagram

Answer Instagram DMs and comments from Claude: sign in with Instagram to see your conversations and comments and send the replies you approve, or paste a conversation to get a reply drafted in your voice, a quick read of the lead and a suggested next step.

Add to Claude
(opens in new tab)

What’s included

  • InstagramConnects to mcp.lia.im

  • configureExplains how to connect an Instagram account to Claude through this plugin's connector, checks whether it is connected, and covers disconnecting. Use when the user asks to set up, connect, configure o…
  • inboxRead, triage and answer Instagram DMs and comments. With the Instagram connector signed in, lists the conversations and comments waiting for an answer, drafts replies and sends only the ones the user…
View all plugins

HubSpot

Auto-connect

CRM context for every answer, insight, and action

Add HubSpot in Claude (opens in new tab)

Small Business

Pre-built small business workflows to help you run and grow your business. Supports a majority of the tools you already use. You approve every step that touches money or customers. Install and then ask Claude to help you get onboarded.

Add Small Business in Claude (opens in new tab)

Gmail

Draft replies, summarize threads, & search your inbox

Add Gmail in Claude (opens in new tab)

Microsoft 365

Access SharePoint, OneDrive, Outlook, and Teams directly in Claude

Add Microsoft 365 in Claude (opens in new tab)

Slack

Auto-connect

Send messages, create canvases, and fetch Slack data

Add Slack in Claude (opens in new tab)

Shopify

Build, manage, and analyze your Shopify store

Add Shopify in Claude (opens in new tab)