Instagram Insights – Automations.app

Analyze Instagram Insights for professional accounts: Reels, Stories, carousels, reach, engagement, retention, and follower growth. Nine read-only skills for reporting and experiments from authorized exports or data already available in your host.

Add to Claude
(opens in new tab)

What’s included

  • instagram-audience-growthReport follower growth, audience activity and actionable cohort trends from authorized Instagram Insights.
  • instagram-carousel-performanceEvaluate Instagram carousel reach, saves, shares and creative structure.
  • instagram-content-experimentsPlan Instagram Reels, Stories and carousel experiments grounded in Insights.
  • instagram-insights-auditAudit Instagram professional account analytics for reach, engagement, content performance and follower growth.
  • instagram-insights-data-qualityValidate Instagram Insights exports, authorized API fields, permissions, freshness and metric definitions.
  • instagram-organic-vs-paidSeparate organic Instagram performance from boosted posts and paid Meta Ads reporting.
View all plugins

Canva

Auto-connect

Search, create, autofill, and export Canva designs

Add Canva in Claude (opens in new tab)

Figma

Auto-connect

Generate diagrams and better code from Figma context

Add Figma in Claude (opens in new tab)

Frontend Design

Frontend design skill for UI/UX implementation

Add Frontend Design in Claude (opens in new tab)

vidIQ

Research and create for YouTube, Instagram & TikTok

Add vidIQ in Claude (opens in new tab)

Schedule posts, analyze, and manage social media with AI

Add Metricool Social Media Management in Claude (opens in new tab)

Adobe

Design, combine, and edit with Adobe pro tools

Add Adobe in Claude (opens in new tab)