Instagram Posts Skills - Automations.app

12 practical Instagram Posts Agent Skills for static feed post briefs, single-image design, carousel storyboards, captions, educational and product posts, offers, social proof, brand voice, accessibility, and approval-ready publishing handoffs.

Add to Claude
(opens in new tab)

What’s included

  • instagram-brand-voice-localizationAdapt static Instagram post text and graphics to a documented brand voice, audience language, regional context, reading direction and cultural nuances.
  • instagram-caption-ctaDraft or improve Instagram static-feed captions with an effective first line, readable body, truthful CTA, appropriate hashtag suggestions, and matched destination.
  • instagram-carousel-storyboardPlan or revise an Instagram static-image carousel with a sequence, slide-by-slide copy, visual system, continuity, payoff and a clear next step.
  • instagram-educational-postDesign a practical Instagram tutorial, explainer, checklist or tip carousel using credible source material and clear examples.
  • instagram-feed-accessibilityReview static Instagram images and carousels for visual accessibility, faithful alt text, readable typography, contrast, caption support and mobile cropping.
  • instagram-feed-approval-handoffValidate an Instagram static-image or carousel posting package, including exact assets, captions, rights, accessibility, claim substantiation, account/format assumptions, and human approval before any…
View all plugins

Canva

Auto-connect

Search, create, autofill, and export Canva designs

Add Canva in Claude (opens in new tab)

Figma

Auto-connect

Generate diagrams and better code from Figma context

Add Figma in Claude (opens in new tab)

Frontend Design

Frontend design skill for UI/UX implementation

Add Frontend Design in Claude (opens in new tab)

vidIQ

Research and create for YouTube, Instagram & TikTok

Add vidIQ in Claude (opens in new tab)

Schedule posts, analyze, and manage social media with AI

Add Metricool Social Media Management in Claude (opens in new tab)

Adobe

Design, combine, and edit with Adobe pro tools

Add Adobe in Claude (opens in new tab)