Instagram Reels Skills - Automations.app

12 instruction-only Instagram Reels skills for concepts, hooks, scripts, storyboards, pacing, captions, covers, accessible editing, production briefs, series, Insights analysis and creative tests.

Add to Claude
(opens in new tab)

What’s included

  • reels-accessible-audio-textReview captions, overlays, narration, sound mix and rights so the Reel remains understandable on small screens and with sound muted.
  • reels-caption-ctaDraft authentic Reel captions, relevant discovery context and a single feasible next action consistent with the actual video.
  • reels-concept-anglesTurn a product, audience insight or editorial brief into distinct Instagram Reels concepts with a visible payoff, proof and production constraints.
  • reels-cover-framePlan a truthful, readable Reel cover and text hierarchy that survives current feed/profile preview cropping.
  • reels-creative-experimentPlan a bounded comparison of hooks, pacing, format or CTA using matched evidence and pre-agreed decision rules.
  • reels-editor-handoffCompile approved Reel script, shot list, assets, captions, sound, exports and acceptance tests into a practical editing handoff.
View all plugins

Canva

Auto-connect

Search, create, autofill, and export Canva designs

Add Canva in Claude (opens in new tab)

Figma

Auto-connect

Generate diagrams and better code from Figma context

Add Figma in Claude (opens in new tab)

Frontend Design

Frontend design skill for UI/UX implementation

Add Frontend Design in Claude (opens in new tab)

vidIQ

Research and create for YouTube, Instagram & TikTok

Add vidIQ in Claude (opens in new tab)

Schedule posts, analyze, and manage social media with AI

Add Metricool Social Media Management in Claude (opens in new tab)

Adobe

Design, combine, and edit with Adobe pro tools

Add Adobe in Claude (opens in new tab)