Instrumentl

Find, evaluate, and manage your grants

Add to Claude
(opens in new tab)

Instrumentl integration for nonprofits. Make Instrumentl a native part of your AI workflow — an intelligent partner that helps you find, win, and manage grants faster, directly in Claude.

Tools

  • get_current_account
  • get_grant
  • get_match
  • list_grants
  • list_project_matches
  • list_projects

Only use plugins from developers you trust. Anthropic does not control which tools developers make available and cannot verify that they will work as intended or that they won’t change.

View all plugins

Jotform

Create forms, surveys, quizzes & analyze submissions

Add Jotform in Claude (opens in new tab)

Planning Center

Interact with your church data

Add Planning Center in Claude (opens in new tab)

Chariot

Manage your nonprofit's DAF donations and deposits

Add Chariot in Claude (opens in new tab)

Granted

Discover every grant opportunity in existence.

Add Granted in Claude (opens in new tab)

Kindora Funder Discovery

Find funders who support causes like yours

Add Kindora Funder Discovery in Claude (opens in new tab)

Givebutter

Manage your fundraising

Add Givebutter in Claude (opens in new tab)