Intapp Celeste

Securely, compliantly access Intapp Celeste products

Add to Claude
(opens in new tab)

Search, create, and update records across the Intapp Celeste portfolio with secure, compliant retrieval via Intapp Celeste connector with Claude. Ensure the workflows you rely on from Intapp Celeste are available to integrate into your Claude projects with the governance your clients demand.

Tools

  • dc_list_objects
  • dc_list_fields
  • dc_find_records
  • dc_entry
  • dc_lookup
  • dc_aggregate
  • dc_check_duplicates
  • dc_create_record
  • dc_update_record
  • dc_query
  • search_companies
  • get_company_by_intapp_id
  • search
  • get_contents
  • find_similar
  • answer
  • research

Only use plugins from developers you trust. Anthropic does not control which tools developers make available and cannot verify that they will work as intended or that they won’t change.

View all plugins

HubSpot

Auto-connect

CRM context for every answer, insight, and action

By HubSpot

Add HubSpot in Claude (opens in new tab)

Schedule posts, analyze, and manage social media with AI

By Metricool

Add Metricool Social Media Management in Claude (opens in new tab)

Windsor.ai

Instagram, Meta Ads, Google Ads, Google Analytics, Google Search Console, Google Business Profile, YouTube, TikTok, LinkedIn & 350+ sources. Report on them and manage ads and posts.

By Windsor.ai

Add Windsor.ai in Claude (opens in new tab)

Windsor.ai for Social Media

Analyze and post organic social content across Instagram, Facebook, TikTok, YouTube, LinkedIn, Threads and Google Business Profile. Reply to comments and reviews, update videos and listings.

By Windsor.ai

Add Windsor.ai for Social Media in Claude (opens in new tab)

Apollo.io

Auto-connect

Find leads by hiring and funding signals, enrich contacts, and manage outreach sequences

By Apollo.io

Add Apollo.io in Claude (opens in new tab)

Jotform

Create forms, surveys, quizzes & analyze submissions

By Jotform

Add Jotform in Claude (opens in new tab)