Interactive Brokers (IBKR)

Trade, invest, analyze, and manage global markets

Add to Claude
(opens in new tab)

Connect your Interactive Brokers account to Claude and manage your portfolio through natural language. Ask about positions, balances, P&L, allocations, and open orders, or request real-time quotes and historical market data. You can also prompt Claude to draft trade instructions — for example, "Buy 100 shares of AAPL at a limit of $200" — which are sent to your IBKR account for your review and approval. Claude never submits orders directly to the market. Any trading symbols displayed or discussed are for illustrative purposes only and are not intended to portray recommendations. Member SIPC.

Tools

  • get_account_balances
  • get_account_positions
  • get_account_summary
  • get_order_instructions
  • get_orders
  • get_portfolio_allocation
  • get_price_history
  • get_price_snapshot
  • get_trades
  • search_contracts

Only use plugins from developers you trust. Anthropic does not control which tools developers make available and cannot verify that they will work as intended or that they won’t change.

View all plugins

Stripe

Payment processing and financial infrastructure tools

By Stripe

Add Stripe in Claude (opens in new tab)

Retiring January 2027. Send QuickBooks invoices, estimates, payment links; get reports, bills, customers, leads, payroll, benchmarks and loans. Move to Intuit QuickBooks to keep working in Claude.

By Intuit QuickBooks

Add [Retiring] Intuit QuickBooks in Claude (opens in new tab)

Era Context

Manage your personal finances using Claude

By Tinwell Labs Inc, DBA Era

Add Era Context in Claude (opens in new tab)

PocketSmith Complete Access

Search and categorise transactions, track your budgets and analyse spending trends, forecast your net worth and monitor your cashflow! Work with your live PocketSmith data in plain language.

By PocketSmith Ltd

Add PocketSmith Complete Access in Claude (opens in new tab)

Intuit Credit Karma

Credit score factors & insights

By Intuit Credit Karma

Add Intuit Credit Karma in Claude (opens in new tab)

Webull

Your Global Multi-Asset Trading & Analysis Powerhouse

By Webull

Add Webull in Claude (opens in new tab)