Intercom

Intercom integration for Claude Code. Search conversations, analyze customer support patterns, look up contacts and companies, and install the Intercom Messenger. Connect your Intercom workspace to get real-time insights from customer data.

  • Install in
  • Plugin source View source
  • Installs 2,952

Connect your Intercom workspace to Claude Code for real-time access to customer support data. Search conversations, analyze support patterns, look up contacts and companies, and generate comprehensive customer profiles — all from your terminal. The plugin connects to Intercom's MCP server for read-only access to your workspace data.

The plugin provides three core skills: Intercom Analysis automatically activates when you ask questions about your support data, retrieving conversations, identifying recurring themes, and producing pattern reports with prioritized recommendations. Customer 360 builds full customer profiles by aggregating contact info, conversation history, key themes, and outstanding items into a single view. Install Messenger generates production-ready backend and frontend code to add the Intercom chat widget to your app with secure JWT-based identity verification, supporting React, Next.js, Vue, Angular, Node.js, Python, PHP, Ruby, and more.

How to use: Ask naturally about your Intercom data and the analysis skill triggers automatically — try prompts like "What are the top support themes this week?" or "Search Intercom for conversations about billing errors." Use /intercom:customer-360 jane@example.com to generate a full customer profile, or /intercom:install-messenger react to scaffold a secure Messenger integration for your framework of choice.

Other plugins

Frontend Design

Frontend design skill for UI/UX implementation

Superpowers

Core skills library for Claude Code: TDD, debugging, collaboration patterns, and proven techniques

Code Review

Automated code review for pull requests using multiple specialized agents with confidence-based scoring

Context7

Upstash Context7 MCP server for up-to-date documentation lookup. Connects to Context7's hosted remote MCP server (https://mcp.context7.com/mcp) — no local Node.js or npx required — to pull version-specific documentation and code examples directly from source repositories into your LLM context. Authenticate with Context7 when prompted.

Code Simplifier

Agent that simplifies and refines code for clarity, consistency, and maintainability while preserving functionality

Playwright

Browser automation and end-to-end testing MCP server by Microsoft. Enables Claude to interact with web pages, take screenshots, fill forms, click elements, and perform automated browser testing workflows.