Intercom

Access to Intercom data for better customer insights

Add to Claude
(opens in new tab)

The Intercom MCP Server gives your AI tools access to customer data—conversations, tickets, and user data. This lets teams across your business, not just support, use that data in their workflows: from spotting bugs and shaping the product roadmap to refining messaging and preparing for QBRs. Every team can act with clearer visibility into what customers need.

Tools

  • search
  • fetch
  • search_conversations
  • get_conversation
  • search_contacts
  • get_contact

Only use plugins from developers you trust. Anthropic does not control which tools developers make available and cannot verify that they will work as intended or that they won’t change.

View all plugins

HubSpot

Auto-connect

CRM context for every answer, insight, and action

By HubSpot

Add HubSpot in Claude (opens in new tab)

ClickUp

Auto-connect

Project management & collaboration for teams & agents

By ClickUp

Add ClickUp in Claude (opens in new tab)

monday.com

Auto-connect

monday.com project management & CRM for projects, tasks, portfolios, boards, workflows, milestones, dependencies, forms, dashboards, cross-project portfolio status, and critical paths.

By monday.com

Add monday.com in Claude (opens in new tab)

Gmail

Draft replies, summarize threads, & search your inbox

By Google

Add Gmail in Claude (opens in new tab)

Microsoft 365

Access SharePoint, OneDrive, Outlook, and Teams directly in Claude

By Anthropic

Add Microsoft 365 in Claude (opens in new tab)

Slack

Auto-connect

Send messages, create canvases, and fetch Slack data

By Slack

Add Slack in Claude (opens in new tab)