Interior Design AI

Room plan studio: turn a room brief into a finished top-down furniture plan with a style palette, saved in your MegaScenes library. Room plans composed without a generative media model.

Add to Claude
(opens in new tab)

What’s included

  • Interior Design AI MegascenesConnects to megascenes.com

  • room-plan-composition-megascenesUse when the person wants a finished top-down room plan: create the finished file with MegaScenes and give them its file link.
View all plugins

Adobe

Design, combine, and edit with Adobe pro tools

Add Adobe in Claude (opens in new tab)

Small Business

Pre-built small business workflows to help you run and grow your business. Supports a majority of the tools you already use. You approve every step that touches money or customers. Install and then ask Claude to help you get onboarded.

Add Small Business in Claude (opens in new tab)

Miro

Access and create new content on Miro boards

Add Miro in Claude (opens in new tab)

Google Drive

Search, read, and upload files instantly

Add Google Drive in Claude (opens in new tab)

Microsoft 365

Access SharePoint, OneDrive, Outlook, and Teams directly in Claude

Add Microsoft 365 in Claude (opens in new tab)

Canva

Auto-connect

Search, create, autofill, and export Canva designs

Add Canva in Claude (opens in new tab)