Intralinks DealCentre AI

AI-powered access to DealCentre AI data rooms for M&A due diligence

Add to Claude
(opens in new tab)

DealCentre AI is Intralinks' AI-enabled dealmaking platform used for M&A due diligence, divestitures, and other secure financial transactions. This MCP server connects Claude directly to a user's deals: it can list and inspect deal records, browse and search a data room's folder structure, and pull AI-generated document insights such as classification, summaries, keywords, and redaction detection. Its "Ask Link" AI tool answers natural-language questions using only the deal's own documents as source material, with citations back to the underlying files. On the transaction-management side, it supports reviewing buyer and third-party document activity (views, downloads) on advisor-side deals, submitting or proposing due diligence questions on buyer-side deals, and creating document requests (DRLs) to chase down missing materials from counterparties. Together these tools let dealmakers query, monitor, and drive an active M&A data room from within Claude, rather than switching to the DealCentre web app. Because these AI capabilities are embedded natively in DealCentre rather than layered on as a separate integration, every MCP tool call is scoped to only the documents the authenticated user is already permissioned to see in the platform. There's no separate copy or cache of permissions the connector could serve stale data from. If a document's access is changed or revoked, that change is reflected immediately in what the tools can return.

Tools

  • ask_deal_ai
  • create_document_request
  • get_all_deals
  • get_data_room_index
  • get_deal
  • get_deal_activity
  • get_deal_contents
  • get_document_insights
  • search_deal_contents
  • submit_question

Only use plugins from developers you trust. Anthropic does not control which tools developers make available and cannot verify that they will work as intended or that they won’t change.

View all plugins

DocSend

Manage data rooms, track engagement, and move deals forward with Dropbox DocSend in Claude

Add DocSend in Claude (opens in new tab)

Airwallex

Manage global finances

Add Airwallex in Claude (opens in new tab)

Zoho Sign

Zoho Sign MCP Server lets AI assistants manage document signing workflows using natural language.

Add Zoho Sign in Claude (opens in new tab)

Papermark

Manage your data rooms and tracked documents from Claude

Add Papermark in Claude (opens in new tab)

PaperOffice

Built for companies. Ready for AI agents. The headless DMS for Claude: search, read, extract, approve, send for signing and archive documents in your own account, with your permissions.

Add PaperOffice in Claude (opens in new tab)

CiteLLM

The verification layer for answers from your PDFs

Add CiteLLM in Claude (opens in new tab)