Introhive

Power your AI with firm-wide relationship intelligence

Add to Claude
(opens in new tab)

Purpose-built for professional services firms, the Introhive MCP Server gives Claude real-time access to your firm's collective relationship network. With this agent, Claude can identify who knows a key prospect, pinpoint at-risk accounts, surface cross-sell signals, generate meeting briefs, and more in your team’s everyday workflow. Powered by live relationship scores, engagement trends, and network paths, your agents move from answering questions to responding like they've been at your firm for years.

Tools

  • ask_introhive

Only use plugins from developers you trust. Anthropic does not control which tools developers make available and cannot verify that they will work as intended or that they won’t change.

View all plugins

HubSpot

Auto-connect

CRM context for every answer, insight, and action

By HubSpot

Add HubSpot in Claude (opens in new tab)

Apollo.io

Auto-connect

Find leads by hiring and funding signals, enrich contacts, and manage outreach sequences

By Apollo.io

Add Apollo.io in Claude (opens in new tab)

Shopify

Build, manage, and analyze your Shopify store

By Shopify

Add Shopify in Claude (opens in new tab)

monday.com

Auto-connect

monday.com project management & CRM for projects, tasks, portfolios, boards, workflows, milestones, dependencies, forms, dashboards, cross-project portfolio status, and critical paths.

By monday.com

Add monday.com in Claude (opens in new tab)

Retiring January 2027. Send QuickBooks invoices, estimates, payment links; get reports, bills, customers, leads, payroll, benchmarks and loans. Move to Intuit QuickBooks to keep working in Claude.

By Intuit QuickBooks

Add [Retiring] Intuit QuickBooks in Claude (opens in new tab)

Salesforce - Beta

Sell, serve, and operate at scale with Salesforce.

By Salesforce

Add Salesforce - Beta in Claude (opens in new tab)