Intuit Accountant Suite

Bring your client books and firm permissions into Claude. Don't have an Intuit Accountant Suite account? Create a free account to get started. Switch between clients in one conversation with the same role-based access. Categorize and match transactions, reconcile accounts, close the books, and run reports like P&L, balance sheet and A/R and A/P aging. You choose which actions need your approval, with a full audit log of completed work. Running a small business? Use Intuit QuickBooks instead.

Other plugins

Frontend Design

Frontend design skill for UI/UX implementation

Superpowers

Core skills library for Claude Code: TDD, debugging, collaboration patterns, and proven techniques

Code Review

Automated code review for pull requests using multiple specialized agents with confidence-based scoring

Context7

Upstash Context7 MCP server for up-to-date documentation lookup. Connects to Context7's hosted remote MCP server (https://mcp.context7.com/mcp) — no local Node.js or npx required — to pull version-specific documentation and code examples directly from source repositories into your LLM context. Authenticate with Context7 when prompted.

Code Simplifier

Agent that simplifies and refines code for clarity, consistency, and maintainability while preserving functionality

Playwright

Browser automation and end-to-end testing MCP server by Microsoft. Enables Claude to interact with web pages, take screenshots, fill forms, click elements, and perform automated browser testing workflows.