Intuit Accountant Suite

Categorize, reconcile, close and report on QuickBooks client books, built for accounting and bookkeeping firms.

Add to Claude
(opens in new tab)

Intuit Accountant Suite brings your client books and firm permissions into Claude, so your firm gets routine work done faster and has more capacity for advisory. Switch between clients in a single conversation with the same role-based access and control. Connect bank and card accounts, categorize and match transactions as they arrive, reconcile each account to its statement, close the books, and keep every client's chart of accounts, products, customers, and vendors clean and current.

Get to the advisory work sooner. Ask what's driving a client's cash or margins and get the answer right from their books. Ask in plain language for a profit and loss, balance sheet, cash flow, trial balance, general ledger, or A/R and A/P aging report, break down sales by customer or product, or create custom reports

You stay in control. Choose which actions Claude can take on its own and which need your approval, with a full audit log of completed work. Record bills, expenses, payments, deposits, transfers, and adjusting journal entries. Create, update, send, and duplicate invoices and estimates, and set up recurring invoices.

How this relates to the Intuit QuickBooks connector: this connector is built for accountants and will include a bunch of cool new features built explicitly for accountants that we will be rolling out across the beta.

Running a small business? Use the Intuit QuickBooks connector instead. If you don’t have an Intuit Accountant Suite account, you can create one for free.

Tools

  • accounts_balances
  • accounts_create
  • accounts_get
  • accounts_search
  • accounts_update
  • attachments_begin_upload
  • attachments_delete
  • attachments_link
  • attachments_search
  • attachments_upload
  • bank_feed_categorize
  • bank_feed_check_posting_status
  • bank_feed_create_rule
  • bank_feed_delete_excluded
  • bank_feed_delete_rule
  • bank_feed_get_match_candidates
  • bank_feed_list_connections
  • bank_feed_list_rules
  • bank_feed_list_transactions
  • bank_feed_review
  • bank_feed_run_read
  • bank_feed_sync
  • bank_feed_transaction_import_check
  • bank_feed_transaction_import_start

Only use plugins from developers you trust. Anthropic does not control which tools developers make available and cannot verify that they will work as intended or that they won’t change.

View all plugins

Intuit QuickBooks

Categorize bank transactions, reconcile accounts, send invoices, and run reports with QuickBooks in Claude.

Add Intuit QuickBooks in Claude (opens in new tab)

Pennylane

Ask Claude about your Pennylane data: invoices, bank transactions, ledger, financial statements and VAT, read-only.

Add Pennylane in Claude (opens in new tab)

AnythingMCP

Connect Claude to SAP, weclapp, DATEV, Odoo, Etsy, Shopware, Billbee, Sendcloud, Deutsche Bahn, Telegram, Bundesbank & 180+ business APIs — or turn any REST, SOAP, GraphQL or SQL API into MCP tools.

Add AnythingMCP in Claude (opens in new tab)

Gemini

Connect AI assistants to live crypto markets, prediction markets, your trading accounts, all through our secure read-only plugin

Add Gemini in Claude (opens in new tab)

etoro

etoro. Where Our Collective Intelligence Meets Your Claude

Add etoro in Claude (opens in new tab)

Bling MCP

Access and manage your Bling directly in Claude.

Add Bling MCP in Claude (opens in new tab)