Intuit Credit Karma

Credit score factors & insights

Add to Claude
(opens in new tab)

Credit Karma helps you understand your credit health. Get a breakdown of the key factors affecting your credit score – including payment history, credit utilization, credit age, credit mix, new credit inquiries, and total accounts – and see how you're rated on each to help you take action toward improving your credit.

Tools

  • get_credit_factors

Only use plugins from developers you trust. Anthropic does not control which tools developers make available and cannot verify that they will work as intended or that they won’t change.

View all plugins

Small Business

Pre-built small business workflows to help you run and grow your business. Supports a majority of the tools you already use. You approve every step that touches money or customers. Install and then ask Claude to help you get onboarded.

Add Small Business in Claude (opens in new tab)

Stripe

Payment processing and financial infrastructure tools

Add Stripe in Claude (opens in new tab)

Retiring January 2027. Send QuickBooks invoices, estimates, payment links; get reports, bills, customers, leads, payroll, benchmarks and loans. Move to Intuit QuickBooks to keep working in Claude.

Add [Retiring] Intuit QuickBooks in Claude (opens in new tab)

Interactive Brokers (IBKR)

Trade, invest, analyze, and manage global markets

Add Interactive Brokers (IBKR) in Claude (opens in new tab)

Era Context

Manage your personal finances using Claude

Add Era Context in Claude (opens in new tab)

PocketSmith Complete Access

Search and categorise transactions, track your budgets and analyse spending trends, forecast your net worth and monitor your cashflow! Work with your live PocketSmith data in plain language.

Add PocketSmith Complete Access in Claude (opens in new tab)