Intuit Developer

Build QuickBooks integrations with the Intuit Developer Platform — workspace and app setup, sandbox management, browser OAuth, and generate verified QuickBooks API calls through the Intuit Developer Platform.

Add to Claude
(opens in new tab)

What’s included

  • build-quickbooks-appBuild or integrate QuickBooks through Intuit Developer Platform. Use for workspace/app read-create-update and confirmation, credentials/properties_id, redirect URI registration or mismatch, callback l…
  • connect-to-intuit-developer-platformConnect Claude Code or Codex to Intuit Developer Platform and diagnose platform-session access. Use for first connection, browser MCP OAuth, missing login window, needs-auth, "No matching partner conf…
View all plugins

Supabase

Auto-connect

Manage databases, authentication, and storage

Add Supabase in Claude (opens in new tab)

Vercel

Auto-connect

Analyze, debug, and manage projects and deployments

Add Vercel in Claude (opens in new tab)

Cloudflare

Build websites and applications, and manage your Cloudflare account

Add Cloudflare in Claude (opens in new tab)

Netlify

Create, deploy, manage, and secure websites on Netlify.

Add Netlify in Claude (opens in new tab)

Datadog

Auto-connect

Debug and resolve issues using Datadog telemetry

Add Datadog in Claude (opens in new tab)

Atlassian

Auto-connect

Search, read and update Jira, Confluence, Bitbucket, Loom and other Atlassian apps with your existing Atlassian permissions.

Add Atlassian in Claude (opens in new tab)