Intuit Developer

Build and test integrations with Intuit APIs.

Add to Claude
(opens in new tab)

Intuit Developer helps developers set up an Intuit API integration from an AI-enabled development environment. It guides users through the onboarding flow for a first QuickBooks API call, including developer authentication, workspace selection, app setup, scope selection, OAuth setup, sandbox setup, API discovery, endpoint details, and first request generation. It is designed for developer onboarding and API setup, not for managing QuickBooks business workflows or production accounting data.

Tools

  • Intuit_developer_app_create
  • Intuit_developer_app_read
  • Intuit_developer_app_update
  • Intuit_developer_connectivity_status
  • Intuit_developer_oauth_details
  • Intuit_developer_sandbox_create
  • Intuit_developer_sandbox_delete
  • Intuit_developer_sandbox_list
  • Intuit_developer_sandbox_reset
  • Intuit_developer_workspace_read
  • Intuit_quickbooks_api_describe
  • Intuit_quickbooks_api_search

Only use plugins from developers you trust. Anthropic does not control which tools developers make available and cannot verify that they will work as intended or that they won’t change.

View all plugins

Atlassian

Auto-connect

Search, read and update Jira, Confluence, Bitbucket, Loom and other Atlassian apps with your existing Atlassian permissions.

By Atlassian

Add Atlassian in Claude (opens in new tab)

Linear

Auto-connect

Manage issues, projects & team workflows in Linear

By Linear (Linear Orbit, Inc.)

Add Linear in Claude (opens in new tab)

Wispr Flow

Auto-connect

Your meetings, notes, and tasks from Wispr Flow — now native context for Claude.

By Wispr Flow

Add Wispr Flow in Claude (opens in new tab)

Notion

Auto-connect

Connect your Notion workspace to search, update, and power workflows across tools

By Notion

Add Notion in Claude (opens in new tab)

Superpowers

Core skills library for Claude Code: TDD, debugging, collaboration patterns, and proven techniques

Skills and hooks · obra/superpowers

Add Superpowers in Claude (opens in new tab)

Supabase

Auto-connect

Manage databases, authentication, and storage

By Supabase

Add Supabase in Claude (opens in new tab)