Intuit Mailchimp

Create marketing campaigns

Add to Claude
(opens in new tab)

Go from business goals to omnichannel campaigns in seconds. Provide your business goals, and we'll generate a data-backed omnichannel strategy with ready-to-use layouts, not just the text, to ensure brand consistency while saving you hours of manual work. Ready to send? Simply connect or create a Mailchimp account to import your assets and reach your audience.

Tools

  • campaign-planner
  • edit-campaign
  • save-to-mailchimp
  • get-email-themes
  • replace-image
  • edit-text
  • apply-theme
  • set-active-campaign
  • get-enrichment
  • get-campaign-content
  • generate-image
  • scrape-product-images

Only use plugins from developers you trust. Anthropic does not control which tools developers make available and cannot verify that they will work as intended or that they won’t change.

View all plugins

Gmail

Draft replies, summarize threads, & search your inbox

By Google

Add Gmail in Claude (opens in new tab)

Microsoft 365

Access SharePoint, OneDrive, Outlook, and Teams directly in Claude

By Anthropic

Add Microsoft 365 in Claude (opens in new tab)

Canva

Auto-connect

Search, create, autofill, and export Canva designs

By Canva

Add Canva in Claude (opens in new tab)

Slack

Auto-connect

Send messages, create canvases, and fetch Slack data

By Slack

Add Slack in Claude (opens in new tab)

Figma

Auto-connect

Generate diagrams and better code from Figma context

By Figma

Add Figma in Claude (opens in new tab)

vidIQ

Research and create for YouTube, Instagram & TikTok

By vidIQ

Add vidIQ in Claude (opens in new tab)