[Retiring] Intuit QuickBooks

This connector is retiring. It leaves the directory on Dec 22, 2026 and stops working in January 2027. To keep using QuickBooks in Claude, connect Intuit QuickBooks, or Intuit Accountant Suite [Beta] if you're an accountant. Then move your automations and skills over and disconnect this connector. Until it retires, you can still send invoices, estimates and payment links, and get reports, bills, customers, payroll and loan details.

Add to Claude
(opens in new tab)

What’s included

  • analyze-payroll-costAnalyze QuickBooks Payroll cost, payroll spend changes, top-paid employees, pay item drivers, and practical payroll cost-control ideas using connected payroll run, employee, payslip, paycheck, and com…
  • business-health-checksynthesize a QuickBooks business health briefing from multiple Intuit QuickBooks app reports. Use when the user asks broad questions such as "how's my business doing?", "give me the big picture", "wha…
  • chase-overdue-invoicesSend payment reminders for invoices with tone matched to aging. ALWAYS use this skill when the user asks to "send a reminder", "send reminder to invoice", "remind about invoice", "send a reminder to i…
  • email-to-estimate-invoiceTurn a customer email thread into a ready-to-send QuickBooks estimate or invoice. Use when the user asks to "create an invoice from my email thread", "draft an estimate based on what I quoted this cus…
  • industry-benchmarkbenchmark the user's CONNECTED QuickBooks company against industry peers using their QuickBooks financial data. Use only when the numbers come from the user's connected QuickBooks account — "how does…
  • lendingQuickBooks Capital small-business financing: QuickBooks Term Loan, Line of Credit, Intuit Business Credit Card (issued by WebBank), and the QuickBooks Business Loan Marketplace. Use to explain how the…
View all plugins

Small Business

Pre-built small business workflows to help you run and grow your business. Supports a majority of the tools you already use. You approve every step that touches money or customers. Install and then ask Claude to help you get onboarded.

Add Small Business in Claude (opens in new tab)

HubSpot

Auto-connect

CRM context for every answer, insight, and action

Add HubSpot in Claude (opens in new tab)

ClickUp

Auto-connect

Project management & collaboration for teams & agents

Add ClickUp in Claude (opens in new tab)

monday.com

Auto-connect

monday.com project management & CRM for projects, tasks, portfolios, boards, workflows, milestones, dependencies, forms, dashboards, cross-project portfolio status, and critical paths.

Add monday.com in Claude (opens in new tab)

Stripe

Payment processing and financial infrastructure tools

Add Stripe in Claude (opens in new tab)

Gmail

Draft replies, summarize threads, & search your inbox

Add Gmail in Claude (opens in new tab)