Intuit QuickBooks

Categorize bank transactions, reconcile accounts, send invoices, and run reports with QuickBooks in Claude.

Add to Claude
(opens in new tab)

The Intuit QuickBooks Plugin brings everyday QuickBooks Online bookkeeping and accounting work into Claude. Connect your bank and card accounts, then categorize and match transactions as they arrive, reconcile each account to its statement, and keep your chart of accounts, products, customers, and vendors current. Ask in plain language for reports like profit and loss, balance sheet, cash flow, trial balance, general ledger, or Accounts Receivable (A/R) and Accounts Payable (A/P) aging. Break down sales by customer or product to see what is driving revenue, or benchmark your results against similar businesses in your industry and region.

It covers the transaction work, too. Create, update, send, duplicate, and schedule invoices and estimates. Set up recurring invoices and record bills, expenses, payments, deposits, transfers, and journal entries. Add customers and products, then generate and send payment links and reminders, always with a clear preview and your confirmation before anything goes out. If you manage more than one company, switch between them in a single conversation.

QuickBooks turns your business financial data into clear, actionable insights, and now takes action on it, too. Analyze profitability, cash flow, and balance sheet health. See who owes you money and which bills are coming due. Get fast read-only answers on payroll and QuickBooks Capital. Look up payroll details, add an employee or set base pay when you need to, and check your QuickBooks Capital loans and peer lending benchmarks.

New to QuickBooks? Create your company during setup and connect your bank. Intuit QuickBooks starts categorizing and analyzing your transactions right away.

If you use [Retiring] Intuit QuickBooks, connect Intuit QuickBooks to migrate and keep using QuickBooks in Claude. [Retiring] Intuit QuickBooks will be deprecated in January.

Accountants: use Intuit Accountant Suite [Beta]. Available in the U.S. only.

Tools

  • accounts_balances
  • accounts_create
  • accounts_get
  • accounts_search
  • accounts_update
  • attachments_delete
  • attachments_search
  • attachments_upload
  • bank_feed_categorize
  • bank_feed_check_posting_status
  • bank_feed_create_rule
  • bank_feed_delete_excluded
  • bank_feed_delete_rule
  • bank_feed_get_match_candidates
  • bank_feed_list_connections
  • bank_feed_list_rules
  • bank_feed_list_transactions
  • bank_feed_review
  • bank_feed_run_read
  • bank_feed_sync
  • bank_feed_transaction_import_check
  • bank_feed_transaction_import_start
  • bank_feed_undo
  • bank_feed_update_rule

Only use plugins from developers you trust. Anthropic does not control which tools developers make available and cannot verify that they will work as intended or that they won’t change.

View all plugins

Wispr Flow

Auto-connect

Your meetings, notes, and tasks from Wispr Flow — now native context for Claude.

Add Wispr Flow in Claude (opens in new tab)

Notion

Auto-connect

Connect your Notion workspace to search, update, and power workflows across tools

Add Notion in Claude (opens in new tab)

Atlassian

Auto-connect

Search, read and update Jira, Confluence, Bitbucket, Loom and other Atlassian apps with your existing Atlassian permissions.

Add Atlassian in Claude (opens in new tab)

HubSpot

Auto-connect

CRM context for every answer, insight, and action

Add HubSpot in Claude (opens in new tab)

Linear

Auto-connect

Manage issues, projects & team workflows in Linear

Add Linear in Claude (opens in new tab)

Granola

Auto-connect

The AI notepad for meetings, now in Claude. Ask about your notes, transcripts and meeting context.

Add Granola in Claude (opens in new tab)