Intuit TurboTax

Estimate tax refunds and connect with live tax experts

Add to Claude
(opens in new tab)

Get fast federal tax estimates and discover filing options with Intuit TurboTax-powered tools. Start with a simple tax estimator that guides you through the info you need and see your refund or amount owed as you go. When you're ready for expert help, connect with trusted tax pros. Confident tax filing starts here.

By connecting, you agree to the Intuit TurboTax [Terms of Service](https://www.intuit.com/legal/terms/en-us/turbotax/online-license/) and acknowledge Intuit's [Global Privacy Statement](https://www.intuit.com/privacy/statement/).

Tools

  • tax_filing_options
  • tax_estimate
  • expert_search

Only use plugins from developers you trust. Anthropic does not control which tools developers make available and cannot verify that they will work as intended or that they won’t change.

View all plugins

Small Business

Pre-built small business workflows to help you run and grow your business. Supports a majority of the tools you already use. You approve every step that touches money or customers. Install and then ask Claude to help you get onboarded.

Add Small Business in Claude (opens in new tab)

Stripe

Payment processing and financial infrastructure tools

Add Stripe in Claude (opens in new tab)

Retiring January 2027. Send QuickBooks invoices, estimates, payment links; get reports, bills, customers, leads, payroll, benchmarks and loans. Move to Intuit QuickBooks to keep working in Claude.

Add [Retiring] Intuit QuickBooks in Claude (opens in new tab)

Interactive Brokers (IBKR)

Trade, invest, analyze, and manage global markets

Add Interactive Brokers (IBKR) in Claude (opens in new tab)

Era Context

Manage your personal finances using Claude

Add Era Context in Claude (opens in new tab)

PocketSmith Complete Access

Search and categorise transactions, track your budgets and analyse spending trends, forecast your net worth and monitor your cashflow! Work with your live PocketSmith data in plain language.

Add PocketSmith Complete Access in Claude (opens in new tab)