Invesco for Advisors

Tools to help solve your investing and business challenges

Add to Claude
(opens in new tab)

Connect with Invesco for solutions and practice support that can help you simplify complexity, strengthen client outcomes and grow what matters for your business.

We exist to help you and your clients succeed by solving investing problems – whether that's making better-informed portfolio decisions, finding clearer ways to navigate changing markets, strengthening client conversations and relationships, or bringing practical thinking to the challenges of building a successful practice.

Together, we can rethink what’s possible for your clients and your business.

Tools

  • get_model_positions
  • get_models
  • get_referral_script

Only use plugins from developers you trust. Anthropic does not control which tools developers make available and cannot verify that they will work as intended or that they won’t change.

View all plugins

Intuit QuickBooks

Categorize bank transactions, reconcile accounts, send invoices, and run reports with QuickBooks in Claude.

Add Intuit QuickBooks in Claude (opens in new tab)

Intuit Accountant Suite

Beta

Categorize, reconcile, close and report on QuickBooks client books, built for accounting and bookkeeping firms.

Add Intuit Accountant Suite in Claude (opens in new tab)

Pennylane

Ask Claude about your Pennylane data: invoices, bank transactions, ledger, financial statements and VAT, read-only.

Add Pennylane in Claude (opens in new tab)

AnythingMCP

Connect Claude to SAP, weclapp, DATEV, Odoo, Etsy, Shopware, Billbee, Sendcloud, Deutsche Bahn, Telegram, Bundesbank & 180+ business APIs — or turn any REST, SOAP, GraphQL or SQL API into MCP tools.

Add AnythingMCP in Claude (opens in new tab)

Gemini

Connect AI assistants to live crypto markets, prediction markets, your trading accounts, all through our secure read-only plugin

Add Gemini in Claude (opens in new tab)

etoro

etoro. Where Our Collective Intelligence Meets Your Claude

Add etoro in Claude (opens in new tab)