Investment Banking

Investment banking productivity tools: client and market insights, deck creation, financial analysis, and transaction management

Add to Claude
(opens in new tab)

Build deal materials, strip profiles, pitch decks, and merger models for investment banking workflows.

You can use Investment Banking to:

CIM Builder:
"Draft a Confidential Information Memorandum for a mid-market healthcare company"

Strip Profile:
"Generate a one-page strip profile for Target Corp for our pitch book"

Merger Model:
"Run an accretion/dilution analysis for a $5B all-stock acquisition"

Buyer List:
"Build a universe of strategic and financial buyers for a B2B SaaS company"

Other plugins

Slack

Slack AI tools for users and developers: interact with your workspace via the Slack MCP server and use skills to develop Slack apps.

Data

Write SQL, explore datasets, and generate insights faster. Build visualizations and dashboards, and turn raw data into clear stories for stakeholders.

Adobe

Brings together Adobe Creative Cloud tools for images, vectors, design, and video. Edit multiple assets at once, adapt for different platforms, and complete multi-step creative workflows for polished results.

ZoomInfo

Search companies and contacts, enrich leads, find lookalikes, and get AI-ranked contact recommendations. Pre-built skills chain multiple ZoomInfo tools into complete B2B sales workflows.

Apollo

Prospect, enrich leads, load outreach sequences, and query sales analytics with Apollo.io — one-click MCP server integration for Claude Code and Cowork.

BigQuery

Connect, query, and generate data insights for BigQuery datasets and data.