Invezgo

Indonesian stock market data (IDX/BEI): prices, broker summary, foreign flow, shareholders, financials, and screener, plus your Invezgo portfolio and watchlist.

Add to Claude
(opens in new tab)

Invezgo connects Claude to Indonesian stock market data from the Indonesia Stock Exchange (IDX / Bursa Efek Indonesia / BEI). Ask in plain English or Bahasa Indonesia and get answers backed by real market data for every listed stock (saham) and index, including IHSG/JCI and LQ45.

Market data

- Real-time and historical price charts, intraday data, order book, order queue, and running trade

- Broker summary (bandarmologi), broker accumulation and distribution, broker inventory, broker stalker, and money-flow Sankey diagrams

- Foreign flow (net buy/sell asing), top gainers and losers, top accumulation, momentum, and sector rotation

- Shareholder composition: owners above 1% and 5%, KSEI ownership by investor type, insider transactions, and shareholder relationships

- Fundamentals: financial statements, key statistics and ratios, company profiles, corporate action calendar (dividends, rights issues, stock splits), IDX disclosures, and news

- Stock screener, price seasonality, and technical indicator charts

Your Invezgo account

- Read your portfolio, unrealized gain/loss, watchlists, trading journal, and trade summary, so Claude can analyze your actual positions

Example prompts: "Who are the biggest shareholders of BBRI?", "Show foreign net buy for BBCA this week", "Which brokers accumulated TLKM over the last month?", "Summarize my portfolio performance".

All tools are read-only. The connector never places orders, moves funds, or changes your account. Sign in with OAuth; an Invezgo account with an active ADVANCE, PRIME, MAX, or ELITE plan is required.

Tools

  • above-five-percent
  • above-one-percent
  • batch-intraday-data
  • batch-intraday-index
  • batch-order-book
  • broker-stalker
  • broker-stalker-list
  • calendar
  • candle-brokers
  • chart
  • chart-indicator
  • disclosure
  • financial
  • flow-of-funds
  • footprint
  • free-float
  • index-chart
  • information
  • insider
  • intraday
  • intraday-data
  • intraday-index
  • intraday-inventory
  • inventory-broker

Only use plugins from developers you trust. Anthropic does not control which tools developers make available and cannot verify that they will work as intended or that they won’t change.

View all plugins

Google Cloud BigQuery

BigQuery: Advanced analytical insights for agents

By Google

Add Google Cloud BigQuery in Claude (opens in new tab)

Notion

Auto-connect

Connect your Notion workspace to search, update, and power workflows across tools

By Notion

Add Notion in Claude (opens in new tab)

Supabase

Auto-connect

Manage databases, authentication, and storage

By Supabase

Add Supabase in Claude (opens in new tab)

Airtable

Bring your structured data to Claude

By Airtable

Add Airtable in Claude (opens in new tab)

Cloudflare

Build websites and applications, and manage your Cloudflare account

By Cloudflare

Add Cloudflare in Claude (opens in new tab)

Lovable

Auto-connect

Build, iterate, inspect, and deploy Lovable apps

By Lovable

Add Lovable in Claude (opens in new tab)