Invoices & Payments for GoHighLevel

See who owes you money in GoHighLevel and for how long, send invoices and payment reminders you approve first, set up recurring invoices, check what was paid, and record cash or bank payments. You get all MakeBox tools for GoHighLevel, not only invoices and payments: more than 700 actions for contacts, conversations, calendars, deals, workflows, emails, social posts, AI agents and more. One MakeBox plan covers all the tools and all MakeBox plugins for GoHighLevel.

Add to Claude
(opens in new tab)

What’s included

  • Makebox GhlConnects to mcp.makebox.ai

  • check-unpaid-invoicesShow who owes money in GoHighLevel, unpaid and overdue invoices by customer and by how late they are, with totals. Use when someone asks who owes me, who has not paid, which invoices are overdue, late…
  • more-gohighlevel-toolsRead or change any other part of GoHighLevel than invoices and payments, and show everything MakeBox can do there. Use when no other installed skill fits, always before the first tool call, also for a…
  • record-paymentNote on a GoHighLevel invoice that the customer already paid outside of it, fully or in part. Use when someone says they paid me in cash, by check, by bank transfer or on another terminal, mark this i…
  • remind-about-invoicesWrite a payment reminder for each late invoice, matched to how late it is and what the customer already said, and send it from GoHighLevel by SMS or email after approval. Use when someone wants to rem…
  • review-paymentsShow the money that came in through GoHighLevel in a period, with refunds, failed payments and biggest customers, and the state of subscriptions. Use when someone asks how much did we get, collect or…
  • send-invoicePrepare one invoice from a plain request, with customer, lines, total and due date to check, then send it from GoHighLevel by email or SMS after approval. Use when someone says invoice, bill or charge…
  • set-recurring-invoicesSet up an invoice that GoHighLevel sends by itself every week, month or year, list the recurring invoices that exist, and stop one, each after approval. Use when someone says recurring, repeating, mon…
  • void-invoiceVoid a wrong, double or no longer needed GoHighLevel invoice after showing exactly which one and what follows from it. Use when someone says void, cancel, delete, remove or take back an invoice, sent…
View all plugins

Small Business

Pre-built small business workflows to help you run and grow your business. Supports a majority of the tools you already use. You approve every step that touches money or customers. Install and then ask Claude to help you get onboarded.

Add Small Business in Claude (opens in new tab)

Stripe

Payment processing and financial infrastructure tools

Add Stripe in Claude (opens in new tab)

Shopify

Build, manage, and analyze your Shopify store

Add Shopify in Claude (opens in new tab)

HubSpot

Auto-connect

CRM context for every answer, insight, and action

Add HubSpot in Claude (opens in new tab)

monday.com

Auto-connect

monday.com project management & CRM for projects, tasks, portfolios, boards, workflows, milestones, dependencies, forms, dashboards, cross-project portfolio status, and critical paths.

Add monday.com in Claude (opens in new tab)

Retiring January 2027. Send QuickBooks invoices, estimates, payment links; get reports, bills, customers, leads, payroll, benchmarks and loans. Move to Intuit QuickBooks to keep working in Claude.

Add [Retiring] Intuit QuickBooks in Claude (opens in new tab)