IONOS Cloud MCP

Inspect and manage IONOS CLOUD infrastructure via MCP

Add to Claude
(opens in new tab)

What’s included

IONOS CloudRuns on your computerConnector
View all plugins

Supabase

Auto-connect

Manage databases, authentication, and storage

Add Supabase in Claude (opens in new tab)

Vercel

Auto-connect

Analyze, debug, and manage projects and deployments

Add Vercel in Claude (opens in new tab)

Cloudflare

Build websites and applications, and manage your Cloudflare account

Add Cloudflare in Claude (opens in new tab)

Netlify

Create, deploy, manage, and secure websites on Netlify.

Add Netlify in Claude (opens in new tab)

Datadog

Auto-connect

Debug and resolve issues using Datadog telemetry

Add Datadog in Claude (opens in new tab)

Atlassian

Auto-connect

Search, read and update Jira, Confluence, Bitbucket, Loom and other Atlassian apps with your existing Atlassian permissions.

Add Atlassian in Claude (opens in new tab)