IP Author

Patent search and analysis

Add to Claude
(opens in new tab)

Search and analyze IP Author's 183M-publication global patent corpus and US prosecution data.

• Run guided prior-art, freedom-to-operate, patent-landscape, evidence-of-use, and SEP-essentiality workflows;

• Inspect application file wrappers, claims, citations, specifications, and response arguments;

• Compare examiners; and

• Prepare downloadable research artifacts.

Results are research support, not legal opinions, and should be reviewed by qualified counsel.

Tools

  • application_citations
  • application_claim_evolution
  • application_document_body
  • application_filewrapper
  • application_precedents
  • application_response_arguments
  • application_spec
  • bulk_download
  • document_status
  • document_upload
  • evidence_of_use
  • examiner_compare
  • filewrapper_search
  • freedom_to_operate
  • landscape
  • landscape_status
  • prior_art_search
  • search
  • sep_analysis

Only use plugins from developers you trust. Anthropic does not control which tools developers make available and cannot verify that they will work as intended or that they won’t change.

View all plugins

Notion

Auto-connect

Connect your Notion workspace to search, update, and power workflows across tools

By Notion

Add Notion in Claude (opens in new tab)

Wispr Flow

Auto-connect

Your meetings, notes, and tasks from Wispr Flow — now native context for Claude.

By Wispr Flow

Add Wispr Flow in Claude (opens in new tab)

Google Cloud BigQuery

BigQuery: Advanced analytical insights for agents

By Google

Add Google Cloud BigQuery in Claude (opens in new tab)

Atlassian

Auto-connect

Search, read and update Jira, Confluence, Bitbucket, Loom and other Atlassian apps with your existing Atlassian permissions.

By Atlassian

Add Atlassian in Claude (opens in new tab)

Supabase

Auto-connect

Manage databases, authentication, and storage

By Supabase

Add Supabase in Claude (opens in new tab)

HubSpot

Auto-connect

CRM context for every answer, insight, and action

By HubSpot

Add HubSpot in Claude (opens in new tab)