IP Legal

Runs first-pass trademark clearance and freedom-to-operate triage, screens invention disclosures for initial patentability, drafts and triages cease-and-desist letters and DMCA takedowns (send and respond), checks open source compliance, reviews IP clauses, and tracks registrations and renewal deadlines.

Add to Claude
(opens in new tab)

What’s included

  • cease-desistDraft a cease-and-desist letter (send mode) or triage one you received (receive mode). Use when asserting your rights against an infringer with a demand letter calibrated to your enforcement posture,…
  • clearanceTrademark clearance first pass — knockout + similar-marks check producing a flag list, not a clearance opinion. Use when a new mark is proposed, when asked whether a mark is available or to run a knoc…
  • cold-start-interviewRun the cold-start interview to learn your IP practice and write your practice profile. Use on first install when the practice profile is missing or still contains placeholders, when re-onboarding wit…
  • customizeGuided customization of your IP practice profile — change one thing without re-running the whole cold-start interview. Adjust risk posture, escalation contacts, portfolio scope, brand protection strat…
  • fto-triageFreedom-to-operate triage — a structured first look at potentially blocking patents, not an FTO opinion. Use when a product, process, or feature is being evaluated for blocking patents, when asked whe…
  • infringement-triageInfringement triage across trademark, copyright, patent, and trade secret — a flag list with the factors cutting each way, not a finding. Use when assessing whether someone is infringing your IP or wh…

  • ip-renewal-watcherScheduled agent that reads the IP portfolio register, computes what's due, and posts a ranked deadline report. Runs weekly by default. Posts to the channel named in `~/.claude/plugins/config/claude-fo…
View all plugins

Small Business

Pre-built small business workflows to help you run and grow your business. Supports a majority of the tools you already use. You approve every step that touches money or customers. Install and then ask Claude to help you get onboarded.

Add Small Business in Claude (opens in new tab)

Google Drive

Search, read, and upload files instantly

Add Google Drive in Claude (opens in new tab)

Microsoft 365

Access SharePoint, OneDrive, Outlook, and Teams directly in Claude

Add Microsoft 365 in Claude (opens in new tab)

Slack

Auto-connect

Send messages, create canvases, and fetch Slack data

Add Slack in Claude (opens in new tab)

Notion

Auto-connect

Connect your Notion workspace to search, update, and power workflows across tools

Add Notion in Claude (opens in new tab)

Atlassian

Auto-connect

Search, read and update Jira, Confluence, Bitbucket, Loom and other Atlassian apps with your existing Atlassian permissions.

Add Atlassian in Claude (opens in new tab)