IPGeolocation.io MCP Server

Official MCP server for IP geolocation, IP security, abuse contacts, ASN, timezone, astronomy, and user-agent parsing.

Add to Claude
(opens in new tab)

Official MCP server from ipgeolocation.io. Provides 16 tools for IP geolocation, IP security, abuse contact lookup, ASN data, timezone lookups and conversions, astronomy data, and user-agent parsing. Supports free and paid API plans. Bulk operations use a default cap of 1,000 items per request in this MCP server.

Tools

  • lookup_ip
  • bulk_lookup_ip
  • get_my_ip
  • lookup_company
  • lookup_currency
  • lookup_network
  • check_security
  • bulk_security_check
  • get_timezone
  • convert_timezone
  • get_astronomy
  • get_astronomy_time_series
  • parse_user_agent
  • bulk_parse_user_agent
  • lookup_asn
  • get_abuse_contact

Only use plugins from developers you trust. Anthropic does not control which tools developers make available and cannot verify that they will work as intended or that they won’t change.

View all plugins

Google Drive

Search, read, and upload files instantly

By Google

Add Google Drive in Claude (opens in new tab)

Gmail

Draft replies, summarize threads, & search your inbox

By Google

Add Gmail in Claude (opens in new tab)

Google Calendar

Manage your schedule and coordinate meetings effortlessly

By Google

Add Google Calendar in Claude (opens in new tab)

Microsoft 365

Access SharePoint, OneDrive, Outlook, and Teams directly in Claude

By Anthropic

Add Microsoft 365 in Claude (opens in new tab)

Canva

Auto-connect

Search, create, autofill, and export Canva designs

By Canva

Add Canva in Claude (opens in new tab)

Slack

Auto-connect

Send messages, create canvases, and fetch Slack data

By Slack

Add Slack in Claude (opens in new tab)