iQuota Hotels

Search live availability and book independent hotels, apartments and villas directly with the property, through the iQuota MCP server. The traveller pays the property.

Add to Claude
(opens in new tab)
  • Developer tierVerified plugins come from developers whose identity Anthropic has verified. Learn more. Verified
  • Made by iQuota
  • Categories Travel, Trips

What’s included

  • Iquota HotelsConnects to iquota.io

  • iquota-hotelsSearch live availability and book independent hotels, apartments and villas directly with the property through the iQuota tools. Use when a traveller asks to find or book a place to stay and wants off…
View all plugins

Booking.com

Find hotels, homes and more

Add Booking.com in Claude (opens in new tab)

Expedia

Plan travel: search flights and hotels with real-time prices and maps

Add Expedia in Claude (opens in new tab)

Kiwi.com

Search flights in Claude

Add Kiwi.com in Claude (opens in new tab)

AccuWeather®

Hyper-local forecasts & alerts

Add AccuWeather® in Claude (opens in new tab)

lastminute.com

Search, compare and book flights, dynamic packages (flight + hotel) and hotels across global airlines and hotel suppliers.

Add lastminute.com in Claude (opens in new tab)

SlickTrip

Search flights, hotels and seats, then get alerted the moment a price drops.

Add SlickTrip in Claude (opens in new tab)