Ironclad Contracts

Plain language search for faster contract answers and manage your contractual obligations

Add to Claude
(opens in new tab)

Ironclad's MCP server lets Claude search your contract repository and workflows using plain language. Ask things like "which MSAs are expiring in the next 90 days" or "show me vendor agreements with termination for convenience clauses" - and get back the right contracts and answers instantly. An extension of Ironclad's contract search, results are automatically scoped to each user's permissions, so your team spends less time searching and more time acting on what they find. Additionally, you will be able to create, read, list, and update contractual obligations (type, name, description, status, owner) tied to Ironclad records. The set of Obligation Management tools require the Obligations add-on, and access follows the same repository-record permissions as the product.

Tools

  • conversational_search
  • create_obligation
  • get_obligation
  • list_obligations
  • list_obligation_types
  • update_obligation

Only use plugins from developers you trust. Anthropic does not control which tools developers make available and cannot verify that they will work as intended or that they won’t change.

View all plugins

Google Drive

Search, read, and upload files instantly

By Google

Add Google Drive in Claude (opens in new tab)

Microsoft 365

Access SharePoint, OneDrive, Outlook, and Teams directly in Claude

By Anthropic

Add Microsoft 365 in Claude (opens in new tab)

Slack

Auto-connect

Send messages, create canvases, and fetch Slack data

By Slack

Add Slack in Claude (opens in new tab)

Notion

Auto-connect

Connect your Notion workspace to search, update, and power workflows across tools

By Notion

Add Notion in Claude (opens in new tab)

Atlassian

Auto-connect

Search, read and update Jira, Confluence, Bitbucket, Loom and other Atlassian apps with your existing Atlassian permissions.

By Atlassian

Add Atlassian in Claude (opens in new tab)

Linear

Auto-connect

Manage issues, projects & team workflows in Linear

By Linear (Linear Orbit, Inc.)

Add Linear in Claude (opens in new tab)