IronFlock

Connect Claude to IronFlock in the cloud with browser sign-in. Work with devices, apps, alarms, logs and project data. Add the optional IronFlock Appliance plugin for a direct connection to a local installation.

Other plugins

Frontend Design

Frontend design skill for UI/UX implementation

Superpowers

Core skills library for Claude Code: TDD, debugging, collaboration patterns, and proven techniques

Code Review

Automated code review for pull requests using multiple specialized agents with confidence-based scoring

Context7

Upstash Context7 MCP server for up-to-date documentation lookup. Connects to Context7's hosted remote MCP server (https://mcp.context7.com/mcp) — no local Node.js or npx required — to pull version-specific documentation and code examples directly from source repositories into your LLM context. Authenticate with Context7 when prompted.

Code Simplifier

Agent that simplifies and refines code for clarity, consistency, and maintainability while preserving functionality

Playwright

Browser automation and end-to-end testing MCP server by Microsoft. Enables Claude to interact with web pages, take screenshots, fill forms, click elements, and perform automated browser testing workflows.