IronFlock

Connect Claude to your industrial machines and IoT data with IronFlock, bringing real-world manufacturing insights into your AI workflows.

Add to Claude
(opens in new tab)

IronFlock brings the physical world into Claude by connecting AI assistants to industrial machines, IoT devices, edge applications and operational data.

With the IronFlock connector, you can:

- Explore industrial projects, connected machines and IoT devices.

- Analyze machine telemetry, production data and operational KPIs using natural language.

- Query project databases, investigate anomalies and identify operational issues.

- Deploy, update and manage applications across distributed edge devices.

- Monitor device health, troubleshoot applications and analyze system logs.

- Configure alarms and automated data transformations.

- Interact with connected machines through application-specific tools.

- Discover industrial IoT applications and estimate deployment costs.

IronFlock bridges the gap between AI and industrial operations, enabling engineers, production teams, system integrators and developers to interact with their connected infrastructure through Claude.

Access is governed by scoped API keys and existing IronFlock user permissions.

An IronFlock account and API key are required.

Tools

  • ask_board_builder
  • cancel_release
  • check_app_status
  • create_alarm
  • create_app
  • create_release
  • delete_alarm
  • delete_app
  • delete_release
  • delete_transform
  • describe_chart_types
  • docs_search
  • edit_app
  • edit_release
  • estimate_project_cost
  • execute_sql
  • get_app_details
  • get_app_logs
  • get_app_repository
  • get_appliance_health
  • get_appliance_logs
  • get_build
  • get_dashboard_details
  • get_dashboard_image

Only use plugins from developers you trust. Anthropic does not control which tools developers make available and cannot verify that they will work as intended or that they won’t change.

View all plugins

Supabase

Auto-connect

Manage databases, authentication, and storage

Add Supabase in Claude (opens in new tab)

Cloudflare

Build websites and applications, and manage your Cloudflare account

Add Cloudflare in Claude (opens in new tab)

Notion

Auto-connect

Connect your Notion workspace to search, update, and power workflows across tools

Add Notion in Claude (opens in new tab)

Atlassian

Auto-connect

Search, read and update Jira, Confluence, Bitbucket, Loom and other Atlassian apps with your existing Atlassian permissions.

Add Atlassian in Claude (opens in new tab)

Superpowers

Core skills library for Claude Code: TDD, debugging, collaboration patterns, and proven techniques

Add Superpowers in Claude (opens in new tab)

Vercel

Auto-connect

Analyze, debug, and manage projects and deployments

Add Vercel in Claude (opens in new tab)