isolved People Cloud

Your isolved data, inside Claude

Add to Claude
(opens in new tab)

The isolved People Cloud connector gives employees self-service access to their own HR data inside Claude. Check time off balances, submit requests, view pay history with full earnings and deduction detail, see withholding in plain language and review direct deposit splits with account numbers always masked.

For payroll teams, The Guardian analyzes every payroll run in real time, flags potential errors before the run closes and prepares fixes for administrator approval. Nothing commits without sign-off.

Authenticates via OAuth and only accesses data your role is authorized to see. Capabilities vary based on your organization's isolved configuration and enabled services.

Tools

  • get_time_off_requests
  • get_time_off_summary
  • cancel_time_off_request
  • submit_time_off_request

Only use plugins from developers you trust. Anthropic does not control which tools developers make available and cannot verify that they will work as intended or that they won’t change.

View all plugins

Gusto

Query and analyze your Gusto data

By Gusto

Add Gusto in Claude (opens in new tab)

Ashby

Search, analyze, and act on your recruiting data

By Ashby

Add Ashby in Claude (opens in new tab)

Lattice

Lattice, wherever you work.

By Lattice

Add Lattice in Claude (opens in new tab)

BambooHR

Look up employees, check time off, run reports, and manage goals and hiring

By BambooHR LLC

Add BambooHR in Claude (opens in new tab)

Deel

Manage your global workforce, right in Claude.

By Deel

Add Deel in Claude (opens in new tab)

Metaview

The AI platform for recruiting.

By Metaview

Add Metaview in Claude (opens in new tab)