Isometric

Agentic certification for the industrial economy

Add to Claude
(opens in new tab)

Isometric is the agentic certification platform for the industrial economy. Its AI agents work alongside human verifiers, reviewing every data point so expert judgment is freed for the calls that matter. From carbon removal and superpollutant reduction to low-carbon energy, fuels, and materials, Isometric brings them all onto a single platform.

Tools

  • how_to
  • isometric_docs_get
  • isometric_docs_list
  • me
  • openapi_documents_get_object
  • openapi_documents_list_objects
  • protocols_analyze
  • protocols_get_content
  • protocols_get_metadata
  • protocols_list
  • skills_get
  • skills_list
  • submit_feedback

Only use plugins from developers you trust. Anthropic does not control which tools developers make available and cannot verify that they will work as intended or that they won’t change.

View all plugins

Vercel

Auto-connect

Analyze, debug, and manage projects and deployments

By Vercel

Add Vercel in Claude (opens in new tab)

Context7

Up-to-date docs for LLMs and AI code editors

By Context7

Add Context7 in Claude (opens in new tab)

Stripe

Payment processing and financial infrastructure tools

By Stripe

Add Stripe in Claude (opens in new tab)

Microsoft Learn

Search trusted Microsoft docs to power your development

By Microsoft

Add Microsoft Learn in Claude (opens in new tab)

Exa

Auto-connect

Web Search + Code Docs Search

By Exa

Add Exa in Claude (opens in new tab)

Clinical Trials

Access ClinicalTrials.gov data

By Anthropic

Add Clinical Trials in Claude (opens in new tab)