item

Search, analyze, and act on CRM data

Add to Claude
(opens in new tab)

Browse, summarize, update, and analyze customer data directly from Claude. Connect live context from contacts, companies, deals, lists, saved views, notes, and relationship history so your assistant can answer account questions, find the right records, and help move work forward without jumping between tabs. Turn scattered CRM data into usable context for research, planning, follow-ups, and customer-facing work.

Tools

  • ask_item_assistant
  • search_objects
  • get_object
  • list_object_types
  • get_object_schema
  • create_object
  • update_object
  • delete_object
  • list_views
  • execute_view
  • list_lists
  • get_list
  • create_list
  • add_to_list
  • remove_from_list
  • create_note
  • edit_note
  • search_notes
  • search_tasks
  • create_task
  • update_task
  • delete_task

Only use plugins from developers you trust. Anthropic does not control which tools developers make available and cannot verify that they will work as intended or that they won’t change.

View all plugins

HubSpot

Auto-connect

CRM context for every answer, insight, and action

By HubSpot

Add HubSpot in Claude (opens in new tab)

Apollo.io

Auto-connect

Find leads by hiring and funding signals, enrich contacts, and manage outreach sequences

By Apollo.io

Add Apollo.io in Claude (opens in new tab)

Shopify

Build, manage, and analyze your Shopify store

By Shopify

Add Shopify in Claude (opens in new tab)

monday.com

Auto-connect

monday.com project management & CRM for projects, tasks, portfolios, boards, workflows, milestones, dependencies, forms, dashboards, cross-project portfolio status, and critical paths.

By monday.com

Add monday.com in Claude (opens in new tab)

Retiring January 2027. Send QuickBooks invoices, estimates, payment links; get reports, bills, customers, leads, payroll, benchmarks and loans. Move to Intuit QuickBooks to keep working in Claude.

By Intuit QuickBooks

Add [Retiring] Intuit QuickBooks in Claude (opens in new tab)

Salesforce - Beta

Sell, serve, and operate at scale with Salesforce.

By Salesforce

Add Salesforce - Beta in Claude (opens in new tab)