itinovo CRM

Work on itinovo, the CRM for travel agencies, tour operators and DMCs, by talking to Claude: turn a client's request into a draft quote, follow up the quotes waiting for an answer, load suppliers' price lists and confirmations, set up groups and events, turn old offers into templates, review the week's departures and prepare their documents, review the agency's numbers, record a client's emails on the booking and enter a period's invoices and payments into the accounting software.

Add to Claude
(opens in new tab)

What’s included

  • Itinovo CrmConnects to api-crm.itinovo.com

  • confirm-with-suppliersAsk suppliers to confirm the services of sold trips in itinovo, chase the answers still missing, and record what a supplier confirmed — code, price, option, cancellation terms, payment dates — from th…
  • follow-up-open-quotesFind the quotes in itinovo still waiting for an answer — sent and not answered, opened, with a change request, expired, or drafts left unsent — and propose the next step for each — a follow-up task wi…
  • import-clientsImport a list of clients into itinovo from a spreadsheet, a CSV or another CRM's export, cleaning names, countries and phone numbers and updating those already there instead of doubling them. Use when…
  • load-supplier-price-listLoad a supplier's price list or contract (a PDF, a spreadsheet, a web page the user opened) into itinovo as the supplier with its rates by season, room, board and occupancy. Use when the user attaches…
  • log-client-emailsRecord in an itinovo booking the emails exchanged with its client in Outlook, Gmail or another mailbox, found with that mailbox's own connector, so the booking's Communications tab holds the whole his…
  • offer-to-templateTurn an offer the agency sold before (a quote in Word or PDF, an old programme) or the programme of a tour operator it works with into a reusable itinovo template, day by day with its services from th…
View all plugins

Small Business

Pre-built small business workflows to help you run and grow your business. Supports a majority of the tools you already use. You approve every step that touches money or customers. Install and then ask Claude to help you get onboarded.

Add Small Business in Claude (opens in new tab)

HubSpot

Auto-connect

CRM context for every answer, insight, and action

Add HubSpot in Claude (opens in new tab)

ClickUp

Auto-connect

Project management & collaboration for teams & agents

Add ClickUp in Claude (opens in new tab)

monday.com

Auto-connect

monday.com project management & CRM for projects, tasks, portfolios, boards, workflows, milestones, dependencies, forms, dashboards, cross-project portfolio status, and critical paths.

Add monday.com in Claude (opens in new tab)

Microsoft 365

Access SharePoint, OneDrive, Outlook, and Teams directly in Claude

Add Microsoft 365 in Claude (opens in new tab)

Slack

Auto-connect

Send messages, create canvases, and fetch Slack data

Add Slack in Claude (opens in new tab)