iubenda: Privacy policy & cookie banner

GDPR and CCPA compliance: cookie consent, cookie scanner, and terms and conditions

Add to Claude
(opens in new tab)

Handle your website's privacy compliance by asking Claude. Generate a privacy policy, cookie policy, and terms and conditions for your website or app, then set up a cookie banner that collects cookie consent from your visitors. iubenda's privacy policy generator builds your policy from the services your site actually uses. Add them from iubenda's catalog of thousands of services, or run the cookie scanner to find the trackers and third-party services on your live site, then add what it finds to your policy. Configure your cookie consent banner (position, colors, and consent behavior) in plain language, and update your documents whenever your site changes. Built for founders, agencies, and developers who need to meet the requirements of the General Data Protection Regulation (GDPR), the EU ePrivacy Directive, the California Consumer Privacy Act (CCPA) and other US state privacy laws, and privacy rules across markets. Works with every iubenda plan, including the free one. Claude asks before anything final or permanent, like finalizing a policy or deleting a site.

Tools

  • create_cookie_solution
  • create_privacy_cookie_policy
  • create_site
  • create_site_pcp_service
  • create_terms_conditions
  • delete_cookie_solution
  • delete_privacy_cookie_policy
  • delete_site
  • delete_site_pcp_service
  • delete_terms_conditions
  • get_cookie_solution
  • get_pcp_service
  • get_pricing_package
  • get_privacy_cookie_policy
  • get_scan
  • get_site
  • get_site_pcp_service
  • get_terms_conditions
  • get_user
  • list_pcp_services
  • list_site_pcp_services
  • list_sites
  • start_scan
  • update_cookie_solution

Only use plugins from developers you trust. Anthropic does not control which tools developers make available and cannot verify that they will work as intended or that they won’t change.

View all plugins

Atlassian

Auto-connect

Search, read and update Jira, Confluence, Bitbucket, Loom and other Atlassian apps with your existing Atlassian permissions.

By Atlassian

Add Atlassian in Claude (opens in new tab)

Linear

Auto-connect

Manage issues, projects & team workflows in Linear

By Linear (Linear Orbit, Inc.)

Add Linear in Claude (opens in new tab)

Wispr Flow

Auto-connect

Your meetings, notes, and tasks from Wispr Flow — now native context for Claude.

By Wispr Flow

Add Wispr Flow in Claude (opens in new tab)

Notion

Auto-connect

Connect your Notion workspace to search, update, and power workflows across tools

By Notion

Add Notion in Claude (opens in new tab)

Supabase

Auto-connect

Manage databases, authentication, and storage

By Supabase

Add Supabase in Claude (opens in new tab)

Vercel

Auto-connect

Analyze, debug, and manage projects and deployments

By Vercel

Add Vercel in Claude (opens in new tab)