Ivo

Explore your contracts, ask questions with supporting evidence, and build renewal calendars with Ivo.

Add to Claude
(opens in new tab)

Connect Claude to Ivo to ask contract questions, compare terms, and retrieve extracted data with supporting quotes. Build renewal calendars with the renewal-calendar skill, or create AI-field definitions and extract missing field values in accessible rooms through Ivo Assistant. Existing answers are skipped; contracts and existing field definitions are not edited or deleted. Each query and Ivo Assistant’s reply are saved as a chat thread in your Ivo workspace, identified by chatId.

Requires a paid Ivo account with Intelligence access and permission to the relevant contract rooms. Connect using your workspace’s MCP URL and OAuth.

Tools

  • GetRoomRows
  • GetRooms
  • PollPromise
  • QueryRepository

Only use plugins from developers you trust. Anthropic does not control which tools developers make available and cannot verify that they will work as intended or that they won’t change.

View all plugins

Arca FDA, Trials & PubMed

Free biomedical research and regulatory intelligence: FDA guidance, warning letters, drug labels, device approvals & scientific literature, with original-source citations. No account needed.

Add Arca FDA, Trials & PubMed in Claude (opens in new tab)

Clio

Research the law, analyze dockets and develop case strategy with Clio Library and Clio Docket, with citations back to the sources.

Add Clio in Claude (opens in new tab)

DocSend

Manage data rooms, track engagement, and move deals forward with Dropbox DocSend in Claude

Add DocSend in Claude (opens in new tab)

Airwallex

Manage global finances

Add Airwallex in Claude (opens in new tab)

Zoho Sign

Zoho Sign MCP Server lets AI assistants manage document signing workflows using natural language.

Add Zoho Sign in Claude (opens in new tab)

SpotDraft

Search, review, and manage contracts from your SpotDraft workspace, right inside Claude.

Add SpotDraft in Claude (opens in new tab)