J.P. Morgan Asset Management (55ip)

Develop and analyze personalized, tax-aware portfolio transition scenarios

Add to Claude
(opens in new tab)

Evaluate the potential tax implications of transitioning a client portfolio to a new investment strategy. 55ip's ActiveTax Technology® enables advisors to generate personalized Tax Transition Proposals and compare different realized capital-gain scenarios based on the client's investment and tax-budget preferences.

Consider using 55ip when you want to:

- Evaluate a proposed portfolio transition. Explore the potential tax implications of moving a client's existing holdings into a recommended investment strategy.

- Compare different tax-budget scenarios. Review multiple potential scenarios to understand how different estimated realized capital-gain levels could affect a proposed transition.

- Address appreciated or legacy holdings. Assess how a portfolio with embedded gains may transition toward a new strategy while managing potential tax consequences.

- Prepare for a client conversation. Generate a personalized Tax Transition Proposal to help illustrate transition scenarios for the client. The existing workflow allows the advisor to create a PDF from the results.

- Explore a transition before taking action. Use the proposal to evaluate alternatives before deciding how to proceed. The 55ip MCP generates proposals only; it does not create transactions.

This Connector capability is for existing 55ip clients only.

Tools

  • generate_proposal
  • generate_proposal_pdf
  • get_proposal_results
  • get_proposal_status

Only use plugins from developers you trust. Anthropic does not control which tools developers make available and cannot verify that they will work as intended or that they won’t change.

View all plugins

Notion

Auto-connect

Connect your Notion workspace to search, update, and power workflows across tools

Add Notion in Claude (opens in new tab)

Supabase

Auto-connect

Manage databases, authentication, and storage

Add Supabase in Claude (opens in new tab)

Small Business

Pre-built small business workflows to help you run and grow your business. Supports a majority of the tools you already use. You approve every step that touches money or customers. Install and then ask Claude to help you get onboarded.

Add Small Business in Claude (opens in new tab)

Airtable

Bring your structured data to Claude

Add Airtable in Claude (opens in new tab)

Cloudflare

Build websites and applications, and manage your Cloudflare account

Add Cloudflare in Claude (opens in new tab)

Lovable

Auto-connect

Build, iterate, inspect, and deploy Lovable apps

Add Lovable in Claude (opens in new tab)