Jam

Record screen and collect automatic context for issues

Add to Claude
(opens in new tab)

Jam's MCP is the fast lane between Jam recordings and your dev tools. Drop a Jam link into VS Code, Cursor, Windsurf, or Claude and the whole recording – video, console, network, logs – arrives pre-packaged. No hand-typing repro steps, no copy-paste stack traces, no screen-share drama. Your tools get instant context, you stay in flow.

Tools

  • getDetails
  • getConsoleLogs
  • getNetworkRequests
  • getScreenshot
  • getUserEvents
  • analyzeVideo

Only use plugins from developers you trust. Anthropic does not control which tools developers make available and cannot verify that they will work as intended or that they won’t change.

View all plugins

Supabase

Auto-connect

Manage databases, authentication, and storage

By Supabase

Add Supabase in Claude (opens in new tab)

Vercel

Auto-connect

Analyze, debug, and manage projects and deployments

By Vercel

Add Vercel in Claude (opens in new tab)

Datadog

Auto-connect

Debug and resolve issues using Datadog telemetry

By Datadog

Add Datadog in Claude (opens in new tab)

Sentry

Search, query, and debug errors intelligently

By Sentry.io

Add Sentry in Claude (opens in new tab)

Atlassian

Auto-connect

Search, read and update Jira, Confluence, Bitbucket, Loom and other Atlassian apps with your existing Atlassian permissions.

By Atlassian

Add Atlassian in Claude (opens in new tab)

Linear

Auto-connect

Manage issues, projects & team workflows in Linear

By Linear (Linear Orbit, Inc.)

Add Linear in Claude (opens in new tab)