Jasper

Keep every Claude session on-brand

Add to Claude
(opens in new tab)

Bring the power of Jasper into Claude, including your brand voices, audiences, style guides, knowledge as context, product details, and agents for GEO and multi-language translation. Instead of relying on PDFs or isolated skill.md files, Jasper brings your brand, knowledge, and guardrails into Claude, so every output is on-brand and grounded in your business.

Tools

  • generate-content
  • get-jasper-agents
  • get-jasper-audiences
  • get-jasper-brand-voices
  • get-jasper-style-guides
  • run-jasper-agent
  • search-knowledge-base
  • upload-attachment
  • get-jasper-geo-analyses
  • get-jasper-geo-run
  • get-jasper-geo-recommendations
  • get-jasper-geo-trends

Only use plugins from developers you trust. Anthropic does not control which tools developers make available and cannot verify that they will work as intended or that they won’t change.

View all plugins

Schedule posts, analyze, and manage social media with AI

By Metricool

Add Metricool Social Media Management in Claude (opens in new tab)

Windsor.ai

Instagram, Meta Ads, Google Ads, Google Analytics, Google Search Console, Google Business Profile, YouTube, TikTok, LinkedIn & 350+ sources. Report on them and manage ads and posts.

By Windsor.ai

Add Windsor.ai in Claude (opens in new tab)

Windsor.ai for Social Media

Analyze and post organic social content across Instagram, Facebook, TikTok, YouTube, LinkedIn, Threads and Google Business Profile. Reply to comments and reviews, update videos and listings.

By Windsor.ai

Add Windsor.ai for Social Media in Claude (opens in new tab)

Analyze & manage ad campaigns & social. PPC, SEO, ecommerce & social media analytics. Google Ads, Meta Ads, Facebook Ads, TikTok Ads, LinkedIn Ads, Instagram, Google Analytics, Search Console & more

By Supermetrics

Add Supermetrics Marketing Analytics in Claude (opens in new tab)

Buffer

Plan, schedule and analyze your social media posts

By Buffer

Add Buffer in Claude (opens in new tab)

Klaviyo

Report, strategize & create with real-time Klaviyo data

By Klaviyo

Add Klaviyo in Claude (opens in new tab)