Jaz Accounting

Fastest way to manage money

Add to Claude
(opens in new tab)

Built for accountants, finance teams, and the businesses they serve. IFRS-first, multi-currency, multi-user by default. The 358 operations listed here are all reachable, but this extension does not load them all at once: it lists 3 meta-tools and loads the operations you need on demand, so it costs about 600 tokens of context instead of 78KB. Ask the agent "what can you do?" for the full map.

Tools

  • get_organization
  • get_my_context
  • list_accounts
  • search_accounts
  • create_account
  • update_account
  • bulk_upsert_chart_of_accounts
  • list_contacts
  • search_contacts
  • get_contact
  • get_contact_signals
  • create_contact
  • update_contact
  • list_invoices
  • search_invoices
  • get_invoice
  • create_invoice
  • update_invoice
  • delete_invoice
  • pay_invoice
  • finalize_invoice
  • apply_credits_to_invoice
  • download_invoice_pdf
  • list_bills

Only use plugins from developers you trust. Anthropic does not control which tools developers make available and cannot verify that they will work as intended or that they won’t change.

View all plugins

Google Drive

Search, read, and upload files instantly

By Google

Add Google Drive in Claude (opens in new tab)

Gmail

Draft replies, summarize threads, & search your inbox

By Google

Add Gmail in Claude (opens in new tab)

Google Calendar

Manage your schedule and coordinate meetings effortlessly

By Google

Add Google Calendar in Claude (opens in new tab)

Microsoft 365

Access SharePoint, OneDrive, Outlook, and Teams directly in Claude

By Anthropic

Add Microsoft 365 in Claude (opens in new tab)

Canva

Auto-connect

Search, create, autofill, and export Canva designs

By Canva

Add Canva in Claude (opens in new tab)

Slack

Auto-connect

Send messages, create canvases, and fetch Slack data

By Slack

Add Slack in Claude (opens in new tab)