Java LSP (Eclipse JDT.LS)

Java language server (Eclipse JDT.LS) for code intelligence

  • Install in
  • Plugin source View source
  • Installs 33,734

Integrates Eclipse JDT Language Server with Claude Code to provide comprehensive Java development support. Get real-time code intelligence including syntax error detection, code completion with Javadoc hovers, semantic highlighting, and navigation features like type search, call hierarchy, and code outline.

Features powerful refactoring capabilities including import organization, code actions, quick fixes, and source refactoring. Supports Java versions 1.8 through 24 with Maven, Gradle, and standalone Java project configurations. Includes annotation processing support and automatic source resolution for external libraries.

How to use: Once installed, the Java language server activates automatically when working with .java files. Claude Code will leverage the language server for intelligent code suggestions, error diagnostics, and refactoring operations as you work on Java projects.

Requirements: Java 17+ (JDK) and the jdtls binary installed via Homebrew (brew install jdtls) on macOS or your package manager on Linux.

Other plugins

Frontend Design

Frontend design skill for UI/UX implementation

Superpowers

Core skills library for Claude Code: TDD, debugging, collaboration patterns, and proven techniques

Code Review

Automated code review for pull requests using multiple specialized agents with confidence-based scoring

Context7

Upstash Context7 MCP server for up-to-date documentation lookup. Connects to Context7's hosted remote MCP server (https://mcp.context7.com/mcp) — no local Node.js or npx required — to pull version-specific documentation and code examples directly from source repositories into your LLM context. Authenticate with Context7 when prompted.

Code Simplifier

Agent that simplifies and refines code for clarity, consistency, and maintainability while preserving functionality

Playwright

Browser automation and end-to-end testing MCP server by Microsoft. Enables Claude to interact with web pages, take screenshots, fill forms, click elements, and perform automated browser testing workflows.