Jedox

Adaptable AI-driven FP&A and performance management software

Add to Claude
(opens in new tab)

Connect to Jedox, the most adaptable AI-driven FP&A and performance management software

Tools

  • create_trial
  • gateway_status
  • get_trial

Only use plugins from developers you trust. Anthropic does not control which tools developers make available and cannot verify that they will work as intended or that they won’t change.

View all plugins

Google Cloud BigQuery

BigQuery: Advanced analytical insights for agents

By Google

Add Google Cloud BigQuery in Claude (opens in new tab)

Notion

Auto-connect

Connect your Notion workspace to search, update, and power workflows across tools

By Notion

Add Notion in Claude (opens in new tab)

Supabase

Auto-connect

Manage databases, authentication, and storage

By Supabase

Add Supabase in Claude (opens in new tab)

Airtable

Bring your structured data to Claude

By Airtable

Add Airtable in Claude (opens in new tab)

Cloudflare

Build websites and applications, and manage your Cloudflare account

By Cloudflare

Add Cloudflare in Claude (opens in new tab)

Lovable

Auto-connect

Build, iterate, inspect, and deploy Lovable apps

By Lovable

Add Lovable in Claude (opens in new tab)