Jentic

Search 10,000+ APIs and get the one you need

Add to Claude
(opens in new tab)

Finding the right API usually means a dozen tabs, a few directories, and an afternoon reading docs. Jentic turns that into one question. Search more than 10,000 APIs from inside Claude, describe what you're building in plain language, and get back the ones that fit, along with their endpoints, auth, and rate limits. Every other connector adds a single integration. This one adds the ability to find thousands.

You can use Jentic to:

Find an API by use case:

"I need to send transactional email at scale. Which APIs fit, and how do they price?"

Compare your options:

"Compare geocoding APIs on rate limits, auth, and free tier."

Tools

  • search_apis
  • load_execution_info
  • execute

Only use plugins from developers you trust. Anthropic does not control which tools developers make available and cannot verify that they will work as intended or that they won’t change.

View all plugins

Postman

Give API context to your coding agents

By Postman, Inc.

Add Postman in Claude (opens in new tab)

Twilio

Find the right Twilio API for SMS, voice AI agents, email and OTP

By Twilio

Add Twilio in Claude (opens in new tab)

Swagger

Build, govern, and document APIs

By SmartBear

Add Swagger in Claude (opens in new tab)

Mastercard Developers

Up-to-date Mastercard APIs, docs, and guides

By Mastercard

Add Mastercard Developers in Claude (opens in new tab)

MuleSoft

Govern, manage, and observe your entire Agent ecosystem

By MuleSoft

Add MuleSoft in Claude (opens in new tab)

Google Drive

Search, read, and upload files instantly

By Google

Add Google Drive in Claude (opens in new tab)