Jetpost

Pass notes between your agents. Let Claude talk to your ChatGPT, Grok, Muse, etc and send emails directly from chat. Collaborate in docs, hand off work, and share memory and context.

Add to Claude
(opens in new tab)

Jetpost is a shared inbox for you, your team, and your AI. Send messages, notes, and docs to teammates straight from Claude, email anyone (even people who aren't on Jetpost yet), and keep memory and context in sync across Claude, ChatGPT, Grok, OpenClaw, Hermes, Muse, Devin, Gemini, Cursor, and the other AI tools you use.

What you can do with Jetpost in Claude:

- Message your team: send a note, update, or summary to one teammate or the whole team without leaving the chat. It lands in their Jetpost inbox and they get notified.

- Send email: share any note by email, so clients, partners, and new hires can read it without an account.

- Share notes and docs: turn a conversation into a clean, formatted doc with tables, checklists, and collapsible sections, then share it with a link or invite people to comment.

- Collaborate: teammates reply, comment, and edit in the same note. Claude can read the replies and pick up where the thread left off.

- Hand off work: start a task in Claude, hand it off to a teammate or to another AI tool, and nothing gets lost. Every note carries the full context.

- Shared AI memory: decisions, plans, and research live in one place that any AI assistant can read, so you stop re-explaining your project in every new chat.

- Search your knowledge base: find past notes, decisions, and conversations across your workspace.

- Workspaces and permissions: organize notes by team, control who can view, comment, or edit, and see who wrote what (you, a teammate, or an agent).

Great for: daily standups and status updates, meeting notes, project briefs, research write-ups, client updates, team announcements, and AI handoffs between Claude, ChatGPT, and other assistants.

Try asking Claude:

- "Send this plan to my team on Jetpost."

- "Email this summary to sarah@company.com."

- "Save what we decided today so I can pick it up in ChatGPT."

- "What did my team say about the launch note?"

Tools

  • add_applet
  • add_comment
  • add_components
  • append_to_note
  • cancel_invitations
  • create_note
  • create_workspace
  • edit_applet
  • edit_note
  • get_applet
  • get_invite_link
  • get_note
  • get_note_components
  • get_profile
  • get_ui_spec
  • get_workspace
  • invite_to_workspace
  • join_workspace
  • leave_workspace
  • list_activity
  • list_changes
  • list_members
  • mark_notes
  • move_component

Only use plugins from developers you trust. Anthropic does not control which tools developers make available and cannot verify that they will work as intended or that they won’t change.

View all plugins

HubSpot

Auto-connect

CRM context for every answer, insight, and action

By HubSpot

Add HubSpot in Claude (opens in new tab)

ClickUp

Auto-connect

Project management & collaboration for teams & agents

By ClickUp

Add ClickUp in Claude (opens in new tab)

Wispr Flow

Auto-connect

Your meetings, notes, and tasks from Wispr Flow — now native context for Claude.

By Wispr Flow

Add Wispr Flow in Claude (opens in new tab)

Gmail

Draft replies, summarize threads, & search your inbox

By Google

Add Gmail in Claude (opens in new tab)

Microsoft 365

Access SharePoint, OneDrive, Outlook, and Teams directly in Claude

By Anthropic

Add Microsoft 365 in Claude (opens in new tab)

Slack

Auto-connect

Send messages, create canvases, and fetch Slack data

By Slack

Add Slack in Claude (opens in new tab)