JFrog

Official JFrog plugin. Connect Claude Code to JFrog to manage, secure, and govern your software supply chain. Give agents the context to build secure, compliant software.

  • Install in
  • Plugin source View source
  • Installs 273

Connect Claude Code to your JFrog Platform to simplify platform administration and bring DevSecOps context directly into agents' development process. This plugin makes it easy for agents to consume artifacts through Artifactory, where they are scanned, verified, and governed by your organization's security and compliance policies.

It also ensures that the MCP tools the agent uses are controlled through the JFrog AI Catalog, enforcing centralized allow and block policies across all agent activity. This gives you a single point of control over both the artifacts flowing through your pipelines and the tools your agent is allowed to use.

Key capabilities include vulnerability scanning, provenance verification, and curation checks on artifacts; governance of MCP tools and AI assets; visibility into build and artifact metadata; and project administration tasks such as repository creation and permission management. The plugin integrates JFrog Platform Skills and MCP tools with simple authentication, while providing reliable, native access to the entire JFrog Platform.

How to use: Once installed and authenticated, interact with Claude Code in natural language as usual. Relevant requests are routed through JFrog for action. Try prompts like:

  • "Is it safe to upgrade to package-name version X.Y.Z?"
  • "Show me curation audit events from the last 7 days"
  • "Which build produced artifact-name in repo-name?"
  • "Which MCP am I allowed to install?"
  • "Provision a new project and create a local NPM repository for it."

You can also orchestrate multi-step workflows, such as:

  • "Show me available repositories, download package-name from repo-name, and check it for vulnerabilities."

Install in Claude Code: claude plugin install jfrog@claude-plugins-official
Made by: JFrog

Other plugins

Frontend Design

Frontend design skill for UI/UX implementation

Superpowers

Core skills library for Claude Code: TDD, debugging, collaboration patterns, and proven techniques

Code Review

Automated code review for pull requests using multiple specialized agents with confidence-based scoring

Context7

Upstash Context7 MCP server for up-to-date documentation lookup. Connects to Context7's hosted remote MCP server (https://mcp.context7.com/mcp) — no local Node.js or npx required — to pull version-specific documentation and code examples directly from source repositories into your LLM context. Authenticate with Context7 when prompted.

Code Simplifier

Agent that simplifies and refines code for clarity, consistency, and maintainability while preserving functionality

Playwright

Browser automation and end-to-end testing MCP server by Microsoft. Enables Claude to interact with web pages, take screenshots, fill forms, click elements, and perform automated browser testing workflows.