Jitter

Turn your ideas and context into on-brand motion videos, fully editable in Jitter.

Add to Claude
(opens in new tab)

Jitter is the motion design platform creative, brand, and marketing teams use to make high-quality social content, ads campaigns, product videos, animated graphics, and UI animations at scale.

This connector brings Claude into your Jitter files, so you can go from a prompt to a real, editable animation, then polish it in Jitter’s timeline and export it.

With it, Claude can:

- Create new Jitter files and animations from your ideas and briefs

- Browse, inspect, and edit existing files and animations

- Capture screenshots of artboards or layers to preview the results

Try asking Claude:

- From brief to content: “Using the product launch brief we just worked on, create 3 animated social posts in Jitter.”

- On-brand creation: “Use our brand guidelines to create an animated announcement for our new feature.”

- Content at scale: “Create 5 variations of this campaign with different headlines and calls to action.”

- Repurpose content: “Adapt my product launch animation into square, vertical, and widescreen formats.”

- Iterate on existing work: “Find my Launch Campaign file, make the animations more dynamic”

Everything Claude creates is a fully editable Jitter file. Open it in Jitter to refine, preview, and export your content.

Connecting requires a Jitter account. Sign in with OAuth and approve access to your files, including write access so Claude can create and edit designs. Claude only acts on files in your account.

Tools

  • applyConf
  • complete_media_upload
  • create_file
  • create_folder
  • create_media_upload
  • delete_folder
  • getEditorApiReference
  • get_export_url
  • listTeamLibraryTokens
  • list_files
  • list_folders
  • list_workspaces
  • manageTeamLibrary
  • rename_folder
  • screenshotNode
  • searchConf
  • searchConfBatch

Only use plugins from developers you trust. Anthropic does not control which tools developers make available and cannot verify that they will work as intended or that they won’t change.

View all plugins

Canva

Auto-connect

Search, create, autofill, and export Canva designs

By Canva

Add Canva in Claude (opens in new tab)

Figma

Auto-connect

Generate diagrams and better code from Figma context

By Figma

Add Figma in Claude (opens in new tab)

Adobe

Design, combine, and edit with Adobe pro tools

By Adobe Inc.

Add Adobe in Claude (opens in new tab)

vidIQ

Research and create for YouTube, Instagram & TikTok

By vidIQ

Add vidIQ in Claude (opens in new tab)

Miro

Access and create new content on Miro boards

By Miro

Add Miro in Claude (opens in new tab)

HyperFrames by HeyGen

Edit videos, build motion effects, hooks and captions with Claude.

By HeyGen Technologies

Add HyperFrames by HeyGen in Claude (opens in new tab)