Jobber

Get answers and take action with context from your Jobber account

Add to Claude
(opens in new tab)

Bring your Jobber business context into Claude. Get answers and take action across your clients, quotes, jobs, invoices, payments, and schedule. Use it to see what needs your attention, check who owes you money, plan upcoming work, or turn a customer email into a ready-to-review quote. Review and approve changes before they’re made.

Tools

  • create_client
  • create_property
  • create_request
  • get_client
  • get_invoice
  • get_job
  • get_property
  • get_quote
  • get_request
  • get_visit
  • search_clients
  • search_invoices
  • search_jobs
  • search_properties
  • search_quotes
  • search_requests
  • search_visits
  • update_client
  • update_property
  • update_request

Only use plugins from developers you trust. Anthropic does not control which tools developers make available and cannot verify that they will work as intended or that they won’t change.

View all plugins

HubSpot

Auto-connect

CRM context for every answer, insight, and action

By HubSpot

Add HubSpot in Claude (opens in new tab)

monday.com

Auto-connect

monday.com project management & CRM for projects, tasks, portfolios, boards, workflows, milestones, dependencies, forms, dashboards, cross-project portfolio status, and critical paths.

By monday.com

Add monday.com in Claude (opens in new tab)

Retiring January 2027. Send QuickBooks invoices, estimates, payment links; get reports, bills, customers, leads, payroll, benchmarks and loans. Move to Intuit QuickBooks to keep working in Claude.

By Intuit QuickBooks

Add [Retiring] Intuit QuickBooks in Claude (opens in new tab)

Apollo.io

Auto-connect

Find leads by hiring and funding signals, enrich contacts, and manage outreach sequences

By Apollo.io

Add Apollo.io in Claude (opens in new tab)

Atlassian

Auto-connect

Search, read and update Jira, Confluence, Bitbucket, Loom and other Atlassian apps with your existing Atlassian permissions.

By Atlassian

Add Atlassian in Claude (opens in new tab)

Shopify

Build, manage, and analyze your Shopify store

By Shopify

Add Shopify in Claude (opens in new tab)