Jotform

Create forms, surveys, quizzes & analyze submissions

Add to Claude
(opens in new tab)

Create, edit, and analyze forms directly inside Claude. Simply describe what you want to collect, and Jotform generates complete forms you can refine through conversation. Whether you're creating surveys, research questionnaires, client intake forms, or internal request workflows, you can update forms, review submissions, and analyze responses using natural language - all without leaving Claude.

Build surveys, research questionnaires, application and intake forms, request forms, lead generation forms, assessments, evaluation forms, feedback forms, quizzes, registration forms, RSVP forms, appointment booking forms, order forms, and more. Add, remove, and reorder fields, customize layouts and themes, and update your forms at any time through conversation.

View submissions in real time, filter responses using natural language, summarize feedback, compare results, identify trends, uncover recurring themes, and generate actionable insights from your form data.

You can use the Jotform connector to:

Create forms with natural language:

"Create an employee satisfaction survey with a 1–5 rating scale, department field, and optional comments."

"Create a language proficiency quiz with 20 multiple-choice questions and automatic scoring."

Edit existing forms:

"Open my 'Job Application' form and add a required LinkedIn profile field and an optional portfolio URL."

"Update my IT Support Request form by adding a priority dropdown and department selector."

Review and analyze submissions:

"Summarize the latest customer feedback responses and identify the most common feature requests."

"Analyze submissions from my employee evaluation form and highlight recurring strengths and improvement areas."

Tools

  • create_form
  • edit_form
  • send_feedback
  • search
  • fetch
  • upload_file
  • create_quiz
  • clone_form
  • create_smart_pdf_form
  • open_form_builder
  • generate_qr_code
  • create_submission
  • list_submissions
  • export_submissions
  • analyze_submissions
  • display_form
  • get_teams
  • api_request
  • assign_form
  • get_embed_code
  • create_app
  • edit_app
  • download_app_mobile_export
  • create_sign_document

Only use plugins from developers you trust. Anthropic does not control which tools developers make available and cannot verify that they will work as intended or that they won’t change.

View all plugins

Notion

Auto-connect

Connect your Notion workspace to search, update, and power workflows across tools

By Notion

Add Notion in Claude (opens in new tab)

HubSpot

Auto-connect

CRM context for every answer, insight, and action

By HubSpot

Add HubSpot in Claude (opens in new tab)

Wispr Flow

Auto-connect

Your meetings, notes, and tasks from Wispr Flow — now native context for Claude.

By Wispr Flow

Add Wispr Flow in Claude (opens in new tab)

Google Cloud BigQuery

BigQuery: Advanced analytical insights for agents

By Google

Add Google Cloud BigQuery in Claude (opens in new tab)

Atlassian

Auto-connect

Search, read and update Jira, Confluence, Bitbucket, Loom and other Atlassian apps with your existing Atlassian permissions.

By Atlassian

Add Atlassian in Claude (opens in new tab)

Supabase

Auto-connect

Manage databases, authentication, and storage

By Supabase

Add Supabase in Claude (opens in new tab)