Jotform App Builder

Build and manage no-code apps with AI. Create CRM apps, event apps, school apps, and internal tools. Customize layouts, automate workflows, and publish and share apps.

Add to Claude
(opens in new tab)

Create and customize fully functional apps directly in Claude. Simply describe what you want to build, and Jotform App Builder generates a ready-to-use app that you can refine through conversation. Create apps for a wide range of use cases, including internal tools, team workspaces, CRM apps, customer portals, employee onboarding, event registration, booking systems, product catalogs, service directories, membership communities, and business dashboards. Customize layouts, add forms and widgets, manage users and permissions, configure payments and workflows, and publish your app—all without coding or leaving the chat.

You can use the Jotform App Builder connector to:

Create apps with natural language:

"Create a menu app for my restaurant with food categories, prices, and online ordering"

Customize existing apps:

"Open my 'Employee Onboarding' app and add a welcome page, onboarding form, and resource section for new hires"

Manage users, data, and workflows:

"Update my 'Customer Portal' app to manage customer information, set user permissions, and automate service request workflows"

Configure and publish apps:

"Update my 'Event App' with attendee registration, payment collection, and event resources, then get it ready to share"

Tools

  • send_feedback
  • create_app
  • edit_app
  • search
  • list_submissions
  • fetch
  • download_app_mobile_export
  • get_teams
  • mcp_app_request

Only use plugins from developers you trust. Anthropic does not control which tools developers make available and cannot verify that they will work as intended or that they won’t change.

View all plugins

Atlassian

Auto-connect

Search, read and update Jira, Confluence, Bitbucket, Loom and other Atlassian apps with your existing Atlassian permissions.

By Atlassian

Add Atlassian in Claude (opens in new tab)

Linear

Auto-connect

Manage issues, projects & team workflows in Linear

By Linear (Linear Orbit, Inc.)

Add Linear in Claude (opens in new tab)

Wispr Flow

Auto-connect

Your meetings, notes, and tasks from Wispr Flow — now native context for Claude.

By Wispr Flow

Add Wispr Flow in Claude (opens in new tab)

Notion

Auto-connect

Connect your Notion workspace to search, update, and power workflows across tools

By Notion

Add Notion in Claude (opens in new tab)

Supabase

Auto-connect

Manage databases, authentication, and storage

By Supabase

Add Supabase in Claude (opens in new tab)

Vercel

Auto-connect

Analyze, debug, and manage projects and deployments

By Vercel

Add Vercel in Claude (opens in new tab)