Jotform Sign

Create, share, and edit e-signature documents right inside Claude

Add to Claude
(opens in new tab)

Create, share, and edit e-sign documents right inside Claude with Jotform Sign.

Generate agreements, forms, and other signable documents from simple prompts, then customize fields, recipients, signing order, and workflows through conversation. Send documents for signature and streamline approvals with legally binding e-signatures that work on any device.

Perfect for creating contracts, onboarding paperwork, consent forms, and other documents that require signatures — without starting from scratch.

Key Features

Generate signable documents from natural language prompts

Create contracts, agreements, forms, and approval documents in minutes

Add signature fields, dates, initials, and other fillable fields

Configure recipients, signing order, and approval workflows

Send documents for secure, legally binding e-signatures

Track document status and manage signed documents in one place

Sign and complete documents from any device

Create e-sign documents for all use cases, including:

Employment contracts and onboarding documents

Client agreements and service contracts

NDAs and confidentiality agreements

Consent and waiver forms

Sales proposals and approval workflows

Vendor and partnership agreements

Rental and lease agreements

Internal approvals, policies, and acknowledgments

Tools

  • create_sign_document
  • display_sign_document
  • edit_sign_document
  • update_sign_document_content
  • get_signers
  • update_signer
  • get_signing_status
  • send_for_signature
  • list_submissions
  • mcp_app_request
  • search

Only use plugins from developers you trust. Anthropic does not control which tools developers make available and cannot verify that they will work as intended or that they won’t change.