Juicebox

Launch sourcing agents and get candidate and usage insights from Juicebox in Claude.

Add to Claude
(opens in new tab)

Connect Juicebox to Claude to explore your sourcing insights and put Agents to work finding candidates. Ask about usage, projects, and outreach, or launch a Juicebox agent straight from a job description.

Tools

  • create_agent
  • get_agent_schema
  • get_candidate_details
  • get_data
  • get_project
  • get_schema
  • manage_agent
  • ping
  • resolve
  • search_shortlist
  • start_sourcing
  • whoami

Only use plugins from developers you trust. Anthropic does not control which tools developers make available and cannot verify that they will work as intended or that they won’t change.

View all plugins

monday.com

Auto-connect

monday.com project management & CRM for projects, tasks, portfolios, boards, workflows, milestones, dependencies, forms, dashboards, cross-project portfolio status, and critical paths.

By monday.com

Add monday.com in Claude (opens in new tab)

Shopify

Build, manage, and analyze your Shopify store

By Shopify

Add Shopify in Claude (opens in new tab)

ElevenLabs

Manage your ElevenAgents voice agents in your chat

By ElevenLabs

Add ElevenLabs in Claude (opens in new tab)

HubSpot

Auto-connect

CRM context for every answer, insight, and action

By HubSpot

Add HubSpot in Claude (opens in new tab)

Retiring January 2027. Send QuickBooks invoices, estimates, payment links; get reports, bills, customers, leads, payroll, benchmarks and loans. Move to Intuit QuickBooks to keep working in Claude.

By Intuit QuickBooks

Add [Retiring] Intuit QuickBooks in Claude (opens in new tab)

Apollo.io

Auto-connect

Find leads by hiring and funding signals, enrich contacts, and manage outreach sequences

By Apollo.io

Add Apollo.io in Claude (opens in new tab)