Jump

Trusted AI for advisors & financial professionals

Add to Claude
(opens in new tab)

Jump is the #1 AI platform for advisors and financial professionals. The Jump connector gives Claude read-only access to your meeting data, contacts, and documents — the same data you already see in Jump. List and search meetings by date or keyword, retrieve transcript snippets and AI-generated summaries, run semantic search across meeting and document content, and look up contacts and meeting participants. All access is scoped to your authenticated Jump account; nothing is created, changed, or deleted.

Tools

  • jump_get_document_content
  • jump_get_meeting_content
  • jump_list_documents
  • jump_list_meetings_beta
  • jump_search_jump_contact
  • jump_search_meeting_participants
  • jump_search_meetings
  • jump_semantic_document_search
  • jump_semantic_meeting_search

Only use plugins from developers you trust. Anthropic does not control which tools developers make available and cannot verify that they will work as intended or that they won’t change.

View all plugins

Notion

Auto-connect

Connect your Notion workspace to search, update, and power workflows across tools

By Notion

Add Notion in Claude (opens in new tab)

Zoom for Claude

Auto-connect

Search, recap, and act on your Zoom meetings

By Zoom

Add Zoom for Claude in Claude (opens in new tab)

monday.com

Auto-connect

monday.com project management & CRM for projects, tasks, portfolios, boards, workflows, milestones, dependencies, forms, dashboards, cross-project portfolio status, and critical paths.

By monday.com

Add monday.com in Claude (opens in new tab)

Google Drive

Search, read, and upload files instantly

By Google

Add Google Drive in Claude (opens in new tab)

Microsoft 365

Access SharePoint, OneDrive, Outlook, and Teams directly in Claude

By Anthropic

Add Microsoft 365 in Claude (opens in new tab)

Slack

Auto-connect

Send messages, create canvases, and fetch Slack data

By Slack

Add Slack in Claude (opens in new tab)