Juniper Square

Juniper Square is the operating system for the private markets. Query and act on your data across investor contacts, fund offerings, positions, subscriptions, documents, and more.

Add to Claude
(opens in new tab)

What’s included

  • JunipersquareConnects to mcp.junipersquare.com

  • capital-call-follow-upFollow up on a Juniper Square capital call. Finds every investor who still owes money on the call (including partial payers), checks that the notice was published to them and whether they opened it, s…
  • contact-importImport a list of people into the Juniper Square CRM without creating duplicates. Reads a conference list, CSV, spreadsheet, Preqin export or pasted table, matches every row against existing contacts b…
  • data-room-builderBuild or add to a Juniper Square offering data room from the GP's own files. Reads the PPM or teaser for the deal terms, lays out the folders, uploads each file with NDA, watermark and download settin…
  • document-coverage-auditCheck, investor by investor, whether everyone in a Juniper Square fund received their K-1, 1042-S, NAV statement or account statement for a tax year or quarter, and flag what a quick search misses - f…
  • entity-org-chartBuild an investment-entity org chart for a Juniper Square workspace (boxes and lines, with ownership on every link), published as a Claude artifact, or a roll-up table of every position a fund owns. U…
  • investor-tearsheetPrep a GP for an LP or prospect meeting with a one-page, source-attributed tearsheet built from Juniper Square data plus the organization's public footprint, published as a Claude artifact. Use when t…
View all plugins

HubSpot

Auto-connect

CRM context for every answer, insight, and action

Add HubSpot in Claude (opens in new tab)

monday.com

Auto-connect

monday.com project management & CRM for projects, tasks, portfolios, boards, workflows, milestones, dependencies, forms, dashboards, cross-project portfolio status, and critical paths.

Add monday.com in Claude (opens in new tab)

Small Business

Pre-built small business workflows to help you run and grow your business. Supports a majority of the tools you already use. You approve every step that touches money or customers. Install and then ask Claude to help you get onboarded.

Add Small Business in Claude (opens in new tab)

Atlassian

Auto-connect

Search, read and update Jira, Confluence, Bitbucket, Loom and other Atlassian apps with your existing Atlassian permissions.

Add Atlassian in Claude (opens in new tab)

Linear

Auto-connect

Manage issues, projects & team workflows in Linear

Add Linear in Claude (opens in new tab)

ClickUp

Auto-connect

Project management & collaboration for teams & agents

Add ClickUp in Claude (opens in new tab)