JupiterOne

Ask questions about your JupiterOne agentic security and it asset graph and manage alerts, rules, and dashboards — in natural language.

Add to Claude
(opens in new tab)

JupiterOne is a agentic risk management platform that maps your cloud resources, identities, devices, vulnerabilities, and the relationships between them into a queryable graph. This connector lets you work with that graph in natural language: run J1QL queries against your asset inventory, explore entity types, triage active alerts, create and evaluate detection rules, review integration ingestion status, and build dashboards. Every action runs with your existing JupiterOne user permissions.

Tools

  • create-dashboard
  • create-dashboard-widget
  • create-inline-question-rule
  • evaluate-rule
  • execute-j1ql-query
  • get-active-alerts
  • get-dashboard-details
  • get-dashboards
  • get-integration-definitions
  • get-integration-events
  • get-integration-instances
  • get-integration-job
  • get-integration-jobs
  • get-raw-data-download-url
  • get-rule-details
  • get-rule-evaluation-details
  • get-rule-evaluation-query-results
  • list-accounts
  • list-entity-types
  • list-rule-evaluations
  • list-rules
  • test-connection
  • update-dashboard
  • update-inline-question-rule

Only use plugins from developers you trust. Anthropic does not control which tools developers make available and cannot verify that they will work as intended or that they won’t change.

View all plugins

Supabase

Auto-connect

Manage databases, authentication, and storage

By Supabase

Add Supabase in Claude (opens in new tab)

Vercel

Auto-connect

Analyze, debug, and manage projects and deployments

By Vercel

Add Vercel in Claude (opens in new tab)

Cloudflare

Build websites and applications, and manage your Cloudflare account

By Cloudflare

Add Cloudflare in Claude (opens in new tab)

Datadog

Auto-connect

Debug and resolve issues using Datadog telemetry

By Datadog

Add Datadog in Claude (opens in new tab)

Netlify

Create, deploy, manage, and secure websites on Netlify.

By Netlify

Add Netlify in Claude (opens in new tab)

MuleSoft

Govern, manage, and observe your entire Agent ecosystem

By MuleSoft

Add MuleSoft in Claude (opens in new tab)