Juro contracts

Query & work with contracts effortlessly throughout the lifecycle to agree contracts faster.

Add to Claude
(opens in new tab)

For any business user who needs to work with contracts or their data, Juro's MCP server enables you to access contract intelligence directly from Claude.

Search and analyse contracts, build reports, create contracts from approved templates, edit and download documents - all without leaving Claude.

Bring the power of the world's leading frontier AI lab into your contract repository - and let your business colleagues work in their AI platform of choice. Connect Juro's MCP server with Claude to agree contracts faster today.

Tools

  • create-contract
  • download-document
  • fetch
  • graphql-search
  • request-upload-url
  • update-smartfields
  • upload-document-version

Only use plugins from developers you trust. Anthropic does not control which tools developers make available and cannot verify that they will work as intended or that they won’t change.

View all plugins

Google Drive

Search, read, and upload files instantly

By Google

Add Google Drive in Claude (opens in new tab)

Microsoft 365

Access SharePoint, OneDrive, Outlook, and Teams directly in Claude

By Anthropic

Add Microsoft 365 in Claude (opens in new tab)

Slack

Auto-connect

Send messages, create canvases, and fetch Slack data

By Slack

Add Slack in Claude (opens in new tab)

Notion

Auto-connect

Connect your Notion workspace to search, update, and power workflows across tools

By Notion

Add Notion in Claude (opens in new tab)

Atlassian

Auto-connect

Search, read and update Jira, Confluence, Bitbucket, Loom and other Atlassian apps with your existing Atlassian permissions.

By Atlassian

Add Atlassian in Claude (opens in new tab)

Linear

Auto-connect

Manage issues, projects & team workflows in Linear

By Linear (Linear Orbit, Inc.)

Add Linear in Claude (opens in new tab)