Jus AI by Jus Mundi (Light Mode)

AI-powered global arbitration intelligence

Add to Claude
(opens in new tab)

Use Jus Mundi's Light AI mode, built for speed. Find the right precedents faster, and build stronger legal strategies with the only platform purpose-built for international arbitration. Jus Mundi combines the world's largest curated arbitration database with Jus AI's agentic intelligence to help you analyze cases, identify winning arguments, and deliver verified citations across multiple jurisdictions and languages. Transform research from hours to minutes without sacrificing the accuracy your practice demands.

Tools

  • legal_research

Only use plugins from developers you trust. Anthropic does not control which tools developers make available and cannot verify that they will work as intended or that they won’t change.

View all plugins

Vercel

Auto-connect

Analyze, debug, and manage projects and deployments

By Vercel

Add Vercel in Claude (opens in new tab)

Context7

Up-to-date docs for LLMs and AI code editors

By Context7

Add Context7 in Claude (opens in new tab)

Stripe

Payment processing and financial infrastructure tools

By Stripe

Add Stripe in Claude (opens in new tab)

Microsoft Learn

Search trusted Microsoft docs to power your development

By Microsoft

Add Microsoft Learn in Claude (opens in new tab)

CoCounsel Legal

Thomson Reuters CoCounsel Legal, in Claude

By Thomson Reuters

Add CoCounsel Legal in Claude (opens in new tab)

Midpage Legal Research

Research US case law, statutes, and regulations, plus live dockets from federal and state courts.

By Midpage

Add Midpage Legal Research in Claude (opens in new tab)