Just Listed

Make a real estate listing video from your photos and clips, right in Claude: smooth camera moves, a voiceover from your own recording or script, music, a title and your agent card. Also writes the listing description and social posts. Every video carries a small "Made with Just Listed" tag.

Add to Claude
(opens in new tab)

What’s included

listing-videoMake a real estate listing video (MP4) from photos and video clips, with smooth Ken Burns camera moves, transitions, a voiceover from their own recording or pasted script, music, a title and an agent…Skill
View all plugins

Adobe

Design, combine, and edit with Adobe pro tools

Add Adobe in Claude (opens in new tab)

Small Business

Pre-built small business workflows to help you run and grow your business. Supports a majority of the tools you already use. You approve every step that touches money or customers. Install and then ask Claude to help you get onboarded.

Add Small Business in Claude (opens in new tab)

Miro

Access and create new content on Miro boards

Add Miro in Claude (opens in new tab)

Google Drive

Search, read, and upload files instantly

Add Google Drive in Claude (opens in new tab)

Microsoft 365

Access SharePoint, OneDrive, Outlook, and Teams directly in Claude

Add Microsoft 365 in Claude (opens in new tab)

Canva

Auto-connect

Search, create, autofill, and export Canva designs

Add Canva in Claude (opens in new tab)