Justworks Official MCP Server

Access your company, employee, payroll, and time data

Add to Claude
(opens in new tab)

Connect your Justworks account and access your company's HR data within Claude. Ask questions in plain language, run reports, and pull team data instantly. Justworks MCP gives HR admins access to member rosters, payroll history, paystubs, time-off balances and requests, and deduction information. Built for HR professionals who need their tools to work where they already are.

Tools

  • cancel_deductions
  • create_deductions
  • create_time_off_balances_report
  • get_company
  • get_company_business_info
  • get_member_by_id
  • get_paystub_by_id
  • get_session
  • get_time_off_balances_report_by_id
  • invite_member
  • list_company_custom_fields
  • list_custom_field_values_by_member_id
  • list_deduction_types
  • list_deductions
  • list_fees_by_payroll_id
  • list_health_enrollments
  • list_members
  • list_payrolls
  • list_paystubs_by_payroll_id
  • list_subscriptions
  • list_time_off_policies
  • list_time_off_requests
  • review_time_off_request_by_id
  • update_deductions

Only use plugins from developers you trust. Anthropic does not control which tools developers make available and cannot verify that they will work as intended or that they won’t change.

View all plugins

Intuit QuickBooks

Categorize bank transactions, reconcile accounts, send invoices, and run reports with QuickBooks in Claude.

Add Intuit QuickBooks in Claude (opens in new tab)

Intuit Accountant Suite

Beta

Categorize, reconcile, close and report on QuickBooks client books, built for accounting and bookkeeping firms.

Add Intuit Accountant Suite in Claude (opens in new tab)

Pennylane

Ask Claude about your Pennylane data: invoices, bank transactions, ledger, financial statements and VAT, read-only.

Add Pennylane in Claude (opens in new tab)

AnythingMCP

Connect Claude to SAP, weclapp, DATEV, Odoo, Etsy, Shopware, Billbee, Sendcloud, Deutsche Bahn, Telegram, Bundesbank & 180+ business APIs — or turn any REST, SOAP, GraphQL or SQL API into MCP tools.

Add AnythingMCP in Claude (opens in new tab)

Gemini

Connect AI assistants to live crypto markets, prediction markets, your trading accounts, all through our secure read-only plugin

Add Gemini in Claude (opens in new tab)

etoro

etoro. Where Our Collective Intelligence Meets Your Claude

Add etoro in Claude (opens in new tab)