JuzPost - Social Media Scheduler

Free social media scheduler with low-cost paid plans. Schedule and publish posts to YouTube, Instagram, Facebook, TikTok, X, LinkedIn, Pinterest, Bluesky, Threads, Tumblr and WordPress from Claude.

Add to Claude
(opens in new tab)

What’s included

  • JuzpostConnects to www.juzpost.com

  • setupConnect or reconnect JuzPost, answer "what can JuzPost do", pick the workspace, and handle sign-in, disconnected-connector, workspace or access problems with the JuzPost tools. Use whenever the user m…
  • social-media-schedulerDraft, schedule and publish social media posts to YouTube, Instagram, Facebook, TikTok, X, LinkedIn, Pinterest, Bluesky, Threads, Tumblr and WordPress with JuzPost, confirming with the user before any…

  • /postDraft and schedule one social media post with JuzPost from a short brief, with confirmation before it is scheduled.
  • /queueShow the JuzPost queue: scheduled, failed and draft posts, with the reason for any failure.
View all plugins

Gmail

Draft replies, summarize threads, & search your inbox

Add Gmail in Claude (opens in new tab)

Microsoft 365

Access SharePoint, OneDrive, Outlook, and Teams directly in Claude

Add Microsoft 365 in Claude (opens in new tab)

Slack

Auto-connect

Send messages, create canvases, and fetch Slack data

Add Slack in Claude (opens in new tab)

Shopify

Build, manage, and analyze your Shopify store

Add Shopify in Claude (opens in new tab)

HubSpot

Auto-connect

CRM context for every answer, insight, and action

Add HubSpot in Claude (opens in new tab)

Firecrawl

Search and extract web data

Add Firecrawl in Claude (opens in new tab)