Kahoot!

Create kahoots instantly

Add to Claude
(opens in new tab)

Transform any topic, document, or link into a live, interactive learning session in seconds. Upload a PDF, paste meeting notes, or describe your idea, and AI will automatically generate a ready-to-play multiple-choice activity tailored to your needs—whether you're a teacher designing formative assessments, a manager running zero-prep icebreakers, or a student creating personalized flashcards.

Onboarding prompts:

“Turn my study notes into a kahoot I can practice with”

“Make a 10-question game from this article”

“Create a quick knowledge check for my team”

“Build an onboarding kahoot for new employees”

“Create an icebreaker game for a team meeting”

Category tags:

Quiz Maker, Interactive Quiz, Formative Assessment, Employee Training, Engagement, Education, Study Tools, Trivia, Team Meeting, Test Prep

Tools

  • create_or_update_kahoot
  • get_kahoot
  • get_kahoot_editor_url
  • get_workspaces
  • preview_kahoot

Only use plugins from developers you trust. Anthropic does not control which tools developers make available and cannot verify that they will work as intended or that they won’t change.

View all plugins

Jotform

Create forms, surveys, quizzes & analyze submissions

By Jotform

Add Jotform in Claude (opens in new tab)

OpenAlex

Search 250M+ research papers, citations and authors

By OurResearch

Add OpenAlex in Claude (opens in new tab)

Claude Academy

Search, read, and work through Claude Academy courses and tutorials

By Anthropic

Add Claude Academy in Claude (opens in new tab)

Quizlet

Flashcards, instantly

By Quizlet

Add Quizlet in Claude (opens in new tab)

Menti

Make Mentimeter presentations

By Mentimeter

Add Menti in Claude (opens in new tab)

Lacuna Research

Literature search over 2.3M ML and AI papers with full text, author profiles and research directions.

By Tiptree Systems

Add Lacuna Research in Claude (opens in new tab)