Kajabi

Build and grow your Kajabi business with Claude

Add to Claude
(opens in new tab)

The Kajabi connector lets Claude manage your creator business directly inside Kajabi: build courses and coaching products, draft email broadcasts and sequences, publish blog posts and landing pages, manage offers, search contacts and products, and update your site's theme content. Read tools (search_contacts, list_orders, get_site_summary) help you analyze your audience and revenue without leaving Claude.

Tools

  • add_account_user
  • add_media
  • add_sequence_email
  • create_announcement
  • create_automation
  • create_blog
  • create_blog_post
  • create_broadcast
  • create_coaching
  • create_coaching_session
  • create_course
  • create_download
  • create_event
  • create_form
  • create_landing_page
  • create_navbar
  • create_navbar_link
  • create_newsletter
  • create_newsletter_post
  • create_offer
  • create_post
  • create_segment
  • create_sequence
  • create_tag

Only use plugins from developers you trust. Anthropic does not control which tools developers make available and cannot verify that they will work as intended or that they won’t change.

View all plugins

Canva

Auto-connect

Search, create, autofill, and export Canva designs

By Canva

Add Canva in Claude (opens in new tab)

Notion

Auto-connect

Connect your Notion workspace to search, update, and power workflows across tools

By Notion

Add Notion in Claude (opens in new tab)

Figma

Auto-connect

Generate diagrams and better code from Figma context

By Figma

Add Figma in Claude (opens in new tab)

HubSpot

Auto-connect

CRM context for every answer, insight, and action

By HubSpot

Add HubSpot in Claude (opens in new tab)

Adobe

Design, combine, and edit with Adobe pro tools

By Adobe Inc.

Add Adobe in Claude (opens in new tab)

Wispr Flow

Auto-connect

Your meetings, notes, and tasks from Wispr Flow — now native context for Claude.

By Wispr Flow

Add Wispr Flow in Claude (opens in new tab)