Kane CLI Agent Tests

Testing skills for your coding agent. Claude reads your repo, proposes what to test, writes the tests you approve, and triages failures without weakening the checks. Local by default, no account needed. Real-browser runs with Kane CLI are optional and stay off until you allow them.

Add to Claude
(opens in new tab)

What’s included

  • kane-failure-triageUse only when the user asks to fix, debug or triage a failing or flaky end-to-end, UI, browser, Playwright, Cypress or Kane CLI test, or a red build caused by one. Classifies the failure first, as a r…
  • kane-pr-evidenceUse only when the user asks what was tested, or asks for the testing section of a pull request description, and tests were run in this session. Writes a short Tested section: the acceptance criteria,…
  • kane-write-e2eUse only when the user asks to add, write or generate end-to-end, UI or browser tests for approved acceptance criteria. Writes the tests in whatever the repo already uses: idiomatic Playwright, Cypres…
  • run-kane-testsUse only when the user asks to run, execute, verify or check end-to-end tests, agent tests or the criteria in tests/kane/. Runs tests written in the repo's own framework with the repo's own runner, lo…
  • scaffold-agent-testsUse only when the user asks to set up, scaffold, plan or write agent tests, end-to-end tests or Kane tests for the app in this repository, for example "set up agent tests for this app". Reads the repo…
View all plugins

Supabase

Auto-connect

Manage databases, authentication, and storage

Add Supabase in Claude (opens in new tab)

Superpowers

Core skills library for Claude Code: TDD, debugging, collaboration patterns, and proven techniques

Add Superpowers in Claude (opens in new tab)

Vercel

Auto-connect

Analyze, debug, and manage projects and deployments

Add Vercel in Claude (opens in new tab)

Cloudflare

Build websites and applications, and manage your Cloudflare account

Add Cloudflare in Claude (opens in new tab)

Playwright

Browser automation and end-to-end testing MCP server by Microsoft. Enables Claude to interact with web pages, take screenshots, fill forms, click elements, and perform automated browser testing workflows.

Add Playwright in Claude (opens in new tab)

Netlify

Create, deploy, manage, and secure websites on Netlify.

Add Netlify in Claude (opens in new tab)