Kapture Browser Automation

Control web browsers through the Model Context Protocol using Chrome DevTools

Add to Claude
(opens in new tab)

Kapture is a powerful browser automation tool that enables AI assistants like Claude to control web browsers through a Chrome DevTools extension. It provides a seamless bridge between MCP clients and browser automation, allowing you to navigate pages, interact with elements, capture screenshots, and extract information from websites.

Key features:

- Navigate and control browser tabs

- Click, hover, and interact with page elements

- Fill forms and input fields

- Capture screenshots of pages or specific elements

- Extract DOM content and query elements

- Monitor console logs in real-time

- Support for multiple simultaneous browser connections

Tools

  • list_tabs
  • tab_detail
  • navigate
  • back
  • forward
  • reload
  • show
  • click
  • hover
  • focus
  • blur
  • fill
  • select
  • keypress
  • screenshot
  • dom
  • elements
  • elementsFromPoint
  • console_logs
  • new_tab
  • close

Only use plugins from developers you trust. Anthropic does not control which tools developers make available and cannot verify that they will work as intended or that they won’t change.

View all plugins

Google Drive

Search, read, and upload files instantly

By Google

Add Google Drive in Claude (opens in new tab)

Gmail

Draft replies, summarize threads, & search your inbox

By Google

Add Gmail in Claude (opens in new tab)

Google Calendar

Manage your schedule and coordinate meetings effortlessly

By Google

Add Google Calendar in Claude (opens in new tab)

Microsoft 365

Access SharePoint, OneDrive, Outlook, and Teams directly in Claude

By Anthropic

Add Microsoft 365 in Claude (opens in new tab)

Canva

Auto-connect

Search, create, autofill, and export Canva designs

By Canva

Add Canva in Claude (opens in new tab)

Slack

Auto-connect

Send messages, create canvases, and fetch Slack data

By Slack

Add Slack in Claude (opens in new tab)