KARP Inspector Lite

Semantic codebase search for Claude Desktop. Find code by meaning, not just keywords. Zero API keys, zero setup.

Add to Claude
(opens in new tab)

Semantic codebase search for Claude Desktop. Find code by meaning, not just keywords. Zero API keys, zero setup.

Tools

  • search_code
  • grep_code
  • file_outline
  • index_project
  • reindex_file
  • file_history
  • file_diff
  • project_stats
  • set_project

Only use plugins from developers you trust. Anthropic does not control which tools developers make available and cannot verify that they will work as intended or that they won’t change.

View all plugins

Google Drive

Search, read, and upload files instantly

By Google

Add Google Drive in Claude (opens in new tab)

Gmail

Draft replies, summarize threads, & search your inbox

By Google

Add Gmail in Claude (opens in new tab)

Google Calendar

Manage your schedule and coordinate meetings effortlessly

By Google

Add Google Calendar in Claude (opens in new tab)

Microsoft 365

Access SharePoint, OneDrive, Outlook, and Teams directly in Claude

By Anthropic

Add Microsoft 365 in Claude (opens in new tab)

Canva

Auto-connect

Search, create, autofill, and export Canva designs

By Canva

Add Canva in Claude (opens in new tab)

Slack

Auto-connect

Send messages, create canvases, and fetch Slack data

By Slack

Add Slack in Claude (opens in new tab)