Katana Cloud Inventory

Run inventory, orders and production in Katana from Claude

Add to Claude
(opens in new tab)

Katana Cloud Inventory is inventory management software for product businesses. Bring Katana into Claude to run stock, orders and production on live data, without switching apps.

Key features:

* Set up fast: build products, variants and BOMs from your website, a supplier price list or engineering drawings.

* Turn paperwork into orders: photos of production sheets, order emails and supplier quotes become manufacturing, sales and purchase orders.

* Change things in bulk: restructure a catalog, swap a component in every BOM, or post a stocktake’s adjustments in one go.

* Plan purchasing: get sales speed and days of cover for a brand or supplier, then the purchase order ready to create.

* Work across your tools: combine Katana with your store, accounting and team chat connectors, and run checks and updates on a schedule.

Permission-aware: each user only sees and changes what their Katana permissions allow. Records can’t be deleted.

Tools

  • analytics-query
  • analytics-tables
  • api-read
  • api-write
  • get-endpoint
  • get-guide
  • list-endpoints
  • report-feedback
  • search-endpoints
  • search-help-center

Only use plugins from developers you trust. Anthropic does not control which tools developers make available and cannot verify that they will work as intended or that they won’t change.

View all plugins

Notion

Auto-connect

Connect your Notion workspace to search, update, and power workflows across tools

By Notion

Add Notion in Claude (opens in new tab)

Wispr Flow

Auto-connect

Your meetings, notes, and tasks from Wispr Flow — now native context for Claude.

By Wispr Flow

Add Wispr Flow in Claude (opens in new tab)

Google Cloud BigQuery

BigQuery: Advanced analytical insights for agents

By Google

Add Google Cloud BigQuery in Claude (opens in new tab)

Atlassian

Auto-connect

Search, read and update Jira, Confluence, Bitbucket, Loom and other Atlassian apps with your existing Atlassian permissions.

By Atlassian

Add Atlassian in Claude (opens in new tab)

Supabase

Auto-connect

Manage databases, authentication, and storage

By Supabase

Add Supabase in Claude (opens in new tab)

Shopify

Build, manage, and analyze your Shopify store

By Shopify

Add Shopify in Claude (opens in new tab)