Kauneonga
Anthropic verifiedWork with your answering service from Claude: check your messages, set up follow-up To Dos, and update who's on call and how they're reached, with your own client portal login.
- Made by Kauneonga LLC
Other plugins
Frontend Design
Anthropic verifiedFrontend design skill for UI/UX implementation
Superpowers
Anthropic verifiedCore skills library for Claude Code: TDD, debugging, collaboration patterns, and proven techniques
Code Review
Anthropic verifiedAutomated code review for pull requests using multiple specialized agents with confidence-based scoring
Context7
Anthropic verifiedUpstash Context7 MCP server for up-to-date documentation lookup. Connects to Context7's hosted remote MCP server (https://mcp.context7.com/mcp) — no local Node.js or npx required — to pull version-specific documentation and code examples directly from source repositories into your LLM context. Authenticate with Context7 when prompted.
Code Simplifier
Anthropic verifiedAgent that simplifies and refines code for clarity, consistency, and maintainability while preserving functionality
Playwright
Anthropic verifiedBrowser automation and end-to-end testing MCP server by Microsoft. Enables Claude to interact with web pages, take screenshots, fill forms, click elements, and perform automated browser testing workflows.