Keel

Build & backtest Hyperliquid strategies

Add to Claude
(opens in new tab)

Keel turns your ideas into systematic strategies for Hyperliquid crypto perpetual futures (perps). Connect it to Claude, describe a strategy, and Claude builds it from Keel's strategy components, backtests it on real Hyperliquid history with fees and slippage, and explains the results.

With Keel in Claude you can:

- Build and edit strategies by describing them

- Backtest them and compare runs side by side

- Start from a verified strategy in the Keel library

- Keep notes on strategies and share a result by link

- See how the strategies you run in Keel are doing

Everything you create stays in your Keel workspace. Nothing is public unless you share it.

Claude can't move money, place orders, or run a strategy with real capital. You start and stop strategies in the Keel web app.

Keel measures the strategies you design. It does not give investment advice or recommendations, and backtest results do not predict future returns.

Tools

  • keel_backtest_compare
  • keel_backtest_positions
  • keel_backtest_run
  • keel_backtest_summarize
  • keel_backtest_watch
  • keel_components_compose_help
  • keel_components_detail_batch
  • keel_components_search
  • keel_doctor
  • keel_feedback
  • keel_help
  • keel_library_fork
  • keel_library_get
  • keel_library_list
  • keel_live_monitor
  • keel_open_in_app
  • keel_ownership_status
  • keel_plan_status
  • keel_share_create
  • keel_status
  • keel_strategy_compose
  • keel_strategy_diff
  • keel_strategy_fork
  • keel_strategy_get

Only use plugins from developers you trust. Anthropic does not control which tools developers make available and cannot verify that they will work as intended or that they won’t change.

View all plugins

Notion

Auto-connect

Connect your Notion workspace to search, update, and power workflows across tools

Add Notion in Claude (opens in new tab)

Supabase

Auto-connect

Manage databases, authentication, and storage

Add Supabase in Claude (opens in new tab)

Small Business

Pre-built small business workflows to help you run and grow your business. Supports a majority of the tools you already use. You approve every step that touches money or customers. Install and then ask Claude to help you get onboarded.

Add Small Business in Claude (opens in new tab)

Cloudflare

Build websites and applications, and manage your Cloudflare account

Add Cloudflare in Claude (opens in new tab)

Airtable

Bring your structured data to Claude

Add Airtable in Claude (opens in new tab)

Lovable

Auto-connect

Build, iterate, inspect, and deploy Lovable apps

Add Lovable in Claude (opens in new tab)