Keenable

Web search and clean page extraction through Keenable's hosted MCP server, with skills for everyday web research and cited multi-source research. Keyless: no signup or API key.

Add to Claude
(opens in new tab)

What’s included

  • KeenableConnects to api.keenable.ai

  • keenable-deep-researchRun multi-source web research with Keenable and synthesize a cited answer. Use for literature reviews, market and competitor analyses, due diligence, and detailed comparisons that one search can't cov…
  • keenable-webSearch and read the web with Keenable. Use when a task needs current information, sources for a claim, documentation, release notes, news, prices, or the content of a known URL.
View all plugins

Shopify

Build, manage, and analyze your Shopify store

Add Shopify in Claude (opens in new tab)

Vercel

Auto-connect

Analyze, debug, and manage projects and deployments

Add Vercel in Claude (opens in new tab)

HubSpot

Auto-connect

CRM context for every answer, insight, and action

Add HubSpot in Claude (opens in new tab)

Firecrawl

Search and extract web data

Add Firecrawl in Claude (opens in new tab)

Context7

Up-to-date docs for LLMs and AI code editors

Add Context7 in Claude (opens in new tab)

Playwright

Browser automation and end-to-end testing MCP server by Microsoft. Enables Claude to interact with web pages, take screenshots, fill forms, click elements, and perform automated browser testing workflows.

Add Playwright in Claude (opens in new tab)