Kemory Plugin

Persistent cross-session memory via Kemory: hooks that keep recall quality improving, a skill for using memory well, and opt-in session capture.

Add to Claude
(opens in new tab)

What’s included

  • KemoryRuns on your computer

  • kemoryHow to use kemory persistent memory well - recall before re-deriving, rate what you use, store durable facts as they happen, and write memories so semantic search can find them again. Load when workin…
  • kemory-setupGet Kemory connected after installing the plugin, or diagnose it when the kemory_* tools are missing, the MCP server is unauthorised, or context injection is silent. Load when the user installs this p…

  • /loginSign in to Kemory in the browser — no CLI to install, no API key to paste
  • /statusCheck whether Kemory is actually working — credentials, API reachability, capture and context-injection settings

  • PostToolUseRuns after a tool call
  • PreToolUseRuns before a tool call
  • SessionEndRuns when a session ends
  • SessionStartRuns when a session starts
  • StopRuns when Claude finishes responding
  • UserPromptSubmitRuns when a prompt is submitted
View all plugins

Notion

Auto-connect

Connect your Notion workspace to search, update, and power workflows across tools

Add Notion in Claude (opens in new tab)

Granola

Auto-connect

The AI notepad for meetings, now in Claude. Ask about your notes, transcripts and meeting context.

Add Granola in Claude (opens in new tab)

Zoom for Claude

Auto-connect

Search, recap, and act on your Zoom meetings

Add Zoom for Claude in Claude (opens in new tab)

Wispr Flow

Auto-connect

Your meetings, notes, and tasks from Wispr Flow — now native context for Claude.

Add Wispr Flow in Claude (opens in new tab)

Enterprise Search

Search across all of your company's tools in one place. Find anything across email, chat, documents, and wikis without switching between apps.

Add Enterprise Search in Claude (opens in new tab)

Cowork Memory

Persistent memory across Cowork sessions. Automatically recalls past decisions, file changes, insights, and errors so you never lose context between sessions. Inspired by claude-mem, rebuilt natively for Cowork.

Add Cowork Memory in Claude (opens in new tab)