Kepler

Connect your Kepler account for sourced financial analysis and model building

Add to Claude
(opens in new tab)

Get citation-backed answers on public company financials, straight from SEC filings, earnings transcripts, and market data. Ask questions like "compare AAPL and MSFT gross margins over the last 4 quarters" or "build a 3-statement model for NVDA," and Kepler returns verified figures with every number traced back to its source document, page, and line item plus downloadable Excel workbooks for model requests.

Built for financial analysts such as buy-side analysts, equity researchers, and asset managers for all workflows where "probably right" isn't good enough.

Tools

  • cancel_run
  • continue_research
  • continue_waiting
  • get_run_result
  • get_workbook_data
  • is_run_done
  • list_recent_runs
  • lookup_company
  • run_financial_research

Only use plugins from developers you trust. Anthropic does not control which tools developers make available and cannot verify that they will work as intended or that they won’t change.

View all plugins

Stripe

Payment processing and financial infrastructure tools

By Stripe

Add Stripe in Claude (opens in new tab)

Retiring January 2027. Send QuickBooks invoices, estimates, payment links; get reports, bills, customers, leads, payroll, benchmarks and loans. Move to Intuit QuickBooks to keep working in Claude.

By Intuit QuickBooks

Add [Retiring] Intuit QuickBooks in Claude (opens in new tab)

Bigdata.com

Financial news, SEC filings, earnings call transcripts, fundamentals, sentiment, market data and stock research for AI, with every answer cited. The sources that move markets.

By RavenPack

Add Bigdata.com in Claude (opens in new tab)

PitchBook Premium

PitchBook data, embedded in the way you work.

By PitchBook

Add PitchBook Premium in Claude (opens in new tab)

Financial Datasets

Access stock market data

By Financial Datasets, Inc.

Add Financial Datasets in Claude (opens in new tab)

Quartr

Financial data and AI infrastructure for company research.

By Quartr

Add Quartr in Claude (opens in new tab)