Ketryx

Search and explore regulated software lifecycle data

Add to Claude
(opens in new tab)

Ketryx MCP gives your AI tools direct access to your unified compliance data. Ask a compliance question and get instant, auditable answers across your entire toolchain: Jira, JAMA, GitHub, TestRail, Polarion, and Azure DevOps.

Tools

  • find_projects
  • find_versions
  • get_kql_filter_context
  • list_configuration_items
  • resolve_references
  • get_item_records
  • get_items_change_history
  • hybrid_search_items
  • get_project_settings

Only use plugins from developers you trust. Anthropic does not control which tools developers make available and cannot verify that they will work as intended or that they won’t change.

View all plugins

PubMed

Search biomedical literature from PubMed

By Anthropic

Add PubMed in Claude (opens in new tab)

athletedata

Connect Garmin, WHOOP, Oura, Apple Health and 40+ apps so Claude can analyse your training, sleep and HRV and send workouts straight to your watch.

By HealthspanOS AG

Add athletedata in Claude (opens in new tab)

Clinical Trials

Access ClinicalTrials.gov data

By Anthropic

Add Clinical Trials in Claude (opens in new tab)

OpenAlex

Search 250M+ research papers, citations and authors

By OurResearch

Add OpenAlex in Claude (opens in new tab)

Hevy

Hevy is a mobile app for tracking gym workouts. Analyse your workouts, build programs and save them to Hevy.

By Hevy Studios S.L.

Add Hevy in Claude (opens in new tab)

bioRxiv

Access bioRxiv and medRxiv preprint data

By Anthropic

Add bioRxiv in Claude (opens in new tab)