Keyword Research by Markifact

Research keywords in Claude. Markifact's Keyword Research MCP pulls search volume, CPC, difficulty, intent and keyword ideas from Google Ads Keyword Planner, Microsoft Ads, Semrush, Ahrefs or DataForSEO, adds Google Trends and live search results, and finds the keywords competitors rank and bid on.

Other plugins

Frontend Design

Frontend design skill for UI/UX implementation

Superpowers

Core skills library for Claude Code: TDD, debugging, collaboration patterns, and proven techniques

Code Review

Automated code review for pull requests using multiple specialized agents with confidence-based scoring

Context7

Upstash Context7 MCP server for up-to-date documentation lookup. Connects to Context7's hosted remote MCP server (https://mcp.context7.com/mcp) — no local Node.js or npx required — to pull version-specific documentation and code examples directly from source repositories into your LLM context. Authenticate with Context7 when prompted.

Code Simplifier

Agent that simplifies and refines code for clarity, consistency, and maintainability while preserving functionality

Playwright

Browser automation and end-to-end testing MCP server by Microsoft. Enables Claude to interact with web pages, take screenshots, fill forms, click elements, and perform automated browser testing workflows.