Keyword Research for Etsy

Research Etsy keywords, tags and niches: find phrases for your product, compare estimated searches with competing listings on one map, see what top listings use, and save the good ones to your own keyword list.

Add to Claude
(opens in new tab)

What’s included

  • MakeboxConnects to mcp.makebox.ai

  • compare-keywordsCompare a list of Etsy keywords or tags by estimated searches and competing listings, and say which to keep, swap or drop. Use when a seller pastes tags or keywords, asks which is better, or wants to…
  • find-keywordsFind Etsy keywords and tag ideas for a product, with estimated searches and competing listings when signed in. Use for research before or without writing a listing, when a seller asks for keyword idea…
  • keep-keyword-listSave, show or clean up the seller's own Etsy keyword list in MakeBox, including phrases pasted from an eRank export. Use when a seller wants to save keywords, import an eRank CSV, see saved keywords o…
  • learn-from-top-listingsSee how the top Etsy listings for a search phrase write their titles and tags and what they charge, and find words for the seller's own product. Use when a seller asks what ranks for a keyword, how th…
  • niche-reportStudy a product niche on Etsy: demand, competition, leading listings and shops, and listing ideas, from a saved MakeBox report or a quick free look. Use when a seller asks if a niche is worth it, what…
View all plugins

Shopify

Build, manage, and analyze your Shopify store

Add Shopify in Claude (opens in new tab)

HubSpot

Auto-connect

CRM context for every answer, insight, and action

Add HubSpot in Claude (opens in new tab)

Firecrawl

Search and extract web data

Add Firecrawl in Claude (opens in new tab)

Playwright

Browser automation and end-to-end testing MCP server by Microsoft. Enables Claude to interact with web pages, take screenshots, fill forms, click elements, and perform automated browser testing workflows.

Add Playwright in Claude (opens in new tab)

Netlify

Create, deploy, manage, and secure websites on Netlify.

Add Netlify in Claude (opens in new tab)

Lovable

Auto-connect

Build, iterate, inspect, and deploy Lovable apps

Add Lovable in Claude (opens in new tab)