Keyword Research Skills - Automations.app

12 read-only keyword research skills for SEO and PPC: discover keywords, analyze search intent and SERPs, cluster topics, find content gaps, assess difficulty, prioritize and review negatives.

Add to Claude
(opens in new tab)
  • Developer tierVerified plugins come from developers whose identity Anthropic has verified. Learn more. Verified
  • Made by Automations.app
  • Categories Marketing, APIs, Websites

What’s included

  • content-gap-analysisFind credible gaps from competitor rankings and first-party coverage. Use to distinguish related topics with missing pages from topics worth ignoring.
  • keyword-clusteringGroup keyword variants by overlapping organic URLs and user intent. Use to decide which queries belong on one page and which need distinct pages.
  • keyword-difficultyEvaluate ranking feasibility using both vendor keyword difficulty and local SERP evidence. Use to compare attainable topics without mixing provider scales.
  • keyword-discoveryFind keyword ideas from seed topics, customer language, first-party query exports, and authorized keyword data. Use when starting research for a market or product.
  • keyword-intentClassify keyword intent using SERP evidence, mixed-intent flags, and page-format recommendations. Use before choosing a landing page or briefing content.
  • keyword-metrics-methodologyReconcile keyword volume, CPC, difficulty, first-party performance, and forecast methodology without mixing incompatible definitions.
View all plugins

Shopify

Build, manage, and analyze your Shopify store

Add Shopify in Claude (opens in new tab)

HubSpot

Auto-connect

CRM context for every answer, insight, and action

Add HubSpot in Claude (opens in new tab)

Firecrawl

Search and extract web data

Add Firecrawl in Claude (opens in new tab)

Schedule posts, analyze, and manage social media with AI

Add Metricool Social Media Management in Claude (opens in new tab)

Windsor.ai

Instagram, Meta Ads, Google Ads, Google Analytics, Google Search Console, Google Business Profile, YouTube, TikTok, LinkedIn & 350+ sources. Report on them and manage ads and posts.

Add Windsor.ai in Claude (opens in new tab)

Playwright

Browser automation and end-to-end testing MCP server by Microsoft. Enables Claude to interact with web pages, take screenshots, fill forms, click elements, and perform automated browser testing workflows.

Add Playwright in Claude (opens in new tab)