Kick

Search, categorize, edit, and report in Kick.

Add to Claude
(opens in new tab)

Kick is the accounting ledger that helps you scale your judgment. Connect to Kick to categorize your transactions, reconcile your books, post journal entries and run custom reports across all your businesses or clients.

Tools

  • financial_accounts_query
  • transactions_query
  • categories_query
  • classes_query
  • counterparties_query
  • rules_query
  • accounting_query
  • opening_balances_query
  • journals_query
  • documents_query
  • documents_download
  • entities_query
  • activity_query
  • tasks_query
  • reports_query
  • context_browse
  • context_resolve
  • transactions_act
  • transactions_transfer_matches_act
  • transactions_document_links_act
  • categories_act
  • classes_act
  • counterparties_act
  • rules_act

Only use plugins from developers you trust. Anthropic does not control which tools developers make available and cannot verify that they will work as intended or that they won’t change.

View all plugins

Stripe

Payment processing and financial infrastructure tools

By Stripe

Add Stripe in Claude (opens in new tab)

Retiring January 2027. Send QuickBooks invoices, estimates, payment links; get reports, bills, customers, leads, payroll, benchmarks and loans. Move to Intuit QuickBooks to keep working in Claude.

By Intuit QuickBooks

Add [Retiring] Intuit QuickBooks in Claude (opens in new tab)

Xero

Access your Xero financials from any conversation

By Xero Limited

Add Xero in Claude (opens in new tab)

NetSuite

Connect Claude to NetSuite data for analysis & insights

By Oracle NetSuite

Add NetSuite in Claude (opens in new tab)

freee

freeeの各種プロダクトへのデータ下書作成、自動登録、登録済みデータの分析 / Draft, register, and analyze data across freee products

By freee K.K.

Add freee in Claude (opens in new tab)

Ramp

Auto-connect

Analyze spend and handle expenses, bills and approvals in Ramp

By Ramp

Add Ramp in Claude (opens in new tab)