Kindora Funder Discovery

Find funders who support causes like yours

Add to Claude
(opens in new tab)

Search 168,000+ foundations, analyze giving patterns, and explore millions of grant records directly from Claude. Make funder research a native part of your AI workflow—helping nonprofit leaders discover aligned funders faster, with real data on who funds causes like yours.

Tools

  • search_funders
  • get_funder_profile
  • get_990_summary
  • get_foundation_grants
  • get_ntee_codes
  • get_funder_stats
  • list_tools
  • health_check

Only use plugins from developers you trust. Anthropic does not control which tools developers make available and cannot verify that they will work as intended or that they won’t change.

View all plugins

Jotform

Create forms, surveys, quizzes & analyze submissions

Add Jotform in Claude (opens in new tab)

Planning Center

Interact with your church data

Add Planning Center in Claude (opens in new tab)

Chariot

Manage your nonprofit's DAF donations and deposits

Add Chariot in Claude (opens in new tab)

Granted

Discover every grant opportunity in existence.

Add Granted in Claude (opens in new tab)

Givebutter

Manage your fundraising

Add Givebutter in Claude (opens in new tab)

Jotform App Builder

Build and manage no-code apps with AI. Create CRM apps, event apps, school apps, and internal tools. Customize layouts, automate workflows, and publish and share apps.

Add Jotform App Builder in Claude (opens in new tab)