Kit

Email marketing for creators. Analyze newsletter performance, draft and schedule emails, manage subscribers and tags, and build sequences.

Add to Claude
(opens in new tab)

The Kit MCP connects Claude directly to your Kit account, putting your creator business in your hands. Ask questions about your audience, subscribers, broadcasts, and performance, then take action immediately. Tag subscribers, manage segments, draft and schedule broadcasts, enroll contacts in sequences, and more. Your data, your AI tool, your workflow all in your control.

Tools

  • add_subscriber_to_form
  • add_subscriber_to_sequence
  • bulk_add_subscribers_to_forms
  • bulk_create_custom_fields
  • bulk_create_subscribers
  • bulk_create_tags
  • bulk_delete_tags
  • bulk_remove_tags_from_subscribers
  • bulk_tag_subscribers
  • bulk_update_subscriber_custom_field_values
  • create_broadcast
  • create_custom_field
  • create_landing_page
  • create_product
  • create_sequence
  • create_sequence_email
  • create_snippet
  • create_subscriber
  • create_tag
  • create_webhook
  • delete_broadcast
  • delete_custom_field
  • delete_sequence
  • delete_sequence_email

Only use plugins from developers you trust. Anthropic does not control which tools developers make available and cannot verify that they will work as intended or that they won’t change.

View all plugins

Notion

Auto-connect

Connect your Notion workspace to search, update, and power workflows across tools

By Notion

Add Notion in Claude (opens in new tab)

ClickUp

Auto-connect

Project management & collaboration for teams & agents

By ClickUp

Add ClickUp in Claude (opens in new tab)

Wispr Flow

Auto-connect

Your meetings, notes, and tasks from Wispr Flow — now native context for Claude.

By Wispr Flow

Add Wispr Flow in Claude (opens in new tab)

Google Cloud BigQuery

BigQuery: Advanced analytical insights for agents

By Google

Add Google Cloud BigQuery in Claude (opens in new tab)

Gmail

Draft replies, summarize threads, & search your inbox

By Google

Add Gmail in Claude (opens in new tab)

Microsoft 365

Access SharePoint, OneDrive, Outlook, and Teams directly in Claude

By Anthropic

Add Microsoft 365 in Claude (opens in new tab)