Kiteworks MCP Server

Securely connect AI assistants to your Kiteworks instance for file, folder, and search operations

Add to Claude
(opens in new tab)

The Kiteworks MCP Server enables Large Language Model (LLM) applications to securely interact with your Kiteworks instance through the Model Context Protocol (MCP). It provides AI assistants with the ability to manage files, folders, and user information within your Kiteworks environment while maintaining enterprise-grade security.

[Documentation](https://developer.kiteworks.com/mcp-landing-page.htm)

**Key Features:**

- File Management: Upload, download, read contents, create from content, rename, move, and delete files

- Folder Operations: Navigate hierarchies, create, rename, move, and delete folders

- Search: Find files and folders by name, path, content, date range

- User Information: Access current user details and authentication status

- OAuth 2.1 Security: Authorization Code flow with PKCE

View all plugins

Google Drive

Search, read, and upload files instantly

Add Google Drive in Claude (opens in new tab)

Gmail

Draft replies, summarize threads, & search your inbox

Add Gmail in Claude (opens in new tab)

Google Calendar

Manage your schedule and coordinate meetings effortlessly

Add Google Calendar in Claude (opens in new tab)

Microsoft 365

Access SharePoint, OneDrive, Outlook, and Teams directly in Claude

Add Microsoft 365 in Claude (opens in new tab)

Canva

Auto-connect

Search, create, autofill, and export Canva designs

Add Canva in Claude (opens in new tab)

Slack

Auto-connect

Send messages, create canvases, and fetch Slack data

Add Slack in Claude (opens in new tab)