KitScout

Let AI look beyond the question. Before you build something new, KitScout researches first, weighs every route including not building at all, and asks only what you alone know. It finds and verifies the right MCP server, skill or plugin for each step, and checks the agent tools you already have when you ask.

Add to Claude
(opens in new tab)

What’s included

  • KitscoutConnects to mcp.kitscout.dev

  • before-you-buildUse before writing code when the user asks to build or automate something new - an app, program, bot, script, pipeline or integration ("make a program that...", "how do I automate...", "where do I sta…
  • check-my-stackCheck the user's installed agent tools (MCP servers and Claude Code plugins) - which fail to connect on this machine, or are archived, deprecated, renamed, abandoned or down - and suggest replacements…
  • find-agent-toolsUse when the user asks which tool, MCP server, Agent Skill or Claude Code plugin to use for a product or task, wants to connect an app to their agent, or is about to install a tool found on the web ("…
View all plugins

Atlassian

Auto-connect

Search, read and update Jira, Confluence, Bitbucket, Loom and other Atlassian apps with your existing Atlassian permissions.

Add Atlassian in Claude (opens in new tab)

Superpowers

Core skills library for Claude Code: TDD, debugging, collaboration patterns, and proven techniques

Add Superpowers in Claude (opens in new tab)

Supabase

Auto-connect

Manage databases, authentication, and storage

Add Supabase in Claude (opens in new tab)

Vercel

Auto-connect

Analyze, debug, and manage projects and deployments

Add Vercel in Claude (opens in new tab)

Linear

Auto-connect

Manage issues, projects & team workflows in Linear

Add Linear in Claude (opens in new tab)

Context7

Up-to-date docs for LLMs and AI code editors

Add Context7 in Claude (opens in new tab)