Kiwi.com

Search flights in Claude

Add to Claude
(opens in new tab)

Brings flight search directly into Claude. The Kiwi connector supports one-way/round-trip, flexible dates, multiple passengers, all cabin classes. Works with Claude and Claude Desktop.

Tools

  • search-flight
  • feedback-to-devs

Only use plugins from developers you trust. Anthropic does not control which tools developers make available and cannot verify that they will work as intended or that they won’t change.

View all plugins

Booking.com

Find hotels, homes and more

By Booking BV

Add Booking.com in Claude (opens in new tab)

Expedia

Plan travel: search flights and hotels with real-time prices and maps

By Expedia Group

Add Expedia in Claude (opens in new tab)

AccuWeather®

Hyper-local forecasts & alerts

By AccuWeather Inc.

Add AccuWeather® in Claude (opens in new tab)

lastminute.com

Search, compare and book flights, dynamic packages (flight + hotel) and hotels across global airlines and hotel suppliers.

By lastminute.com

Add lastminute.com in Claude (opens in new tab)

SlickTrip

Search flights, hotels and seats, then get alerted the moment a price drops.

By SlickTrip

Add SlickTrip in Claude (opens in new tab)

Trivago

Use trivago's powerful metasearch to find your ideal hotel and compare prices from multiple providers.

By trivago

Add Trivago in Claude (opens in new tab)