Klaviyo

Report, strategize & create with real-time Klaviyo data

Add to Claude
(opens in new tab)

Chat directly with Klaviyo to report, strategize, and launch faster. Ask for performance summaries, content and copy, optimization opportunities, and profile insights – AI responds with the full context of your Klaviyo data.

Tools

  • get_account_details
  • get_campaigns
  • get_campaign
  • create_campaign
  • assign_template_to_campaign_message
  • get_catalog_items
  • get_events
  • get_metrics
  • get_metric
  • query_metric_aggregates
  • get_flows
  • get_flow
  • get_lists
  • get_list
  • get_segments
  • get_segment
  • upload_image_from_url
  • get_profiles
  • get_profile
  • create_profile
  • update_profile
  • subscribe_profile_to_marketing
  • unsubscribe_profile_from_marketing
  • get_campaign_report

Only use plugins from developers you trust. Anthropic does not control which tools developers make available and cannot verify that they will work as intended or that they won’t change.

View all plugins

Gmail

Draft replies, summarize threads, & search your inbox

By Google

Add Gmail in Claude (opens in new tab)

Microsoft 365

Access SharePoint, OneDrive, Outlook, and Teams directly in Claude

By Anthropic

Add Microsoft 365 in Claude (opens in new tab)

Slack

Auto-connect

Send messages, create canvases, and fetch Slack data

By Slack

Add Slack in Claude (opens in new tab)

Shopify

Build, manage, and analyze your Shopify store

By Shopify

Add Shopify in Claude (opens in new tab)

HubSpot

Auto-connect

CRM context for every answer, insight, and action

By HubSpot

Add HubSpot in Claude (opens in new tab)

Schedule posts, analyze, and manage social media with AI

By Metricool

Add Metricool Social Media Management in Claude (opens in new tab)