Klaviyo Skills – Automations.app

12 Klaviyo skills for ecommerce flows, audiences, consent, email and SMS, signup forms, campaign testing, reporting, deliverability, and read-only API planning.

Add to Claude
(opens in new tab)

What’s included

  • klaviyo-ab-testingDesign and interpret Klaviyo campaign, flow, or form tests with a clear hypothesis and decision rule.
  • klaviyo-account-auditAudit a Klaviyo account using sanitized settings and aggregate reports; prioritize flow, consent, deliverability, and reporting fixes.
  • klaviyo-api-readonlyDesign or review authorized read-only Klaviyo data access using current API revisions, minimal scopes, cursor pagination and rate limits.
  • klaviyo-campaign-draftsDraft a Klaviyo email campaign or newsletter with copy, targeting, exclusions, dynamic fallback and pre-send QA.
  • klaviyo-deliverabilityDiagnose changes in Klaviyo email delivery and engagement using redacted reports, branded sending-domain status, suppression and complaint signals.
  • klaviyo-email-and-sms-coordinationPlan coordinated Klaviyo email and SMS touches without treating channel permissions or frequency controls as interchangeable.
View all plugins

Small Business

Pre-built small business workflows to help you run and grow your business. Supports a majority of the tools you already use. You approve every step that touches money or customers. Install and then ask Claude to help you get onboarded.

Add Small Business in Claude (opens in new tab)

Shopify

Build, manage, and analyze your Shopify store

Add Shopify in Claude (opens in new tab)

Gmail

Draft replies, summarize threads, & search your inbox

Add Gmail in Claude (opens in new tab)

Microsoft 365

Access SharePoint, OneDrive, Outlook, and Teams directly in Claude

Add Microsoft 365 in Claude (opens in new tab)

Slack

Auto-connect

Send messages, create canvases, and fetch Slack data

Add Slack in Claude (opens in new tab)

HubSpot

Auto-connect

CRM context for every answer, insight, and action

Add HubSpot in Claude (opens in new tab)