Klue
Anthropic verifiedCompetitive research for Klue: grounded seller guidance on competitors, positioning, objections, win/loss, buyer feedback, and deals, with a connection to Klue's MCP.
- Made by Klue
Other plugins
Frontend Design
Anthropic verifiedFrontend design skill for UI/UX implementation
Superpowers
Anthropic verifiedCore skills library for Claude Code: TDD, debugging, collaboration patterns, and proven techniques
Code Review
Anthropic verifiedAutomated code review for pull requests using multiple specialized agents with confidence-based scoring
Context7
Anthropic verifiedUpstash Context7 MCP server for up-to-date documentation lookup. Connects to Context7's hosted remote MCP server (https://mcp.context7.com/mcp) — no local Node.js or npx required — to pull version-specific documentation and code examples directly from source repositories into your LLM context. Authenticate with Context7 when prompted.
Code Simplifier
Anthropic verifiedAgent that simplifies and refines code for clarity, consistency, and maintainability while preserving functionality
Playwright
Anthropic verifiedBrowser automation and end-to-end testing MCP server by Microsoft. Enables Claude to interact with web pages, take screenshots, fill forms, click elements, and perform automated browser testing workflows.