Klue

Access competitive intelligence, win-loss, & deal support

Add to Claude
(opens in new tab)

Connect Klue to Claude to get instant, cited answers based on trusted competitive intelligence and win-loss data.

With Klue’s MCP, sellers get real-time, cited answers on positioning, objections, and what to do next in their specific deals that are in flight. PMMs can analyze win-loss patterns and competitive signals, research voice of buyer, and directly update content in Klue via Claude.

Tools

  • klue-cards_extract_cards
  • klue-cards_extract_battlecards
  • klue-cards_create_card
  • klue-cards_update_card
  • klue-cards_delete_cards
  • klue-cards_create_battlecard
  • klue-cards_update_battlecard
  • klue-cards_delete_battlecards
  • klue-content_search_win_loss_transcripts
  • klue-content_list_win_loss_transcripts
  • klue-content_get_win_loss_transcript
  • klue-content_search_win_loss_reports
  • klue-content_list_win_loss_reports
  • klue-content_get_win_loss_report
  • klue-answers_match-smart-answers
  • klue-cards_search
  • klue-cards_fetch
  • deals_find-opportunities
  • deals_get-buyer-requirements
  • deals_get-competitors
  • deals_get-recent-deal-tips
  • deals_get-deal-tip
  • klue-content_report_data_gap
  • klue-content_search_klue_content

Only use plugins from developers you trust. Anthropic does not control which tools developers make available and cannot verify that they will work as intended or that they won’t change.

View all plugins

Schedule posts, analyze, and manage social media with AI

By Metricool

Add Metricool Social Media Management in Claude (opens in new tab)

Windsor.ai

Instagram, Meta Ads, Google Ads, Google Analytics, Google Search Console, Google Business Profile, YouTube, TikTok, LinkedIn & 350+ sources. Report on them and manage ads and posts.

By Windsor.ai

Add Windsor.ai in Claude (opens in new tab)

Windsor.ai for Social Media

Analyze and post organic social content across Instagram, Facebook, TikTok, YouTube, LinkedIn, Threads and Google Business Profile. Reply to comments and reviews, update videos and listings.

By Windsor.ai

Add Windsor.ai for Social Media in Claude (opens in new tab)

Marketing

Create content, plan campaigns, and analyze performance across marketing channels. Maintain brand voice consistency, track competitors, and report on what's working.

Skills · anthropics/knowledge-work-plugins

Add Marketing in Claude (opens in new tab)

Analyze & manage ad campaigns & social. PPC, SEO, ecommerce & social media analytics. Google Ads, Meta Ads, Facebook Ads, TikTok Ads, LinkedIn Ads, Instagram, Google Analytics, Search Console & more

By Supermetrics

Add Supermetrics Marketing Analytics in Claude (opens in new tab)

Buffer

Plan, schedule and analyze your social media posts

By Buffer

Add Buffer in Claude (opens in new tab)