Knock

Skills and MCP tools for building notifications with Knock

Add to Claude
(opens in new tab)

What’s included

  • KnockConnects to mcp.knock.app

  • knock-cliGuidelines for working with the Knock CLI to manage workflows, templates, and other notification resources in a Knock project.
  • knock-in-app-uiGuidance for implementing Knock in-app UI in a web app, with a focus on setting up, rendering, and debugging Knock guides in React.
  • knock-lifecycle-opportunitiesScan a product codebase for activation, engagement, and retention moments and recommend lifecycle messaging opportunities. Use when finding onboarding, churn, trial, or habit-forming notification cand…
  • knock-migrate-to-knockInvestigate existing messaging infrastructure in a codebase and recommend how it maps to Knock. Use when migrating from Braze, Courier, Customer.io, Iterable, SendGrid, or custom notification code, or…
  • knock-notification-best-practicesComprehensive guidelines for designing, writing, and implementing effective notification systems across email, push, SMS, in-app, and chat channels.
  • knock-product-messaging-strategyDesign a cross-channel product messaging system that drives activation, engagement, and retention while controlling fatigue. Use when planning lifecycle messaging, auditing notification strategy, prio…
  • knock-setupConnect Knock to your coding agent, discover and build notification workflows, and recommend how to trigger them from your application.
View all plugins

Supabase

Auto-connect

Manage databases, authentication, and storage

Add Supabase in Claude (opens in new tab)

Lovable

Auto-connect

Build, iterate, inspect, and deploy Lovable apps

Add Lovable in Claude (opens in new tab)

Figma

Auto-connect

Generate diagrams and better code from Figma context

Add Figma in Claude (opens in new tab)

Superpowers

Core skills library for Claude Code: TDD, debugging, collaboration patterns, and proven techniques

Add Superpowers in Claude (opens in new tab)

Vercel

Auto-connect

Analyze, debug, and manage projects and deployments

Add Vercel in Claude (opens in new tab)

Cloudflare

Build websites and applications, and manage your Cloudflare account

Add Cloudflare in Claude (opens in new tab)