Knowledge Catalog

Connect to Knowledge Catalog to discover, manage, monitor, and govern data and AI artifacts across your data platform

  • Install in
  • Plugin source View source
  • Installs 619

Connect to Knowledge Catalog to discover, manage, monitor, and govern data and AI artifacts across your data platform

Other plugins

Frontend Design

Frontend design skill for UI/UX implementation

Superpowers

Core skills library for Claude Code: TDD, debugging, collaboration patterns, and proven techniques

Code Review

Automated code review for pull requests using multiple specialized agents with confidence-based scoring

Context7

Upstash Context7 MCP server for up-to-date documentation lookup. Connects to Context7's hosted remote MCP server (https://mcp.context7.com/mcp) — no local Node.js or npx required — to pull version-specific documentation and code examples directly from source repositories into your LLM context. Authenticate with Context7 when prompted.

Code Simplifier

Agent that simplifies and refines code for clarity, consistency, and maintainability while preserving functionality

Playwright

Browser automation and end-to-end testing MCP server by Microsoft. Enables Claude to interact with web pages, take screenshots, fill forms, click elements, and perform automated browser testing workflows.