What’s included

  • koalafixThe team's shared memory in KoalaFix, holding facts, decisions, conventions and who is working on what, each with who checked it and when. Use it before acting on, or answering a question about, the u…
  • startConnects KoalaFix and shows what it does, in about a minute. Use when the user has just added or installed KoalaFix, asks how to start, set up, connect or sign in to KoalaFix, asks whether KoalaFix is…
View all plugins

Atlassian

Auto-connect

Search, read and update Jira, Confluence, Bitbucket, Loom and other Atlassian apps with your existing Atlassian permissions.

Add Atlassian in Claude (opens in new tab)

Linear

Auto-connect

Manage issues, projects & team workflows in Linear

Add Linear in Claude (opens in new tab)

Wispr Flow

Auto-connect

Your meetings, notes, and tasks from Wispr Flow — now native context for Claude.

Add Wispr Flow in Claude (opens in new tab)

Notion

Auto-connect

Connect your Notion workspace to search, update, and power workflows across tools

Add Notion in Claude (opens in new tab)

Superpowers

Core skills library for Claude Code: TDD, debugging, collaboration patterns, and proven techniques

Add Superpowers in Claude (opens in new tab)

Supabase

Auto-connect

Manage databases, authentication, and storage

Add Supabase in Claude (opens in new tab)