KoalaFix

One memory for every AI tool on your team. Facts show who checked them and when, and agents can see who is working on what.

Add to Claude
(opens in new tab)

KoalaFix is one shared memory for a software team that uses more than one AI tool. Claude, Claude Code and the other AI assistants your team uses connect to the same hosted server over MCP, so a note saved from one assistant can be recalled from another.

Ten tools:

- Recall memory. Ask what your team already knows. You get a verdict first, then the facts, notes and teammates' work.

- Remember a note. Record a team decision, rule or fact under a name. Earlier values stay in its history.

- Verify a fact. Mark that a fact's source still holds, or record the new value.

- Track work. Claim a task, see overlapping work, finish it or hand it to a teammate.

- List open items. What is waiting on you or the team, who owns it and how it closes.

- Settle an item. Retire a note, dismiss an item, undo, resolve a disagreement, or erase a note for good.

- Share to the team. Copy one of your private notes to the team when you ask.

- Save a new note. Keep a private note only you can see (a full export of your organisation includes it).

- Search and read help pages. Answer "how do I..." questions from KoalaFix's own docs.

When two people save different values, more standing wins; a tie opens a dispute for a person to settle.

KoalaFix keeps what you and your agents save, the topic of a team search that found nothing (secrets removed) for 14 days, and which facts each person was shown for 90 days. The server receives only what Claude sends in a tool call, and it refuses notes that look like secrets or keys.

Recall does not edit saved facts or notes; it logs what was read, extends your own work leases and can flag repeated unanswered team searches. KoalaFix does not fetch memory exports from other services. If you paste one from another assistant, it is saved as a private note: search your private memory to find it, retire it to hide it, or erase the original to delete it and any team copies.

Built for software teams of 3 to 15 people. Questions: support@koalafix.com

Tools

  • docs_read
  • docs_search
  • open
  • recall
  • remember
  • save
  • settle
  • share
  • verify
  • work

Only use plugins from developers you trust. Anthropic does not control which tools developers make available and cannot verify that they will work as intended or that they won’t change.

View all plugins

Atlassian

Auto-connect

Search, read and update Jira, Confluence, Bitbucket, Loom and other Atlassian apps with your existing Atlassian permissions.

Add Atlassian in Claude (opens in new tab)

Linear

Auto-connect

Manage issues, projects & team workflows in Linear

Add Linear in Claude (opens in new tab)

Wispr Flow

Auto-connect

Your meetings, notes, and tasks from Wispr Flow — now native context for Claude.

Add Wispr Flow in Claude (opens in new tab)

Notion

Auto-connect

Connect your Notion workspace to search, update, and power workflows across tools

Add Notion in Claude (opens in new tab)

Superpowers

Core skills library for Claude Code: TDD, debugging, collaboration patterns, and proven techniques

Add Superpowers in Claude (opens in new tab)

Supabase

Auto-connect

Manage databases, authentication, and storage

Add Supabase in Claude (opens in new tab)