Kolena
Anthropic verifiedRun documents through your Kolena Agents from a conversation, follow processing, and read the results, using your own Kolena sign-in and permissions.
- Made byKolena
- Plugin sourceView source
Other plugins
Frontend Design
Anthropic verifiedFrontend design skill for UI/UX implementation
Superpowers
Anthropic verifiedCore skills library for Claude Code: TDD, debugging, collaboration patterns, and proven techniques
Code Review
Anthropic verifiedAutomated code review for pull requests using multiple specialized agents with confidence-based scoring
Context7
Anthropic verifiedUpstash Context7 MCP server for up-to-date documentation lookup. Connects to Context7's hosted remote MCP server (https://mcp.context7.com/mcp) — no local Node.js or npx required — to pull version-specific documentation and code examples directly from source repositories into your LLM context. Authenticate with Context7 when prompted.
Code Simplifier
Anthropic verifiedAgent that simplifies and refines code for clarity, consistency, and maintainability while preserving functionality
Playwright
Anthropic verifiedBrowser automation and end-to-end testing MCP server by Microsoft. Enables Claude to interact with web pages, take screenshots, fill forms, click elements, and perform automated browser testing workflows.