Kolena

Codify document workflows. Run them on everything. Act on what they find

Add to Claude
(opens in new tab)

Turn the document review your team repeats into a Kolena Agent, from inside Claude. Go beyond reading one file at a time: describe the fields, the checks, and the judgment calls in natural language, and Kolena codifies them into an Agent that applies the same rules to every lease, invoice, or filing that arrives afterwards. Then ask things like "which invoices weren't approved last week, and why," and get the answer the workflow exists to produce: the exceptions to chase, the renewal dates, the figures that feed your model, each traced to the page it came from.

Tools

  • kolena_create_agent
  • kolena_create_folder
  • kolena_create_prompt
  • kolena_create_upload_target
  • kolena_delete_prompt
  • kolena_download_run_documents
  • kolena_get_agent
  • kolena_get_billing_summary
  • kolena_get_run
  • kolena_list_accounts
  • kolena_list_agents
  • kolena_list_folders
  • kolena_list_run_results
  • kolena_list_runs
  • kolena_list_usage_records
  • kolena_list_workspaces
  • kolena_run_prompts
  • kolena_update_agent
  • kolena_update_folder
  • kolena_update_prompt

Only use plugins from developers you trust. Anthropic does not control which tools developers make available and cannot verify that they will work as intended or that they won’t change.

View all plugins

Notion

Auto-connect

Connect your Notion workspace to search, update, and power workflows across tools

Add Notion in Claude (opens in new tab)

Atlassian

Auto-connect

Search, read and update Jira, Confluence, Bitbucket, Loom and other Atlassian apps with your existing Atlassian permissions.

Add Atlassian in Claude (opens in new tab)

Supabase

Auto-connect

Manage databases, authentication, and storage

Add Supabase in Claude (opens in new tab)

Linear

Auto-connect

Manage issues, projects & team workflows in Linear

Add Linear in Claude (opens in new tab)

Small Business

Pre-built small business workflows to help you run and grow your business. Supports a majority of the tools you already use. You approve every step that touches money or customers. Install and then ask Claude to help you get onboarded.

Add Small Business in Claude (opens in new tab)

Cloudflare

Build websites and applications, and manage your Cloudflare account

Add Cloudflare in Claude (opens in new tab)