Kombai
Anthropic verifiedDesign and build user interfaces with the installed Kombai desktop app from Claude Code.
Other plugins
Frontend Design
Anthropic verifiedFrontend design skill for UI/UX implementation
Superpowers
Anthropic verifiedCore skills library for Claude Code: TDD, debugging, collaboration patterns, and proven techniques
Code Review
Anthropic verifiedAutomated code review for pull requests using multiple specialized agents with confidence-based scoring
Context7
Anthropic verifiedUpstash Context7 MCP server for up-to-date documentation lookup. Connects to Context7's hosted remote MCP server (https://mcp.context7.com/mcp) — no local Node.js or npx required — to pull version-specific documentation and code examples directly from source repositories into your LLM context. Authenticate with Context7 when prompted.
Code Simplifier
Anthropic verifiedAgent that simplifies and refines code for clarity, consistency, and maintainability while preserving functionality
Playwright
Anthropic verifiedBrowser automation and end-to-end testing MCP server by Microsoft. Enables Claude to interact with web pages, take screenshots, fill forms, click elements, and perform automated browser testing workflows.