Kotlin LSP

Kotlin language server for Claude Code, providing code intelligence, refactoring, and analysis.

  • Install in
  • Plugin sourceView source
  • Installs24,127

The Kotlin LSP plugin brings advanced Kotlin language intelligence to Claude Code, powered by JetBrains' official Kotlin Language Server. It provides IDE-quality code intelligence for Kotlin source files (.kt) and Kotlin script files (.kts), leveraging technology from IntelliJ IDEA.

Key features include semantic highlighting, code completion, on-the-fly diagnostics, navigation to Kotlin and Java sources, code actions with quickfixes and inspections, import organization, rename refactoring, and documentation hovers. The plugin is optimized for JVM-only Kotlin Gradle projects.

How to use: Install the Kotlin LSP CLI with brew install JetBrains/utils/kotlin-lsp (requires Java 17+). Once installed, the plugin automatically activates when working with Kotlin files, providing intelligent code suggestions, error diagnostics, and refactoring capabilities as you develop.

Other plugins

Frontend Design

Frontend design skill for UI/UX implementation

Superpowers

Core skills library for Claude Code: TDD, debugging, collaboration patterns, and proven techniques

Code Review

Automated code review for pull requests using multiple specialized agents with confidence-based scoring

Context7

Upstash Context7 MCP server for up-to-date documentation lookup. Connects to Context7's hosted remote MCP server (https://mcp.context7.com/mcp) — no local Node.js or npx required — to pull version-specific documentation and code examples directly from source repositories into your LLM context. Authenticate with Context7 when prompted.

Code Simplifier

Agent that simplifies and refines code for clarity, consistency, and maintainability while preserving functionality

Playwright

Browser automation and end-to-end testing MCP server by Microsoft. Enables Claude to interact with web pages, take screenshots, fill forms, click elements, and perform automated browser testing workflows.