Kotlin LSP

Real-time Kotlin code intelligence for Claude — instant diagnostics, go-to-definition, find references, and type info via kotlin-language-server.

Add to Claude
(opens in new tab)
  • Developer tierVerified plugins come from developers whose identity Anthropic has verified. Learn more. Verified
  • Categories Engineering, Code

What’s included

kotlin-lspReal-time Kotlin code intelligence via kotlin-language-server. Gives Claude instant error detection, go-to-definition, find-references, and type info for .kt and .kts files. Trigger on: "kotlin lsp",…Skill
View all plugins

Superpowers

Core skills library for Claude Code: TDD, debugging, collaboration patterns, and proven techniques

Add Superpowers in Claude (opens in new tab)

Supabase

Auto-connect

Manage databases, authentication, and storage

Add Supabase in Claude (opens in new tab)

Playwright

Browser automation and end-to-end testing MCP server by Microsoft. Enables Claude to interact with web pages, take screenshots, fill forms, click elements, and perform automated browser testing workflows.

Add Playwright in Claude (opens in new tab)

Cloudflare

Build websites and applications, and manage your Cloudflare account

Add Cloudflare in Claude (opens in new tab)

Atlassian

Auto-connect

Search, read and update Jira, Confluence, Bitbucket, Loom and other Atlassian apps with your existing Atlassian permissions.

Add Atlassian in Claude (opens in new tab)

Figma

Auto-connect

Generate diagrams and better code from Figma context

Add Figma in Claude (opens in new tab)