Kowalah

For marketing team leaders rebuilding how their team works. Start from a reference process for your function, with KPIs and sourced benchmarks, so you can see what good looks like. Tell it the project you're on, such as a campaign, an event or leads going cold, and it drafts the plan, brief or reply. With a Kowalah account, the team's context, processes and goals sit in one place, so everyone works from the same playbook.

Add to Claude
(opens in new tab)

What’s included

  • KowalahConnects to mcp.kowalah.com

  • buyer-enablement-toolsWhat do buyers find and use before they talk to us, and what can we give them to make the case internally? Run a buyer experience audit (what AI assistants, search, review sites and communities say, w…
  • campaign-planningHow do we plan a campaign that actually moves pipeline? Who it's for, what it says, which channels, what it costs, who does what, and how you'll know it worked. Not for events (`event-programme`), lau…
  • churn-reductionWhich customers are at risk, and what do we do? Run, improve or set up how your team keeps and grows customers, alongside customer success. Spot the ones at risk of leaving and act in time, treat rene…
  • content-productionHow do we get more good content out without it all going through me? Run, improve or set up how your team takes content from brief to draft, review, approval, publishing, reuse and measurement, with o…
  • customer-advocacyWe need case studies, references and reviews. Who's asking customers? Run, improve or set up how your team finds happy customers, asks them at the right moment, gets their approval, produces the story…
  • customer-interviewsWhen did we last talk to customers about why they bought? Run, improve or set up a standing programme of customer interviews by persona, covering why people buy, expand, renew and leave, and turn what…
View all plugins

Wispr Flow

Auto-connect

Your meetings, notes, and tasks from Wispr Flow — now native context for Claude.

Add Wispr Flow in Claude (opens in new tab)

Notion

Auto-connect

Connect your Notion workspace to search, update, and power workflows across tools

Add Notion in Claude (opens in new tab)

Atlassian

Auto-connect

Search, read and update Jira, Confluence, Bitbucket, Loom and other Atlassian apps with your existing Atlassian permissions.

Add Atlassian in Claude (opens in new tab)

Vercel

Auto-connect

Analyze, debug, and manage projects and deployments

Add Vercel in Claude (opens in new tab)

HubSpot

Auto-connect

CRM context for every answer, insight, and action

Add HubSpot in Claude (opens in new tab)

Linear

Auto-connect

Manage issues, projects & team workflows in Linear

Add Linear in Claude (opens in new tab)