Kpler

Explore Kpler's maritime and commodities intelligence

Add to Claude
(opens in new tab)

The Kpler MCP connector gives Claude read-only access to Kpler's maritime and commodities intelligence — analyst-verified trade flows, AIS vessel tracking, port calls, refinery operations, freight markets, compliance risk, and supply/demand balances. Ask questions in plain English instead of writing API calls or SQL. Built for the analysts, traders, compliance officers, and operators who already use Kpler day-to-day. All operations are read-only; the connector cannot modify any data in Kpler's systems.

Tools

  • kpler_get_ais_historical
  • kpler_get_ais_latest
  • kpler_get_arbitrage_benchmarks
  • kpler_get_arbitrage_combinations
  • kpler_get_arbitrage_products
  • kpler_get_arbitrage_regions
  • kpler_get_arbitrage_timeseries
  • kpler_get_arbitrage_timeseries_rolling
  • kpler_get_cargo_fleet_metrics
  • kpler_get_fleet_metrics_vessels
  • kpler_get_flows
  • kpler_get_lng_diversions
  • kpler_get_port_calls_v1
  • kpler_get_trades
  • kpler_get_compliance_screening
  • kpler_get_vessel_risks
  • kpler_get_congestion_series
  • kpler_get_congestion_vessels
  • kpler_get_fleet_development_series
  • kpler_get_fleet_development_vessels
  • kpler_get_fleet_utilization_series
  • kpler_get_fleet_utilization_vessels
  • kpler_get_freight_fixtures
  • kpler_get_freight_metrics_series_alt

Only use plugins from developers you trust. Anthropic does not control which tools developers make available and cannot verify that they will work as intended or that they won’t change.

View all plugins

Google Cloud BigQuery

BigQuery: Advanced analytical insights for agents

By Google

Add Google Cloud BigQuery in Claude (opens in new tab)

Notion

Auto-connect

Connect your Notion workspace to search, update, and power workflows across tools

By Notion

Add Notion in Claude (opens in new tab)

Supabase

Auto-connect

Manage databases, authentication, and storage

By Supabase

Add Supabase in Claude (opens in new tab)

Airtable

Bring your structured data to Claude

By Airtable

Add Airtable in Claude (opens in new tab)

Cloudflare

Build websites and applications, and manage your Cloudflare account

By Cloudflare

Add Cloudflare in Claude (opens in new tab)

Lovable

Auto-connect

Build, iterate, inspect, and deploy Lovable apps

By Lovable

Add Lovable in Claude (opens in new tab)