Krea

Krea AI skills: generation workflows, marketing creative, product motion, and packaging design.

Add to Claude
(opens in new tab)

What’s included

  • KreaConnects to api.krea.ai

  • faceless-videoCreate finished multi-scene, narrator-led faceless explainers, documentaries, educational stories, myth or fairy-tale retellings, kids stories, and narrated picture stories. Do not use for single clip…
  • krea-generateUse before any image, video, edit, or enhancement generation (beyond the simplest one-shot request) for model recommendations and prompting guides. Route marketing, campaign, UGC, marketplace, and pai…
  • krea-marketingUse for marketing and paid-social creative: packaging design and mockups, product photoshoots, marketplace cards, static/UGC/video ads, campaign key visuals, ad storyboards, product launches, and Meta…
  • krea-motionUse for product, brand, and marketing motion: animating a product still, render, logo, or mark; reveal films; web and PDP loops. Not for anime, character, or narrative animation — use krea-generate fo…
View all plugins

Canva

Auto-connect

Search, create, autofill, and export Canva designs

Add Canva in Claude (opens in new tab)

Figma

Auto-connect

Generate diagrams and better code from Figma context

Add Figma in Claude (opens in new tab)

Frontend Design

Frontend design skill for UI/UX implementation

Add Frontend Design in Claude (opens in new tab)

vidIQ

Research and create for YouTube, Instagram & TikTok

Add vidIQ in Claude (opens in new tab)

Schedule posts, analyze, and manage social media with AI

Add Metricool Social Media Management in Claude (opens in new tab)

Adobe

Design, combine, and edit with Adobe pro tools

Add Adobe in Claude (opens in new tab)