Krisp

Add your meetings context via transcripts and notes

Add to Claude
(opens in new tab)

Connect your meeting history to AI tools so past decisions, action items, and conversation context are easy to find and use.

Tools

  • date_time
  • get_multiple_documents
  • get_user_preferences
  • list_action_items
  • list_activities
  • list_upcoming_meetings
  • search_meetings

Only use plugins from developers you trust. Anthropic does not control which tools developers make available and cannot verify that they will work as intended or that they won’t change.

View all plugins

Wispr Flow

Auto-connect

Your meetings, notes, and tasks from Wispr Flow — now native context for Claude.

By Wispr Flow

Add Wispr Flow in Claude (opens in new tab)

Notion

Auto-connect

Connect your Notion workspace to search, update, and power workflows across tools

By Notion

Add Notion in Claude (opens in new tab)

Atlassian

Auto-connect

Search, read and update Jira, Confluence, Bitbucket, Loom and other Atlassian apps with your existing Atlassian permissions.

By Atlassian

Add Atlassian in Claude (opens in new tab)

HubSpot

Auto-connect

CRM context for every answer, insight, and action

By HubSpot

Add HubSpot in Claude (opens in new tab)

Linear

Auto-connect

Manage issues, projects & team workflows in Linear

By Linear (Linear Orbit, Inc.)

Add Linear in Claude (opens in new tab)

Granola

Auto-connect

The AI notepad for meetings, now in Claude. Ask about your notes, transcripts and meeting context.

By Granola

Add Granola in Claude (opens in new tab)