Kubernetes MCP Server

MCP server for interacting with Kubernetes clusters via kubectl

Add to Claude
(opens in new tab)

MCP Server that can connect to a Kubernetes cluster and manage it.

By default, the server loads kubeconfig from `~/.kube/config`.

The server will automatically connect to your current kubectl context. Make sure you have:

1. kubectl installed and in your PATH

2. A valid kubeconfig file with contexts configured

3. Access to a Kubernetes cluster configured for kubectl (e.g. minikube, Rancher Desktop, GKE, etc.)

4. Optional: Helm v3 installed and in your PATH.

You can verify your connection by asking Claude to list your pods or create a test deployment.

If you have errors open up a standard terminal and run `kubectl get pods` to see if you can connect to your cluster without credentials issues.

## Features

- [x] Connect to a Kubernetes cluster

- [x] Unified kubectl API for managing resources

- Get or list resources with `kubectl_get`

- Describe resources with `kubectl_describe`

- List resources with `kubectl_get`

- Create resources with `kubectl_create`

- Apply YAML manifests with `kubectl_apply`

- Delete resources with `kubectl_delete`

- Get logs with `kubectl_logs`

- and more.

Tools

  • ping
  • cleanup
  • kubectl_get
  • kubectl_describe
  • kubectl_apply
  • kubectl_delete
  • kubectl_create
  • kubectl_logs
  • kubectl_patch
  • kubectl_rollout
  • kubectl_scale
  • kubectl_context
  • kubectl_generic
  • install_helm_chart
  • upgrade_helm_chart
  • uninstall_helm_chart
  • explain_resource
  • list_api_resources
  • node_management
  • exec_in_pod
  • port_forward
  • stop_port_forward

Only use plugins from developers you trust. Anthropic does not control which tools developers make available and cannot verify that they will work as intended or that they won’t change.

View all plugins

Google Drive

Search, read, and upload files instantly

Add Google Drive in Claude (opens in new tab)

Gmail

Draft replies, summarize threads, & search your inbox

Add Gmail in Claude (opens in new tab)

Google Calendar

Manage your schedule and coordinate meetings effortlessly

Add Google Calendar in Claude (opens in new tab)

Microsoft 365

Access SharePoint, OneDrive, Outlook, and Teams directly in Claude

Add Microsoft 365 in Claude (opens in new tab)

Canva

Auto-connect

Search, create, autofill, and export Canva designs

Add Canva in Claude (opens in new tab)

Slack

Auto-connect

Send messages, create canvases, and fetch Slack data

Add Slack in Claude (opens in new tab)