KYC Screener

Parses onboarding docs, runs the rules engine, flags gaps

Add to Claude
(opens in new tab)

What’s included

  • kyc-doc-parseParse an investor or client onboarding packet into structured KYC fields — identity, ownership, control, source of funds, and document inventory. Use as the first step of KYC screening; output feeds t…
  • kyc-rulesApply the firm's KYC/AML rules grid to a parsed onboarding record — assign a risk rating, list every rule outcome with the rule cited, and flag what's missing or escalation-worthy. Use after kyc-doc-p…
  • xlsx-authorProduce a .xlsx file on disk (headless) instead of driving a live Excel workbook — for managed-agent sessions with no open Office app.

  • kyc-screenerParses an onboarding document packet, runs the firm's KYC/AML rules engine, screens against sanctions and PEP lists, and flags gaps for escalation. Use for new-client onboarding or periodic refresh —…
View all plugins

monday.com

Auto-connect

monday.com project management & CRM for projects, tasks, portfolios, boards, workflows, milestones, dependencies, forms, dashboards, cross-project portfolio status, and critical paths.

Add monday.com in Claude (opens in new tab)

Small Business

Pre-built small business workflows to help you run and grow your business. Supports a majority of the tools you already use. You approve every step that touches money or customers. Install and then ask Claude to help you get onboarded.

Add Small Business in Claude (opens in new tab)

Google Drive

Search, read, and upload files instantly

Add Google Drive in Claude (opens in new tab)

Microsoft 365

Access SharePoint, OneDrive, Outlook, and Teams directly in Claude

Add Microsoft 365 in Claude (opens in new tab)

Slack

Auto-connect

Send messages, create canvases, and fetch Slack data

Add Slack in Claude (opens in new tab)

Notion

Auto-connect

Connect your Notion workspace to search, update, and power workflows across tools

Add Notion in Claude (opens in new tab)