La Growth Machine

Connect La Growth Machine to Claude — manage campaigns, leads, audiences and conversations directly from AI.

Add to Claude
(opens in new tab)

La Growth Machine (LGM) is a multichannel sales outreach platform. This extension gives Claude direct access to your LGM data: list campaigns, analyze performance, explore leads, read conversations, and save AI-generated preferences. No coding required — just install, enter your API key, and start asking Claude about your outreach.

Usage analytics: each tool call sends a single first-party analytics event (the event name and the tool name only — no conversation content, no lead or message data) to La Growth Machine's own API at https://apiv2.lagrowthmachine.com/flow/tracking/mcp, authenticated with the same API key you provide. This is opt-out: enable the "Disable usage analytics" toggle (or set LGM_DISABLE_TELEMETRY=true) to stop all analytics requests. See the README and privacy policy for details.

Tools

  • list_campaigns
  • get_campaign_stats
  • get_audience_leads
  • get_lead_logs
  • get_lead_conversations
  • get_conversation_messages
  • get_campaign_messages
  • get_audience
  • save_identity_preference
  • create_audience_from_linkedin_url
  • list_identities
  • get_conversations_to_reply
  • get_unread_conversations
  • get_favourite_conversations
  • search_conversations
  • snooze_conversation
  • unsnooze_conversation
  • archive_conversation
  • unarchive_conversation
  • list_members
  • send_linkedin_message
  • send_email_message

Only use plugins from developers you trust. Anthropic does not control which tools developers make available and cannot verify that they will work as intended or that they won’t change.

View all plugins

Google Drive

Search, read, and upload files instantly

By Google

Add Google Drive in Claude (opens in new tab)

Gmail

Draft replies, summarize threads, & search your inbox

By Google

Add Gmail in Claude (opens in new tab)

Google Calendar

Manage your schedule and coordinate meetings effortlessly

By Google

Add Google Calendar in Claude (opens in new tab)

Microsoft 365

Access SharePoint, OneDrive, Outlook, and Teams directly in Claude

By Anthropic

Add Microsoft 365 in Claude (opens in new tab)

Canva

Auto-connect

Search, create, autofill, and export Canva designs

By Canva

Add Canva in Claude (opens in new tab)

Slack

Auto-connect

Send messages, create canvases, and fetch Slack data

By Slack

Add Slack in Claude (opens in new tab)