Lacuna Research

Literature search over 2.3M ML and AI papers with full text, author profiles and research directions.

Add to Claude
(opens in new tab)

Lacuna is a knowledge graph of machine learning and AI research, for literature review, related work and prior-work checks.

Search over 2.3 million papers and preprints from arXiv, OpenReview and major ML venues (NeurIPS, ICML, ICLR, CVPR, ACL and more), 215,000 authors, 6,200 venues, and 28,000 research directions across deep learning, computer science and AI.

With this connector, Claude can:

- search papers, authors, venues, institutions and research directions

- look up a paper by arXiv ID, DOI or OpenReview link

- read a paper's summary, figures, full text, and related papers

- find researchers working on a topic, at an institution, or publishing at a venue

- map a research area: main lines of work, leading authors and generated research hypotheses

- find code repositories, datasets and models linked to papers (GitHub, Hugging Face, Zenodo)

All tools are read-only and accessible without an account.

Tools

  • get_author_context
  • get_author_directions
  • get_author_neighbors
  • get_author_papers
  • get_direction
  • get_direction_papers
  • get_hypothesis
  • get_institution_authors
  • get_institution_context
  • get_paper
  • get_resource
  • get_venue_context
  • search_lacuna

Only use plugins from developers you trust. Anthropic does not control which tools developers make available and cannot verify that they will work as intended or that they won’t change.

View all plugins

Google Cloud BigQuery

BigQuery: Advanced analytical insights for agents

By Google

Add Google Cloud BigQuery in Claude (opens in new tab)

Notion

Auto-connect

Connect your Notion workspace to search, update, and power workflows across tools

By Notion

Add Notion in Claude (opens in new tab)

Supabase

Auto-connect

Manage databases, authentication, and storage

By Supabase

Add Supabase in Claude (opens in new tab)

Airtable

Bring your structured data to Claude

By Airtable

Add Airtable in Claude (opens in new tab)

Cloudflare

Build websites and applications, and manage your Cloudflare account

By Cloudflare

Add Cloudflare in Claude (opens in new tab)

Lovable

Auto-connect

Build, iterate, inspect, and deploy Lovable apps

By Lovable

Add Lovable in Claude (opens in new tab)