Landbot
Anthropic verifiedBuild and publish AI agents and chatbots in Landbot from your coding agent — qualify leads, book meetings and answer customer questions, on your site and on WhatsApp.
- Made by Landbot
Other plugins
Frontend Design
Anthropic verifiedFrontend design skill for UI/UX implementation
Superpowers
Anthropic verifiedCore skills library for Claude Code: TDD, debugging, collaboration patterns, and proven techniques
Code Review
Anthropic verifiedAutomated code review for pull requests using multiple specialized agents with confidence-based scoring
Context7
Anthropic verifiedUpstash Context7 MCP server for up-to-date documentation lookup. Connects to Context7's hosted remote MCP server (https://mcp.context7.com/mcp) — no local Node.js or npx required — to pull version-specific documentation and code examples directly from source repositories into your LLM context. Authenticate with Context7 when prompted.
Code Simplifier
Anthropic verifiedAgent that simplifies and refines code for clarity, consistency, and maintainability while preserving functionality
Playwright
Anthropic verifiedBrowser automation and end-to-end testing MCP server by Microsoft. Enables Claude to interact with web pages, take screenshots, fill forms, click elements, and perform automated browser testing workflows.