Langfuse

Skills for working with Langfuse, the open-source LLM engineering platform for tracing, prompt management, and evaluation.

  • Install in
  • Plugin source View source
  • Installs 444

Integrate with Langfuse, the open-source LLM engineering platform, directly from Claude Code. This plugin gives you skills for setting up tracing and observability in your LLM applications, migrating hardcoded prompts into Langfuse's managed prompt system, querying traces and datasets via the Langfuse CLI, configuring CI/CD experiment gates for automated regression checks, and looking up Langfuse documentation, SDK usage, and integration guides.

Key capabilities include a guided instrumentation workflow that assesses your current setup and adds proper span hierarchy, token tracking, and PII masking; a prompt migration skill that inventories your codebase's prompts and moves them to Langfuse with versioning and labeling; error analysis and LLM judge calibration references; and CI/CD gating via the langfuse/experiment-action GitHub Action for automated quality checks on pull requests.

How to use: Ask Claude to help with Langfuse tasks naturally — for example, "Set up Langfuse tracing in my project", "Migrate my hardcoded prompts to Langfuse", "Query my recent traces using the Langfuse CLI", "Add a Langfuse experiment gate to my CI pipeline", or "How do I capture user feedback with Langfuse?". The plugin automatically fetches the latest Langfuse docs and uses the langfuse-cli to interact with your Langfuse instance.

Other plugins

Frontend Design

Frontend design skill for UI/UX implementation

Superpowers

Core skills library for Claude Code: TDD, debugging, collaboration patterns, and proven techniques

Code Review

Automated code review for pull requests using multiple specialized agents with confidence-based scoring

Context7

Upstash Context7 MCP server for up-to-date documentation lookup. Connects to Context7's hosted remote MCP server (https://mcp.context7.com/mcp) — no local Node.js or npx required — to pull version-specific documentation and code examples directly from source repositories into your LLM context. Authenticate with Context7 when prompted.

Code Simplifier

Agent that simplifies and refines code for clarity, consistency, and maintainability while preserving functionality

Playwright

Browser automation and end-to-end testing MCP server by Microsoft. Enables Claude to interact with web pages, take screenshots, fill forms, click elements, and perform automated browser testing workflows.