Langfuse Observability

The Langfuse x Claude Code Observability Plugin

  • Install in
  • Plugin source View source
  • Installs 575

Instruments Claude Code sessions with OpenTelemetry-compatible tracing and sends trace data to Langfuse, enabling visibility into model calls, token usage, latency, and agent execution flow

Other plugins

Frontend Design

Frontend design skill for UI/UX implementation

Superpowers

Core skills library for Claude Code: TDD, debugging, collaboration patterns, and proven techniques

Code Review

Automated code review for pull requests using multiple specialized agents with confidence-based scoring

Context7

Upstash Context7 MCP server for up-to-date documentation lookup. Connects to Context7's hosted remote MCP server (https://mcp.context7.com/mcp) — no local Node.js or npx required — to pull version-specific documentation and code examples directly from source repositories into your LLM context. Authenticate with Context7 when prompted.

Code Simplifier

Agent that simplifies and refines code for clarity, consistency, and maintainability while preserving functionality

Playwright

Browser automation and end-to-end testing MCP server by Microsoft. Enables Claude to interact with web pages, take screenshots, fill forms, click elements, and perform automated browser testing workflows.