Laravel Boost

Laravel development toolkit MCP server. Provides intelligent assistance for Laravel applications including Artisan commands, Eloquent queries, routing, migrations, and framework-specific code generation.

  • Install in
  • Plugin source View source
  • Installs 21,924

Laravel Boost is a development toolkit MCP server that provides intelligent assistance for Laravel applications. It integrates directly with your Laravel project through Artisan commands, offering context-aware help for common development workflows including Eloquent database queries, route management, schema migrations, and framework-specific code generation.

The plugin runs as an MCP server via php artisan boost:mcp, giving Claude direct access to your Laravel application's structure and capabilities. This enables real-time assistance with Laravel's conventions and best practices while you code.

How to use: Ask Claude to help with Laravel-specific tasks such as "generate a migration for a posts table with title and content columns", "create an Eloquent model with relationships", "set up API routes for a resource controller", or "run artisan commands to clear cache and optimize the application".

Other plugins

Frontend Design

Frontend design skill for UI/UX implementation

Superpowers

Core skills library for Claude Code: TDD, debugging, collaboration patterns, and proven techniques

Code Review

Automated code review for pull requests using multiple specialized agents with confidence-based scoring

Context7

Upstash Context7 MCP server for up-to-date documentation lookup. Connects to Context7's hosted remote MCP server (https://mcp.context7.com/mcp) — no local Node.js or npx required — to pull version-specific documentation and code examples directly from source repositories into your LLM context. Authenticate with Context7 when prompted.

Code Simplifier

Agent that simplifies and refines code for clarity, consistency, and maintainability while preserving functionality

Playwright

Browser automation and end-to-end testing MCP server by Microsoft. Enables Claude to interact with web pages, take screenshots, fill forms, click elements, and perform automated browser testing workflows.