lastminute.com

Search, compare and book flights, dynamic packages (flight + hotel) and hotels across global airlines and hotel suppliers.

Add to Claude
(opens in new tab)

Access real-time flight and hotel data directly through Claude to search, compare, and book flights, dynamic packages (flight + hotel), and hotels across a global network of airlines and hotel suppliers. Benefit from instant price comparisons, flexible filters, and intelligent recommendations that seamlessly integrate Claude's capabilities into your travel planning. Enhance your workflow with comprehensive flight, dynamic package, and hotel search powered by lastminute.com.

Tools

  • search_flights

Only use plugins from developers you trust. Anthropic does not control which tools developers make available and cannot verify that they will work as intended or that they won’t change.

View all plugins

Booking.com

Find hotels, homes and more

By Booking BV

Add Booking.com in Claude (opens in new tab)

Expedia

Plan travel: search flights and hotels with real-time prices and maps

By Expedia Group

Add Expedia in Claude (opens in new tab)

Kiwi.com

Search flights in Claude

By Kiwi.com

Add Kiwi.com in Claude (opens in new tab)

AccuWeather®

Hyper-local forecasts & alerts

By AccuWeather Inc.

Add AccuWeather® in Claude (opens in new tab)

SlickTrip

Search flights, hotels and seats, then get alerted the moment a price drops.

By SlickTrip

Add SlickTrip in Claude (opens in new tab)

Trivago

Use trivago's powerful metasearch to find your ideal hotel and compare prices from multiple providers.

By trivago

Add Trivago in Claude (opens in new tab)