LatchBio

Analyze data and launch bioinformatics workflows

Add to Claude
(opens in new tab)

The Latch MCP lets you connect Latch to Claude, allowing you to browse data, start bioinformatics workflows and monitor workflow executions. Run serverless bioinformatics pipelines written in Nextflow or Python without leaving Claude.

Tools

  • list_files
  • get_file
  • list_workflows
  • get_workflow_schema
  • launch_workflow
  • list_executions
  • get_execution
  • get_task_logs
  • list_workspaces

Only use plugins from developers you trust. Anthropic does not control which tools developers make available and cannot verify that they will work as intended or that they won’t change.

View all plugins

Supabase

Auto-connect

Manage databases, authentication, and storage

By Supabase

Add Supabase in Claude (opens in new tab)

Vercel

Auto-connect

Analyze, debug, and manage projects and deployments

By Vercel

Add Vercel in Claude (opens in new tab)

Google Drive

Search, read, and upload files instantly

By Google

Add Google Drive in Claude (opens in new tab)

Microsoft 365

Access SharePoint, OneDrive, Outlook, and Teams directly in Claude

By Anthropic

Add Microsoft 365 in Claude (opens in new tab)

Slack

Auto-connect

Send messages, create canvases, and fetch Slack data

By Slack

Add Slack in Claude (opens in new tab)

Notion

Auto-connect

Connect your Notion workspace to search, update, and power workflows across tools

By Notion

Add Notion in Claude (opens in new tab)