LaTeX to PDF

Get a resume, CV, cover letter, paper or set of slides as a PDF. Claude writes the LaTeX, or takes your .tex file or zipped project from a link, compiles it, checks the first page and the warnings, and gives you the PDF.

Add to Claude
(opens in new tab)

What’s included

  • Pagespool for LaTeXConnects to api.pagespool.com

  • latex-to-pdfUse before writing or compiling LaTeX, for example when someone wants a resume, CV, cover letter, paper, thesis, report or Beamer slides as a PDF, has a .tex file or an Overleaf project to compile, or…
View all plugins

Adobe

Design, combine, and edit with Adobe pro tools

Add Adobe in Claude (opens in new tab)

Small Business

Pre-built small business workflows to help you run and grow your business. Supports a majority of the tools you already use. You approve every step that touches money or customers. Install and then ask Claude to help you get onboarded.

Add Small Business in Claude (opens in new tab)

Miro

Access and create new content on Miro boards

Add Miro in Claude (opens in new tab)

Google Drive

Search, read, and upload files instantly

Add Google Drive in Claude (opens in new tab)

Microsoft 365

Access SharePoint, OneDrive, Outlook, and Teams directly in Claude

Add Microsoft 365 in Claude (opens in new tab)

Canva

Auto-connect

Search, create, autofill, and export Canva designs

Add Canva in Claude (opens in new tab)