Lattice

Lattice, wherever you work.

Add to Claude
(opens in new tab)

Performance management doesn't happen just in performance management software. It happens in meetings, feedback, goals, updates, and increasingly in the AI tool you open before your email. Lattice MCP connects that context into Claude so employees can submit updates, managers can draft stronger reviews, and prepare for people conversations without leaving the conversation. It brings Lattice data into the flow of work, grounded in the same permissions customers already trust.

Tools

  • whoami
  • find-employees
  • find-reports
  • find-ancestors
  • list-departments
  • get-draft-reviews
  • submit-review
  • find-reviews
  • get-review-cycles
  • get-review-context-for-reviewee
  • get-review-packet-for-reviewee
  • save-draft-review
  • validate-draft-review
  • list-updates-for-employee
  • get-current-update-draft
  • save-draft-update
  • find-feedback
  • list-goals-for-employees
  • list-grow-competencies-for-employees
  • find-one-on-ones

Only use plugins from developers you trust. Anthropic does not control which tools developers make available and cannot verify that they will work as intended or that they won’t change.

View all plugins

Gusto

Query and analyze your Gusto data

By Gusto

Add Gusto in Claude (opens in new tab)

Ashby

Search, analyze, and act on your recruiting data

By Ashby

Add Ashby in Claude (opens in new tab)

BambooHR

Look up employees, check time off, run reports, and manage goals and hiring

By BambooHR LLC

Add BambooHR in Claude (opens in new tab)

Deel

Manage your global workforce, right in Claude.

By Deel

Add Deel in Claude (opens in new tab)

Metaview

The AI platform for recruiting.

By Metaview

Add Metaview in Claude (opens in new tab)

Teamtailor

Chat with your recruitment data: jobs, candidates, pipelines, and todos from Teamtailor.

By Teamtailor

Add Teamtailor in Claude (opens in new tab)