LaunchDarkly

LaunchDarkly agent skills and MCP servers for feature flag management, AgentControl, and metrics

Add to Claude
(opens in new tab)

Take control of your code and agents at runtime, right from Claude. The LaunchDarkly plugin connects Claude to LaunchDarkly's hosted MCP server and adds skills for CodeControl and AgentControl, so you can control releases, experiments, and AI behavior in production without leaving your editor.

CodeControl: Claude creates feature flags that follow your codebase's existing patterns and wraps new code in them. It manages targeting, rules, and progressive rollouts in each environment. It audits your project for stale or fully launched flags and removes finished flags from your code, using LaunchDarkly as the source of truth so production behavior doesn't change. Metrics skills help you choose the right metric for an experiment or rollout, create it, and add the track() call to your code. The Release Autopilot skill turns on GitHub auto-flagging and auto-releasing, and explains why a pull request wasn't classified.

AgentControl: Claude creates and updates configs for your agents, tries different models and prompts as variations, attaches tools for function calling, and targets variations to the right users. It also adds online evals with custom LLM-as-a-judge evaluators so you can watch quality in production.

How to use: Install the plugin and sign in to LaunchDarkly when prompted. Then ask Claude what you need, for example "Create a flag for the new checkout flow and wrap the code in it," "Which flags are stale and safe to remove?", "Roll out new-checkout to 10% of users in production," or "Add an online eval to my support-bot agent config." Skills are also available directly as /launchdarkly:<skill-name>.

What’s included

  • LaunchDarklyConnects to mcp.launchdarkly.com

  • agent-graphsCreate and manage agent graphs — directed graphs of configs connected by edges with handoff logic. Use when building multi-agent workflows where configs route to each other.
  • alert-investigationInvestigates a firing or recently fired observability alert: finds the firing and replays the value it evaluated, decides whether the alert is chronic noise or a new problem, reuses any automatic inve…
  • applyApply LaunchDarkly SDK onboarding: install dependency (or dual-SDK pair), configure env and secrets with consent, add init at entrypoint(s), verify compile. Nested under sdk-install; next is run.
  • built-in-metricsInstrument an existing codebase so LaunchDarkly records config metrics (duration, tokens, success/error, tool calls). Walks the ladder (convenience function → config() with a handler package → custom…
  • configs-createCreate and configure configs in LaunchDarkly. Helps you choose between agent vs completion mode, create the config, add variations with models and prompts, and verify the setup.
  • configs-targetingConfigure config targeting rules to control which variations serve to different users. Enable percentage rollouts, attribute-based rules, segment targeting, and guarded rollouts.
View all plugins

Superpowers

Core skills library for Claude Code: TDD, debugging, collaboration patterns, and proven techniques

Add Superpowers in Claude (opens in new tab)

Supabase

Auto-connect

Manage databases, authentication, and storage

Add Supabase in Claude (opens in new tab)

Vercel

Auto-connect

Analyze, debug, and manage projects and deployments

Add Vercel in Claude (opens in new tab)

Playwright

Browser automation and end-to-end testing MCP server by Microsoft. Enables Claude to interact with web pages, take screenshots, fill forms, click elements, and perform automated browser testing workflows.

Add Playwright in Claude (opens in new tab)

Cloudflare

Build websites and applications, and manage your Cloudflare account

Add Cloudflare in Claude (opens in new tab)

Netlify

Create, deploy, manage, and secure websites on Netlify.

Add Netlify in Claude (opens in new tab)