LaunchNotes
Anthropic verifiedBring LaunchNotes into your AI assistant — draft your announcements, turn feedback into roadmap items, and recap how your launches land, in your own voice.
- Plugin sourceView source
Other plugins
Frontend Design
Anthropic verifiedFrontend design skill for UI/UX implementation
Superpowers
Anthropic verifiedCore skills library for Claude Code: TDD, debugging, collaboration patterns, and proven techniques
Code Review
Anthropic verifiedAutomated code review for pull requests using multiple specialized agents with confidence-based scoring
Context7
Anthropic verifiedUpstash Context7 MCP server for up-to-date documentation lookup. Connects to Context7's hosted remote MCP server (https://mcp.context7.com/mcp) — no local Node.js or npx required — to pull version-specific documentation and code examples directly from source repositories into your LLM context. Authenticate with Context7 when prompted.
Code Simplifier
Anthropic verifiedAgent that simplifies and refines code for clarity, consistency, and maintainability while preserving functionality
Playwright
Anthropic verifiedBrowser automation and end-to-end testing MCP server by Microsoft. Enables Claude to interact with web pages, take screenshots, fill forms, click elements, and perform automated browser testing workflows.