Law Student

Drills Socratically, briefs cases, builds outlines, runs bar prep sessions tuned to your jurisdiction, grades IRAC practice, and plans the study schedule — without ever writing it for you.

Add to Claude
(opens in new tab)

What’s included

  • bar-prep-questionsBar prep questions — MBE or essay, targeted at your weak subjects and bar jurisdiction. Tracks misses and comes back to patterns. Use when the user says "bar prep", "MBE questions", "practice essay",…
  • case-briefBrief a case in your preferred format. In drill-me mode, makes the student state the holding first. Use when the user says "brief [case]", "what's the holding in", "case brief", or pastes a case.
  • cold-call-prepPrep for a cold-call — predict the professor's likely questions and drill them Socratically, flagging where you're shaky so you know what to re-read before class. Use when the user says "prep for clas…
  • cold-start-interviewAbout-you interview and materials intake — classes, bar jurisdiction, learning style (drill-me vs explain-to-me), past outlines, graded essays, old exams, MBE sets, syllabi, papers. Use on a fresh ins…
  • customizeGuided customization of your law-student study profile — change one thing without re-running the whole cold-start interview. Adjust current classes, learning style, outline preferences, bar prep subje…
  • exam-forecastAnalyze past exams from the same professor to surface patterns — subject weighting, recurring issue-spot traps, favored hypo types, policy-vs-doctrine mix — and forecast likely emphases for the upcomi…
View all plugins

Notion

Auto-connect

Connect your Notion workspace to search, update, and power workflows across tools

Add Notion in Claude (opens in new tab)

Vercel

Auto-connect

Analyze, debug, and manage projects and deployments

Add Vercel in Claude (opens in new tab)

PubMed

Search biomedical literature from PubMed

Add PubMed in Claude (opens in new tab)

Granola

Auto-connect

The AI notepad for meetings, now in Claude. Ask about your notes, transcripts and meeting context.

Add Granola in Claude (opens in new tab)

Firecrawl

Search and extract web data

Add Firecrawl in Claude (opens in new tab)

Context7

Up-to-date docs for LLMs and AI code editors

Add Context7 in Claude (opens in new tab)