Lawstronaut

52+ million verified legal records, sourced directly from official authorities.

Add to Claude
(opens in new tab)

Connect Claude to the Lawstronaut MCP — a fast, developer-friendly Model Context Protocol server. Access legislation, regulations, case law, regulatory guidance, enforcement actions, legislative history, and more across 170+ jurisdictions. Built for AI-powered legal research, compliance workflows, and enterprise automation, Lawstronaut delivers continuously updated legal data with comprehensive jurisdictional coverage, so every result is traceable back to its official source.

Plans start at just $15 per user/month. Research, draft, automate compliance, and build legal AI workflows using legal data that stays up to date as the law changes.

Tools

  • list_jurisdictions
  • list_portals
  • list_domains
  • list_subdomains
  • list_categories
  • list_subcategories
  • list_law_types
  • list_authority_types
  • list_issuing_authorities
  • list_documents
  • get_document_text
  • get_markdown
  • get_document_with_version
  • get_source_url
  • horizon_scan

Only use plugins from developers you trust. Anthropic does not control which tools developers make available and cannot verify that they will work as intended or that they won’t change.

View all plugins

General Legal

Submit contracts for attorney review, answer their questions, and get redlined documents back — without leaving Claude.

By General Legal

Add General Legal in Claude (opens in new tab)

RIA Sign

Electronic document signing via WhatsApp

By RIA

Add RIA Sign in Claude (opens in new tab)

Harvey

Answer legal queries, search vaults, and research

By Harvey

Add Harvey in Claude (opens in new tab)

Datasite

Manage your M&A data room from Claude

By Datasite

Add Datasite in Claude (opens in new tab)

Arca FDA, Trials & PubMed

Free biomedical research and regulatory intelligence: FDA guidance, warning letters, drug labels, device approvals & scientific literature, with original-source citations. No account needed.

By Arca

Add Arca FDA, Trials & PubMed in Claude (opens in new tab)

Zoho Sign

Zoho Sign MCP Server lets AI assistants manage document signing workflows using natural language.

By Zoho Corporation

Add Zoho Sign in Claude (opens in new tab)