Lawtern

Zweryfikowane źródła prawa polskiego i UE (przepisy, orzecznictwo, decyzje, rejestry, kalkulatory) przez konektor MCP Lawtern oraz pakiet skilli kancelaryjnych: research, weryfikacja podmiotów, analiza i redakcja umów. Odpowiedzi mają charakter informacyjny i nie stanowią porady prawnej.

Add to Claude
(opens in new tab)

What’s included

  • LawternConnects to mcp.lawtern.com

  • asystentPunkt wejścia do pracy z prawem polskim i unijnym w Lawtern, gdy prośba jest ogólna albo obejmuje kilka dziedzin naraz. Rozpoznaje zadanie, ustala brakujące fakty i prowadzi do właściwego skilla Lawte…
  • orzecznictwoResearch orzecznictwa polskiego, TSUE i ETPCz z Lawtern: materiał do pisma, stan orzecznictwa, argumenty za i przeciw tezie, podsumowanie wyroku, sprawdzenie sygnatur. Use when the user asks „czy są w…
  • podmiotyWeryfikacja kontrahenta, klienta lub spółki w rejestrach przez Lawtern: KRS (odpis i historia reprezentacji), CEIDG, REGON, Biała Lista VAT i rachunek bankowy, VIES, beneficjenci rzeczywiści (CRBR), u…
  • pytanie-prawneOdpowiedź na pytanie prawne z prawa polskiego lub unijnego (cywilne, pracy, nieruchomości, spadkowe, rodzinne, karne i wykroczeń, konsumenckie, podatkowe, administracyjne, ochrona danych, dobra osobis…
  • redakcjaRedakcja językowa, stylistyczna i formalna polskich tekstów prawniczych z regułami redakcji Lawtern: umowy, ugody, regulaminy, klauzule, pisma procesowe, pisma do ZUS, urzędu i innych organów, opinie,…
  • sporyPraca procesowa i przed organami w prawie polskim z Lawtern: analiza pozwu i pisma, ocena szans, odpowiedź na pozew, replika, sprzeciw, apelacja, pozew, chronologia akt (także karnych), pytania do świ…
  • terminyObliczenia prawne kalkulatorami Lawtern: koniec terminu cywilnego i procesowego (także przy e-Doręczeniach, PUE ZUS i portalu informacyjnym), przedawnienie, odsetki ustawowe, za opóźnienie i w transak…
  • umowyAnaliza, audyt ryzyk, redakcja i przygotowanie umów, aneksów, ugód i regulaminów w prawie polskim (B2B, IT, IP, SaaS, NDA, body leasing, usługi prawne), z przepisami, klauzulami i danymi stron sprawdz…
View all plugins

monday.com

Auto-connect

monday.com project management & CRM for projects, tasks, portfolios, boards, workflows, milestones, dependencies, forms, dashboards, cross-project portfolio status, and critical paths.

Add monday.com in Claude (opens in new tab)

Small Business

Pre-built small business workflows to help you run and grow your business. Supports a majority of the tools you already use. You approve every step that touches money or customers. Install and then ask Claude to help you get onboarded.

Add Small Business in Claude (opens in new tab)

Atlassian

Auto-connect

Search, read and update Jira, Confluence, Bitbucket, Loom and other Atlassian apps with your existing Atlassian permissions.

Add Atlassian in Claude (opens in new tab)

HubSpot

Auto-connect

CRM context for every answer, insight, and action

Add HubSpot in Claude (opens in new tab)

Linear

Auto-connect

Manage issues, projects & team workflows in Linear

Add Linear in Claude (opens in new tab)

ClickUp

Auto-connect

Project management & collaboration for teams & agents

Add ClickUp in Claude (opens in new tab)