Lawve AI

Discover expert-written skills for legal work

Add to Claude
(opens in new tab)

Browse a curated library of legal AI skills written by practicing lawyers, in-house counsel, and legal technologists. Every skill covers a specific workflow — contract review, NDA analysis, GDPR compliance, legal drafting, jurisdiction-specific research. Search the catalog from inside Claude to find the skill that fits your task and preview its practitioner-authored instructions. Bring expert guidance into your workflow — whether you're at a law firm, in-house, or building legal tech.

Tools

  • lawvable_search_skills
  • lawvable_get_skill_manifest

Only use plugins from developers you trust. Anthropic does not control which tools developers make available and cannot verify that they will work as intended or that they won’t change.

View all plugins

iManage Work

Governed knowledge. AI ready.

By iManage LLC

Add iManage Work in Claude (opens in new tab)

CoCounsel Legal

Thomson Reuters CoCounsel Legal, in Claude

By Thomson Reuters

Add CoCounsel Legal in Claude (opens in new tab)

Arca FDA, Trials & PubMed

Free biomedical research and regulatory intelligence: FDA guidance, warning letters, drug labels, device approvals & scientific literature, with original-source citations. No account needed.

By Arca

Add Arca FDA, Trials & PubMed in Claude (opens in new tab)

Filevine

Connect Claude to Filevine through the Filevine API to securely access and work with Filevine data and functionality.

By Filevine

Add Filevine in Claude (opens in new tab)

8am MyCase

Connect your MyCase practice data to Claude — look up and update matters, contacts, tasks, time, and billing without leaving your AI workspace.

By 8am

Add 8am MyCase in Claude (opens in new tab)

NetDocuments

Securely access your documents in NetDocuments

By NetDocuments

Add NetDocuments in Claude (opens in new tab)