LawVu

Operating system for in-house legal teams

Add to Claude
(opens in new tab)

LawVu is the legal operating system for in-house corporate legal teams, combining matter management, contract lifecycle management, spend, intake, documents, and a knowledge base in one unified platform.

Connect Claude to the operational data your legal team relies on every day. Search and retrieve matters and contracts in natural language, generate status summaries and reports, retrieve answers grounded in your internal legal knowledge base, create new matters or intake requests, update matter status, and create tasks - all without leaving Claude.

You can also combine LawVu data with information from other connected systems, like CRM or HR platforms, for cross-system reporting and analysis.

Access is scoped to each user's own permissions and record access in LawVu and provides a full audit trail.

Tools

  • add_contract_status_message
  • add_field_option
  • add_matter_status_message
  • create_contract
  • create_matter
  • create_matter_conversation
  • create_matter_conversation_message
  • create_matter_legal_note
  • create_task
  • delete_contract_status_message
  • delete_legal_note
  • delete_matter_conversation
  • delete_matter_conversation_message
  • delete_matter_status_message
  • explain_tool
  • get_article
  • get_contract
  • get_contract_creation_schema
  • get_matter
  • get_matter_creation_schema
  • get_my_profile
  • join_contract
  • join_matter
  • list_articles

Only use plugins from developers you trust. Anthropic does not control which tools developers make available and cannot verify that they will work as intended or that they won’t change.

View all plugins

Atlassian

Auto-connect

Search, read and update Jira, Confluence, Bitbucket, Loom and other Atlassian apps with your existing Atlassian permissions.

By Atlassian

Add Atlassian in Claude (opens in new tab)

Linear

Auto-connect

Manage issues, projects & team workflows in Linear

By Linear (Linear Orbit, Inc.)

Add Linear in Claude (opens in new tab)

ClickUp

Auto-connect

Project management & collaboration for teams & agents

By ClickUp

Add ClickUp in Claude (opens in new tab)

monday.com

Auto-connect

monday.com project management & CRM for projects, tasks, portfolios, boards, workflows, milestones, dependencies, forms, dashboards, cross-project portfolio status, and critical paths.

By monday.com

Add monday.com in Claude (opens in new tab)

Google Drive

Search, read, and upload files instantly

By Google

Add Google Drive in Claude (opens in new tab)

Microsoft 365

Access SharePoint, OneDrive, Outlook, and Teams directly in Claude

By Anthropic

Add Microsoft 365 in Claude (opens in new tab)