LawY

Efficiently work with your legal matters and documents from within Claude.

Add to Claude
(opens in new tab)

Work with your LawY matters directly from Claude. The LawY MCP server lets you read, write and move documents within your matters. Document content is indexed for both keyword and meaning-based search, helping you find relevant information and work more efficiently across large matters.

Tools

  • add_document
  • create_folder
  • list_granted_documents
  • list_granted_folders
  • list_granted_matters
  • move_document
  • read_document_text
  • read_original_document
  • request_document_upload
  • search_granted_documents
  • update_existing_document

Only use plugins from developers you trust. Anthropic does not control which tools developers make available and cannot verify that they will work as intended or that they won’t change.

View all plugins

Wispr Flow

Auto-connect

Your meetings, notes, and tasks from Wispr Flow — now native context for Claude.

Add Wispr Flow in Claude (opens in new tab)

Notion

Auto-connect

Connect your Notion workspace to search, update, and power workflows across tools

Add Notion in Claude (opens in new tab)

Atlassian

Auto-connect

Search, read and update Jira, Confluence, Bitbucket, Loom and other Atlassian apps with your existing Atlassian permissions.

Add Atlassian in Claude (opens in new tab)

HubSpot

Auto-connect

CRM context for every answer, insight, and action

Add HubSpot in Claude (opens in new tab)

Linear

Auto-connect

Manage issues, projects & team workflows in Linear

Add Linear in Claude (opens in new tab)

Granola

Auto-connect

The AI notepad for meetings, now in Claude. Ask about your notes, transcripts and meeting context.

Add Granola in Claude (opens in new tab)