Layerz: Financial Models

Budgets, forecasts, business plans and cash flow plans your agent builds and keeps as live financial models: items, formulas, dependencies, scenarios. Five skills (first session, business plan, monthly close, scenarios and cash, review and fix) on top of the hosted Layerz MCP server. Versioned, exported to standard Excel with live formulas.

Other plugins

Frontend Design

Frontend design skill for UI/UX implementation

Superpowers

Core skills library for Claude Code: TDD, debugging, collaboration patterns, and proven techniques

Code Review

Automated code review for pull requests using multiple specialized agents with confidence-based scoring

Context7

Upstash Context7 MCP server for up-to-date documentation lookup. Connects to Context7's hosted remote MCP server (https://mcp.context7.com/mcp) — no local Node.js or npx required — to pull version-specific documentation and code examples directly from source repositories into your LLM context. Authenticate with Context7 when prompted.

Code Simplifier

Agent that simplifies and refines code for clarity, consistency, and maintainability while preserving functionality

Playwright

Browser automation and end-to-end testing MCP server by Microsoft. Enables Claude to interact with web pages, take screenshots, fill forms, click elements, and perform automated browser testing workflows.