Lead Follow-Up for GoHighLevel

See which GoHighLevel leads are waiting for an answer, get a ready SMS or email for each one, and send only what you approve. Also finds leads that went quiet, sets reminders and shows who replied. You get all MakeBox tools for GoHighLevel, not only lead follow-up: more than 700 actions for contacts, conversations, calendars, deals, workflows, invoices, emails, social posts and more. One MakeBox plan covers all the tools and all MakeBox plugins for GoHighLevel.

Add to Claude
(opens in new tab)

What’s included

  • Makebox GhlConnects to mcp.makebox.ai

  • check-follow-up-resultsShow which GoHighLevel follow-up messages were delivered, which failed and who wrote back. Use when someone asks did they reply, was my SMS delivered, or how did the follow-ups go.
  • find-waiting-leadsFind GoHighLevel leads who are waiting for an answer, with their last message and how long they have waited. Use when someone asks who is waiting, who they forgot to answer, about unanswered messages,…
  • more-gohighlevel-toolsRead or change any other part of GoHighLevel than lead follow-up, and show everything MakeBox can do there. Use when no other installed skill fits, always before the first tool call, also for a short…
  • revive-quiet-leadsFind GoHighLevel leads who stopped answering and write one short message to bring each of them back, sent only after approval. Use when someone asks about cold, dead, old or ghosted leads, re-engageme…
  • set-follow-up-remindersAdd follow-up reminders as tasks on GoHighLevel contacts, with a clear title, date and time. Use when someone wants the next follow-up with one or more leads planned, or no lead forgotten.
  • write-follow-upsWrite a reply or follow-up to a lead or customer as an SMS or email, one or many, show it for approval, then send it from GoHighLevel and check delivery. Use when someone asks to follow up with leads,…
View all plugins

HubSpot

Auto-connect

CRM context for every answer, insight, and action

Add HubSpot in Claude (opens in new tab)

Small Business

Pre-built small business workflows to help you run and grow your business. Supports a majority of the tools you already use. You approve every step that touches money or customers. Install and then ask Claude to help you get onboarded.

Add Small Business in Claude (opens in new tab)

ClickUp

Auto-connect

Project management & collaboration for teams & agents

Add ClickUp in Claude (opens in new tab)

monday.com

Auto-connect

monday.com project management & CRM for projects, tasks, portfolios, boards, workflows, milestones, dependencies, forms, dashboards, cross-project portfolio status, and critical paths.

Add monday.com in Claude (opens in new tab)

Gmail

Draft replies, summarize threads, & search your inbox

Add Gmail in Claude (opens in new tab)

Microsoft 365

Access SharePoint, OneDrive, Outlook, and Teams directly in Claude

Add Microsoft 365 in Claude (opens in new tab)