Leadfeeder

Turn website visitor signals into pipeline. Six Leadfeeder-powered skills — Getting Started, Daily Visitor Brief, Visitor Company Brief, Outreach Companion, Find My Buyer, and Add to Pipeline — let you identify high-intent accounts, research buyers, find the right contacts, personalise outreach, and add companies to your lists, all from within Claude. New here? Type "Set up my Leadfeeder brief" to run a 30-second readiness check first.

Add to Claude
(opens in new tab)

The Leadfeeder plugin turns the companies visiting your website into pipeline without leaving Claude. Leadfeeder shows you which companies are on your site and how well they fit your ideal customer. With the plugin, you can ask Claude to identify high-intent accounts, research buyers, find the right contacts, personalise outreach, and add companies to your lists.

Six skills cover the work from first signal to saved account. Getting Started runs a 30-second readiness check. Daily Visitor Brief surfaces the high-intent accounts on your site. Visitor Company Brief researches a company that visited. Find My Buyer finds the right contacts there. Outreach Companion helps you personalise your outreach. Add to Pipeline adds companies to your Leadfeeder lists. The plugin also includes the Leadfeeder connector, which gives Claude access to your Leadfeeder data.

How to use:
Install the plugin and sign in with your own Leadfeeder account. New here? Type “Set up my Leadfeeder brief” to run the readiness check first. Then describe what you want and Claude picks the right skill, whether that’s a brief on today’s visitors, research on a company that visited, the right contacts to reach, or a draft of personalised outreach.

What’s included

  • a-getting-startedOne-time setup and readiness check for the Leadfeeder plugin — confirms the account is configured, checks that ICPs exist, verifies website visitors are actually being tracked, and then runs a sample…
  • add-to-pipelineTag a company and/or add it to a list in Leadfeeder. Use this skill when the user wants to action a company — "tag Acme as Hot Lead", "add Acme to my DACH-Enterprise list", "mark Acme as Tier-1", "put…
  • daily-visitor-briefBuild a prioritised daily brief of website visitor companies from Leadfeeder, ranked by ICP fit and engagement signal. Use this skill when the user asks "what should I work on today", "show me today's…
  • find-my-buyerIdentify the best 1–5 contacts to reach out to at a named company, ranked by Buyer Persona fit and visit identification, plus a buying-committee coverage read showing which departments are covered and…
  • outreach-companionPull visit context and recent signals for a named contact or company and return structured talking points for outreach. Use this skill when the user wants to prepare a personalised message — "draft ou…
  • visitor-company-briefProduce a deep, structured company brief on a single named company from Leadfeeder — firmographics, engagement history, contacts on file, recent intent signals, and a recommended next move. Use this s…
View all plugins

HubSpot

Auto-connect

CRM context for every answer, insight, and action

Add HubSpot in Claude (opens in new tab)

Shopify

Build, manage, and analyze your Shopify store

Add Shopify in Claude (opens in new tab)

Firecrawl

Search and extract web data

Add Firecrawl in Claude (opens in new tab)

monday.com

Auto-connect

monday.com project management & CRM for projects, tasks, portfolios, boards, workflows, milestones, dependencies, forms, dashboards, cross-project portfolio status, and critical paths.

Add monday.com in Claude (opens in new tab)

Playwright

Browser automation and end-to-end testing MCP server by Microsoft. Enables Claude to interact with web pages, take screenshots, fill forms, click elements, and perform automated browser testing workflows.

Add Playwright in Claude (opens in new tab)

Small Business

Pre-built small business workflows to help you run and grow your business. Supports a majority of the tools you already use. You approve every step that touches money or customers. Install and then ask Claude to help you get onboarded.

Add Small Business in Claude (opens in new tab)