Leadfeeder

Find, enrich, and act on the companies on your site

Add to Claude
(opens in new tab)

Leadfeeder shows you which companies are visiting your website and how well they fit your ideal customer. Connect Leadfeeder to Claude and just ask: find the right-fit companies showing interest this week, see what they viewed, enrich them with the right contacts, build and tag lists, and check your usage — all in plain language. Start from the demand your website already creates, not a cold database. You sign in with your own Leadfeeder account and stay in control of what the assistant can do.

Leadfeeder provides business contact data from its B2B database, built from publicly available sources. The legal basis for processing this personal data is Leadfeeder's legitimate interests (Art. 6(1)(f) GDPR) in providing and marketing our services to our users and clients. Individuals can request removal, object to processing, or opt out at https://privacycockpit.leadfeeder.com/ or by contacting privacy@leadfeeder.com. More information available on our Privacy Center: https://www.leadfeeder.com/privacy/privacy-center/

Tools

  • add_company_to_lists
  • add_contact_to_lists
  • assign_tags_to_company
  • create_company_enrichment_job
  • create_custom_field
  • create_find_contact_data_job
  • create_list
  • create_tag
  • create_web_visits_custom_feed
  • delete_custom_field
  • delete_list
  • delete_tag
  • delete_web_visits_custom_feed
  • enrich_ip
  • estimate_company_enrichment_job
  • estimate_find_contact_data_job
  • get_account_info
  • get_buyer_persona
  • get_buyer_personas
  • get_campaign
  • get_campaign_stats
  • get_campaigns
  • get_companies_by_ids
  • get_company

Only use plugins from developers you trust. Anthropic does not control which tools developers make available and cannot verify that they will work as intended or that they won’t change.

View all plugins

HubSpot

Auto-connect

CRM context for every answer, insight, and action

By HubSpot

Add HubSpot in Claude (opens in new tab)

Shopify

Build, manage, and analyze your Shopify store

By Shopify

Add Shopify in Claude (opens in new tab)

monday.com

Auto-connect

monday.com project management & CRM for projects, tasks, portfolios, boards, workflows, milestones, dependencies, forms, dashboards, cross-project portfolio status, and critical paths.

By monday.com

Add monday.com in Claude (opens in new tab)

Small Business

Pre-built small business workflows to help you run and grow your business. Supports a majority of the tools you already use. You approve every step that touches money or customers. Install and then ask Claude to help you get onboarded.

Skills · anthropics/knowledge-work-plugins

Add Small Business in Claude (opens in new tab)

Retiring January 2027. Send QuickBooks invoices, estimates, payment links; get reports, bills, customers, leads, payroll, benchmarks and loans. Move to Intuit QuickBooks to keep working in Claude.

By Intuit QuickBooks

Add [Retiring] Intuit QuickBooks in Claude (opens in new tab)

Apollo.io

Auto-connect

Find leads by hiring and funding signals, enrich contacts, and manage outreach sequences

By Apollo.io

Add Apollo.io in Claude (opens in new tab)