LeanData MCP

Connect Claude to LeanData to administer pools, manage meetings, and audit routing.

Add to Claude
(opens in new tab)

Run LeanData conversationally. The LeanData MCP connects Claude to LeanData Orchestration and Scheduling: Claude does the reasoning, and LeanData enforces your rules and permissions throughout.

What admins can do:

- Manage who gets work: add or remove pool members, take a rep out of rotation, give a rep their turn back, and change a rep’s share, count, or place

- Set up and change pools: create, copy, and delete pools, and edit settings, distribution, capping, membership rules, and pool managers

- Find out what happened to a record: explain how a record was routed, trace its history, and confirm a notification or meeting happened

- Run scheduling operations: check live availability, route and book meetings, reassign meetings, approve credit requests, find broken calendar connections, and pull meeting metrics

- Manage BookIt users: invite reps, change their product access, and offboard them from every pool

What reps can do:

- Get their booking links, check their availability, and look up their meetings

- Reschedule or cancel a meeting, or request a credit for a no-show

Example prompts:

- “Take Jordan out of rotation while she’s on PTO next week.”

- “Why did the jane.doe@acme.com lead go to Alex?”

- “Copy West SMB as West Mid-Market and turn on weighting.”

- “Remove Sam from every round robin pool he’s in.”

- “List users with a broken calendar connection.”

- “Give me my booking link for the 30-minute intro meeting.”

View all plugins

Google Calendar

Manage your schedule and coordinate meetings effortlessly

By Google

Add Google Calendar in Claude (opens in new tab)

Microsoft 365

Access SharePoint, OneDrive, Outlook, and Teams directly in Claude

By Anthropic

Add Microsoft 365 in Claude (opens in new tab)

HubSpot

Auto-connect

CRM context for every answer, insight, and action

By HubSpot

Add HubSpot in Claude (opens in new tab)

Wispr Flow

Auto-connect

Your meetings, notes, and tasks from Wispr Flow — now native context for Claude.

By Wispr Flow

Add Wispr Flow in Claude (opens in new tab)

Apollo.io

Auto-connect

Find leads by hiring and funding signals, enrich contacts, and manage outreach sequences

By Apollo.io

Add Apollo.io in Claude (opens in new tab)

Clarify

Query your CRM. Create records. Ask anything.

By Clarify

Add Clarify in Claude (opens in new tab)