Learn with Coursera

Turn any learning intent into a personalized Coursera experience. Asks three quick questions (topic, familiarity, preferred format), searches Coursera's catalog, and delivers the right next step — a course, hands-on project, short video, or live roleplay — then maps a path forward. Requires the Coursera connector for catalog tools.

  • Install in
  • Plugin source View source
  • Installs 292

Turn any learning goal into a personalized Coursera experience. This plugin acts as an AI learning advisor: it asks three quick diagnostic questions to understand your topic, current skill level, and preferred way to learn, then searches Coursera's catalog and delivers the right resource — a structured course, hands-on project, short video, or live roleplay session. After delivering content, it maps a personalized learning path forward based on your professional context and goals.

The plugin works in three steps. First, it diagnoses your needs by asking about your topic and how it applies to your role, your familiarity level (from "brand new" to "solid, want more"), and your preferred learning format. Then it searches and delivers matching content from Coursera's catalog in real time. Finally, a Path Finder step reviews course curricula, validates fit for your role, and recommends a concrete next step — with ratings, key topics, and a reason the course fits your specific situation.

How to use: Express any learning intent naturally — try prompts like "Teach me SQL for product management," "I want to get better at negotiation," "Help me prepare for a cloud certification," or "I need a real foundation in Python — I keep using AI but don't understand what's happening." The plugin activates automatically when it detects a learning goal. Requires the Coursera connector to be enabled for catalog search and content delivery.

Other plugins

Frontend Design

Frontend design skill for UI/UX implementation

Superpowers

Core skills library for Claude Code: TDD, debugging, collaboration patterns, and proven techniques

Code Review

Automated code review for pull requests using multiple specialized agents with confidence-based scoring

Context7

Upstash Context7 MCP server for up-to-date documentation lookup. Connects to Context7's hosted remote MCP server (https://mcp.context7.com/mcp) — no local Node.js or npx required — to pull version-specific documentation and code examples directly from source repositories into your LLM context. Authenticate with Context7 when prompted.

Code Simplifier

Agent that simplifies and refines code for clarity, consistency, and maintainability while preserving functionality

Playwright

Browser automation and end-to-end testing MCP server by Microsoft. Enables Claude to interact with web pages, take screenshots, fill forms, click elements, and perform automated browser testing workflows.