Learning Commons

K-12 standards, skills, and learning progressions

Add to Claude
(opens in new tab)

Connect Learning Commons to Claude to align with all 50 states’ academic standards, break them into granular learning components, and trace learning progressions. Generate more precise, standards-aligned instructional content that supports coherent learning and reflects educational best practices and learning science.

Tools

  • find_learning_components_from_standard
  • find_standards_progression_from_standard
  • find_standard_statement

Only use plugins from developers you trust. Anthropic does not control which tools developers make available and cannot verify that they will work as intended or that they won’t change.

View all plugins

Vercel

Auto-connect

Analyze, debug, and manage projects and deployments

By Vercel

Add Vercel in Claude (opens in new tab)

Context7

Up-to-date docs for LLMs and AI code editors

By Context7

Add Context7 in Claude (opens in new tab)

Stripe

Payment processing and financial infrastructure tools

By Stripe

Add Stripe in Claude (opens in new tab)

Microsoft Learn

Search trusted Microsoft docs to power your development

By Microsoft

Add Microsoft Learn in Claude (opens in new tab)

Exa

Auto-connect

Web Search + Code Docs Search

By Exa

Add Exa in Claude (opens in new tab)

Jotform

Create forms, surveys, quizzes & analyze submissions

By Jotform

Add Jotform in Claude (opens in new tab)