dot.

Get feedback on anything you build in Claude.

Add to Claude
(opens in new tab)

Build something in Claude. Get feedback in seconds. Say "add dot. feedback to my artifact" and Claude creates a shareable review link — anyone can click anywhere on the page to leave pinned comments. No deploy, no signup for reviewers, no switching tabs. Works with Claude artifacts, Vercel previews, Lovable, v0, or any URL. You can also ask Claude to check your feedback or list your projects without leaving the conversation.

Tools

  • create_review_link
  • list_projects
  • get_feedback

Only use plugins from developers you trust. Anthropic does not control which tools developers make available and cannot verify that they will work as intended or that they won’t change.

View all plugins

Shopify

Build, manage, and analyze your Shopify store

By Shopify

Add Shopify in Claude (opens in new tab)

HubSpot

Auto-connect

CRM context for every answer, insight, and action

By HubSpot

Add HubSpot in Claude (opens in new tab)

Firecrawl

Search and extract web data

By Firecrawl

Add Firecrawl in Claude (opens in new tab)

Netlify

Create, deploy, manage, and secure websites on Netlify.

By Netlify

Add Netlify in Claude (opens in new tab)

Lovable

Auto-connect

Build, iterate, inspect, and deploy Lovable apps

By Lovable

Add Lovable in Claude (opens in new tab)

Gamma

Create presentations, docs, socials, and sites with AI

By Gamma

Add Gamma in Claude (opens in new tab)