Leeward Product Management Toolkit

Product management (PM) skills, commands and agents for the whole job: market research, competitive analysis, strategy, pricing, launch planning, PRDs, sprint planning, OKRs, stakeholder updates and adversarial review.

Other plugins

Frontend Design

Frontend design skill for UI/UX implementation

Superpowers

Core skills library for Claude Code: TDD, debugging, collaboration patterns, and proven techniques

Code Review

Automated code review for pull requests using multiple specialized agents with confidence-based scoring

Context7

Upstash Context7 MCP server for up-to-date documentation lookup. Connects to Context7's hosted remote MCP server (https://mcp.context7.com/mcp) — no local Node.js or npx required — to pull version-specific documentation and code examples directly from source repositories into your LLM context. Authenticate with Context7 when prompted.

Code Simplifier

Agent that simplifies and refines code for clarity, consistency, and maintainability while preserving functionality

Playwright

Browser automation and end-to-end testing MCP server by Microsoft. Enables Claude to interact with web pages, take screenshots, fill forms, click elements, and perform automated browser testing workflows.