Legal

Speed up contract review, NDA triage, and compliance workflows for in-house legal teams. Draft legal briefs, organize precedent research, and manage institutional knowledge.

Add to Claude
(opens in new tab)

Legal automates contract review, NDA triage, compliance workflows, legal briefings, and templated responses — all configurable to your organization's playbook and risk tolerances. Built for commercial counsel, product counsel, privacy/compliance, and litigation support teams.

Use /review-contract to review contracts clause-by-clause against your configured negotiation playbook, with GREEN/YELLOW/RED flags and specific redline suggestions. Use /triage-nda for rapid NDA pre-screening that categorizes incoming NDAs for standard approval, counsel review, or full review.

Check vendor agreement status with /vendor-check, generate contextual briefings with /brief (daily briefs, topic research, or incident response), and create templated responses for common inquiries like data subject requests and discovery holds with /respond.

Configure your playbook in a local settings file to define standard positions, acceptable ranges, and escalation triggers. Connect your document management, chat, and project tracking tools via MCP for richer context. All outputs should be reviewed by licensed attorneys.

What’s included

  • briefGenerate contextual briefings for legal work — daily summary, topic research, or incident response. Use when starting your day and need a scan of legal-relevant items across email, calendar, and contr…
  • compliance-checkRun a compliance check on a proposed action, product feature, or business initiative, surfacing applicable regulations, required approvals, and risk areas. Use when launching a feature that touches pe…
  • legal-responseGenerate a response to a common legal inquiry using configured templates, with built-in escalation checks for situations that shouldn't use a templated reply. Use when responding to data subject reque…
  • legal-risk-assessmentAssess and classify legal risks using a severity-by-likelihood framework with escalation criteria. Use when evaluating contract risk, assessing deal exposure, classifying issues by severity, or determ…
  • meeting-briefingPrepare structured briefings for meetings with legal relevance and track resulting action items. Use when preparing for contract negotiations, board meetings, compliance reviews, or any meeting where…
  • review-contractReview a contract against your organization's negotiation playbook — flag deviations, generate redlines, provide business impact analysis. Use when reviewing vendor or customer agreements, when you ne…
View all plugins

Google Drive

Search, read, and upload files instantly

Add Google Drive in Claude (opens in new tab)

Microsoft 365

Access SharePoint, OneDrive, Outlook, and Teams directly in Claude

Add Microsoft 365 in Claude (opens in new tab)

Slack

Auto-connect

Send messages, create canvases, and fetch Slack data

Add Slack in Claude (opens in new tab)

Notion

Auto-connect

Connect your Notion workspace to search, update, and power workflows across tools

Add Notion in Claude (opens in new tab)

Atlassian

Auto-connect

Search, read and update Jira, Confluence, Bitbucket, Loom and other Atlassian apps with your existing Atlassian permissions.

Add Atlassian in Claude (opens in new tab)

Vercel

Auto-connect

Analyze, debug, and manage projects and deployments

Add Vercel in Claude (opens in new tab)