Legal Brain Agent

日本最大級の法律データベースを基盤にした、法務特化AIエージェント

Add to Claude
(opens in new tab)

「LegalBrain エージェント」MCPサーバーを使うと、Claudeから日本屈指の法律データベースに直接アクセスできます。法令・判例・書籍・ガイドラインといった膨大な情報源を横断的に検索し、複雑な調査や作業を自律的に進める、法務に特化したAIエージェントです。

「LegalBrain エージェント」のすべての出力には出典が明記され、信頼性の高い情報源に基づくため、実務でそのまま使える根拠のある回答が得られます。

さらに、その回答をもとに、法的書面、経営陣向けの報告書、交渉資料、社内規程といった文書をClaude上で作成することもできます。

※ご利用には、LegalBrain エージェントのご契約(有料)が必要です。

The Legal Brain Agent MCP server enables lawyers and corporate legal professionals to access Japan's top legal database directly from Claude, providing a legal-specialized AI agent that autonomously executes complex tasks. Developed by Bengo4.com, Japan's leading legal platform, it cross-searches vast information sources including statutes, case law, books, and guidelines. All outputs include citations and are grounded in highly reliable sources, delivering substantiated answers that are practical for real-world legal work. Based on those answers, users can also draft practical documents directly within Claude, such as reports for executives, negotiation materials, and internal regulations.

Tools

  • ask_legalbrain

Only use plugins from developers you trust. Anthropic does not control which tools developers make available and cannot verify that they will work as intended or that they won’t change.

View all plugins

Vercel

Auto-connect

Analyze, debug, and manage projects and deployments

Add Vercel in Claude (opens in new tab)

Context7

Up-to-date docs for LLMs and AI code editors

Add Context7 in Claude (opens in new tab)

Stripe

Payment processing and financial infrastructure tools

Add Stripe in Claude (opens in new tab)

CoCounsel Legal

Thomson Reuters CoCounsel Legal, in Claude

Add CoCounsel Legal in Claude (opens in new tab)

Litigation Legal

Manages the litigation portfolio — matters, deadlines, holds, demands, outside counsel — and does the work: claim charts (patent and civil), chronologies, depo prep, privilege logs, brief drafting. Adapts to how you work litigation: in-house, firm, or solo.

Add Litigation Legal in Claude (opens in new tab)

Midpage Legal Research

Research US case law, statutes, and regulations, plus live dockets from federal and state courts.

Add Midpage Legal Research in Claude (opens in new tab)