Legal Builder Hub

Finds, evaluates, and installs community legal skills — with a security review gate before anything lands in your environment.

Add to Claude
(opens in new tab)

What’s included

  • auto-updaterCheck installed community skills for updates. Shows a diff and requires explicit approval before applying. Use when the user says "check for updates", "update my skills", "anything new for my installe…
  • cold-start-interviewPractice-profile interview that recommends and installs a starter pack of community legal skills. This IS the cold start for the whole ecosystem — it asks what kind of lawyer you are and recommends wh…
  • customizeGuided customization of your Legal Builder Hub profile — change one thing without re-running the whole cold-start interview. Adjust practice profile, installed starter pack, watched registries, update…
  • disableDisable a community skill installed through the hub without removing its files. Use when the user wants to temporarily quiet a community skill ("disable [skill]"), stop its hooks from firing while kee…
  • registry-browserSearch watched registries for community legal skills, showing matches with descriptions and offering to show the full SKILL.md before install. Use when the user says "browse", "search skills", "find a…
  • related-skills-surfacerSuggest community skills based on recent activity in other plugins. Checks whether the community has built something relevant to a task and mentions it once, non-intrusively. Use when the user says "i…

  • registry-syncPeriodic check of watched registries for new and updated skills. Posts notifications per update preferences. Trigger: "sync registries", "anything new", or on schedule.
View all plugins

Figma

Auto-connect

Generate diagrams and better code from Figma context

Add Figma in Claude (opens in new tab)

Superpowers

Core skills library for Claude Code: TDD, debugging, collaboration patterns, and proven techniques

Add Superpowers in Claude (opens in new tab)

Supabase

Auto-connect

Manage databases, authentication, and storage

Add Supabase in Claude (opens in new tab)

Cloudflare

Build websites and applications, and manage your Cloudflare account

Add Cloudflare in Claude (opens in new tab)

Design

Accelerate design workflows — critique, design system management, UX writing, accessibility audits, research synthesis, and dev handoff. From exploration to pixel-perfect specs.

Add Design in Claude (opens in new tab)

Playwright

Browser automation and end-to-end testing MCP server by Microsoft. Enables Claude to interact with web pages, take screenshots, fill forms, click elements, and perform automated browser testing workflows.

Add Playwright in Claude (opens in new tab)