Legal Clinic

Sets up the clinic, onboards students, runs structured intake, tracks deadlines with malpractice-aware caution, and hands off cases at semester end — built within ABA Formal Op. 512.

Add to Claude
(opens in new tab)

What’s included

  • build-guideHelp a clinic supervisor author a practice-area guide that configures how student-facing skills behave — intake questions, pedagogy posture (assist / guide / teach), review gates, cross-plugin checks,…
  • client-comms-logLog a client communication — call, email, text, letter, in-person, voicemail. Append-only per-case record with dated entries, direction, medium, summary, action items. Works alongside /client-letter a…
  • client-intakeStructured intake — practice-area templates, cross-area issue spotting, conflict flags, and triage classification. Produces a formatted case summary the student analyzes and the professor reviews. Doe…
  • client-letterRoutine client correspondence from templates — appointment confirmations, document requests, brief "we filed it" updates. Plain language, required elements, supervision routing. NOT substantive advice…
  • cold-start-interviewProfessor's one-time clinic setup — practice areas, jurisdiction, supervision style (formal review queue / configurable flags / lighter-touch), and handbook/rules upload. Writes CLAUDE.md so every oth…
  • customizeGuided customization of your legal clinic profile — change one thing without re-running the whole cold-start interview. Adjust clinic profile, jurisdiction, supervision style, practice-area templates,…
View all plugins

Notion

Auto-connect

Connect your Notion workspace to search, update, and power workflows across tools

Add Notion in Claude (opens in new tab)

Atlassian

Auto-connect

Search, read and update Jira, Confluence, Bitbucket, Loom and other Atlassian apps with your existing Atlassian permissions.

Add Atlassian in Claude (opens in new tab)

Linear

Auto-connect

Manage issues, projects & team workflows in Linear

Add Linear in Claude (opens in new tab)

ClickUp

Auto-connect

Project management & collaboration for teams & agents

Add ClickUp in Claude (opens in new tab)

Zoom for Claude

Auto-connect

Search, recap, and act on your Zoom meetings

Add Zoom for Claude in Claude (opens in new tab)

monday.com

Auto-connect

monday.com project management & CRM for projects, tasks, portfolios, boards, workflows, milestones, dependencies, forms, dashboards, cross-project portfolio status, and critical paths.

Add monday.com in Claude (opens in new tab)