Legal Data Hunter

Search 23M+ legal docs in 160+ jurisdictions.

Add to Claude
(opens in new tab)

Legal Data Hunter is trying to build the world's first omni-jurisdictional legal database, giving Claude access to 23M+ documents from 160+ jurisdictions in one MCP server. We ingest directly from official registries : Légifrance, EUR-Lex, BOE, RIS, the Bundesgerichtshof, the European Court of Human Rights, and 180+ more, covering EU consolidated law, supreme and constitutional court case law, and official doctrine. Resolve loose citations (ECLI, CELEX, case numbers), search with hybrid semantic + keyword filters, and fetch full document text. Authoritative primary sources only, no scraped web copy.

Tools

  • search
  • resolve_reference
  • get_document
  • discover_countries
  • discover_sources
  • get_filters
  • report_source_issue

Only use plugins from developers you trust. Anthropic does not control which tools developers make available and cannot verify that they will work as intended or that they won’t change.

View all plugins

Vercel

Auto-connect

Analyze, debug, and manage projects and deployments

By Vercel

Add Vercel in Claude (opens in new tab)

Context7

Up-to-date docs for LLMs and AI code editors

By Context7

Add Context7 in Claude (opens in new tab)

Stripe

Payment processing and financial infrastructure tools

By Stripe

Add Stripe in Claude (opens in new tab)

Microsoft Learn

Search trusted Microsoft docs to power your development

By Microsoft

Add Microsoft Learn in Claude (opens in new tab)

CourtListener

Legal research across millions of court records

By Free Law Project

Add CourtListener in Claude (opens in new tab)

Lawstronaut

52+ million verified legal records, sourced directly from official authorities.

By Lawstronaut

Add Lawstronaut in Claude (opens in new tab)