LegalZoom

LegalZoom Plugin - AI-powered business legal assistance with contract review and attorney consultation

  • Install in
  • Plugin source View source
  • Installs 4,371

AI-powered legal assistance for business and personal needs. The LegalZoom plugin provides contract review with automated risk assessment, identifies critical clauses and potential issues using a RED/YELLOW/GREEN risk framework, and connects you to LegalZoom's network of licensed attorneys when professional expertise is needed. All AI-generated analysis includes confidence scores and clear disclaimers that it does not constitute legal advice.

The /review-contract command analyzes contracts in PDF, DOCX, or pasted text. It classifies the agreement type, extracts the governing jurisdiction, and evaluates key provisions — liability, IP, confidentiality, payment terms, and more — flagging clauses that need negotiation and recommending attorney review when warranted.

The attorney-assist skill connects you directly to a LegalZoom attorney with full conversation context. It verifies your plan entitlements, matches you with the right legal specialty, compiles relevant documentation, and shows real-time attorney availability with named professionals and specific time slots. Requires a LegalZoom Business Attorney Plan.

How to use: Paste or attach a contract and type /review-contract to get an AI-driven risk assessment. After reviewing the analysis, use the attorney-assist skill to schedule a consultation with a licensed attorney for any flagged issues. You can also ask questions like "Review this NDA for red flags" or "What are the liability risks in this agreement?"

Other plugins

Frontend Design

Frontend design skill for UI/UX implementation

Superpowers

Core skills library for Claude Code: TDD, debugging, collaboration patterns, and proven techniques

Code Review

Automated code review for pull requests using multiple specialized agents with confidence-based scoring

Context7

Upstash Context7 MCP server for up-to-date documentation lookup. Connects to Context7's hosted remote MCP server (https://mcp.context7.com/mcp) — no local Node.js or npx required — to pull version-specific documentation and code examples directly from source repositories into your LLM context. Authenticate with Context7 when prompted.

Code Simplifier

Agent that simplifies and refines code for clarity, consistency, and maintainability while preserving functionality

Playwright

Browser automation and end-to-end testing MCP server by Microsoft. Enables Claude to interact with web pages, take screenshots, fill forms, click elements, and perform automated browser testing workflows.