LegalZoom

Attorney guidance & tools for business & personal needs

Add to Claude
(opens in new tab)

AI-powered document review meets attorney guidance. Connect to LegalZoom for real-time scans of legal documents to identify critical risks and important clauses, advise on when to engage an attorney, and share notes in advance—all within one workflow. When matters require professional expertise, users will be routed directly into LegalZoom's network of vetted attorneys for timely, jurisdiction-specific guidance. From contract questions to small business matters, LegalZoom helps users get the right support quickly and securely.

Tools

  • check-attorney-consultation-entitlements
  • get_consultation_topics
  • get_valid_locations
  • get_attorney_availability
  • request_attorney_review
  • attach_document_to_attorney_review
  • prepare_document_upload
  • add-bap-to-cart

Only use plugins from developers you trust. Anthropic does not control which tools developers make available and cannot verify that they will work as intended or that they won’t change.

View all plugins

Google Drive

Search, read, and upload files instantly

Add Google Drive in Claude (opens in new tab)

Microsoft 365

Access SharePoint, OneDrive, Outlook, and Teams directly in Claude

Add Microsoft 365 in Claude (opens in new tab)

Slack

Auto-connect

Send messages, create canvases, and fetch Slack data

Add Slack in Claude (opens in new tab)

Notion

Auto-connect

Connect your Notion workspace to search, update, and power workflows across tools

Add Notion in Claude (opens in new tab)

Atlassian

Auto-connect

Search, read and update Jira, Confluence, Bitbucket, Loom and other Atlassian apps with your existing Atlassian permissions.

Add Atlassian in Claude (opens in new tab)

Linear

Auto-connect

Manage issues, projects & team workflows in Linear

Add Linear in Claude (opens in new tab)