Legistry

Gründung, Buchführung und Jahresabschluss für GmbH und UG: Buchungen und Belege nachschlagen, Rechnungen schreiben und Meldungen an Finanzamt und Gewerbeamt vorbereiten.

Add to Claude
(opens in new tab)

Legistry übernimmt Gründung, Buchführung und Steuern für Kapitalgesellschaften in Deutschland. Mit diesem Konnektor arbeitet Claude mit den Daten Ihrer GmbH oder UG in Legistry, mit Ihren Rechten und nur für die Gesellschaften, auf die Sie Zugriff haben.

Was Claude kann:

- Buchführung: Konten, Kontoblätter, Postenlisten, offene Posten, Bankkonten und Zahlungen einsehen und Zahlungen aus Kontoauszügen erfassen.

- Rechnungen und Mahnungen: Rechnungen und Gutschriften ausstellen, offene Rechnungen einsehen und Mahnungen erstellen.

- Dokumente: Belege, Verträge und Bescheide suchen, lesen und benennen sowie Arbeits-, Darlehens- und Managementverträge und Gesellschafterbeschlüsse entwerfen.

- Gewerbemeldungen: Gewerbeanmeldungen, -ummeldungen und -abmeldungen ausfüllen und zur Unterschrift versenden.

- Steuern: den Fragebogen zur steuerlichen Erfassung ausfüllen, ELSTER-Vorgänge einsehen und Nachrichten an das Finanzamt vorbereiten.

- Gründung: Notar-Vorgänge, Eröffnungsbilanzen und Einträge im Transparenzregister vorbereiten.

- Recherche: Handelsregister, Finanzämter, Notare, Banken, Staaten und Domains durchsuchen.

Lesende Werkzeuge ruft Claude ohne Rückfrage auf, vor jeder Änderung, etwa dem Ausstellen einer Rechnung oder dem Versand eines Unterschriftslinks, fragt Claude Sie um Erlaubnis. Legistry führt keine Überweisungen aus. Zahlungen werden nur als Buchungen aus Kontoauszügen erfasst.

Voraussetzung ist ein Konto bei Legistry mit mindestens einer Gesellschaft.

Tools

  • calculate
  • check_domain_availability
  • create_arbeitsvertrag
  • create_bankkonto
  • create_darlehensvertrag
  • create_eroeffnungsbilanz
  • create_gesellschafterbeschluss
  • create_gewerbeabmeldung
  • create_gewerbeanmeldung
  • create_gewerbeanmeldung_unterzeichnung_link
  • create_gewerbeummeldung
  • create_mahnung
  • create_managementvertrag
  • create_mandant
  • create_notar_vorgang
  • create_rechnung
  • create_sonstige_nachricht
  • create_steuerliche_erfassung
  • create_transparenzregistereintrag
  • create_zahlung
  • finalize_arbeitsvertrag
  • finalize_darlehensvertrag
  • finalize_gesellschafterbeschluss
  • finalize_managementvertrag

Only use plugins from developers you trust. Anthropic does not control which tools developers make available and cannot verify that they will work as intended or that they won’t change.

View all plugins

Wispr Flow

Auto-connect

Your meetings, notes, and tasks from Wispr Flow — now native context for Claude.

Add Wispr Flow in Claude (opens in new tab)

Notion

Auto-connect

Connect your Notion workspace to search, update, and power workflows across tools

Add Notion in Claude (opens in new tab)

Atlassian

Auto-connect

Search, read and update Jira, Confluence, Bitbucket, Loom and other Atlassian apps with your existing Atlassian permissions.

Add Atlassian in Claude (opens in new tab)

HubSpot

Auto-connect

CRM context for every answer, insight, and action

Add HubSpot in Claude (opens in new tab)

Linear

Auto-connect

Manage issues, projects & team workflows in Linear

Add Linear in Claude (opens in new tab)

Granola

Auto-connect

The AI notepad for meetings, now in Claude. Ask about your notes, transcripts and meeting context.

Add Granola in Claude (opens in new tab)