Legora

Ask legal questions and get grounded answers with citations.

Add to Claude
(opens in new tab)

Bring Legora’s legal intelligence into Claude. The Legora MCP server supports legal questions and jurisdiction-scoped research using Legora’s legal research capabilities where available. Claude can ask Legora a question and receive a grounded text answer with links back to Legora for citations, source review, and auditability.

Tools

  • ask_legora

Only use plugins from developers you trust. Anthropic does not control which tools developers make available and cannot verify that they will work as intended or that they won’t change.

View all plugins

Arca FDA, Trials & PubMed

Free biomedical research and regulatory intelligence: FDA guidance, warning letters, drug labels, device approvals & scientific literature, with original-source citations. No account needed.

By Arca

Add Arca FDA, Trials & PubMed in Claude (opens in new tab)

Clio

Research the law, analyze dockets and develop case strategy with Clio Library and Clio Docket, with citations back to the sources.

By Themis Solutions Inc. (DBA Clio)

Add Clio in Claude (opens in new tab)

DocSend

Manage data rooms, track engagement, and move deals forward with Dropbox DocSend in Claude

By Dropbox DocSend

Add DocSend in Claude (opens in new tab)

Airwallex

Manage global finances

By Airwallex

Add Airwallex in Claude (opens in new tab)

Zoho Sign

Zoho Sign MCP Server lets AI assistants manage document signing workflows using natural language.

By Zoho Corporation

Add Zoho Sign in Claude (opens in new tab)

SpotDraft

Search, review, and manage contracts from your SpotDraft workspace, right inside Claude.

By SpotDraft

Add SpotDraft in Claude (opens in new tab)