lemlist

AI agents find signals, enrich leads, enable outreach

Add to Claude
(opens in new tab)

Manage lemlist campaigns, search leads, analyze performance - all through natural conversation.

Tools

  • create_campaign_with_sequence
  • get_campaign_details
  • get_campaign_sequences
  • get_inbox_conversations
  • get_lemleads_filters
  • get_settings
  • lemleads_search
  • load_skill
  • push_leads_to_contacts
  • search_help_center

Only use plugins from developers you trust. Anthropic does not control which tools developers make available and cannot verify that they will work as intended or that they won’t change.

View all plugins

HubSpot

Auto-connect

CRM context for every answer, insight, and action

By HubSpot

Add HubSpot in Claude (opens in new tab)

Apollo.io

Auto-connect

Find leads by hiring and funding signals, enrich contacts, and manage outreach sequences

By Apollo.io

Add Apollo.io in Claude (opens in new tab)

Gmail

Draft replies, summarize threads, & search your inbox

By Google

Add Gmail in Claude (opens in new tab)

Microsoft 365

Access SharePoint, OneDrive, Outlook, and Teams directly in Claude

By Anthropic

Add Microsoft 365 in Claude (opens in new tab)

Slack

Auto-connect

Send messages, create canvases, and fetch Slack data

By Slack

Add Slack in Claude (opens in new tab)

Shopify

Build, manage, and analyze your Shopify store

By Shopify

Add Shopify in Claude (opens in new tab)