Lens Studio

An agentic AI system that help you build, debug, and generate Lenses for Snapchat and Spectacles

Add to Claude
(opens in new tab)

**Important: Launch Lens Studio 5.15 or later before installing this extension. The extension requires an active Lens Studio session to connect properly.**

---

The Lens Studio AI extension brings intelligent AR development assistance directly into your workflow. This agentic AI system lets you build, debug, and generate Lenses through natural language interactions.

**Key Features:**

- Build complete Lenses from text descriptions

- Manipulate scene objects, components, and assets conversationally

- Generate 3D models, textures, and face masks with GenAI

- Debug and analyze your Lens with AI-powered insights

- Search and install packages, music, and assets from libraries

- Query Lens Studio's knowledge base for help and best practices

Learn more about [how the system works](https://developers.snap.com/lens-studio/features/lens-studio-ai/overview).

**Setup and Usage:** Make sure you have Lens Studio open. When you first use the extension, accept the authentication permission prompt. You won't need to do this again in subsequent sessions.

Tools

  • Set Lens Studio Property
  • Install Lens Studio Package
  • Generate Texture

Only use plugins from developers you trust. Anthropic does not control which tools developers make available and cannot verify that they will work as intended or that they won’t change.

View all plugins

Google Drive

Search, read, and upload files instantly

By Google

Add Google Drive in Claude (opens in new tab)

Gmail

Draft replies, summarize threads, & search your inbox

By Google

Add Gmail in Claude (opens in new tab)

Google Calendar

Manage your schedule and coordinate meetings effortlessly

By Google

Add Google Calendar in Claude (opens in new tab)

Microsoft 365

Access SharePoint, OneDrive, Outlook, and Teams directly in Claude

By Anthropic

Add Microsoft 365 in Claude (opens in new tab)

Canva

Auto-connect

Search, create, autofill, and export Canva designs

By Canva

Add Canva in Claude (opens in new tab)

Slack

Auto-connect

Send messages, create canvases, and fetch Slack data

By Slack

Add Slack in Claude (opens in new tab)