LetMeWatch

Give Claude eyes for video. Extracts key frames using scene detection and lets Claude analyze screen recordings, bug reports, tutorials, and any video content.

Add to Claude
(opens in new tab)

What’s included

  • letmewatchAnalyze video files by extracting key frames with scene detection. Use when the user wants you to watch, review, or analyze a video file (screen recordings, bug reports, tutorials, demos).

  • /video
  • /video-dir
  • /video-last
View all plugins

Canva

Auto-connect

Search, create, autofill, and export Canva designs

Add Canva in Claude (opens in new tab)

Atlassian

Auto-connect

Search, read and update Jira, Confluence, Bitbucket, Loom and other Atlassian apps with your existing Atlassian permissions.

Add Atlassian in Claude (opens in new tab)

Figma

Auto-connect

Generate diagrams and better code from Figma context

Add Figma in Claude (opens in new tab)

Superpowers

Core skills library for Claude Code: TDD, debugging, collaboration patterns, and proven techniques

Add Superpowers in Claude (opens in new tab)

Supabase

Auto-connect

Manage databases, authentication, and storage

Add Supabase in Claude (opens in new tab)

Frontend Design

Frontend design skill for UI/UX implementation

Add Frontend Design in Claude (opens in new tab)