LetsBot

Manage your Letsbot conversations and get smart reports

Add to Claude
(opens in new tab)

LetsBot is a WhatsApp Business management platform. This connector lets Claude read and act on your own LetsBot data — contacts, conversations, messages, labels, bot settings, and campaigns — and turn it into reports. Everything is scoped to your account via OAuth; you only ever see your own data.

Tools

  • send_text_message
  • send_image
  • send_video
  • send_audio
  • send_file
  • send_location
  • send_contact_card
  • send_template
  • send_buttons
  • send_list
  • reply_to_message
  • send_reaction
  • forward_message
  • get_contacts
  • get_contact
  • create_contact
  • update_contact
  • get_my_chats
  • get_unread_contacts
  • pin_contact
  • archive_contact
  • block_contact
  • assign_label
  • assign_moderator

Only use plugins from developers you trust. Anthropic does not control which tools developers make available and cannot verify that they will work as intended or that they won’t change.

View all plugins

Gmail

Draft replies, summarize threads, & search your inbox

By Google

Add Gmail in Claude (opens in new tab)

Microsoft 365

Access SharePoint, OneDrive, Outlook, and Teams directly in Claude

By Anthropic

Add Microsoft 365 in Claude (opens in new tab)

Slack

Auto-connect

Send messages, create canvases, and fetch Slack data

By Slack

Add Slack in Claude (opens in new tab)

Shopify

Build, manage, and analyze your Shopify store

By Shopify

Add Shopify in Claude (opens in new tab)

HubSpot

Auto-connect

CRM context for every answer, insight, and action

By HubSpot

Add HubSpot in Claude (opens in new tab)

ClickUp

Auto-connect

Project management & collaboration for teams & agents

By ClickUp

Add ClickUp in Claude (opens in new tab)