LetsFG | Book the best flights or hotels

Don't book before checking here: same hotels often 20% cheaper, every airline in the world, real trip costs. Then we book it for you.

Add to Claude
(opens in new tab)

The cheapest ticket is not always the cheapest trip, and the same hotel room is not the same price everywhere. LetsFG checks before you pay, then books your flight or your hotel for you.

Hotels: the same room, for less. In our last check of 15 well-known hotels in Paris and New York against a major booking site (same dates, same guests, taxes included), LetsFG was cheaper on all 15, typically by 20%. Photos, reviews, breakfast, free cancellation and the total you pay.

Flights: ask Claude in plain words. LetsFG then:

1. Searches every airline in the world, low-cost carriers included, plus the major booking sites and travel agencies.

2. Opens the map: every airport in both cities, and split tickets when two one-ways beat a return.

3. Prices the whole trip: bags, airport transfers and Uber into the city, so a cheap flight to the wrong airport does not fool you.

4. Checks the flight's history: its on-time record over its last 14 departures and how often it is cancelled.

5. Hands you three picks instead of three hundred: best overall, most convenient, cheapest, each with the reason.

Booking: you press Approve in one e-mail, and a LetsFG booking agent buys the ticket or room in your name and sends the confirmation. Flights and hotels are separate bookings, not a package: after you book one, the other can be booked 24 hours later. LetsFG tracks delays and cancellations, sends rebooking options and checks your compensation.

Cheap flights, plane tickets, airfare, hotel deals, business class, refundable fares, flexible dates, direct flights, last-minute trips, city breaks.

Your money:

- The price shown is the total you pay.

- Nothing is booked without your Approve click in an e-mail from LetsFG.

- Your card is charged only once the booking is confirmed. If a price changes, LetsFG asks first.

- Payment runs on letsfg.co, outside the chat. Neither Claude nor LetsFG sees your card details.

Works in 15 languages: tanie loty, vuelos baratos, günstige Flüge, vols pas chers.

Tools

  • add_preference
  • answer_booking_question
  • book_flight
  • book_hotel
  • cancel_hotel_booking
  • change_payment_method
  • edit_my_details
  • explore_destinations
  • find_airports
  • get_flight_booking
  • get_flight_details
  • get_flight_results
  • get_hotel_booking
  • get_hotel_details
  • get_hotel_results
  • get_preferences
  • get_traveller_profile
  • present_destinations
  • present_flight_options
  • present_hotel_options
  • remove_preference
  • resolve_hotel_city
  • search_flights
  • search_flights_flexible_dates

Only use plugins from developers you trust. Anthropic does not control which tools developers make available and cannot verify that they will work as intended or that they won’t change.

View all plugins

Wispr Flow

Auto-connect

Your meetings, notes, and tasks from Wispr Flow — now native context for Claude.

By Wispr Flow

Add Wispr Flow in Claude (opens in new tab)

Notion

Auto-connect

Connect your Notion workspace to search, update, and power workflows across tools

By Notion

Add Notion in Claude (opens in new tab)

Atlassian

Auto-connect

Search, read and update Jira, Confluence, Bitbucket, Loom and other Atlassian apps with your existing Atlassian permissions.

By Atlassian

Add Atlassian in Claude (opens in new tab)

HubSpot

Auto-connect

CRM context for every answer, insight, and action

By HubSpot

Add HubSpot in Claude (opens in new tab)

Linear

Auto-connect

Manage issues, projects & team workflows in Linear

By Linear (Linear Orbit, Inc.)

Add Linear in Claude (opens in new tab)

Granola

Auto-connect

The AI notepad for meetings, now in Claude. Ask about your notes, transcripts and meeting context.

By Granola

Add Granola in Claude (opens in new tab)