Levels

Use your Levels glucose, meals and lab data in Claude, and log from the chat.

Add to Claude
(opens in new tab)

Levels connects your continuous glucose monitor, food logs and lab results so you can see how your choices affect your metabolic health. The Levels connector brings that data into Claude, so you can ask about it in plain language and log from the chat.

See your data: daily stats, glucose readings and spikes, Zones, long-range trends (up to 12 months), meals and other Logs, check-ins, lab results and biological age, health document summaries, your program and habits, app insights, and coach message threads (read only).

Log and edit: describe a meal and Levels identifies the foods and macros, or log a past meal again item for item. Log exercise, sleep, weight, water, mindful time, basal body temperature, menstrual flow and notes. Edit or delete any Log, answer check-ins, manage saved foods and recipes, and add lab results.

Grounded answers: explanations of your data draw on Levels' own blog and biomarker guides.

For Coaches: read data for Clients who have consented. Coaches can never change a Client's data.

Tools

  • create_custom_food
  • create_food_log
  • create_log
  • create_recipe
  • delete_check_in_answer
  • delete_log
  • delete_manual_lab_results
  • delete_saved_food
  • get_check_ins
  • get_day_stats
  • get_glucose_readings
  • get_glucose_spikes
  • get_glucose_summary
  • get_insights
  • get_lab_results
  • get_lab_upload_link
  • get_log
  • get_message_thread
  • get_profile
  • get_program
  • get_trends
  • get_zones
  • list_clients
  • list_health_documents

Only use plugins from developers you trust. Anthropic does not control which tools developers make available and cannot verify that they will work as intended or that they won’t change.

View all plugins

OpenAlex

Search 250M+ research papers, citations and authors

By OurResearch

Add OpenAlex in Claude (opens in new tab)

Google Drive

Search, read, and upload files instantly

By Google

Add Google Drive in Claude (opens in new tab)

Opus Growth

Manage Google Ads, Meta Ads, Microsoft Advertising, TikTok Ads, LinkedIn Ads, ChatGPT Ads, Apple Ads, Snapchat Ads and Reddit Ads by chatting with AI

By Opus Growth

Add Opus Growth in Claude (opens in new tab)

Schedule posts, analyze, and manage social media with AI

By Metricool

Add Metricool Social Media Management in Claude (opens in new tab)

Strava

Analyze, summarize, and explore your Strava data

By Strava, Inc.

Add Strava in Claude (opens in new tab)

Gemini

Connect AI assistants to live crypto markets, prediction markets, your trading accounts, all through our secure read-only plugin

By Gemini Space Station, LLC

Add Gemini in Claude (opens in new tab)