Lifesight

Lifesight is an agentic marketing measurement platform that combines MMM and Causal Attribution to measure incremental ROI, forecast outcomes and optimize budgets.

Add to Claude
(opens in new tab)

Lifesight is an agentic marketing measurement platform that combines Marketing Mix Modeling (MMM) and Causal Attribution to help teams understand incremental marketing ROI and make confident budget decisions.

Lifesight connects Claude to your workspace so you can explore channel contributions, saturation, causal attribution, geo experiments, creative and tactic spend, data-source health, spend anomalies and saved plans—all through natural-language questions.

Compare budget scenarios, forecast outcomes, create scratch optimizations and save named plans when requested. Making a plan the workspace default requires separate human approval inside Lifesight. These actions do not transfer money, make payments or change spending on advertising platforms.

The connector provides 22 tools for marketing measurement and budget planning, with example questions in the setup guide to help you get started. Results include units and provenance, with unavailable data and limitations clearly identified. Access follows your Lifesight account’s workspace membership and permissions.

An existing Lifesight account and access to a populated workspace are required. Available insights depend on your models, experiments and connected data sources. Authentication uses OAuth, and you can revoke the connection in Lifesight. The optional Claude Code plugin is distributed separately.

Tools

  • check_figures
  • compare_budget_scenarios
  • compare_channel_measurements
  • detect_spend_anomalies
  • get_approval_status
  • get_attribution_report
  • get_budget_optimisation
  • get_channel_saturation_curves
  • get_creative_performance
  • get_cue_cards
  • get_current_budget_allocation
  • get_data_source_health
  • get_geo_experiments
  • get_mmm_report
  • get_saved_plans
  • get_workspace_context
  • list_mmm_models
  • request_plan_promotion
  • save_budget_plan
  • send_feedback
  • start_budget_optimisation
  • switch_workspace

Only use plugins from developers you trust. Anthropic does not control which tools developers make available and cannot verify that they will work as intended or that they won’t change.

View all plugins

Notion

Auto-connect

Connect your Notion workspace to search, update, and power workflows across tools

Add Notion in Claude (opens in new tab)

Supabase

Auto-connect

Manage databases, authentication, and storage

Add Supabase in Claude (opens in new tab)

Small Business

Pre-built small business workflows to help you run and grow your business. Supports a majority of the tools you already use. You approve every step that touches money or customers. Install and then ask Claude to help you get onboarded.

Add Small Business in Claude (opens in new tab)

Cloudflare

Build websites and applications, and manage your Cloudflare account

Add Cloudflare in Claude (opens in new tab)

Airtable

Bring your structured data to Claude

Add Airtable in Claude (opens in new tab)

Lovable

Auto-connect

Build, iterate, inspect, and deploy Lovable apps

Add Lovable in Claude (opens in new tab)