Light

Work with your Light finance data in Claude

Add to Claude
(opens in new tab)

Light is the finance platform for your company's spend, bills, cards, and accounting. This connector lets Claude work with your Light data on your behalf, scoped to your account and your permissions.

Once connected, you can ask Claude to:

- Search bills and vendors and manage payables

- Look up cards and card transactions and edit draft transactions

- Draft expenses and submit them for reimbursement

- Search the chart of accounts and tax codes

- Find team members and see pending approvals

- Answer questions from your company policy and Light help articles

- Run and edit financial reports scoped to your company

Tools

  • approve_task
  • attach_card_transaction_receipt
  • attach_files
  • create_support_ticket
  • delete_system_skill
  • delete_user_skill
  • get_batch_operation_status
  • get_bill_details
  • get_card_details
  • get_card_transaction_details
  • get_draft_expenses
  • get_help_articles
  • get_reimbursement_profile
  • get_reimbursement_status
  • get_user_details
  • google_search
  • list_documents
  • load_skill
  • modify_draft_card_transactions
  • query_policy
  • read_documents
  • read_help_article
  • search_accounts
  • search_bills

Only use plugins from developers you trust. Anthropic does not control which tools developers make available and cannot verify that they will work as intended or that they won’t change.

View all plugins

Stripe

Payment processing and financial infrastructure tools

Add Stripe in Claude (opens in new tab)

Retiring January 2027. Send QuickBooks invoices, estimates, payment links; get reports, bills, customers, leads, payroll, benchmarks and loans. Move to Intuit QuickBooks to keep working in Claude.

Add [Retiring] Intuit QuickBooks in Claude (opens in new tab)

Small Business

Pre-built small business workflows to help you run and grow your business. Supports a majority of the tools you already use. You approve every step that touches money or customers. Install and then ask Claude to help you get onboarded.

Add Small Business in Claude (opens in new tab)

Xero

Access your Xero financials from any conversation

Add Xero in Claude (opens in new tab)

NetSuite

Connect Claude to NetSuite data for analysis & insights

Add NetSuite in Claude (opens in new tab)

freee

freeeの各種プロダクトへのデータ下書作成、自動登録、登録済みデータの分析 / Draft, register, and analyze data across freee products

Add freee in Claude (opens in new tab)