Lightbringer

Patent and invention management for your AI assistant — search your portfolio, draft, validate and submit inventions, and collaborate on patent reviews without leaving the chat.

Add to Claude
(opens in new tab)

Lightbringer brings patent and invention management into Claude. Connect your Lightbringer organisation and work with your IP directly in the chat.

With Lightbringer connected, you can:

- Search and read your portfolio — inventions, patent applications, strategies, and reports.

- Draft new invention disclosures against the Lightbringer authoring template, validate them against the schema, and update or submit them for review.

- Run Lightbringer's patent-analysis suite on a disclosure to get structured feedback on clarity, problem framing, and completeness.

- Collaborate on patent reviews — list reviews, read the document and comment threads, respond, and add or reply to comments anchored to specific passages.

Because Claude can use all of your connected tools in one conversation, it can pull in the engineering work you've already done — code, design docs, tickets, and chat — and help you capture the inventive parts straight into Lightbringer.

Access is scoped to your authenticated Lightbringer organisation via OAuth, with separate read and write consent.

Tools

  • add_comment
  • check_task_status
  • create_invention
  • fetch
  • get_invention
  • get_invention_feedback
  • get_invention_template
  • get_review
  • list_inventions
  • list_reviews
  • reply_to_comment
  • respond_to_review
  • search
  • submit_invention
  • update_invention
  • validate_invention
  • whoami

Only use plugins from developers you trust. Anthropic does not control which tools developers make available and cannot verify that they will work as intended or that they won’t change.

View all plugins

Google Drive

Search, read, and upload files instantly

By Google

Add Google Drive in Claude (opens in new tab)

Microsoft 365

Access SharePoint, OneDrive, Outlook, and Teams directly in Claude

By Anthropic

Add Microsoft 365 in Claude (opens in new tab)

Slack

Auto-connect

Send messages, create canvases, and fetch Slack data

By Slack

Add Slack in Claude (opens in new tab)

Notion

Auto-connect

Connect your Notion workspace to search, update, and power workflows across tools

By Notion

Add Notion in Claude (opens in new tab)

Atlassian

Auto-connect

Search, read and update Jira, Confluence, Bitbucket, Loom and other Atlassian apps with your existing Atlassian permissions.

By Atlassian

Add Atlassian in Claude (opens in new tab)

Linear

Auto-connect

Manage issues, projects & team workflows in Linear

By Linear (Linear Orbit, Inc.)

Add Linear in Claude (opens in new tab)