Lightfield

CRM that remembers everything and works for you.

Add to Claude
(opens in new tab)

Access and manage your CRM directly from Claude. Search, create, and update accounts, contacts, opportunities, notes, tasks, and lists — all through natural language. Look up records, filter by any field, track deals through your pipeline, and manage your workspace without leaving the conversation.

Tools

  • get_current_user
  • get_lightfield_api_details
  • read_from_lightfield
  • search_lightfield_api_docs
  • write_to_lightfield

Only use plugins from developers you trust. Anthropic does not control which tools developers make available and cannot verify that they will work as intended or that they won’t change.

View all plugins

HubSpot

Auto-connect

CRM context for every answer, insight, and action

By HubSpot

Add HubSpot in Claude (opens in new tab)

monday.com

Auto-connect

monday.com project management & CRM for projects, tasks, portfolios, boards, workflows, milestones, dependencies, forms, dashboards, cross-project portfolio status, and critical paths.

By monday.com

Add monday.com in Claude (opens in new tab)

Wispr Flow

Auto-connect

Your meetings, notes, and tasks from Wispr Flow — now native context for Claude.

By Wispr Flow

Add Wispr Flow in Claude (opens in new tab)

Apollo.io

Auto-connect

Find leads by hiring and funding signals, enrich contacts, and manage outreach sequences

By Apollo.io

Add Apollo.io in Claude (opens in new tab)

Notion

Auto-connect

Connect your Notion workspace to search, update, and power workflows across tools

By Notion

Add Notion in Claude (opens in new tab)

Atlassian

Auto-connect

Search, read and update Jira, Confluence, Bitbucket, Loom and other Atlassian apps with your existing Atlassian permissions.

By Atlassian

Add Atlassian in Claude (opens in new tab)