LILT

High-quality translation with human verification

Add to Claude
(opens in new tab)

Seamlessly integrate high-quality, guaranteed translation capabilities directly into your Claude instance, bringing your brand's unique context where you already work. Submit content for brand-aligned translation via customized AI or human-verified translation with a simple prompt, ensuring the highest quality while you maintain full control.

Tools

  • translate_text
  • translate_files_with_verification
  • get_credit_balance_information
  • check_job_status
  • download_job

Only use plugins from developers you trust. Anthropic does not control which tools developers make available and cannot verify that they will work as intended or that they won’t change.

View all plugins

Google Drive

Search, read, and upload files instantly

Add Google Drive in Claude (opens in new tab)

Microsoft 365

Access SharePoint, OneDrive, Outlook, and Teams directly in Claude

Add Microsoft 365 in Claude (opens in new tab)

Slack

Auto-connect

Send messages, create canvases, and fetch Slack data

Add Slack in Claude (opens in new tab)

Notion

Auto-connect

Connect your Notion workspace to search, update, and power workflows across tools

Add Notion in Claude (opens in new tab)

Atlassian

Auto-connect

Search, read and update Jira, Confluence, Bitbucket, Loom and other Atlassian apps with your existing Atlassian permissions.

Add Atlassian in Claude (opens in new tab)

Linear

Auto-connect

Manage issues, projects & team workflows in Linear

Add Linear in Claude (opens in new tab)