Lindo AI

Create websites, pages, and blog posts with AI. Manage clients and credits.

Add to Claude
(opens in new tab)

Lindo AI is a website builder platform for agencies. This extension lets you create websites, pages, and blog posts using AI directly from Claude. You can also manage clients, assign websites, generate magic login links, and allocate credits — all without leaving the conversation.

Tools

  • create_website
  • create_page
  • create_blog
  • publish_blog
  • list_websites
  • create_client
  • list_clients
  • assign_website
  • generate_magic_link
  • allocate_credits

Only use plugins from developers you trust. Anthropic does not control which tools developers make available and cannot verify that they will work as intended or that they won’t change.

View all plugins

Google Drive

Search, read, and upload files instantly

Add Google Drive in Claude (opens in new tab)

Gmail

Draft replies, summarize threads, & search your inbox

Add Gmail in Claude (opens in new tab)

Google Calendar

Manage your schedule and coordinate meetings effortlessly

Add Google Calendar in Claude (opens in new tab)

Microsoft 365

Access SharePoint, OneDrive, Outlook, and Teams directly in Claude

Add Microsoft 365 in Claude (opens in new tab)

Canva

Auto-connect

Search, create, autofill, and export Canva designs

Add Canva in Claude (opens in new tab)

Slack

Auto-connect

Send messages, create canvases, and fetch Slack data

Add Slack in Claude (opens in new tab)