Linear

Linear issue tracking integration. Create issues, manage projects, update statuses, search across workspaces, and streamline your software development workflow with Linear's modern issue tracker.

  • Install in
  • Plugin source View source
  • Installs 48,038

Connect Claude Code to Linear's modern issue tracking platform. This plugin lets you create and manage issues, update statuses, search across your workspaces, and keep your development workflow in sync—all without leaving your terminal.

With the Linear plugin, you can quickly file bugs, track feature requests, update project statuses, and query your issue backlog directly from Claude Code. It integrates seamlessly with Linear's fast, streamlined interface designed for product teams.

How to use: Ask Claude to interact with your Linear workspace naturally. Try prompts like "create a Linear issue for this bug", "what are my assigned Linear issues?", "update the status of issue ABC-123 to In Progress", or "search Linear for authentication issues".

Other plugins

Frontend Design

Frontend design skill for UI/UX implementation

Superpowers

Core skills library for Claude Code: TDD, debugging, collaboration patterns, and proven techniques

Code Review

Automated code review for pull requests using multiple specialized agents with confidence-based scoring

Context7

Upstash Context7 MCP server for up-to-date documentation lookup. Connects to Context7's hosted remote MCP server (https://mcp.context7.com/mcp) — no local Node.js or npx required — to pull version-specific documentation and code examples directly from source repositories into your LLM context. Authenticate with Context7 when prompted.

Code Simplifier

Agent that simplifies and refines code for clarity, consistency, and maintainability while preserving functionality

Playwright

Browser automation and end-to-end testing MCP server by Microsoft. Enables Claude to interact with web pages, take screenshots, fill forms, click elements, and perform automated browser testing workflows.