Linear

Manage issues, projects & team workflows in Linear

Add to Claude
(opens in new tab)

Manage issues, projects, and team workflows in Linear with natural language. Create and update issues, track progress, plan cycles, and coordinate development tasks using Linear’s streamlined project management interface for faster, more efficient workflows.

Tools

  • list_comments
  • create_comment
  • list_cycles
  • get_document
  • list_documents
  • get_issue
  • list_issues
  • create_issue
  • update_issue
  • list_issue_statuses
  • get_issue_status
  • list_my_issues
  • list_issue_labels
  • list_projects
  • get_project
  • create_project
  • update_project
  • list_teams
  • get_team
  • list_users
  • get_user
  • search_documentation

Only use plugins from developers you trust. Anthropic does not control which tools developers make available and cannot verify that they will work as intended or that they won’t change.

View all plugins

Atlassian

Auto-connect

Search, read and update Jira, Confluence, Bitbucket, Loom and other Atlassian apps with your existing Atlassian permissions.

By Atlassian

Add Atlassian in Claude (opens in new tab)

ClickUp

Auto-connect

Project management & collaboration for teams & agents

By ClickUp

Add ClickUp in Claude (opens in new tab)

monday.com

Auto-connect

monday.com project management & CRM for projects, tasks, portfolios, boards, workflows, milestones, dependencies, forms, dashboards, cross-project portfolio status, and critical paths.

By monday.com

Add monday.com in Claude (opens in new tab)

Google Drive

Search, read, and upload files instantly

By Google

Add Google Drive in Claude (opens in new tab)

Microsoft 365

Access SharePoint, OneDrive, Outlook, and Teams directly in Claude

By Anthropic

Add Microsoft 365 in Claude (opens in new tab)

Slack

Auto-connect

Send messages, create canvases, and fetch Slack data

By Slack

Add Slack in Claude (opens in new tab)