LinkedIn Ads by Markifact

Create, manage and report on LinkedIn Ads in Claude. Markifact's LinkedIn Ads MCP builds campaigns, lead gen forms and image, video and document ads, manages budgets, bids and targeting, and reports by job title and company. Every change waits for your approval.

Other plugins

Frontend Design

Frontend design skill for UI/UX implementation

Superpowers

Core skills library for Claude Code: TDD, debugging, collaboration patterns, and proven techniques

Code Review

Automated code review for pull requests using multiple specialized agents with confidence-based scoring

Context7

Upstash Context7 MCP server for up-to-date documentation lookup. Connects to Context7's hosted remote MCP server (https://mcp.context7.com/mcp) — no local Node.js or npx required — to pull version-specific documentation and code examples directly from source repositories into your LLM context. Authenticate with Context7 when prompted.

Code Simplifier

Agent that simplifies and refines code for clarity, consistency, and maintainability while preserving functionality

Playwright

Browser automation and end-to-end testing MCP server by Microsoft. Enables Claude to interact with web pages, take screenshots, fill forms, click elements, and perform automated browser testing workflows.