LinkedIn Ads Optimizer – Automations.app

Audit LinkedIn Ads in Campaign Manager for B2B pipeline, Lead Gen Forms, targeting, creative, objectives, Insight Tag, Conversions API, attribution, budgets and experiments. Includes 12 evidence-first, read-only skills. No account writes, uploads or spend.

Add to Claude
(opens in new tab)
  • Developer tierVerified plugins come from developers whose identity Anthropic has verified. Learn more. Verified
  • Made by Automations.app
  • Categories Marketing, APIs, Finances

What’s included

  • linkedin-ads-action-planTranslate a LinkedIn Ads audit into an evidence-ranked read-only action plan with practical tests, owners and expected checks.
  • linkedin-ads-attributionReconcile LinkedIn Campaign Manager with web analytics and CRM, click/view windows, campaign categories, conversion deduplication and maturity.
  • linkedin-ads-auditAudit LinkedIn Advertising in Campaign Manager for B2B campaigns, lead generation, targeting, creative, conversion measurement and qualified pipeline.
  • linkedin-ads-budget-biddingReview LinkedIn Ads budgets, pacing, bid strategy, frequency and cost tradeoffs without changing spend or forecasting unsupported outcomes.
  • linkedin-ads-creativeAudit LinkedIn B2B ad creative, formats, copy, landing pages and offer-message match from approved screenshots or existing assets.
  • linkedin-ads-experimentsDesign LinkedIn Ads tests for audience, offer, creative, Lead Gen Forms, bidding or measurement with qualified-pipeline guardrails.
View all plugins

Small Business

Pre-built small business workflows to help you run and grow your business. Supports a majority of the tools you already use. You approve every step that touches money or customers. Install and then ask Claude to help you get onboarded.

Add Small Business in Claude (opens in new tab)

Schedule posts, analyze, and manage social media with AI

Add Metricool Social Media Management in Claude (opens in new tab)

Windsor.ai

Instagram, Meta Ads, Google Ads, Google Analytics, Google Search Console, Google Business Profile, YouTube, TikTok, LinkedIn & 350+ sources. Report on them and manage ads and posts.

Add Windsor.ai in Claude (opens in new tab)

Stripe

Payment processing and financial infrastructure tools

Add Stripe in Claude (opens in new tab)

Windsor.ai for Social Media

Analyze and post organic social content across Instagram, Facebook, TikTok, YouTube, LinkedIn, Threads and Google Business Profile. Reply to comments and reviews, update videos and listings.

Add Windsor.ai for Social Media in Claude (opens in new tab)

Retiring January 2027. Send QuickBooks invoices, estimates, payment links; get reports, bills, customers, leads, payroll, benchmarks and loans. Move to Intuit QuickBooks to keep working in Claude.

Add [Retiring] Intuit QuickBooks in Claude (opens in new tab)