LinkedIn Ads Skills by PaidSync.ai

LinkedIn Ads skills for Campaign Manager: account audit, wasted spend by job title, seniority and company, Insight Tag and conversion tracking check, Lead Gen Forms review and build, campaign build, and results recap. Work from your Campaign Manager exports, or live through the bundled PaidSync connector and the skills ask for your approval before any change.

Add to Claude
(opens in new tab)

What’s included

  • PaidsyncConnects to mcp.paidsync.ai

  • linkedin-account-auditAudits a LinkedIn Campaign Manager account end to end: conversion tracking first, campaign groups and objectives, targeting and audience size, Audience Network and Audience Expansion, bid strategy and…
  • linkedin-campaign-buildPlans a complete LinkedIn campaign from a short brief: campaign group, objective, targeting by job title, function, seniority, company and industry with exclusions and audience size, Audience Network…
  • linkedin-conversion-tracking-checkChecks that LinkedIn conversion tracking counts what the business counts: Insight Tag and Conversions API set up, each conversion enabled, typed, valued and attached to the right campaigns, duplicate…
  • linkedin-lead-gen-formsReviews and builds LinkedIn Lead Gen Forms for lead quality, not just volume: cost per lead against cost per qualified lead from the CRM, form opens and completion rate, fields and custom questions, t…
  • linkedin-results-recapWrites a plain-words recap of LinkedIn ads results for a period: spend, leads and website conversions against target and the period before, what moved them, which campaigns, ads and audiences did it,…
  • linkedin-wasted-spendFinds where a LinkedIn ad account spends without return: campaigns and ads with cost but no leads or conversions, spend on job titles, seniorities and companies outside the ideal buyer, Audience Expan…
View all plugins

Small Business

Pre-built small business workflows to help you run and grow your business. Supports a majority of the tools you already use. You approve every step that touches money or customers. Install and then ask Claude to help you get onboarded.

Add Small Business in Claude (opens in new tab)

Retiring January 2027. Send QuickBooks invoices, estimates, payment links; get reports, bills, customers, leads, payroll, benchmarks and loans. Move to Intuit QuickBooks to keep working in Claude.

Add [Retiring] Intuit QuickBooks in Claude (opens in new tab)

Shopify

Build, manage, and analyze your Shopify store

Add Shopify in Claude (opens in new tab)

HubSpot

Auto-connect

CRM context for every answer, insight, and action

Add HubSpot in Claude (opens in new tab)

Schedule posts, analyze, and manage social media with AI

Add Metricool Social Media Management in Claude (opens in new tab)

monday.com

Auto-connect

monday.com project management & CRM for projects, tasks, portfolios, boards, workflows, milestones, dependencies, forms, dashboards, cross-project portfolio status, and critical paths.

Add monday.com in Claude (opens in new tab)