LinkedIn Hiring Pro

Draft, review, and post one free LinkedIn job from Claude.

Add to Claude
(opens in new tab)

LinkedIn Hiring Pro helps eligible LinkedIn members draft and post one free job from Claude. Share or confirm a job title, company, location, workplace type, employment type, responsibilities, and skills. Claude drafts a clear job description, then LinkedIn opens an interactive review with the complete job and applicable Jobs Terms. Nothing is posted until you select Agree and post. The connector can resolve ambiguous company and location matches, complete work-email verification when required, and show whether the job is live or under review. It does not create paid or promoted jobs, edit or close existing jobs, or manage applicants.

View all plugins

Wispr Flow

Auto-connect

Your meetings, notes, and tasks from Wispr Flow — now native context for Claude.

By Wispr Flow

Add Wispr Flow in Claude (opens in new tab)

Notion

Auto-connect

Connect your Notion workspace to search, update, and power workflows across tools

By Notion

Add Notion in Claude (opens in new tab)

Atlassian

Auto-connect

Search, read and update Jira, Confluence, Bitbucket, Loom and other Atlassian apps with your existing Atlassian permissions.

By Atlassian

Add Atlassian in Claude (opens in new tab)

HubSpot

Auto-connect

CRM context for every answer, insight, and action

By HubSpot

Add HubSpot in Claude (opens in new tab)

Linear

Auto-connect

Manage issues, projects & team workflows in Linear

By Linear (Linear Orbit, Inc.)

Add Linear in Claude (opens in new tab)

Granola

Auto-connect

The AI notepad for meetings, now in Claude. Ask about your notes, transcripts and meeting context.

By Granola

Add Granola in Claude (opens in new tab)