LinkedIn Posts Skills - Automations.app

12 LinkedIn organic post skills for editorial planning, thought leadership, tutorials, case studies, launches, carousels, media, polls and analytics. Instruction-only, no built-in network client or telemetry. Your AI host may process inputs remotely; optional authorized tools may send queries or report parameters to providers.

Add to Claude
(opens in new tab)

What’s included

  • linkedin-document-carousel-outlinePrepare a slide-by-slide LinkedIn document-post or PDF carousel outline that conveys one useful professional concept with accessible text and evidence.
  • linkedin-educational-howto-postDraft a practical LinkedIn educational post that teaches one professional task with accurate steps and a reproducible example.
  • linkedin-evidence-case-study-postDraft a truthful LinkedIn case study or results post from permission-cleared evidence, with a baseline, denominator and bounded conclusion.
  • linkedin-founder-point-of-viewDraft an evidence-led LinkedIn personal-profile thought-leadership post from the author's real experiences or clearly attributed opinion.
  • linkedin-link-commentary-postDraft LinkedIn commentary on a real article, resource or news item, distinguishing source facts from the author's analysis and verifying the destination.
  • linkedin-neutral-poll-postDesign a neutral LinkedIn organic poll and accompanying text to explore a professional question without treating a convenience sample as representative research.
View all plugins

Small Business

Pre-built small business workflows to help you run and grow your business. Supports a majority of the tools you already use. You approve every step that touches money or customers. Install and then ask Claude to help you get onboarded.

Add Small Business in Claude (opens in new tab)

Gmail

Draft replies, summarize threads, & search your inbox

Add Gmail in Claude (opens in new tab)

Microsoft 365

Access SharePoint, OneDrive, Outlook, and Teams directly in Claude

Add Microsoft 365 in Claude (opens in new tab)

Canva

Auto-connect

Search, create, autofill, and export Canva designs

Add Canva in Claude (opens in new tab)

Slack

Auto-connect

Send messages, create canvases, and fetch Slack data

Add Slack in Claude (opens in new tab)

Figma

Auto-connect

Generate diagrams and better code from Figma context

Add Figma in Claude (opens in new tab)