Linkly
Create branded short links, track click analytics, and keep the links in your docs healthy — powered by the official Linkly MCP connector.
Add to Claude (opens in new tab)What’s included
- link-hygieneAudit, shorten, and track the links in a document, README, or campaign — bulk-shorten with consistent UTM tags, check click performance, and find dead or underperforming links using Linkly analytics…
- /shortenShorten one or more URLs with Linkly, optionally naming the link
