Linkly

Create and manage short links, track click analytics, and automate URL management.

Add to Claude
(opens in new tab)

Linkly is a link-management and analytics platform. Connect it to Claude to create branded short links, look up and search your links, read click analytics (time-series, broken down by country, device and referrer, plus raw exports), manage custom domains, and configure click webhooks — all within your authenticated Linkly workspace.

Sign in with Linkly via OAuth; there are no API keys to copy or paste.

Tools

  • batchDeleteLinks
  • create_domain
  • create_link
  • delete_domain
  • delete_link
  • export_clicks
  • get_analytics
  • get_analytics_by
  • get_clicks
  • get_link
  • list_domains
  • list_link_webhooks
  • list_links
  • list_webhooks
  • list_workspaces
  • ping
  • search_links
  • subscribe_link_webhook
  • subscribe_webhook
  • test_authentication
  • unsubscribe_link_webhook
  • unsubscribe_webhook
  • update_domain_favicon
  • update_link

Only use plugins from developers you trust. Anthropic does not control which tools developers make available and cannot verify that they will work as intended or that they won’t change.

View all plugins

Schedule posts, analyze, and manage social media with AI

By Metricool

Add Metricool Social Media Management in Claude (opens in new tab)

Windsor.ai

Instagram, Meta Ads, Google Ads, Google Analytics, Google Search Console, Google Business Profile, YouTube, TikTok, LinkedIn & 350+ sources. Report on them and manage ads and posts.

By Windsor.ai

Add Windsor.ai in Claude (opens in new tab)

Windsor.ai for Social Media

Analyze and post organic social content across Instagram, Facebook, TikTok, YouTube, LinkedIn, Threads and Google Business Profile. Reply to comments and reviews, update videos and listings.

By Windsor.ai

Add Windsor.ai for Social Media in Claude (opens in new tab)

Marketing

Create content, plan campaigns, and analyze performance across marketing channels. Maintain brand voice consistency, track competitors, and report on what's working.

Skills · anthropics/knowledge-work-plugins

Add Marketing in Claude (opens in new tab)

Analyze & manage ad campaigns & social. PPC, SEO, ecommerce & social media analytics. Google Ads, Meta Ads, Facebook Ads, TikTok Ads, LinkedIn Ads, Instagram, Google Analytics, Search Console & more

By Supermetrics

Add Supermetrics Marketing Analytics in Claude (opens in new tab)

Buffer

Plan, schedule and analyze your social media posts

By Buffer

Add Buffer in Claude (opens in new tab)