LinkSquares

Automate legal intake and contract intelligence — create agreements, manage legal requests, and search your contract data directly from Claude.

Add to Claude
(opens in new tab)

LinkSquares brings contract lifecycle management and contract intelligence into Claude. Create agreements, manage legal requests, search your contract repository, and take action on legal work without switching applications. Purpose-built for legal and business teams, LinkSquares helps you move work forward faster with trusted contract data and AI-powered workflows, directly within Claude.

Tools

  • create_agreement
  • download_agreement
  • get_full_document_text
  • legal_request_action
  • legal_request_comment
  • list_contract_templates
  • list_legal_requests
  • list_uploaded_files
  • render_file_upload_widget
  • search_documents_public
  • search_results_public
  • show_legal_request
  • start_contract_template
  • update_form_field

Only use plugins from developers you trust. Anthropic does not control which tools developers make available and cannot verify that they will work as intended or that they won’t change.

View all plugins

Arca FDA, Trials & PubMed

Free biomedical research and regulatory intelligence: FDA guidance, warning letters, drug labels, device approvals & scientific literature, with original-source citations. No account needed.

Add Arca FDA, Trials & PubMed in Claude (opens in new tab)

Clio

Research the law, analyze dockets and develop case strategy with Clio Library and Clio Docket, with citations back to the sources.

Add Clio in Claude (opens in new tab)

DocSend

Manage data rooms, track engagement, and move deals forward with Dropbox DocSend in Claude

Add DocSend in Claude (opens in new tab)

Airwallex

Manage global finances

Add Airwallex in Claude (opens in new tab)

Zoho Sign

Digital signature workflows for businesses

Add Zoho Sign in Claude (opens in new tab)

SpotDraft

Search, review, and manage contracts from your SpotDraft workspace, right inside Claude.

Add SpotDraft in Claude (opens in new tab)