Liquid LSP

LSP integration for Shopify Liquid templates via the Shopify CLI theme language server.

  • Install in
  • Made by Shopify
  • Installs 1,847

LSP integration for Shopify Liquid templates via the Shopify CLI theme language server.

View all plugins

Google Drive

Search, read, and upload files instantly

Add Google Drive in Claude (opens in new tab)

Gmail

Draft replies, summarize threads, & search your inbox

Add Gmail in Claude (opens in new tab)

Google Calendar

Manage your schedule and coordinate meetings effortlessly

Add Google Calendar in Claude (opens in new tab)

Microsoft 365

Access SharePoint, OneDrive, Outlook, and Teams directly in Claude

Add Microsoft 365 in Claude (opens in new tab)

Canva

Auto-connect

Search, create, autofill, and export Canva designs

Add Canva in Claude (opens in new tab)

Slack

Auto-connect

Send messages, create canvases, and fetch Slack data

Add Slack in Claude (opens in new tab)