Liquid Skills

Liquid language fundamentals, CSS/JS/HTML coding standards, and WCAG accessibility patterns for Shopify themes

  • Install in
  • Plugin source View source
  • Installs 4,475

Liquid language fundamentals, CSS/JS/HTML coding standards, and WCAG accessibility patterns for Shopify themes

Other plugins

Frontend Design

Frontend design skill for UI/UX implementation

Superpowers

Core skills library for Claude Code: TDD, debugging, collaboration patterns, and proven techniques

Code Review

Automated code review for pull requests using multiple specialized agents with confidence-based scoring

Context7

Upstash Context7 MCP server for up-to-date documentation lookup. Connects to Context7's hosted remote MCP server (https://mcp.context7.com/mcp) — no local Node.js or npx required — to pull version-specific documentation and code examples directly from source repositories into your LLM context. Authenticate with Context7 when prompted.

Code Simplifier

Agent that simplifies and refines code for clarity, consistency, and maintainability while preserving functionality

Playwright

Browser automation and end-to-end testing MCP server by Microsoft. Enables Claude to interact with web pages, take screenshots, fill forms, click elements, and perform automated browser testing workflows.