Listen Labs

Analyze user insights from Listen Labs

Add to Claude
(opens in new tab)

Browse your Listen Labs studies, pull response data, review study designs, and surface analysis insights directly from Claude. Make Listen Labs a native part of your research workflow, an AI-powered research assistant that helps you synthesize qualitative findings faster, with deeper insight.

Tools

  • list_studies
  • get_study_responses
  • get_response
  • get_study_analysis
  • search_across_studies

Only use plugins from developers you trust. Anthropic does not control which tools developers make available and cannot verify that they will work as intended or that they won’t change.

View all plugins

Wispr Flow

Auto-connect

Your meetings, notes, and tasks from Wispr Flow — now native context for Claude.

By Wispr Flow

Add Wispr Flow in Claude (opens in new tab)

Notion

Auto-connect

Connect your Notion workspace to search, update, and power workflows across tools

By Notion

Add Notion in Claude (opens in new tab)

Atlassian

Auto-connect

Search, read and update Jira, Confluence, Bitbucket, Loom and other Atlassian apps with your existing Atlassian permissions.

By Atlassian

Add Atlassian in Claude (opens in new tab)

HubSpot

Auto-connect

CRM context for every answer, insight, and action

By HubSpot

Add HubSpot in Claude (opens in new tab)

Linear

Auto-connect

Manage issues, projects & team workflows in Linear

By Linear (Linear Orbit, Inc.)

Add Linear in Claude (opens in new tab)

Granola

Auto-connect

The AI notepad for meetings, now in Claude. Ask about your notes, transcripts and meeting context.

By Granola

Add Granola in Claude (opens in new tab)