Litera

Compare documents with a legal-grade redline and search your firm’s clients, matters, relationships, finances, and experience, all inside Claude.

Add to Claude
(opens in new tab)

Litera brings legal-grade document comparison and your firm’s own knowledge into Claude, so lawyers can negotiate from an exact redline and answer client, matter, and financial questions without switching tools.

Compare documents with confidence

Upload two or more document versions and ask Claude to compare them. Litera’s rules-based comparison engine, refined over 30 years of legal comparison, detects every change in text, tables, headers, footnotes, and more. You get a redline and a link to review it in the Litera viewer.

Find the experience behind the next matter

Firm AI Search, powered by Litera Foundation, answers plain-language questions about clients, matters, people, packets, and content across the firm, with results in a table you can review.

Work with matter, finance, and scoping data

- Foundation 365: list clients, search matters, and understand relationships

- Foundation Finance: ask about collections, billing, and other financial data

- Foundation Scoping: find budgets, review summaries, details, categories, and spend against budget, and look up clients, matters, and scoping codes

Built for firm governance

Results are limited to what the signed-in user is authorized to see. Your tenant administrator decides who can use the connector and which capabilities are enabled.

Requirements

For current Litera customers. You need a Litera Platform account, a tenant administrator who has enabled the connector and granted entitlements, and completed onboarding. Comparisons require a Practice of Law Pro or Advanced license. Firm AI Search and the Foundation tools require the matching Litera Foundation products.

Tools

  • compare__compare_documents
  • compare__perform_redline_summarization
  • foundation365__list_clients
  • foundation365__search_matters
  • foundation__get_client_by_id
  • foundation__get_matter_by_id
  • foundation__get_packet_by_id
  • foundation__get_person_by_id
  • foundation__get_table
  • foundation__nl_search
  • foundation_finance__search_foundation_finance
  • foundation_scoping__budget_get_categories
  • foundation_scoping__budget_get_details
  • foundation_scoping__budget_get_progress
  • foundation_scoping__budget_get_summary
  • foundation_scoping__budget_get_total_realised_value
  • foundation_scoping__budget_get_warnings
  • foundation_scoping__budget_search
  • foundation_scoping__client_search
  • foundation_scoping__get_nomenclatures
  • foundation_scoping__matter_search
  • litera__upload_document

Only use plugins from developers you trust. Anthropic does not control which tools developers make available and cannot verify that they will work as intended or that they won’t change.

View all plugins

Wispr Flow

Auto-connect

Your meetings, notes, and tasks from Wispr Flow — now native context for Claude.

Add Wispr Flow in Claude (opens in new tab)

Notion

Auto-connect

Connect your Notion workspace to search, update, and power workflows across tools

Add Notion in Claude (opens in new tab)

Atlassian

Auto-connect

Search, read and update Jira, Confluence, Bitbucket, Loom and other Atlassian apps with your existing Atlassian permissions.

Add Atlassian in Claude (opens in new tab)

HubSpot

Auto-connect

CRM context for every answer, insight, and action

Add HubSpot in Claude (opens in new tab)

Linear

Auto-connect

Manage issues, projects & team workflows in Linear

Add Linear in Claude (opens in new tab)

Granola

Auto-connect

The AI notepad for meetings, now in Claude. Ask about your notes, transcripts and meeting context.

Add Granola in Claude (opens in new tab)