Litigation Legal

Manages the litigation portfolio — matters, deadlines, holds, demands, outside counsel — and does the work: claim charts (patent and civil), chronologies, depo prep, privilege logs, brief drafting. Adapts to how you work litigation: in-house, firm, or solo.

Add to Claude
(opens in new tab)

What’s included

  • brief-section-drafterDraft a brief section in house style, consistent with the case theory — every fact cited, every case checked, every argument tied to the theory. Use when the user says "draft the [section]", "write th…
  • chronologyBuild or update a chronology from declared document sources and uploads — dated events extracted, de-duped, and tagged by significance per the matter theory. Use when the user asks to build a chronolo…
  • claim-chartBuild or review an element chart — a patent claim chart (infringement, invalidity, or review) or a civil element chart for any cause of action or defense — with every cell pin-cited and gap detection…
  • cold-start-interviewHouse cold-start for the litigation plugin — branches by role (in-house, firm associate, solo) and side (plaintiff, defense, both), captures risk calibration, landscape, and house style, and writes th…
  • customizeGuided customization of your litigation practice profile — change one thing without re-running the whole cold-start interview. Adjust practice role, side (plaintiff / defense / mixed), risk calibratio…
  • demand-draftDraft a demand letter from a completed intake, gated on a privilege / FRE 408 / waiver / admission checklist, with a .docx output, post-send checklist, and an offer to create a matter. Use when the us…

  • docket-watcherScheduled agent that watches court dockets for matters in the active portfolio. Pulls new filings, computes candidate deadlines, cross-references against each matter's history and deliverables, and wr…
View all plugins

Atlassian

Auto-connect

Search, read and update Jira, Confluence, Bitbucket, Loom and other Atlassian apps with your existing Atlassian permissions.

Add Atlassian in Claude (opens in new tab)

Linear

Auto-connect

Manage issues, projects & team workflows in Linear

Add Linear in Claude (opens in new tab)

ClickUp

Auto-connect

Project management & collaboration for teams & agents

Add ClickUp in Claude (opens in new tab)

monday.com

Auto-connect

monday.com project management & CRM for projects, tasks, portfolios, boards, workflows, milestones, dependencies, forms, dashboards, cross-project portfolio status, and critical paths.

Add monday.com in Claude (opens in new tab)

Small Business

Pre-built small business workflows to help you run and grow your business. Supports a majority of the tools you already use. You approve every step that touches money or customers. Install and then ask Claude to help you get onboarded.

Add Small Business in Claude (opens in new tab)

Google Drive

Search, read, and upload files instantly

Add Google Drive in Claude (opens in new tab)