Litmus MCP

Connect Claude to Litmus Edge industrial devices through your Litmus MCP Server.

Add to Claude
(opens in new tab)

Gives Claude access to your Litmus Edge deployment: browse DeviceHub devices and tags, read real-time and historical process data, manage Digital Twins, inspect system health, and reach the full Litmus SDK surface. This extension bridges Claude Desktop to a Litmus MCP Server you run on your own network (see https://github.com/litmusautomation/litmus-mcp-server); your credentials are stored in the operating system keychain and sent only to that server.

View all plugins

Google Drive

Search, read, and upload files instantly

By Google

Add Google Drive in Claude (opens in new tab)

Gmail

Draft replies, summarize threads, & search your inbox

By Google

Add Gmail in Claude (opens in new tab)

Google Calendar

Manage your schedule and coordinate meetings effortlessly

By Google

Add Google Calendar in Claude (opens in new tab)

Microsoft 365

Access SharePoint, OneDrive, Outlook, and Teams directly in Claude

By Anthropic

Add Microsoft 365 in Claude (opens in new tab)

Canva

Auto-connect

Search, create, autofill, and export Canva designs

By Canva

Add Canva in Claude (opens in new tab)

Slack

Auto-connect

Send messages, create canvases, and fetch Slack data

By Slack

Add Slack in Claude (opens in new tab)