Livestorm

Manage and analyze your webinars from Claude

Add to Claude
(opens in new tab)

Manage your Livestorm events, sessions, and attendees directly from Claude. Create and update events, register and segment participants and monitor engagement. Pull attendance, chat and contact data from sessions that already ran to measure event impact and feed it into your workflows. Claude cross-references registration, attendance, and session activity in a single conversation, turning raw event data into next steps for marketing and sales.

Event & Session Management:

"Create a product demo event for next Wednesday with a morning and afternoon session"

Attendee Registration:

"Register these 50 signups for Thursday's product webinar'"

Engagement & Lead Scoring:

"Show me which registrants attended more than 30 minutes of yesterday's webinar and rank them by engagement"

Event Impact Analysis:

"Pull attendance and registration numbers for last month's events so I can calculate the show-up rate"

Team Management:

"List all team members with admin role across our Livestorm organization"

Tools

  • livestorm_assign_tag
  • livestorm_bulk_register_people
  • livestorm_create_event
  • livestorm_create_event_session
  • livestorm_create_user
  • livestorm_create_webhook
  • livestorm_delete_event
  • livestorm_delete_session
  • livestorm_delete_user
  • livestorm_delete_webhook
  • livestorm_get_current_user
  • livestorm_get_event
  • livestorm_get_event_person
  • livestorm_get_job
  • livestorm_get_organization
  • livestorm_get_person
  • livestorm_get_session
  • livestorm_get_session_person
  • livestorm_list_chat_messages
  • livestorm_list_event_people
  • livestorm_list_event_sessions
  • livestorm_list_events
  • livestorm_list_job_tasks
  • livestorm_list_people

Only use plugins from developers you trust. Anthropic does not control which tools developers make available and cannot verify that they will work as intended or that they won’t change.

View all plugins

Google Calendar

Manage your schedule and coordinate meetings effortlessly

By Google

Add Google Calendar in Claude (opens in new tab)

Microsoft 365

Access SharePoint, OneDrive, Outlook, and Teams directly in Claude

By Anthropic

Add Microsoft 365 in Claude (opens in new tab)

Shopify

Build, manage, and analyze your Shopify store

By Shopify

Add Shopify in Claude (opens in new tab)

HubSpot

Auto-connect

CRM context for every answer, insight, and action

By HubSpot

Add HubSpot in Claude (opens in new tab)

Schedule posts, analyze, and manage social media with AI

By Metricool

Add Metricool Social Media Management in Claude (opens in new tab)

monday.com

Auto-connect

monday.com project management & CRM for projects, tasks, portfolios, boards, workflows, milestones, dependencies, forms, dashboards, cross-project portfolio status, and critical paths.

By monday.com

Add monday.com in Claude (opens in new tab)