Living World Kit Lite for RPG Maker by oasis-b

Claude finds the bugs in your RPG Maker MV or MZ project and shows how to fix them: events, switches, items, maps, database and plugins, in the words of the editor. Free and read only.

Add to Claude
(opens in new tab)

What’s included

  • Living World LiteRuns on your computer

  • rpg-maker-projectUse when the user works on an RPG Maker MV or MZ game, asks how something in their project works, why an event, door, quest or switch does not do what they expect, wants bugs found, or wants a map, ev…

  • /bug-huntFind bugs in the RPG Maker project and explain how to fix each one in the editor
  • /explain-mapWalk through one map of the RPG Maker project, with its events, exits and what happens where
  • /plugin-auditCheck the plugin list of the RPG Maker project for order problems and conflicts, and summarize what each plugin does
  • /traceTrace a switch, variable, item or quest through the whole RPG Maker game and find why something does not happen
  • /world-mapDraw every map of the RPG Maker game and how they connect, as a diagram
View all plugins

Atlassian

Auto-connect

Search, read and update Jira, Confluence, Bitbucket, Loom and other Atlassian apps with your existing Atlassian permissions.

Add Atlassian in Claude (opens in new tab)

Superpowers

Core skills library for Claude Code: TDD, debugging, collaboration patterns, and proven techniques

Add Superpowers in Claude (opens in new tab)

Supabase

Auto-connect

Manage databases, authentication, and storage

Add Supabase in Claude (opens in new tab)

Linear

Auto-connect

Manage issues, projects & team workflows in Linear

Add Linear in Claude (opens in new tab)

Cloudflare

Build websites and applications, and manage your Cloudflare account

Add Cloudflare in Claude (opens in new tab)

Playwright

Browser automation and end-to-end testing MCP server by Microsoft. Enables Claude to interact with web pages, take screenshots, fill forms, click elements, and perform automated browser testing workflows.

Add Playwright in Claude (opens in new tab)