LlamaParse

Turn your documents into agent-ready context for Claude

Add to Claude
(opens in new tab)

Connect Claude to LlamaParse to read, search, and pull structured data from your documents. LlamaParse helps you achieve the Pareto frontier in cost and accuracy, enabling you to read documents at 4x lower token costs and up to 5x higher accuracy.

LlamaParse is especially helpful when dealing with documents that include:

- Complex page layouts with multiple columns or nested sections that need dedicated layout parsing, not just text extraction

- Embedded visuals like charts, images, and tables that require structured visual parsing to extract accurate numbers

- Low-quality scans or handwriting that need specialized document processing beyond what general-purpose models provide

LlamaParse provides multiple SOTA capabilities for document understanding, including the ability to:

- Parse entire documents into structured markdown, JSON, or HTML, ready for downstream agentic reasoning

- Extract defined schemas of information from long documents to pull out only what's relevant

- Index documents and search across them with filesystem-style tools: locate relevant files, grep for pattern matches, read a file in full, or run hybrid retrieval

- Classify documents into known types

- Split document pages into individual pre-defined sections

We also offer LiteParse, our open-source parser, which works well for text-heavy PDFs with straightforward single-column layouts and no tables, charts, or scanned pages to interpret.

Requires a LlamaParse account.

Tools

  • addFilesToDirectory
  • classifyFile
  • createDirectory
  • createIndex
  • estimateFileComplexity
  • extractFile
  • findFilesInIndex
  • generateExtractionConfig
  • getIndexStatus
  • getUploadUrl
  • getUserProjects
  • grepFileFromIndex
  • listDirectories
  • listDirectory
  • listIndexes
  • parseFile
  • parseWithLiteParse
  • readFileFromIndex
  • retrieveFromIndex
  • splitFile
  • syncIndex
  • uploadFileByUrl

Only use plugins from developers you trust. Anthropic does not control which tools developers make available and cannot verify that they will work as intended or that they won’t change.

View all plugins

Google Drive

Search, read, and upload files instantly

By Google

Add Google Drive in Claude (opens in new tab)

Microsoft 365

Access SharePoint, OneDrive, Outlook, and Teams directly in Claude

By Anthropic

Add Microsoft 365 in Claude (opens in new tab)

Slack

Auto-connect

Send messages, create canvases, and fetch Slack data

By Slack

Add Slack in Claude (opens in new tab)

Notion

Auto-connect

Connect your Notion workspace to search, update, and power workflows across tools

By Notion

Add Notion in Claude (opens in new tab)

Atlassian

Auto-connect

Search, read and update Jira, Confluence, Bitbucket, Loom and other Atlassian apps with your existing Atlassian permissions.

By Atlassian

Add Atlassian in Claude (opens in new tab)

Linear

Auto-connect

Manage issues, projects & team workflows in Linear

By Linear (Linear Orbit, Inc.)

Add Linear in Claude (opens in new tab)