Lloyd by The L Suite

Inhouse counsel insights for members of The L Suite

Add to Claude
(opens in new tab)

Connect with the collective knowledge of 5,000+ inhouse counsel in The L Suite community - cited & sourced -- including 2,000+ annual discussion threads, 300+ playbooks, 3,000 shared documents/artifacts, 2,000+ hours of video content, 10,000 unbiased pieces of outside counsel and vendor feedback, Members Only.

Tools

  • get_peer_insights
  • find_vendors

Only use plugins from developers you trust. Anthropic does not control which tools developers make available and cannot verify that they will work as intended or that they won’t change.

View all plugins

Docusign

Intelligent, secure contract management by Docusign

By Docusign

Add Docusign in Claude (opens in new tab)

Legal Data Hunter

Search 23M+ legal docs in 160+ jurisdictions.

By GoodLegal

Add Legal Data Hunter in Claude (opens in new tab)

CourtListener

Legal research across millions of court records

By Free Law Project

Add CourtListener in Claude (opens in new tab)

iManage Work

Governed knowledge. AI ready.

By iManage LLC

Add iManage Work in Claude (opens in new tab)

Ironclad Contracts

Plain language search for faster contract answers and manage your contractual obligations

By Ironclad, Inc

Add Ironclad Contracts in Claude (opens in new tab)

CoCounsel Legal

Thomson Reuters CoCounsel Legal, in Claude

By Thomson Reuters

Add CoCounsel Legal in Claude (opens in new tab)