Local Falcon

AI visibility and local search intelligence platform

Add to Claude
(opens in new tab)

Local Falcon gives Claude access to real-time local search data across Google Maps, Apple Maps, and AI search platforms. With 37 tools spanning geo-grid rank tracking, competitor intelligence, campaign management, Google Business Profile monitoring, and AI search visibility tracking, Claude becomes a full-service local search and AI visibility analyst.

Tools

  • listLocalFalconScanReports
  • getLocalFalconReport
  • runLocalFalconScan
  • listLocalFalconCampaignReports
  • getLocalFalconCampaignReport
  • createLocalFalconCampaign
  • runLocalFalconCampaign
  • pauseLocalFalconCampaign
  • resumeLocalFalconCampaign
  • reactivateLocalFalconCampaign
  • listLocalFalconTrendReports
  • getLocalFalconTrendReport
  • listLocalFalconLocationReports
  • getLocalFalconLocationReport
  • listLocalFalconKeywordReports
  • getLocalFalconKeywordReport
  • getLocalFalconCompetitorReports
  • getLocalFalconCompetitorReport
  • listLocalFalconGuardReports
  • getLocalFalconGuardReport
  • addLocationsToFalconGuard
  • pauseFalconGuardProtection
  • resumeFalconGuardProtection
  • removeFalconGuardProtection

Only use plugins from developers you trust. Anthropic does not control which tools developers make available and cannot verify that they will work as intended or that they won’t change.

View all plugins

Schedule posts, analyze, and manage social media with AI

By Metricool

Add Metricool Social Media Management in Claude (opens in new tab)

Windsor.ai

Instagram, Meta Ads, Google Ads, Google Analytics, Google Search Console, Google Business Profile, YouTube, TikTok, LinkedIn & 350+ sources. Report on them and manage ads and posts.

By Windsor.ai

Add Windsor.ai in Claude (opens in new tab)

Windsor.ai for Social Media

Analyze and post organic social content across Instagram, Facebook, TikTok, YouTube, LinkedIn, Threads and Google Business Profile. Reply to comments and reviews, update videos and listings.

By Windsor.ai

Add Windsor.ai for Social Media in Claude (opens in new tab)

Analyze & manage ad campaigns & social. PPC, SEO, ecommerce & social media analytics. Google Ads, Meta Ads, Facebook Ads, TikTok Ads, LinkedIn Ads, Instagram, Google Analytics, Search Console & more

By Supermetrics

Add Supermetrics Marketing Analytics in Claude (opens in new tab)

Buffer

Plan, schedule and analyze your social media posts

By Buffer

Add Buffer in Claude (opens in new tab)

Klaviyo

Report, strategize & create with real-time Klaviyo data

By Klaviyo

Add Klaviyo in Claude (opens in new tab)