Local Falcon

Monitor and improve visibility across AI search platforms (ChatGPT, Gemini, Grok, Google AI Overviews, AI Mode) and in local search (Google Maps, Apple Maps) with 37 tools for AI visibility tracking, geo-grid rank analysis, competitor intelligence, campaign management, and Google Business Profile monitoring.

Add to Claude
(opens in new tab)

An MCP server for the Local Falcon AI Visibility and local SEO platform. Connect Claude to your Local Falcon account to track how businesses appear across AI search results and traditional map platforms.

Capabilities include running geo-grid scans that check visibility from dozens of surrounding coordinates simultaneously, retrieving scan reports with AI-powered analysis, tracking visibility trends over time, managing scheduled campaigns across multiple locations and keywords, monitoring Google Business Profiles for unwanted changes with Falcon Guard, analyzing reviews with sentiment and topic breakdowns, and researching competitors to identify strategic opportunities.

Supported platforms: Google Maps, Apple Maps, Google AI Overviews, Google AI Mode, ChatGPT, Gemini, and Grok.

Tools

  • listLocalFalconScanReports
  • getLocalFalconReport
  • listAllLocalFalconLocations
  • getLocalFalconGoogleBusinessLocations
  • runLocalFalconScan
  • listLocalFalconCampaignReports
  • getLocalFalconCampaignReport
  • createLocalFalconCampaign
  • updateLocalFalconCampaign
  • runLocalFalconCampaign
  • pauseLocalFalconCampaign
  • resumeLocalFalconCampaign
  • reactivateLocalFalconCampaign
  • listLocalFalconReviewsAnalysisReports
  • getLocalFalconReviewsAnalysisReport
  • listLocalFalconGuardReports
  • getLocalFalconGuardReport
  • addLocationsToFalconGuard
  • pauseFalconGuardProtection
  • resumeFalconGuardProtection
  • removeFalconGuardProtection
  • listLocalFalconTrendReports
  • getLocalFalconTrendReport
  • listLocalFalconAutoScans

Only use plugins from developers you trust. Anthropic does not control which tools developers make available and cannot verify that they will work as intended or that they won’t change.

View all plugins

Google Drive

Search, read, and upload files instantly

By Google

Add Google Drive in Claude (opens in new tab)

Gmail

Draft replies, summarize threads, & search your inbox

By Google

Add Gmail in Claude (opens in new tab)

Google Calendar

Manage your schedule and coordinate meetings effortlessly

By Google

Add Google Calendar in Claude (opens in new tab)

Microsoft 365

Access SharePoint, OneDrive, Outlook, and Teams directly in Claude

By Anthropic

Add Microsoft 365 in Claude (opens in new tab)

Canva

Auto-connect

Search, create, autofill, and export Canva designs

By Canva

Add Canva in Claude (opens in new tab)

Slack

Auto-connect

Send messages, create canvases, and fetch Slack data

By Slack

Add Slack in Claude (opens in new tab)