Logfire

Add Logfire observability to Python applications with auto-instrumentation for FastAPI, httpx, asyncpg, SQLAlchemy, a...

  • Install in
  • Made by Pydantic
  • Installs 1,199

Add Logfire observability to Python applications with auto-instrumentation for FastAPI, httpx, asyncpg, SQLAlchemy, and more

View all plugins

Google Drive

Search, read, and upload files instantly

Add Google Drive in Claude (opens in new tab)

Gmail

Draft replies, summarize threads, & search your inbox

Add Gmail in Claude (opens in new tab)

Google Calendar

Manage your schedule and coordinate meetings effortlessly

Add Google Calendar in Claude (opens in new tab)

Microsoft 365

Access SharePoint, OneDrive, Outlook, and Teams directly in Claude

Add Microsoft 365 in Claude (opens in new tab)

Canva

Auto-connect

Search, create, autofill, and export Canva designs

Add Canva in Claude (opens in new tab)

Slack

Auto-connect

Send messages, create canvases, and fetch Slack data

Add Slack in Claude (opens in new tab)