LogMeIn Resolve

RMM and unified endpoint management (UEM) for IT teams and MSPs — manage devices, tickets, and alerts, start remote support, and connect Resolve with your other tools, right from Claude.

Add to Claude
(opens in new tab)

LogMeIn Resolve is a unified endpoint management (UEM) and remote monitoring and management (RMM) platform for internal IT teams and managed service providers (MSPs). This connector brings your Resolve environment into Claude, so you can ask about your fleet in plain language and act on the answer in the same place.

What IT teams use it for:

- See the whole estate at once — device health, alerts, and inventory across every account and tenant you manage, instead of clicking through them one by one

- Cut alert noise — review what's firing, spot the pattern, and acknowledge in bulk

- Automate the busywork — run scripts and Remote Execution jobs across the fleet, then check status without opening a separate console

- Move tickets forward — read the queue, draft updates, and open tickets with the right service and priority already set

- Answer hardware and software inventory questions on the spot — what's deployed, where, and on which version, across every device you manage

- Capture what you learn — turn a resolved issue into a Knowledge Base article while the detail is still fresh

- Start remote support faster — set up a session and send the invitation without leaving the conversation

- Connect Resolve to your other tools — e.g., “Check this device's alert history in Resolve, then post a summary to our incident channel in Slack.”

The connector is most valuable where endpoint data meets everything around it: correlating an alert with the ticket it produced, or turning device and ticket history into a report a client can read.

It acts on behalf of the signed-in technician and stays within that user's existing Resolve permissions. Read actions never change data; creates, updates, and session actions are yours to approve.

Requires a LogMeIn Resolve account. Learn more at logmein.com/products/resolve.

Tools

  • acknowledge_alerts
  • add_helpdesk_ticket_comment
  • close_remote_support_session
  • create_asset
  • create_asset_common_model
  • create_asset_label
  • create_asset_location
  • create_asset_location_details
  • create_asset_manufacturer
  • create_helpdesk_ticket
  • create_kb_document
  • create_kb_draft
  • create_kb_folder
  • create_software
  • delete_asset
  • delete_kb_document
  • delete_kb_draft
  • delete_kb_folder
  • delete_software
  • get_asset
  • get_device
  • get_helpdesk_services
  • get_helpdesk_ticket
  • get_helpdesk_ticket_history

Only use plugins from developers you trust. Anthropic does not control which tools developers make available and cannot verify that they will work as intended or that they won’t change.

View all plugins

Notion

Auto-connect

Connect your Notion workspace to search, update, and power workflows across tools

By Notion

Add Notion in Claude (opens in new tab)

Atlassian

Auto-connect

Search, read and update Jira, Confluence, Bitbucket, Loom and other Atlassian apps with your existing Atlassian permissions.

By Atlassian

Add Atlassian in Claude (opens in new tab)

Supabase

Auto-connect

Manage databases, authentication, and storage

By Supabase

Add Supabase in Claude (opens in new tab)

Linear

Auto-connect

Manage issues, projects & team workflows in Linear

By Linear (Linear Orbit, Inc.)

Add Linear in Claude (opens in new tab)

Cloudflare

Build websites and applications, and manage your Cloudflare account

By Cloudflare

Add Cloudflare in Claude (opens in new tab)

Wispr Flow

Auto-connect

Your meetings, notes, and tasks from Wispr Flow — now native context for Claude.

By Wispr Flow

Add Wispr Flow in Claude (opens in new tab)