Logo Generator

Brand mark studio: draw a vector symbol and wordmark from your brand name and palette, saved in your MegaScenes library. Brand marks drawn without a generative media model.

Add to Claude
(opens in new tab)

What’s included

  • Logo Generator MegascenesConnects to megascenes.com

  • brand-mark-drawing-megascenesUse when the person wants a finished vector brand mark: create the finished file with MegaScenes and give them its file link.
View all plugins

Adobe

Design, combine, and edit with Adobe pro tools

Add Adobe in Claude (opens in new tab)

Canva

Auto-connect

Search, create, autofill, and export Canva designs

Add Canva in Claude (opens in new tab)

Figma

Auto-connect

Generate diagrams and better code from Figma context

Add Figma in Claude (opens in new tab)

Frontend Design

Frontend design skill for UI/UX implementation

Add Frontend Design in Claude (opens in new tab)

Design

Accelerate design workflows — critique, design system management, UX writing, accessibility audits, research synthesis, and dev handoff. From exploration to pixel-perfect specs.

Add Design in Claude (opens in new tab)

Small Business

Pre-built small business workflows to help you run and grow your business. Supports a majority of the tools you already use. You approve every step that touches money or customers. Install and then ask Claude to help you get onboarded.

Add Small Business in Claude (opens in new tab)