LogRocket

Connect Claude Code to LogRocket to query session replays, metrics, issues, and user behavior using natural language.

  • Install in
  • Plugin sourceView source
  • Installs199

Connect Claude Code to LogRocket to query session replays, metrics, issues, and user behavior using natural language. Investigate user-reported bugs by searching and watching session replays, analyze feature usage patterns, identify regressions after deployments, and surface high-impact issues — all without leaving your terminal.

The plugin provides six tools: list_organizations and list_projects for discovering your LogRocket resources, use_logrocket for broad natural language queries, find_sessions to filter sessions by user, URL, timeframe, or events, watch_sessions to examine specific session details and user behavior, and build_metric to query analytics data directly.

How to use: Ask Claude naturally about your LogRocket data. Try prompts like:

  • "Find sessions where users hit errors on the checkout page in the last 24 hours"
  • "What are the top issues affecting users this week?"
  • "Watch the session for user jane@example.com and tell me what went wrong"
  • "Build a metric showing page load times for /dashboard over the past month"
  • "Show me sessions with rage clicks on the signup form"

For open-ended investigation, use natural language and the plugin will route to the right tool. For targeted debugging, be specific about URLs, user identifiers, time ranges, and custom events to get more precise results. You can also combine LogRocket data with your backend observability tools for comprehensive end-to-end debugging.

Other plugins

Frontend Design

Frontend design skill for UI/UX implementation

Superpowers

Core skills library for Claude Code: TDD, debugging, collaboration patterns, and proven techniques

Code Review

Automated code review for pull requests using multiple specialized agents with confidence-based scoring

Context7

Upstash Context7 MCP server for up-to-date documentation lookup. Connects to Context7's hosted remote MCP server (https://mcp.context7.com/mcp) — no local Node.js or npx required — to pull version-specific documentation and code examples directly from source repositories into your LLM context. Authenticate with Context7 when prompted.

Code Simplifier

Agent that simplifies and refines code for clarity, consistency, and maintainability while preserving functionality

Playwright

Browser automation and end-to-end testing MCP server by Microsoft. Enables Claude to interact with web pages, take screenshots, fill forms, click elements, and perform automated browser testing workflows.