LOIS

Ask questions about your Filevine matter documents and get answers grounded in them.

Add to Claude
(opens in new tab)

LOIS is Filevine's legal AI assistant. This connector lets you ask about the documents in one Filevine matter from inside Claude and get an answer drawn from them, without opening the LOIS console. It is read only and cannot change anything in Filevine. Everything runs as the signed-in user, so it reaches only the matters and documents that user can already access in Filevine. Requires a Filevine account with the LOIS product.

Tools

  • ask_lois
  • handshake

Only use plugins from developers you trust. Anthropic does not control which tools developers make available and cannot verify that they will work as intended or that they won’t change.

View all plugins

Arca FDA, Trials & PubMed

Free biomedical research and regulatory intelligence: FDA guidance, warning letters, drug labels, device approvals & scientific literature, with original-source citations. No account needed.

Add Arca FDA, Trials & PubMed in Claude (opens in new tab)

Clio

Research the law, analyze dockets and develop case strategy with Clio Library and Clio Docket, with citations back to the sources.

Add Clio in Claude (opens in new tab)

DocSend

Manage data rooms, track engagement, and move deals forward with Dropbox DocSend in Claude

Add DocSend in Claude (opens in new tab)

Airwallex

Manage global finances

Add Airwallex in Claude (opens in new tab)

Zoho Sign

Digital signature workflows for businesses

Add Zoho Sign in Claude (opens in new tab)

SpotDraft

Search, review, and manage contracts from your SpotDraft workspace, right inside Claude.

Add SpotDraft in Claude (opens in new tab)