LSEG

Access best in class data & analytics across a broad spectrum of asset classes.

Add to Claude
(opens in new tab)

The LSEG Connector provides real-time access to LSEG's comprehensive financial market data ecosystem, spanning across asset classes and domains. It enables seamless integration of institutional-grade market data, analytics, and valuation tools directly into conversational AI workflows, allowing users to access deep market insights, perform complex calculations, and analyze financial instruments through natural language interactions.

Tools

  • fx_spot_price
  • fx_forward_price
  • bond_price
  • bond_future_price
  • option_value
  • ir_swap
  • interest_rate_curve
  • credit_curve
  • inflation_curve
  • fx_forward_curve
  • qa_ibes_consensus
  • qa_macroeconomic
  • qa_company_fundamentals
  • fx_vol_surface
  • equity_vol_surface
  • insight_headlines
  • tscc_historical_pricing_summaries
  • fixed_income_bond_reference
  • fixed_income_risk_analytics
  • yieldbook_scenario_calculation

Only use plugins from developers you trust. Anthropic does not control which tools developers make available and cannot verify that they will work as intended or that they won’t change.

View all plugins

Intuit QuickBooks

Categorize bank transactions, reconcile accounts, send invoices, and run reports with QuickBooks in Claude.

Add Intuit QuickBooks in Claude (opens in new tab)

Intuit Accountant Suite

Beta

Categorize, reconcile, close and report on QuickBooks client books, built for accounting and bookkeeping firms.

Add Intuit Accountant Suite in Claude (opens in new tab)

Bigdata.com

Financial news, SEC filings, earnings call transcripts, fundamentals, sentiment, market data and stock research for AI, with every answer cited. The sources that move markets.

Add Bigdata.com in Claude (opens in new tab)

Intuit QuickBooks

Do your QuickBooks Online bookkeeping in Claude. New to QuickBooks? Create your company right in Claude and connect your bank to get started. Categorize and match transactions, reconcile accounts, and run reports like P&L, balance sheet, cash flow and A/R and A/P aging. Create and send invoices, estimates and payment links, and record bills, expenses and payments, always with a preview and your confirmation first. Switch between companies in one conversation.

Add Intuit QuickBooks in Claude (opens in new tab)

PitchBook Premium

PitchBook data, embedded in the way you work.

Add PitchBook Premium in Claude (opens in new tab)

Pennylane

Ask Claude about your Pennylane data: invoices, bank transactions, ledger, financial statements and VAT, read-only.

Add Pennylane in Claude (opens in new tab)