Long Session

Tells Claude to write a handoff when the context passes a token threshold (once per 50k band, and before running a plan approved late), checks CLAUDE.md and skill files against size budgets, and adds a measured git and handoff board at session start. Local Python, no network.

Add to Claude
(opens in new tab)

What’s included

  • budgetCheck CLAUDE.md, rules, skills and other configured files against their size budgets and suggest how to trim the ones that are over.
  • handoffWrite or update a handoff document so a fresh Claude Code session can continue the current work without this conversation. Use when the long-session hook says context is large, before executing a plan…

  • PostToolUseRuns after a tool call
  • SessionStartRuns when a session starts
  • UserPromptSubmitRuns when a prompt is submitted
View all plugins

Atlassian

Auto-connect

Search, read and update Jira, Confluence, Bitbucket, Loom and other Atlassian apps with your existing Atlassian permissions.

Add Atlassian in Claude (opens in new tab)

Linear

Auto-connect

Manage issues, projects & team workflows in Linear

Add Linear in Claude (opens in new tab)

Google Drive

Search, read, and upload files instantly

Add Google Drive in Claude (opens in new tab)

Microsoft 365

Access SharePoint, OneDrive, Outlook, and Teams directly in Claude

Add Microsoft 365 in Claude (opens in new tab)

Slack

Auto-connect

Send messages, create canvases, and fetch Slack data

Add Slack in Claude (opens in new tab)

Notion

Auto-connect

Connect your Notion workspace to search, update, and power workflows across tools

Add Notion in Claude (opens in new tab)