Looker
Anthropic verifiedConnect to Looker and interact with your data using LookML.
- Install in
- Installs 365
Connect to Looker and interact with your data using LookML.
Other plugins
Frontend Design
Anthropic verifiedFrontend design skill for UI/UX implementation
Superpowers
Anthropic verifiedCore skills library for Claude Code: TDD, debugging, collaboration patterns, and proven techniques
Code Review
Anthropic verifiedAutomated code review for pull requests using multiple specialized agents with confidence-based scoring
Context7
Anthropic verifiedUpstash Context7 MCP server for up-to-date documentation lookup. Connects to Context7's hosted remote MCP server (https://mcp.context7.com/mcp) — no local Node.js or npx required — to pull version-specific documentation and code examples directly from source repositories into your LLM context. Authenticate with Context7 when prompted.
Code Simplifier
Anthropic verifiedAgent that simplifies and refines code for clarity, consistency, and maintainability while preserving functionality
Playwright
Anthropic verifiedBrowser automation and end-to-end testing MCP server by Microsoft. Enables Claude to interact with web pages, take screenshots, fill forms, click elements, and perform automated browser testing workflows.