Loomi Connect

Bloomreach's layer for exposing commerce intelligence, marketing, analytics, and search.

Add to Claude
(opens in new tab)

Loomi Connect lets Claude work with your Bloomreach Marketing and Search accounts after you sign in with Bloomreach SSO. Access follows your existing IAM permissions: Claude can only see and change what your user is already allowed to do.

Read access covers Marketing and analytics objects (projects, customers and events, segmentations, campaigns, scenarios, reports, catalogs, and related configuration) plus Search merchandising, catalogs, categories, and performance data.

Write tools can create and update Marketing campaigns and scenarios as drafts (nothing goes live until activated in the Bloomreach UI), manage related Marketing objects such as filters and catalog items where permitted, and create or update Search ranking rules and A/B experiments. Search merchandising writes change live search configuration immediately for site visitors.

Requires a Bloomreach account with Loomi Connect enabled. Sign in via Bloomreach SSO; no separate API keys for Claude.

Tools

  • calculate_report
  • call_tool
  • create_discovery_experiment
  • create_email_campaign
  • create_scenario
  • create_sms_campaign
  • estimate_eql_cost
  • execute_analytics_eql
  • get_autosuggest_results
  • get_campaign_calendar
  • get_catalog_usages
  • get_cloud_organization_details
  • get_customer_prediction_score
  • get_customer_properties
  • get_customer_property_schema
  • get_customer_recommendations
  • get_customer_schema
  • get_discovery_api_requests
  • get_discovery_brand_performance
  • get_discovery_category_performance
  • get_discovery_category_performance_table
  • get_discovery_experiment_report
  • get_discovery_media_rule
  • get_discovery_multi_slot_customizations

Only use plugins from developers you trust. Anthropic does not control which tools developers make available and cannot verify that they will work as intended or that they won’t change.

View all plugins

Shopify

Build, manage, and analyze your Shopify store

By Shopify

Add Shopify in Claude (opens in new tab)

HubSpot

Auto-connect

CRM context for every answer, insight, and action

By HubSpot

Add HubSpot in Claude (opens in new tab)

Schedule posts, analyze, and manage social media with AI

By Metricool

Add Metricool Social Media Management in Claude (opens in new tab)

Windsor.ai

Instagram, Meta Ads, Google Ads, Google Analytics, Google Search Console, Google Business Profile, YouTube, TikTok, LinkedIn & 350+ sources. Report on them and manage ads and posts.

By Windsor.ai

Add Windsor.ai in Claude (opens in new tab)

Windsor.ai for Social Media

Analyze and post organic social content across Instagram, Facebook, TikTok, YouTube, LinkedIn, Threads and Google Business Profile. Reply to comments and reviews, update videos and listings.

By Windsor.ai

Add Windsor.ai for Social Media in Claude (opens in new tab)

Apollo.io

Auto-connect

Find leads by hiring and funding signals, enrich contacts, and manage outreach sequences

By Apollo.io

Add Apollo.io in Claude (opens in new tab)