Loops

Run Loops with Claude

Add to Claude
(opens in new tab)

Work with Loops without leaving Claude. Manage contacts and mailing lists, send transactional emails, work with events, and access everything else available through the Loops API. Just tell Claude what you want to do.

Tools

  • describe
  • execute
  • search
  • teams

Only use plugins from developers you trust. Anthropic does not control which tools developers make available and cannot verify that they will work as intended or that they won’t change.

View all plugins

Gmail

Draft replies, summarize threads, & search your inbox

By Google

Add Gmail in Claude (opens in new tab)

Microsoft 365

Access SharePoint, OneDrive, Outlook, and Teams directly in Claude

By Anthropic

Add Microsoft 365 in Claude (opens in new tab)

Slack

Auto-connect

Send messages, create canvases, and fetch Slack data

By Slack

Add Slack in Claude (opens in new tab)

Shopify

Build, manage, and analyze your Shopify store

By Shopify

Add Shopify in Claude (opens in new tab)

HubSpot

Auto-connect

CRM context for every answer, insight, and action

By HubSpot

Add HubSpot in Claude (opens in new tab)

ClickUp

Auto-connect

Project management & collaboration for teams & agents

By ClickUp

Add ClickUp in Claude (opens in new tab)