Lorikeet

A universal concierge for complex businesses

Add to Claude
(opens in new tab)

Lorikeet is a platform that complex and regulated businesses use to provide their customers with a universal concierge. Lorikeet does this with AI agents that work across voice, chat and email. The agents are built on a unique architecture that focuses on flexibility and the ability to take actions to solve customers' problems (not just tell them to self serve) in the most challenging circumstances. Our customers include global FinTech, HealthTechs, crypto marketplaces, and other complex businesses.

Tools

  • whoami
  • get_brand
  • list_workflows
  • get_workflow
  • get_workflow_context
  • get_natural_language_workflow_guidelines
  • list_tools
  • list_integrations
  • list_integration_endpoints
  • list_integration_instances
  • list_apis
  • get_api
  • list_auth_configs
  • get_auth_config
  • list_articles
  • get_article
  • list_scrapers
  • get_scraper
  • list_guardrails
  • list_message_checks
  • list_agent_guardrails
  • get_guardrail
  • list_phone_numbers
  • search_available_phone_numbers

Only use plugins from developers you trust. Anthropic does not control which tools developers make available and cannot verify that they will work as intended or that they won’t change.

View all plugins

ElevenLabs

Manage your ElevenAgents voice agents in your chat

By ElevenLabs

Add ElevenLabs in Claude (opens in new tab)

monday.com

Auto-connect

monday.com project management & CRM for projects, tasks, portfolios, boards, workflows, milestones, dependencies, forms, dashboards, cross-project portfolio status, and critical paths.

By monday.com

Add monday.com in Claude (opens in new tab)

Intercom

Access to Intercom data for better customer insights

By Intercom

Add Intercom in Claude (opens in new tab)

Hugging Face

Access the Hugging Face Hub and thousands of Gradio Apps

By Hugging Face

Add Hugging Face in Claude (opens in new tab)

Speko

Make phone calls, transcribe audio, and narrate text.

By Speko

Add Speko in Claude (opens in new tab)

Zoho Desk

Zoho Desk MCP for Customer Support Automation

By Zoho

Add Zoho Desk in Claude (opens in new tab)