Lovable

Build, run and grow real apps from Claude with Lovable. Bundles the official Lovable MCP server (remote, OAuth 2.1) with 13 skills: launch pages, a CRM filled with lookalike customers, research and hiring trackers, plain-language answers from an app's live database, a workspace security review, root-cause fixes shipped live, and idea, spreadsheet or Claude Design to a working app. Every skill asks before spending credits and before publishing.

  • Install in
  • Plugin source View source
  • Installs 1,057

Build, iterate on, deploy, and manage full-stack Lovable apps without leaving Claude Code. This plugin bundles the official Lovable MCP server (remote, OAuth 2.1 — no API keys to configure) and adds focused commands for the most common workflows: creating new apps, sending change requests, managing Cloud Postgres databases, and publishing to live URLs.

The plugin connects to Lovable's AI-powered app builder through three streamlined commands. /lovable:build creates a new project from a description, monitors the build, and optionally deploys it to a public URL. /lovable:iterate sends change requests to an existing project, shows unified diffs for review, and lets you continue refining or publish. /lovable:db manages your project's Cloud Postgres database — check status, provision new databases, run SQL queries, and retrieve connection info.

Safety prompts are built in: you'll be asked to confirm before spending build credits, before publishing to a public URL, and before executing any write or schema-altering SQL. Beyond the three main commands, the plugin gives access to the full Lovable MCP toolset including project inspection, edit history, analytics, file uploads, and external integrations with Linear, Notion, and Slack.

How to use: Run /lovable:build to create a new app (e.g., "build me a project tracker with a Kanban board"). Use /lovable:iterate to request changes to an existing project (e.g., "add dark mode to my project"). Use /lovable:db to manage your project's database (e.g., "show me all users in my app's database"). You can also ask naturally — "deploy my Lovable project" or "check the database status for my app" — and the plugin's tools will handle it.

Other plugins

Frontend Design

Frontend design skill for UI/UX implementation

Superpowers

Core skills library for Claude Code: TDD, debugging, collaboration patterns, and proven techniques

Code Review

Automated code review for pull requests using multiple specialized agents with confidence-based scoring

Context7

Upstash Context7 MCP server for up-to-date documentation lookup. Connects to Context7's hosted remote MCP server (https://mcp.context7.com/mcp) — no local Node.js or npx required — to pull version-specific documentation and code examples directly from source repositories into your LLM context. Authenticate with Context7 when prompted.

Code Simplifier

Agent that simplifies and refines code for clarity, consistency, and maintainability while preserving functionality

Playwright

Browser automation and end-to-end testing MCP server by Microsoft. Enables Claude to interact with web pages, take screenshots, fill forms, click elements, and perform automated browser testing workflows.