Lovable

Build, iterate, inspect, and deploy Lovable apps

Add to Claude
(opens in new tab)

Lovable MCP Server lets you create, iterate on, inspect, and deploy Lovable projects.

Tools

  • get_me
  • list_workspaces
  • get_workspace
  • list_projects
  • get_project
  • create_project
  • deploy_project
  • remix_project
  • set_project_visibility
  • set_folder_visibility
  • list_template_projects
  • list_library_projects
  • send_message
  • get_message
  • get_diff
  • list_files
  • read_file
  • list_edits
  • get_workspace_knowledge
  • set_workspace_knowledge
  • get_project_knowledge
  • set_project_knowledge
  • get_database_status
  • enable_database

Only use plugins from developers you trust. Anthropic does not control which tools developers make available and cannot verify that they will work as intended or that they won’t change.

View all plugins

Supabase

Auto-connect

Manage databases, authentication, and storage

By Supabase

Add Supabase in Claude (opens in new tab)

Cloudflare

Build websites and applications, and manage your Cloudflare account

By Cloudflare

Add Cloudflare in Claude (opens in new tab)

Netlify

Create, deploy, manage, and secure websites on Netlify.

By Netlify

Add Netlify in Claude (opens in new tab)

Notion

Auto-connect

Connect your Notion workspace to search, update, and power workflows across tools

By Notion

Add Notion in Claude (opens in new tab)

Figma

Auto-connect

Generate diagrams and better code from Figma context

By Figma

Add Figma in Claude (opens in new tab)

Shopify

Build, manage, and analyze your Shopify store

By Shopify

Add Shopify in Claude (opens in new tab)