LSEG

Price bonds, analyze yield curves, evaluate FX carry trades, value options, and build macro dashboards using LSEG financial data and analytics.

Add to Claude
(opens in new tab)

The LSEG plugin gives financial professionals direct access to LSEG's market data and analytics from within Claude. Build DCF models with live yield curves, draft morning notes with real-time news, rebalance portfolios with current cross-asset pricing, and analyse deals with actual financing economics. Claude handles the orchestration; LSEG provides the institutional-grade content. Designed for analysts, portfolio managers, traders, and strategists with active LSEG data entitlements.

Fixed Income & Rates

Bond Relative Value:
Price a bond, decompose its spread into G-spread, credit spread, and residual, then stress test across rate scenarios to determine if it's rich or cheap.

Swap Curve Strategy:
Build a full swap curve with government and inflation overlays, compute curve metrics like 2s10s slope and butterflies, and get DV01-neutral trade recommendations.

Bond Futures Basis:
Identify the cheapest-to-deliver, compute gross and net basis, compare implied repo to market repo, and assess basis trade opportunities.

Portfolio Review:
Price an entire bond portfolio, aggregate risk metrics, project cashflows, and run scenario analysis in one step.

FX & Macro

FX Carry Trade:
Evaluate carry opportunities with spot and forward curves, map carry-to-vol ratios across tenors, and assess vol skew for risk signals.

Macro & Rates Dashboard:
Monitor economic indicators, yield curve shapes, real rate decomposition, and financial conditions for any major economy.

Equities & Derivatives

Equity Research:
Generate a research snapshot combining IBES consensus estimates, historical fundamentals, price performance, and macro context into an investment thesis.

Option Volatility:
Analyze the vol surface, price specific options with full Greeks, and compare implied versus realized volatility to identify trading opportunities.

Other plugins

Slack

Slack AI tools for users and developers: interact with your workspace via the Slack MCP server and use skills to develop Slack apps.

Data

Write SQL, explore datasets, and generate insights faster. Build visualizations and dashboards, and turn raw data into clear stories for stakeholders.

Adobe

Brings together Adobe Creative Cloud tools for images, vectors, design, and video. Edit multiple assets at once, adapt for different platforms, and complete multi-step creative workflows for polished results.

ZoomInfo

Search companies and contacts, enrich leads, find lookalikes, and get AI-ranked contact recommendations. Pre-built skills chain multiple ZoomInfo tools into complete B2B sales workflows.

Apollo

Prospect, enrich leads, load outreach sequences, and query sales analytics with Apollo.io — one-click MCP server integration for Claude Code and Cowork.

BigQuery

Connect, query, and generate data insights for BigQuery datasets and data.