Lua LSP

Lua language server for code intelligence

  • Install in
  • Plugin source View source
  • Installs 15,595

Lua LSP integrates the Lua Language Server with Claude Code, providing intelligent code assistance for Lua development. It supports Lua 5.1 through 5.5 and LuaJIT, offering features like go-to-definition, code completion, type checking, diagnostics, and hover documentation.

The plugin enables Claude to understand your Lua codebase with full language server capabilities including reference finding, symbol renaming, code formatting, and syntax validation with over 20 supported annotations for documentation.

How to use: Once installed, the language server activates automatically when working with .lua files. Ask Claude to help with Lua code and it will leverage the language server for accurate completions, error detection, and navigation. For example: "Find all references to this function" or "What's wrong with this Lua code?"

Other plugins

Frontend Design

Frontend design skill for UI/UX implementation

Superpowers

Core skills library for Claude Code: TDD, debugging, collaboration patterns, and proven techniques

Code Review

Automated code review for pull requests using multiple specialized agents with confidence-based scoring

Context7

Upstash Context7 MCP server for up-to-date documentation lookup. Connects to Context7's hosted remote MCP server (https://mcp.context7.com/mcp) — no local Node.js or npx required — to pull version-specific documentation and code examples directly from source repositories into your LLM context. Authenticate with Context7 when prompted.

Code Simplifier

Agent that simplifies and refines code for clarity, consistency, and maintainability while preserving functionality

Playwright

Browser automation and end-to-end testing MCP server by Microsoft. Enables Claude to interact with web pages, take screenshots, fill forms, click elements, and perform automated browser testing workflows.