Lucid

Create diagrams, flowcharts, process maps, and whiteboards your team can edit in Lucidchart and Lucidspark

Add to Claude
(opens in new tab)

What’s included

  • creating-lucid-skillsCreates or improves a reusable workflow skill for Lucidchart or Lucidspark from a task description, example board, or existing instructions. Use when someone asks to write a Lucid skill, standardize a…
  • find-and-use-lucid-templatesA guide for creating new documents. How and when to use template documents to ensure new documents align with company standards, user preferences, best practices, and stable formatting. Load this skil…
  • lucidUse when working with Lucidchart or Lucidspark tasks: search/list documents, fetch or summarize content, create or edit diagrams, export, share, comment, or work with Lucid IDs/URLs through the Lucid…
  • lucid-audit-artifactsCreate evidence-based Lucid diagrams and supporting views for an audit or compliance documentation request: scope boundaries, protected-data flows, network topology, controls, ownership, or remediatio…
  • lucid-create-flowchartCreate or edit Lucid flowcharts and process maps, including ownership swimlanes, inserting steps, and reorganizing branches. Use when the requested view shows process steps and decisions; use editable…
  • lucid-diagram-bpmnCreate and edit Lucid BPMN 2.0 process, collaboration, choreography, and conversation diagrams from descriptions or existing models. Use when the user explicitly requests BPMN or invokes this skill; g…
View all plugins

Adobe

Design, combine, and edit with Adobe pro tools

Add Adobe in Claude (opens in new tab)

Small Business

Pre-built small business workflows to help you run and grow your business. Supports a majority of the tools you already use. You approve every step that touches money or customers. Install and then ask Claude to help you get onboarded.

Add Small Business in Claude (opens in new tab)

Miro

Access and create new content on Miro boards

Add Miro in Claude (opens in new tab)

Google Drive

Search, read, and upload files instantly

Add Google Drive in Claude (opens in new tab)

Microsoft 365

Access SharePoint, OneDrive, Outlook, and Teams directly in Claude

Add Microsoft 365 in Claude (opens in new tab)

Canva

Auto-connect

Search, create, autofill, and export Canva designs

Add Canva in Claude (opens in new tab)