Lucid

Ideate, diagram, and align teams

Add to Claude
(opens in new tab)

Simplify your workflow by using Claude to generate foundational Lucidchart diagrams directly from your conversation. Beyond seamless diagram creation, this integration acts as a digital bridge, allowing you to instantly search, retrieve, share, and summarize your existing Lucid documents right within Claude. Whether you are jumpstarting a new process map or extracting insights from complex boards, you can now eliminate the bottleneck of context-switching and provide your AI with the visual context it needs to accelerate your work.

Tools

  • fetch
  • get_mcp_resource
  • import-claude-board-from-url
  • list_document_thread_comments
  • list_document_threads
  • lucid_convert_svg_to_diagram
  • lucid_copy_document_style
  • lucid_create_blank_document
  • lucid_create_diagram_from_mermaid
  • lucid_create_diagram_from_specification
  • lucid_create_document_from_template
  • lucid_create_document_share_link
  • lucid_create_erd
  • lucid_create_folder
  • lucid_create_mind_map
  • lucid_create_org_chart
  • lucid_create_sequence_diagram
  • lucid_export_document_as_PNG
  • lucid_fetch_item_image
  • lucid_get_document_metadata
  • lucid_get_script_catalog
  • lucid_import_integration_cards
  • lucid_list_folder_contents
  • lucid_list_integrations

Only use plugins from developers you trust. Anthropic does not control which tools developers make available and cannot verify that they will work as intended or that they won’t change.

View all plugins

Canva

Auto-connect

Search, create, autofill, and export Canva designs

By Canva

Add Canva in Claude (opens in new tab)

Figma

Auto-connect

Generate diagrams and better code from Figma context

By Figma

Add Figma in Claude (opens in new tab)

Frontend Design

Frontend design skill for UI/UX implementation

Skills · anthropics/claude-plugins-official

Add Frontend Design in Claude (opens in new tab)

vidIQ

Research and create for YouTube, Instagram & TikTok

By vidIQ

Add vidIQ in Claude (opens in new tab)

Adobe

Design, combine, and edit with Adobe pro tools

By Adobe Inc.

Add Adobe in Claude (opens in new tab)

Design

Accelerate design workflows — critique, design system management, UX writing, accessibility audits, research synthesis, and dev handoff. From exploration to pixel-perfect specs.

Skills · anthropics/knowledge-work-plugins

Add Design in Claude (opens in new tab)