Lukka Prediction Markets Data MCP

Prediction market intelligence across several venues, including Kalshi and Polymarket: market discovery, classification, pricing, open interest and volume.

Add to Claude
(opens in new tab)

Lukka Prediction Markets Data MCP brings prediction market intelligence to Claude, normalized across several venues, including Kalshi and Polymarket.

Ask for markets on a topic, a specific event, or a price history and get back structured data: events with their outcomes, current and latest pricing with bid/ask, open interest, traded volume and trade counts over 1-hour and 24-hour windows, and OHLC price history per outcome. Because venues are normalized behind one interface, the same question listed on two platforms can be compared side by side.

Events are classified under PMCS, the Prediction Market Classification System - a hierarchy from category through supersector, macrosector and midsector down to subsector - so you can navigate by subject matter rather than by venue-specific tags. Embedding-based similarity surfaces related markets on the same underlying question, and each venue carries its Lukka VASP identifier, classification, jurisdiction and quality grade.

Typical uses: finding what markets exist on a given topic, comparing implied probabilities across venues, tracking how a market's pricing moved, measuring open interest and volume trends, and using market-implied odds as a signal alongside other research.

Lukka is a digital-asset data company serving institutional clients, and this connector exposes the same prediction market data behind its commercial products. Access is read-only.

Tools

  • prediction-markets___GetExchanges
  • prediction-markets___GetMarketNews
  • prediction-markets___GetMarketOverview
  • prediction-markets___GetMarketRecap
  • prediction-markets___GetOpenInterest
  • prediction-markets___GetPMCSstats
  • prediction-markets___GetPredictionMarketTotalVolume
  • prediction-markets___GetPredictionMarkets
  • prediction-markets___GetPredictionMarketsTaxonomy
  • prediction-markets___GetPriceHistory
  • prediction-markets___GetSimilarMarkets
  • x_amz_bedrock_agentcore_search

Only use plugins from developers you trust. Anthropic does not control which tools developers make available and cannot verify that they will work as intended or that they won’t change.

View all plugins

Google Cloud BigQuery

BigQuery: Advanced analytical insights for agents

By Google

Add Google Cloud BigQuery in Claude (opens in new tab)

Notion

Auto-connect

Connect your Notion workspace to search, update, and power workflows across tools

By Notion

Add Notion in Claude (opens in new tab)

Supabase

Auto-connect

Manage databases, authentication, and storage

By Supabase

Add Supabase in Claude (opens in new tab)

Airtable

Bring your structured data to Claude

By Airtable

Add Airtable in Claude (opens in new tab)

Cloudflare

Build websites and applications, and manage your Cloudflare account

By Cloudflare

Add Cloudflare in Claude (opens in new tab)

Lovable

Auto-connect

Build, iterate, inspect, and deploy Lovable apps

By Lovable

Add Lovable in Claude (opens in new tab)