Lumen

Precise local semantic code search via MCP. Indexes your codebase with Go AST parsing, embeds with Ollama or LM Studi...

  • Install in
  • Made by Ory Corp
  • Plugin source View source
  • Installs 651

Precise local semantic code search via MCP. Indexes your codebase with Go AST parsing, embeds with Ollama or LM Studio, and exposes vector search to Claude through an MCP server — no cloud, no npm.

Other plugins

Frontend Design

Frontend design skill for UI/UX implementation

Superpowers

Core skills library for Claude Code: TDD, debugging, collaboration patterns, and proven techniques

Code Review

Automated code review for pull requests using multiple specialized agents with confidence-based scoring

Context7

Upstash Context7 MCP server for up-to-date documentation lookup. Connects to Context7's hosted remote MCP server (https://mcp.context7.com/mcp) — no local Node.js or npx required — to pull version-specific documentation and code examples directly from source repositories into your LLM context. Authenticate with Context7 when prompted.

Code Simplifier

Agent that simplifies and refines code for clarity, consistency, and maintainability while preserving functionality

Playwright

Browser automation and end-to-end testing MCP server by Microsoft. Enables Claude to interact with web pages, take screenshots, fill forms, click elements, and perform automated browser testing workflows.