Lumin

Contracts, templates, e-signatures and PDFs, all handled in Lumin from your Claude chat.

Add to Claude
(opens in new tab)

Connect Lumin to Claude to create agreements, send them for signature and track them through to completion. Claude can draft contracts, generate documents from your Lumin templates, send signature requests with a signing order and due date, check who has and hasn't signed, send reminders, and download signed copies with their Certificate of Completion. Useful for getting contracts signed faster, keeping track of agreements that are still waiting on signatures, reusing your standard templates without starting from scratch, and keeping signed records organized.

Tools

  • get_lumin_user_information
  • get_workspace_info
  • upload_file_to_lumin
  • lumin_markdown2pdf
  • lumin_get_templates
  • lumin_get_template_details
  • lumin_generate_document_from_template
  • send_signature_request_on_lumin
  • lumin_send_signature_request_from_template
  • get_signature_request_on_lumin_by_id
  • remind_signature_request_signers
  • cancel_signature_request_on_lumin_by_id
  • lumin_get_signature_request_file
  • lumin_post_agreement
  • lumin_get_agreement_file
  • search_lumin_documents

Only use plugins from developers you trust. Anthropic does not control which tools developers make available and cannot verify that they will work as intended or that they won’t change.

View all plugins

Google Drive

Search, read, and upload files instantly

By Google

Add Google Drive in Claude (opens in new tab)

Microsoft 365

Access SharePoint, OneDrive, Outlook, and Teams directly in Claude

By Anthropic

Add Microsoft 365 in Claude (opens in new tab)

Slack

Auto-connect

Send messages, create canvases, and fetch Slack data

By Slack

Add Slack in Claude (opens in new tab)

Notion

Auto-connect

Connect your Notion workspace to search, update, and power workflows across tools

By Notion

Add Notion in Claude (opens in new tab)

Atlassian

Auto-connect

Search, read and update Jira, Confluence, Bitbucket, Loom and other Atlassian apps with your existing Atlassian permissions.

By Atlassian

Add Atlassian in Claude (opens in new tab)

Linear

Auto-connect

Manage issues, projects & team workflows in Linear

By Linear (Linear Orbit, Inc.)

Add Linear in Claude (opens in new tab)