Lumin

Smarter Workflows for Files and Signatures

Add to Claude
(opens in new tab)

This extension empowers developers to build smarter, more automated document workflows. Access user profiles, browse workspaces, and manage signature requests from start to finish—sending, retrieving, or canceling with ease. Upload documents on demand and convert Markdown into high-quality PDFs in seconds. Designed for seamless integration, these tools reduce friction and simplify how files, signatures, and collaboration flow through any Model Context Protocol–powered system.

Tools

  • get_lumin_user_information
  • get_signature_request_on_lumin_by_id
  • cancel_signature_request_on_lumin_by_id
  • send_signature_request_on_lumin
  • get_workspace_list_of_user_on_lumin
  • upload_file_to_lumin
  • lumin_markdown2pdf

Only use plugins from developers you trust. Anthropic does not control which tools developers make available and cannot verify that they will work as intended or that they won’t change.

View all plugins

Google Drive

Search, read, and upload files instantly

By Google

Add Google Drive in Claude (opens in new tab)

Gmail

Draft replies, summarize threads, & search your inbox

By Google

Add Gmail in Claude (opens in new tab)

Google Calendar

Manage your schedule and coordinate meetings effortlessly

By Google

Add Google Calendar in Claude (opens in new tab)

Microsoft 365

Access SharePoint, OneDrive, Outlook, and Teams directly in Claude

By Anthropic

Add Microsoft 365 in Claude (opens in new tab)

Canva

Auto-connect

Search, create, autofill, and export Canva designs

By Canva

Add Canva in Claude (opens in new tab)

Slack

Auto-connect

Send messages, create canvases, and fetch Slack data

By Slack

Add Slack in Claude (opens in new tab)