Lumnia

Draft legal requests, shortlist law firms and compare proposals in Claude. Send invitations through Lumnia or, with your approval, your connected mail tool such as Outlook. Confirm the engagement in Lumnia.

Add to Claude
(opens in new tab)

What’s included

  • LumniaConnects to mcp.lumnia.com

  • lumnia-requestsUse when the user wants outside legal help or asks about their Lumnia requests (RFPs) - drafting a request for law firms, answering Lumnia's questions, reviewing and editing the request, approving it,…
View all plugins

monday.com

Auto-connect

monday.com project management & CRM for projects, tasks, portfolios, boards, workflows, milestones, dependencies, forms, dashboards, cross-project portfolio status, and critical paths.

Add monday.com in Claude (opens in new tab)

Small Business

Pre-built small business workflows to help you run and grow your business. Supports a majority of the tools you already use. You approve every step that touches money or customers. Install and then ask Claude to help you get onboarded.

Add Small Business in Claude (opens in new tab)

Atlassian

Auto-connect

Search, read and update Jira, Confluence, Bitbucket, Loom and other Atlassian apps with your existing Atlassian permissions.

Add Atlassian in Claude (opens in new tab)

HubSpot

Auto-connect

CRM context for every answer, insight, and action

Add HubSpot in Claude (opens in new tab)

Linear

Auto-connect

Manage issues, projects & team workflows in Linear

Add Linear in Claude (opens in new tab)

ClickUp

Auto-connect

Project management & collaboration for teams & agents

Add ClickUp in Claude (opens in new tab)