Lumonic

Analyze portfolio data and reporting in Claude

Add to Claude
(opens in new tab)

Lumonic connects Claude to permission-aware portfolio monitoring and reporting data. Use it to discover entities, fields, dimensions, and metrics; build portfolio tables; summarize reporting status; identify missing submissions; validate LX expressions; generate refreshable Excel formulas; and inspect source context or traceback links. Claude can only access the Lumonic workspaces and data available to the authenticated user.

Tools

  • namespaces_list
  • namespaces_list_relationships
  • entities_list
  • entities_list_related
  • dimensions_list
  • schema_groups_list
  • schema_list_properties
  • discovery_search_properties
  • resources_list
  • resources_read
  • lx_validate
  • lx_resolve
  • lx_traceback_url
  • views_table_query_guide
  • views_render_table
  • excel_functions_list
  • excel_formulas_validate
  • users_list_cluster_team
  • users_list_entity_team
  • reporting_entity_status
  • reporting_period_summary
  • reporting_reminder_targets
  • skills_list
  • skills_read

Only use plugins from developers you trust. Anthropic does not control which tools developers make available and cannot verify that they will work as intended or that they won’t change.

View all plugins

Stripe

Payment processing and financial infrastructure tools

By Stripe

Add Stripe in Claude (opens in new tab)

Retiring January 2027. Send QuickBooks invoices, estimates, payment links; get reports, bills, customers, leads, payroll, benchmarks and loans. Move to Intuit QuickBooks to keep working in Claude.

By Intuit QuickBooks

Add [Retiring] Intuit QuickBooks in Claude (opens in new tab)

Bigdata.com

Financial news, SEC filings, earnings call transcripts, fundamentals, sentiment, market data and stock research for AI, with every answer cited. The sources that move markets.

By RavenPack

Add Bigdata.com in Claude (opens in new tab)

PitchBook Premium

PitchBook data, embedded in the way you work.

By PitchBook

Add PitchBook Premium in Claude (opens in new tab)

Financial Datasets

Access stock market data

By Financial Datasets, Inc.

Add Financial Datasets in Claude (opens in new tab)

Quartr

Financial data and AI infrastructure for company research.

By Quartr

Add Quartr in Claude (opens in new tab)