LunarCrush

Add real-time social media data to your searches

Add to Claude
(opens in new tab)

Access comprehensive social analytics and market intelligence for companies, brands, stocks, and cryptocurrencies through LunarCrush's AI-data platform. Stream real-time social metrics, sentiment analysis, trending topics, and market data directly into your AI workflows.

Tools

  • List
  • Cryptocurrencies
  • Stocks
  • Topic
  • Creator
  • Post
  • Topic_Time_Series
  • Topic_Posts
  • Search
  • Fetch
  • Authentication

Only use plugins from developers you trust. Anthropic does not control which tools developers make available and cannot verify that they will work as intended or that they won’t change.

View all plugins

Google Cloud BigQuery

BigQuery: Advanced analytical insights for agents

By Google

Add Google Cloud BigQuery in Claude (opens in new tab)

Notion

Auto-connect

Connect your Notion workspace to search, update, and power workflows across tools

By Notion

Add Notion in Claude (opens in new tab)

Supabase

Auto-connect

Manage databases, authentication, and storage

By Supabase

Add Supabase in Claude (opens in new tab)

Airtable

Bring your structured data to Claude

By Airtable

Add Airtable in Claude (opens in new tab)

Cloudflare

Build websites and applications, and manage your Cloudflare account

By Cloudflare

Add Cloudflare in Claude (opens in new tab)

Lovable

Auto-connect

Build, iterate, inspect, and deploy Lovable apps

By Lovable

Add Lovable in Claude (opens in new tab)