Lusha

Prospect, enrich, and build call-ready lead lists using Lusha's B2B intelligence platform — verified phone numbers, company signals, and lookalike targeting.

Add to Claude
(opens in new tab)

Connect Lusha to Claude to access verified B2B data, contact data, and company data without leaving your chat. Lusha is a B2B database and sales intelligence platform with 300M+ verified contacts, direct emails, phone numbers, and mobile numbers, plus actionable buyer signals - used for prospecting, data enrichment, and lead enrichment across sales, marketing, and RevOps workflows. Backed by GDPR, CCPA, SOC 2 Type II, and ISO 27701 compliance. It is perfect for building prospect lists, researching accounts before a call, qualifying inbound leads, and natural language prospecting inside Claude.

What’s included

  • enrich-contactLook up a person and get their verified phone numbers, email, and company context. Use when the user says "look up [name]", "get me the contact info for [person]", "find [name]'s phone number", "who i…
  • lookalike-prospectFind companies or contacts similar to a set of references, then enrich results with verified phone numbers. Use when the user says "find companies like my best customers", "find more contacts like the…
  • outreach-researchBuilds a reusable outreach positioning brief: what the user's company sells, to which personas, with what proof, and against which competitors. Use when asked to build, review or update a positioning…
  • outreach-sequenceDrafts personalized B2B outreach (Email 1, optional Email 2 and 3, and LinkedIn copy) for contacts the user already has, from an outreach-research positioning brief plus Lusha buying signals. Use when…
  • prospectBuild a targeted list of contacts or companies from Lusha and return verified phone numbers alongside emails. Use when the user says "find me [title] at [company type]", "build a list of [ICP descript…
  • save-or-exportSave Lusha contacts or companies from this conversation to a Lusha Workspace table, or export them to the user's CRM (Salesforce, HubSpot and other supported CRMs). Use when the user says "save these…
View all plugins

HubSpot

Auto-connect

CRM context for every answer, insight, and action

Add HubSpot in Claude (opens in new tab)

Shopify

Build, manage, and analyze your Shopify store

Add Shopify in Claude (opens in new tab)

Firecrawl

Search and extract web data

Add Firecrawl in Claude (opens in new tab)

monday.com

Auto-connect

monday.com project management & CRM for projects, tasks, portfolios, boards, workflows, milestones, dependencies, forms, dashboards, cross-project portfolio status, and critical paths.

Add monday.com in Claude (opens in new tab)

Small Business

Pre-built small business workflows to help you run and grow your business. Supports a majority of the tools you already use. You approve every step that touches money or customers. Install and then ask Claude to help you get onboarded.

Add Small Business in Claude (opens in new tab)

Playwright

Browser automation and end-to-end testing MCP server by Microsoft. Enables Claude to interact with web pages, take screenshots, fill forms, click elements, and perform automated browser testing workflows.

Add Playwright in Claude (opens in new tab)