Lusha

Find and enrich B2B contacts and companies

Add to Claude
(opens in new tab)

Ask Claude for a contact and Lusha returns the verified business email, direct dial and company details, with dated buying signals, and the cost of each reveal before you spend a credit.

Try: "Find 20 VP of Engineering contacts at Series B companies in New York, and tell me who raised funding this quarter."

Lusha is a business contacts database and sales intelligence platform with 515M+ verified contacts, 29M+ companies and 26 dated buying signal types. One sign in, no API key, every Lusha plan including Free.

What you can do:

Lead generation and prospect lists. Find people by title, seniority, department and location, at companies filtered by industry, headcount, revenue, technographics, funding and intent.

Email finder and phone lookup. Get emails, direct dials and mobile numbers from a name and company, an email or a LinkedIn URL.

Buying signals. Spot funding rounds, hiring surges, headcount changes, job changes and leadership moves, each dated, so you reach out at the right moment.

Lead scoring and ICP fit. Rank contacts and companies against your ICP, sales history and live signals, with the reasoning behind each score. Qualify inbound leads in seconds.

Account research and buying groups. Map decision makers and the buying committee at target accounts.

Lookalike prospecting. Find companies and contacts like the customers you already won.

CRM enrichment. Fill missing emails, phones and firmographics, then push to Salesforce, HubSpot, Zoho, Pipedrive or SalesLoft. Waterfall enrichment adds sources when Lusha has no match.

Workspace tables. Save results to a Lusha table your team can reopen.

Revealing a contact uses Lusha credits, and you see the cost first. Lusha does not send messages or add anyone to sequences.

Built for sales, marketing, RevOps and recruiting. A modern alternative to Apollo, ZoomInfo, Clay, RocketReach, Clearbit and Cognism. Independently audited: SOC 2 Type II, ISO 27001, 27701 and 42001. GDPR certified, CCPA validated.

Tools

  • contacts_search
  • companies_search
  • prospecting_contact_search
  • prospecting_contact_enrich
  • prospecting_company_search
  • prospecting_company_enrich
  • prospecting_contact_filters
  • prospecting_company_filters
  • account_usage
  • lookalike_companies
  • lookalike_contacts
  • signals_contacts_get
  • signals_contacts_search
  • signals_contact_filters
  • signals_companies_get
  • signals_companies_search
  • signals_company_filters
  • decision_makers_search
  • purchase_options
  • recommendations_companies
  • recommendations_companies_filters
  • recommendations_contacts
  • recommendations_contacts_filters
  • website_visits_search

Only use plugins from developers you trust. Anthropic does not control which tools developers make available and cannot verify that they will work as intended or that they won’t change.

View all plugins

HubSpot

Auto-connect

CRM context for every answer, insight, and action

By HubSpot

Add HubSpot in Claude (opens in new tab)

Shopify

Build, manage, and analyze your Shopify store

By Shopify

Add Shopify in Claude (opens in new tab)

monday.com

Auto-connect

monday.com project management & CRM for projects, tasks, portfolios, boards, workflows, milestones, dependencies, forms, dashboards, cross-project portfolio status, and critical paths.

By monday.com

Add monday.com in Claude (opens in new tab)

Small Business

Pre-built small business workflows to help you run and grow your business. Supports a majority of the tools you already use. You approve every step that touches money or customers. Install and then ask Claude to help you get onboarded.

Skills · anthropics/knowledge-work-plugins

Add Small Business in Claude (opens in new tab)

Retiring January 2027. Send QuickBooks invoices, estimates, payment links; get reports, bills, customers, leads, payroll, benchmarks and loans. Move to Intuit QuickBooks to keep working in Claude.

By Intuit QuickBooks

Add [Retiring] Intuit QuickBooks in Claude (opens in new tab)

Apollo.io

Auto-connect

Find leads by hiring and funding signals, enrich contacts, and manage outreach sequences

By Apollo.io

Add Apollo.io in Claude (opens in new tab)