Lusha Talent Sourcing

Lusha Talent Sourcing: Find best-fit talent, get verified contact details, and see who may be open to a move.

Add to Claude
(opens in new tab)

What’s included

  • Lusha Talent SourcingConnects to mcp-hr.lusha.com

  • keep-a-list-liveReport what changed on a saved candidate list, and work the list. Use when the user asks what has changed, asks to refresh or update a list, asks whether anyone has moved or been promoted, returns to…
  • leadership-change-sourcingFind people whose position changed because a senior leader above them left or was replaced. Use when the user asks who is in play after a leadership change, asks about executive departures or new exec…
  • source-movable-talentSource talent for an open position. Use when the user describes a position they are hiring for, pastes a job description, asks who is out there or available for a role, or asks to source, find or shor…
View all plugins

HubSpot

Auto-connect

CRM context for every answer, insight, and action

Add HubSpot in Claude (opens in new tab)

Shopify

Build, manage, and analyze your Shopify store

Add Shopify in Claude (opens in new tab)

monday.com

Auto-connect

monday.com project management & CRM for projects, tasks, portfolios, boards, workflows, milestones, dependencies, forms, dashboards, cross-project portfolio status, and critical paths.

Add monday.com in Claude (opens in new tab)

Small Business

Pre-built small business workflows to help you run and grow your business. Supports a majority of the tools you already use. You approve every step that touches money or customers. Install and then ask Claude to help you get onboarded.

Add Small Business in Claude (opens in new tab)

Apollo.io

Auto-connect

Find leads by hiring and funding signals, enrich contacts, and manage outreach sequences

Add Apollo.io in Claude (opens in new tab)

Salesforce - Beta

Sell, serve, and operate at scale with Salesforce.

Add Salesforce - Beta in Claude (opens in new tab)