Lyrenth

Read any web page as a clean, token-efficient AIDocument.

Add to Claude
(opens in new tab)

Lyrenth turns any public URL into an AIDocument: clean Markdown plus title, description, and structure, with navigation and boilerplate stripped. Each read carries a provenance header showing the token count and how much smaller it is than the raw page.

**read_url** reads one page. **read_urls** batches up to 20 in a single call, with per-URL error isolation so one failure does not block the rest. **check_usage** reports your plan tier, credits used, credits remaining, and the reset date.

Reads resolve through Lyrenth's shared cache, so a page many agents want is served without hammering the origin. Backed by Lyrenth's independently built web index, over 1.9 billion pages and growing about 50 million a day.

A free API key takes about a minute at https://lyrenth.com/signup.

Tools

  • read_url
  • read_urls
  • check_usage

Only use plugins from developers you trust. Anthropic does not control which tools developers make available and cannot verify that they will work as intended or that they won’t change.

View all plugins

Google Drive

Search, read, and upload files instantly

By Google

Add Google Drive in Claude (opens in new tab)

Gmail

Draft replies, summarize threads, & search your inbox

By Google

Add Gmail in Claude (opens in new tab)

Google Calendar

Manage your schedule and coordinate meetings effortlessly

By Google

Add Google Calendar in Claude (opens in new tab)

Microsoft 365

Access SharePoint, OneDrive, Outlook, and Teams directly in Claude

By Anthropic

Add Microsoft 365 in Claude (opens in new tab)

Canva

Auto-connect

Search, create, autofill, and export Canva designs

By Canva

Add Canva in Claude (opens in new tab)

Slack

Auto-connect

Send messages, create canvases, and fetch Slack data

By Slack

Add Slack in Claude (opens in new tab)