LZ Virtual Mail

Manage your physical mail from anywhere

Add to Claude
(opens in new tab)

LegalZoom Virtual Mail digitizes your business and personal postal mail and now you can find, understand, and manage it directly in Claude.

Ask about new or unread mail, search for specific items, and read or summarize scanned documents. You can also organize mail with folders and tags, review mailbox status and alerts, and check the progress of mail-handling requests.

What you can do:

• Find mail by sender, recipient, date, status, tag, or content

• Read and summarize scanned mail

• Request eligible items to be opened and scanned

• Archive, organize, or securely shred eligible mail

• Track shipments and available check-forwarding activity

A LegalZoom Virtual Mail account is required. Some features depend on your account, plan, verification status, and the actions available for each mail item. Physical mail requests may require processing time.

Tools

  • apply_mail_items_tags
  • cancel_mail_items_scan
  • cancel_mail_items_shred
  • create_mail_item_tag
  • delete_mail_item_tags
  • get_check_deposit_by_mail_item
  • get_current_user
  • get_field_reference
  • get_inbox_overview
  • get_mail_item
  • get_mail_item_envelope_image_url
  • get_mail_item_history
  • get_mail_item_pdf_url
  • get_mail_item_text
  • get_shipment_by_mail_item
  • list_folders
  • list_inboxes
  • list_mail_items
  • list_recipients
  • list_tags
  • mark_mail_items_read
  • mark_mail_items_unread
  • move_mail_items
  • ping

Only use plugins from developers you trust. Anthropic does not control which tools developers make available and cannot verify that they will work as intended or that they won’t change.

View all plugins

Wispr Flow

Auto-connect

Your meetings, notes, and tasks from Wispr Flow — now native context for Claude.

By Wispr Flow

Add Wispr Flow in Claude (opens in new tab)

Notion

Auto-connect

Connect your Notion workspace to search, update, and power workflows across tools

By Notion

Add Notion in Claude (opens in new tab)

Atlassian

Auto-connect

Search, read and update Jira, Confluence, Bitbucket, Loom and other Atlassian apps with your existing Atlassian permissions.

By Atlassian

Add Atlassian in Claude (opens in new tab)

HubSpot

Auto-connect

CRM context for every answer, insight, and action

By HubSpot

Add HubSpot in Claude (opens in new tab)

Linear

Auto-connect

Manage issues, projects & team workflows in Linear

By Linear (Linear Orbit, Inc.)

Add Linear in Claude (opens in new tab)

Granola

Auto-connect

The AI notepad for meetings, now in Claude. Ask about your notes, transcripts and meeting context.

By Granola

Add Granola in Claude (opens in new tab)