M2Immo

Search and compare new-build homes and lands in France from M2's partner developers: filter, compare, check availability and request a callback.

Add to Claude
(opens in new tab)

What’s included

  • M2immoneufConnects to app-promoters.m2agent.co

  • comparer-programmes-et-lieuxComparer plusieurs résidences neuves du catalogue M2Immoneuf et les situer sur une carte, avec distances à des lieux de référence (travail, gare, école) et plans PDF.
  • consulter-le-catalogueRechercher, comparer et vérifier des logements neufs et terrains en France dans le catalogue M2Immoneuf, jusqu'à la mise en relation client.
View all plugins

monday.com

Auto-connect

monday.com project management & CRM for projects, tasks, portfolios, boards, workflows, milestones, dependencies, forms, dashboards, cross-project portfolio status, and critical paths.

Add monday.com in Claude (opens in new tab)

Small Business

Pre-built small business workflows to help you run and grow your business. Supports a majority of the tools you already use. You approve every step that touches money or customers. Install and then ask Claude to help you get onboarded.

Add Small Business in Claude (opens in new tab)

Google Drive

Search, read, and upload files instantly

Add Google Drive in Claude (opens in new tab)

Microsoft 365

Access SharePoint, OneDrive, Outlook, and Teams directly in Claude

Add Microsoft 365 in Claude (opens in new tab)

Slack

Auto-connect

Send messages, create canvases, and fetch Slack data

Add Slack in Claude (opens in new tab)

Notion

Auto-connect

Connect your Notion workspace to search, update, and power workflows across tools

Add Notion in Claude (opens in new tab)