mabl

Author, run, edit, and analyze end-to-end tests

Add to Claude
(opens in new tab)

This is the MCP server for mabl, the test automation harness that closes the loop between application change and verified behavior. It enables you and your coding agents to author, coordinate, execute, and maintain automated end-to-end test suites, analyze failures, and generate custom reporting -- with all evidence retained for auditability. This lets teams move at the speed of agentic development without giving up the quality, compliance, and control that business-critical applications require.

Tools

  • analyze_mabl_failure
  • analyze_mabl_results
  • analyze_test_impact
  • assign_xray_to_mabl_plan
  • assign_xray_to_mabl_test
  • check_release_readiness
  • compare_mabl_flow_versions
  • compare_mabl_test_versions
  • create_mabl_application
  • create_mabl_branch
  • create_mabl_credentials
  • create_mabl_data_table
  • create_mabl_environment
  • create_mabl_flow
  • create_mabl_plan
  • create_mabl_test
  • edit_mabl_data_table
  • edit_mabl_environment
  • edit_mabl_flow_steps
  • edit_mabl_plan
  • edit_mabl_test_metadata
  • edit_mabl_test_steps
  • export_mabl_test_playwright
  • get_current_user

Only use plugins from developers you trust. Anthropic does not control which tools developers make available and cannot verify that they will work as intended or that they won’t change.

View all plugins

Atlassian

Auto-connect

Search, read and update Jira, Confluence, Bitbucket, Loom and other Atlassian apps with your existing Atlassian permissions.

By Atlassian

Add Atlassian in Claude (opens in new tab)

Supabase

Auto-connect

Manage databases, authentication, and storage

By Supabase

Add Supabase in Claude (opens in new tab)

Vercel

Auto-connect

Analyze, debug, and manage projects and deployments

By Vercel

Add Vercel in Claude (opens in new tab)

Linear

Auto-connect

Manage issues, projects & team workflows in Linear

By Linear (Linear Orbit, Inc.)

Add Linear in Claude (opens in new tab)

Context7

Up-to-date docs for LLMs and AI code editors

By Context7

Add Context7 in Claude (opens in new tab)

Cloudflare

Build websites and applications, and manage your Cloudflare account

By Cloudflare

Add Cloudflare in Claude (opens in new tab)