Mac Disk Cleaner

Free up disk space on Mac by clearing caches, finding large files, and getting smart storage recommendations. Works in any language.

Add to Claude
(opens in new tab)

What’s included

  • disk-explorer
  • mac-cleanup
View all plugins

Google Drive

Search, read, and upload files instantly

Add Google Drive in Claude (opens in new tab)

Microsoft 365

Access SharePoint, OneDrive, Outlook, and Teams directly in Claude

Add Microsoft 365 in Claude (opens in new tab)

Slack

Auto-connect

Send messages, create canvases, and fetch Slack data

Add Slack in Claude (opens in new tab)

Notion

Auto-connect

Connect your Notion workspace to search, update, and power workflows across tools

Add Notion in Claude (opens in new tab)

Atlassian

Auto-connect

Search, read and update Jira, Confluence, Bitbucket, Loom and other Atlassian apps with your existing Atlassian permissions.

Add Atlassian in Claude (opens in new tab)

Supabase

Auto-connect

Manage databases, authentication, and storage

Add Supabase in Claude (opens in new tab)