MacOS-MCP

Lightweight MCP Server for macOS desktop interaction

Add to Claude
(opens in new tab)

MacOS-MCP is a lightweight, open-source MCP server that bridges AI agents with the macOS operating system. It enables LLM agents to perform real-world tasks such as app launching, window management, UI interaction, browser automation, desktop state capture, and shell execution using native macOS accessibility and automation APIs.

**KEY FEATURES**

- **Native macOS Integration**: Interact with applications, windows, and UI elements through the macOS Accessibility API and Quartz event system.

- **Bring Your Own LLM/VLM**: Works with any language model and optionally provides visual snapshots when needed.

- **Rich Toolset for Desktop Automation**: Pre-built tools for application control, mouse and keyboard input, scrolling, shell commands, and desktop state capture.

- **Lightweight and Open Source**: Minimal setup with a focused Python package and MIT license.

**MINIMUM REQUIREMENTS**

- Python 3.11 or higher

- macOS 12 or higher

- Accessibility permissions granted to the terminal or application running the MCP server

- UV Package Manager

This MCP server uses UV for running the package in a managed Python environment.

Installation:

`curl -LsSf https://astral.sh/uv/install.sh | sh`

For detailed installation instructions, [see the UV documentation](https://docs.astral.sh/uv/)

Tools

  • App
  • Shell
  • Snapshot
  • Click
  • Type
  • Scroll
  • Move
  • Shortcut
  • Wait
  • Scrape
  • Notification

Only use plugins from developers you trust. Anthropic does not control which tools developers make available and cannot verify that they will work as intended or that they won’t change.

View all plugins

Google Drive

Search, read, and upload files instantly

By Google

Add Google Drive in Claude (opens in new tab)

Gmail

Draft replies, summarize threads, & search your inbox

By Google

Add Gmail in Claude (opens in new tab)

Google Calendar

Manage your schedule and coordinate meetings effortlessly

By Google

Add Google Calendar in Claude (opens in new tab)

Microsoft 365

Access SharePoint, OneDrive, Outlook, and Teams directly in Claude

By Anthropic

Add Microsoft 365 in Claude (opens in new tab)

Canva

Auto-connect

Search, create, autofill, and export Canva designs

By Canva

Add Canva in Claude (opens in new tab)

Slack

Auto-connect

Send messages, create canvases, and fetch Slack data

By Slack

Add Slack in Claude (opens in new tab)