Macrobond Assist

Spend your time on the analysis, not on finding the data

Add to Claude
(opens in new tab)

Macrobond Assist connects Claude to 290M+ licensed macroeconomic time series, enabling trusted data discovery, retrieval and analysis directly from AI workflows.

Describe what you want to investigate in plain language. Macrobond Assist finds the relevant data, shows you where it comes from, and charts it so you can check it is the right data before you use it.

Private by design.

Grounded in trusted macro intelligence.

Ready for institutional AI deployments.

Tools

  • fetch_all_vintages
  • fetch_entities
  • fetch_nth_release
  • fetch_observation_history
  • fetch_series
  • fetch_vintage_series
  • get_attribute_information
  • get_instructions
  • get_revision_info
  • list_attribute_values
  • search_entities
  • suggest_search_phrase

Only use plugins from developers you trust. Anthropic does not control which tools developers make available and cannot verify that they will work as intended or that they won’t change.

View all plugins

Supabase

Auto-connect

Manage databases, authentication, and storage

By Supabase

Add Supabase in Claude (opens in new tab)

Cloudflare

Build websites and applications, and manage your Cloudflare account

By Cloudflare

Add Cloudflare in Claude (opens in new tab)

Google Cloud BigQuery

BigQuery: Advanced analytical insights for agents

By Google

Add Google Cloud BigQuery in Claude (opens in new tab)

Notion

Auto-connect

Connect your Notion workspace to search, update, and power workflows across tools

By Notion

Add Notion in Claude (opens in new tab)

Atlassian

Auto-connect

Search, read and update Jira, Confluence, Bitbucket, Loom and other Atlassian apps with your existing Atlassian permissions.

By Atlassian

Add Atlassian in Claude (opens in new tab)

Vercel

Auto-connect

Analyze, debug, and manage projects and deployments

By Vercel

Add Vercel in Claude (opens in new tab)