Magic Patterns

Discuss and iterate on Magic Patterns designs

Add to Claude
(opens in new tab)

Discuss and iterate on Magic Patterns designs directly from Claude. Magic Patterns is an AI agent specialized in frontend design.

Tools

  • get_design
  • read_files
  • update_design

Only use plugins from developers you trust. Anthropic does not control which tools developers make available and cannot verify that they will work as intended or that they won’t change.

View all plugins

Canva

Auto-connect

Search, create, autofill, and export Canva designs

By Canva

Add Canva in Claude (opens in new tab)

Figma

Auto-connect

Generate diagrams and better code from Figma context

By Figma

Add Figma in Claude (opens in new tab)

Adobe

Design, combine, and edit with Adobe pro tools

By Adobe Inc.

Add Adobe in Claude (opens in new tab)

vidIQ

Research and create for YouTube, Instagram & TikTok

By vidIQ

Add vidIQ in Claude (opens in new tab)

Miro

Access and create new content on Miro boards

By Miro

Add Miro in Claude (opens in new tab)

HyperFrames by HeyGen

Edit videos, build motion effects, hooks and captions with Claude.

By HeyGen Technologies

Add HyperFrames by HeyGen in Claude (opens in new tab)