MagicSchool AI

Save teaching materials directly to your MagicSchool Resource Library

Add to Claude
(opens in new tab)

The MagicSchool Connector allows educators to save teaching content directly into their MagicSchool Resource Library. When your organization has enabled the connector, you can import classroom-ready materials such as lesson plans, activities, planning notes, and reusable instructional resources, then access and edit them later in MagicSchool.

The connector is designed to be import-only. It can save new content that you choose to send into MagicSchool, but it cannot read, search, retrieve, or export your existing MagicSchool documents, Resource Library items, chat history, student data, classroom data, connected school systems, or district knowledge. It also does not use Raina, MagicSchool tools, or MagicSchool AI providers to generate content.

Imported content is stored in your MagicSchool Resource Library under MagicSchool’s normal retention and privacy policies, the same as if you saved the content manually in MagicSchool. Your organization controls whether this connector is available.

Save teaching content to MagicSchool: “Save this lesson plan to my MagicSchool Resource Library.”

Create reusable classroom resources: “Turn this activity into a MagicSchool resource I can edit and use later.”

Import planning materials: “Save these unit planning notes to MagicSchool so I can reuse them with my class.”

Tools

  • import_document_to_resource_library

Only use plugins from developers you trust. Anthropic does not control which tools developers make available and cannot verify that they will work as intended or that they won’t change.

View all plugins

Brisk Teaching

Turn your ideas into interactive student activities, standards-aligned materials, and teaching resources

Add Brisk Teaching in Claude (opens in new tab)

Diffit

Quality, classroom-ready resources for anything

Add Diffit in Claude (opens in new tab)

Oak National Academy

Free, national curriculum-aligned Oak teaching resources.

Add Oak National Academy in Claude (opens in new tab)

Jotform

Create forms, surveys, quizzes & analyze submissions

Add Jotform in Claude (opens in new tab)

OpenAlex

Search 250M+ research papers, citations and authors

Add OpenAlex in Claude (opens in new tab)

Claude Academy

Search, read, and work through Claude Academy courses and tutorials

Add Claude Academy in Claude (opens in new tab)