MAIA

The geospatial research engine: get answers from the physical world, built as map and table datasets.

Add to Claude
(opens in new tab)

MAIA is the geospatial research engine for questions about places in the United States, in any field. Ask in plain language and MAIA's agent researches it and builds the answer as a project with a map and a table: which places or properties match your criteria, who owns them, what is near them, how many there are in an area, or a list of them with contacts or other details MAIA researches for each row. Data can include parcels, owners, zoning, buildings, contacts, businesses and points of interest, schools, roads and land use, and MAIA's agent can find and add suitable public map layers. Through this connector you can start a project for a county, send follow-up requests, answer MAIA's questions and approve larger steps during a run, check progress, review your projects' layers and views, and save notes and reusable skills that MAIA uses in later projects. Each answer links to the full map and table in MAIA.

Tools

  • add_county_of_choice
  • approve_step
  • create_project
  • find_county
  • get_import
  • get_project
  • get_run
  • get_upload_link
  • import_rows
  • list_projects
  • list_skills
  • maia_guide
  • project_schema
  • query_project
  • respond
  • save_skill
  • save_to_maia_memory
  • search_docs
  • send_message
  • stop_run

Only use plugins from developers you trust. Anthropic does not control which tools developers make available and cannot verify that they will work as intended or that they won’t change.

View all plugins

Google Cloud BigQuery

BigQuery: Advanced analytical insights for agents

By Google

Add Google Cloud BigQuery in Claude (opens in new tab)

Notion

Auto-connect

Connect your Notion workspace to search, update, and power workflows across tools

By Notion

Add Notion in Claude (opens in new tab)

Supabase

Auto-connect

Manage databases, authentication, and storage

By Supabase

Add Supabase in Claude (opens in new tab)

Airtable

Bring your structured data to Claude

By Airtable

Add Airtable in Claude (opens in new tab)

Cloudflare

Build websites and applications, and manage your Cloudflare account

By Cloudflare

Add Cloudflare in Claude (opens in new tab)

Lovable

Auto-connect

Build, iterate, inspect, and deploy Lovable apps

By Lovable

Add Lovable in Claude (opens in new tab)