Mailchimp Skills – Automations.app

12 Mailchimp skills for audience and consent, segmentation, email campaigns, automation flows, ecommerce, experiments, reporting, deliverability and read-only Marketing API planning.

Add to Claude
(opens in new tab)

What’s included

  • mailchimp-ab-testingDesign a Mailchimp A/B or multivariate email experiment and interpret the result without overreacting to noisy opens or small samples.
  • mailchimp-account-auditAudit a Mailchimp account from sanitized reports or user-provided settings and prioritize audience, campaign, deliverability, and automation fixes.
  • mailchimp-audience-architectureDesign Mailchimp audiences, tags, groups, and merge fields for a new setup or consolidation. Choose this for durable contact organization rather than a one-off target list.
  • mailchimp-automation-flowsPlan Mailchimp Marketing Automation Flows for welcome, onboarding, re-engagement, and lifecycle messages with clear timing, branches, and exit rules.
  • mailchimp-campaign-draftsDraft Mailchimp newsletters, launches, or promotional emails with a subject line, preview text, body, and a send-ready review checklist. Does not send.
  • mailchimp-contact-import-qaPrepare a Mailchimp contact import or cleanup from a sanitized CSV and validate field mappings, consent provenance, suppression records, duplicates, and safe defaults.
View all plugins

Small Business

Pre-built small business workflows to help you run and grow your business. Supports a majority of the tools you already use. You approve every step that touches money or customers. Install and then ask Claude to help you get onboarded.

Add Small Business in Claude (opens in new tab)

Gmail

Draft replies, summarize threads, & search your inbox

Add Gmail in Claude (opens in new tab)

Microsoft 365

Access SharePoint, OneDrive, Outlook, and Teams directly in Claude

Add Microsoft 365 in Claude (opens in new tab)

Slack

Auto-connect

Send messages, create canvases, and fetch Slack data

Add Slack in Claude (opens in new tab)

Notion

Auto-connect

Connect your Notion workspace to search, update, and power workflows across tools

Add Notion in Claude (opens in new tab)

Supabase

Auto-connect

Manage databases, authentication, and storage

Add Supabase in Claude (opens in new tab)