MailerLite

Turn Claude into your email marketing assistant

Add to Claude
(opens in new tab)

Connect Claude with MailerLite to create your very own email assistant. Use it to build email, analyze campaign performance, manage subscribers, and more, all with natural language prompts.

Tools

  • add_subscriber
  • get_subscriber
  • update_subscriber
  • list_subscribers
  • get_subscriber_activity
  • get_subscriber_count
  • delete_subscriber
  • forget_subscriber
  • get_single_import
  • create_campaign
  • get_campaign
  • list_campaigns
  • update_campaign
  • delete_campaign
  • schedule_campaign
  • cancel_campaign
  • get_campaign_subscribers
  • list_groups
  • create_group
  • update_group
  • delete_group
  • get_group_subscribers
  • assign_subscriber_to_group
  • unassign_subscriber_from_group

Only use plugins from developers you trust. Anthropic does not control which tools developers make available and cannot verify that they will work as intended or that they won’t change.

View all plugins

Gmail

Draft replies, summarize threads, & search your inbox

By Google

Add Gmail in Claude (opens in new tab)

Microsoft 365

Access SharePoint, OneDrive, Outlook, and Teams directly in Claude

By Anthropic

Add Microsoft 365 in Claude (opens in new tab)

Slack

Auto-connect

Send messages, create canvases, and fetch Slack data

By Slack

Add Slack in Claude (opens in new tab)

Shopify

Build, manage, and analyze your Shopify store

By Shopify

Add Shopify in Claude (opens in new tab)

HubSpot

Auto-connect

CRM context for every answer, insight, and action

By HubSpot

Add HubSpot in Claude (opens in new tab)

Schedule posts, analyze, and manage social media with AI

By Metricool

Add Metricool Social Media Management in Claude (opens in new tab)