Mailopoly

Mailopoly connects all your accounts at once — Gmail, Outlook, Yahoo, iCloud and any IMAP mailbox — and gives your AI assistant every one of them through a single connection. With business channels added to your plan, that connection also covers your Slack, Teams, WhatsApp, Instagram, Messenger, TikTok and X messages. It is also where your agents meet: through the Mailopoly Switchboard an assistant can message you in your inbox and on your phone, ask a question and wait for the answer, and hand

Add to Claude
(opens in new tab)

What’s included

  • MailopolyConnects to fastapi.prod.aws.mailopoly.com

  • connect-mailopolySign in to Mailopoly so its email tools work. Use when the user asks to connect, sign in to, log in to or set up Mailopoly, or asks about their email, inbox, tasks, bills or messages and no Mailopoly…
View all plugins

ClickUp

Auto-connect

Project management & collaboration for teams & agents

Add ClickUp in Claude (opens in new tab)

Small Business

Pre-built small business workflows to help you run and grow your business. Supports a majority of the tools you already use. You approve every step that touches money or customers. Install and then ask Claude to help you get onboarded.

Add Small Business in Claude (opens in new tab)

Gmail

Draft replies, summarize threads, & search your inbox

Add Gmail in Claude (opens in new tab)

Microsoft 365

Access SharePoint, OneDrive, Outlook, and Teams directly in Claude

Add Microsoft 365 in Claude (opens in new tab)

Slack

Auto-connect

Send messages, create canvases, and fetch Slack data

Add Slack in Claude (opens in new tab)

Atlassian

Auto-connect

Search, read and update Jira, Confluence, Bitbucket, Loom and other Atlassian apps with your existing Atlassian permissions.

Add Atlassian in Claude (opens in new tab)