MailProbe

Verify email addresses in real time from your assistant: deliverability, disposable and role addresses, typo fixes. Nothing is sent to the address. Hosted in the EU.

Add to Claude
(opens in new tab)

What’s included

  • MailprobeConnects to api.mailprobe.dev

  • mailprobeVerify email addresses with the MailProbe tools. Use when the user asks whether an email address exists or can receive mail, wants a mailing list, a file of contacts or sign-up addresses cleaned befor…
View all plugins

Small Business

Pre-built small business workflows to help you run and grow your business. Supports a majority of the tools you already use. You approve every step that touches money or customers. Install and then ask Claude to help you get onboarded.

Add Small Business in Claude (opens in new tab)

Gmail

Draft replies, summarize threads, & search your inbox

Add Gmail in Claude (opens in new tab)

Microsoft 365

Access SharePoint, OneDrive, Outlook, and Teams directly in Claude

Add Microsoft 365 in Claude (opens in new tab)

Slack

Auto-connect

Send messages, create canvases, and fetch Slack data

Add Slack in Claude (opens in new tab)

Shopify

Build, manage, and analyze your Shopify store

Add Shopify in Claude (opens in new tab)

HubSpot

Auto-connect

CRM context for every answer, insight, and action

Add HubSpot in Claude (opens in new tab)