Mailtrap

Send emails and manage templates using Mailtrap

Add to Claude
(opens in new tab)

**[Mailtrap.io](https://mailtrap.io)** is a comprehensive email platform that helps developers and teams test, debug, and deliver emails safely. It provides both email testing (sandbox) and email delivery services.

This MCP (Model Context Protocol) server provides AI assistants with the ability to:

- **Send emails** via Mailtrap's delivery API

- **Test emails** using Mailtrap's sandbox environment

- **Manage email templates** (create, update, delete, list).

Tools

  • send-email
  • create-template
  • list-templates
  • update-template
  • delete-template
  • send-sandbox-email
  • get-sandbox-messages
  • show-sandbox-email-message
  • list-sandbox-projects
  • create-sandbox-project
  • delete-sandbox-project
  • create-sandbox-inbox
  • get-sandbox-inbox
  • update-sandbox-inbox
  • delete-sandbox-inbox
  • clean-sandbox-inbox
  • get-sending-stats
  • list-email-logs
  • get-email-log-message
  • list-sending-domains
  • get-sending-domain
  • create-sending-domain
  • delete-sending-domain

Only use plugins from developers you trust. Anthropic does not control which tools developers make available and cannot verify that they will work as intended or that they won’t change.

View all plugins

Google Drive

Search, read, and upload files instantly

Add Google Drive in Claude (opens in new tab)

Gmail

Draft replies, summarize threads, & search your inbox

Add Gmail in Claude (opens in new tab)

Google Calendar

Manage your schedule and coordinate meetings effortlessly

Add Google Calendar in Claude (opens in new tab)

Microsoft 365

Access SharePoint, OneDrive, Outlook, and Teams directly in Claude

Add Microsoft 365 in Claude (opens in new tab)

Canva

Auto-connect

Search, create, autofill, and export Canva designs

Add Canva in Claude (opens in new tab)

Slack

Auto-connect

Send messages, create canvases, and fetch Slack data

Add Slack in Claude (opens in new tab)