Make

Turn recurring work you spot in Claude into Make automations and AI Agents that keep running in the cloud. Build, run, and manage them from Claude Chat, Cowork, or Claude Code, connected to the apps and data they need. Everything stays visible in Make's visual landscape, so you can inspect and change it anytime.

Other plugins

Frontend Design

Frontend design skill for UI/UX implementation

Superpowers

Core skills library for Claude Code: TDD, debugging, collaboration patterns, and proven techniques

Code Review

Automated code review for pull requests using multiple specialized agents with confidence-based scoring

Context7

Upstash Context7 MCP server for up-to-date documentation lookup. Connects to Context7's hosted remote MCP server (https://mcp.context7.com/mcp) — no local Node.js or npx required — to pull version-specific documentation and code examples directly from source repositories into your LLM context. Authenticate with Context7 when prompted.

Code Simplifier

Agent that simplifies and refines code for clarity, consistency, and maintainability while preserving functionality

Playwright

Browser automation and end-to-end testing MCP server by Microsoft. Enables Claude to interact with web pages, take screenshots, fill forms, click elements, and perform automated browser testing workflows.