Make

Build Make automations and AI Agents from Claude

Add to Claude
(opens in new tab)

Turn recurring work you spot in Claude into Make automations and AI Agents that keep running in the cloud. Build, run, and manage them from Claude Chat, Cowork, or Claude Code, connected to the apps and data they need, without switching tools. Everything stays visible in Make's visual landscape, so you can inspect and change it anytime.

Tools

  • scenarios_list
  • scenarios_get
  • scenarios_create
  • scenarios_update
  • scenarios_delete
  • scenarios_activate
  • scenarios_deactivate
  • scenarios_run
  • scenarios_interface
  • scenarios_set_interface
  • connections_list
  • connections_get
  • data-stores_list
  • data-stores_get
  • data-stores_create
  • data-stores_update
  • data-stores_delete
  • data-store-records_list
  • data-store-records_create
  • data-store-records_update
  • data-store-records_replace
  • data-store-records_delete
  • teams_list
  • teams_get

Only use plugins from developers you trust. Anthropic does not control which tools developers make available and cannot verify that they will work as intended or that they won’t change.

View all plugins

Supabase

Auto-connect

Manage databases, authentication, and storage

By Supabase

Add Supabase in Claude (opens in new tab)

Lovable

Auto-connect

Build, iterate, inspect, and deploy Lovable apps

By Lovable

Add Lovable in Claude (opens in new tab)

Notion

Auto-connect

Connect your Notion workspace to search, update, and power workflows across tools

By Notion

Add Notion in Claude (opens in new tab)

Vercel

Auto-connect

Analyze, debug, and manage projects and deployments

By Vercel

Add Vercel in Claude (opens in new tab)

Small Business

Pre-built small business workflows to help you run and grow your business. Supports a majority of the tools you already use. You approve every step that touches money or customers. Install and then ask Claude to help you get onboarded.

Skills · anthropics/knowledge-work-plugins

Add Small Business in Claude (opens in new tab)

Zapier

Automate workflows across 10k+ apps. Run one-off actions or build automations with triggers and actions for Facebook Lead Ads, Typeform, LinkedIn, Instagram, YouTube, Google Ads, Telegram, webhooks.

By Zapier

Add Zapier in Claude (opens in new tab)