MakeBox for Etsy

Etsy SEO, listing creation, keyword research and shop management for Etsy sellers. After installing, sign in to MakeBox once (in Codex: Settings, Plugins, MCPs, makebox, Authenticate); your Etsy shop is connected in MakeBox, never through this plugin.

Other plugins

Frontend Design

Frontend design skill for UI/UX implementation

Superpowers

Core skills library for Claude Code: TDD, debugging, collaboration patterns, and proven techniques

Code Review

Automated code review for pull requests using multiple specialized agents with confidence-based scoring

Context7

Upstash Context7 MCP server for up-to-date documentation lookup. Connects to Context7's hosted remote MCP server (https://mcp.context7.com/mcp) — no local Node.js or npx required — to pull version-specific documentation and code examples directly from source repositories into your LLM context. Authenticate with Context7 when prompted.

Code Simplifier

Agent that simplifies and refines code for clarity, consistency, and maintainability while preserving functionality

Playwright

Browser automation and end-to-end testing MCP server by Microsoft. Enables Claude to interact with web pages, take screenshots, fill forms, click elements, and perform automated browser testing workflows.