MakeBox for GoHighLevel

Connect GoHighLevel CRM to Claude: work with contacts, conversations, SMS, appointments, pipelines and supported workflows through MakeBox MCP.

Add to Claude
(opens in new tab)

What’s included

  • Makebox GhlConnects to mcp.makebox.ai

  • makebox-ghlSet up and use the MakeBox GoHighLevel MCP connection; identify the selected location, subscription and relevant CRM task before using live tools.
  • makebox-ghl-agencyInspect authorized agency-level resources and switch among permitted GoHighLevel locations.
  • makebox-ghl-ai-agentsInspect available GoHighLevel AI agents and knowledge-base resources in an authorized location.
  • makebox-ghl-apiFind a GoHighLevel capability in the MakeBox MCP catalog and select a registered tool with its current schema and restrictions.
  • makebox-ghl-calendar-salesReview GoHighLevel calendars, appointments, sales opportunities and pipelines in an authorized location.
  • makebox-ghl-commerce-financeReview GoHighLevel products, invoices, payments and commerce information in an authorized workspace.

  • makebox-crm-operatorInvestigate or operate an authorized GoHighLevel location using MakeBox MCP and the relevant bundled skills.
View all plugins

Small Business

Pre-built small business workflows to help you run and grow your business. Supports a majority of the tools you already use. You approve every step that touches money or customers. Install and then ask Claude to help you get onboarded.

Add Small Business in Claude (opens in new tab)

HubSpot

Auto-connect

CRM context for every answer, insight, and action

Add HubSpot in Claude (opens in new tab)

monday.com

Auto-connect

monday.com project management & CRM for projects, tasks, portfolios, boards, workflows, milestones, dependencies, forms, dashboards, cross-project portfolio status, and critical paths.

Add monday.com in Claude (opens in new tab)

Microsoft 365

Access SharePoint, OneDrive, Outlook, and Teams directly in Claude

Add Microsoft 365 in Claude (opens in new tab)

ClickUp

Auto-connect

Project management & collaboration for teams & agents

Add ClickUp in Claude (opens in new tab)

Wispr Flow

Auto-connect

Your meetings, notes, and tasks from Wispr Flow — now native context for Claude.

Add Wispr Flow in Claude (opens in new tab)