MakeBox for Pinterest

Create, publish and schedule Pinterest Pins from Claude: image, carousel and video Pins with SEO titles, descriptions and alt text, boards and sections, a content calendar, analytics and trends, and a visual workspace in the chat. You approve every Pin.

Add to Claude
(opens in new tab)

What’s included

  • Makebox PinterestConnects to pin.makebox.ai

  • connect-pinterestCheck the MakeBox for Pinterest account, connect or disconnect Pinterest accounts, and explain plans, monthly Pin allowance and errors.
  • create-pinWrite and publish one Pinterest Pin (image, carousel or video) from the user's facts and media, show it for approval, then publish now or schedule it through MakeBox for Pinterest. Also prepares copy-…
  • manage-boardsReview and organize the user's Pinterest boards, sections and existing Pins with MakeBox for Pinterest - list, create, rename, edit Pin text, move or delete, always with the user's approval for change…
  • pinterest-insightsRead Pinterest analytics, top Pins and trends through MakeBox for Pinterest and explain them plainly, without forecasts or promised results.
  • pinterest-workspaceOpen the MakeBox for Pinterest panel beside the chat to create Pins with file upload, review the queue, boards, journal and analytics, when the client supports MCP Apps.
  • plan-pin-schedulePlan a Pinterest content calendar across days and boards, schedule each approved Pin with MakeBox for Pinterest, and manage the queue (move, cancel, review results).

  • makebox-pinterest-managerPinterest content manager for the user's own accounts - writes Pins from real facts, plans calendars, publishes and schedules each approved Pin, organizes boards and reads analytics through MakeBox fo…
View all plugins

Canva

Auto-connect

Search, create, autofill, and export Canva designs

Add Canva in Claude (opens in new tab)

Figma

Auto-connect

Generate diagrams and better code from Figma context

Add Figma in Claude (opens in new tab)

Supabase

Auto-connect

Manage databases, authentication, and storage

Add Supabase in Claude (opens in new tab)

Frontend Design

Frontend design skill for UI/UX implementation

Add Frontend Design in Claude (opens in new tab)

vidIQ

Research and create for YouTube, Instagram & TikTok

Add vidIQ in Claude (opens in new tab)

Vercel

Auto-connect

Analyze, debug, and manage projects and deployments

Add Vercel in Claude (opens in new tab)