MakeBox Telegram Bot MCP

Connect Telegram bots to Claude for safe drafting and publishing. Start at tg.makebox.ai to set up your bot and plan.

Add to Claude
(opens in new tab)
  • Developer tierVerified plugins come from developers whose identity Anthropic has verified. Learn more. Verified
  • Made by MakeBox AI

What’s included

  • Makebox TelegramConnects to tg.makebox.ai

  • telegram-bot-publishingSet up and manage a Telegram bot through MakeBox: connect the workspace, inspect allowed destinations, prepare drafts and publish only after owner approval.

  • telegram-publishing-specialistAssist with authorized Telegram bot content, reviewing drafts and destinations before an owner-approved publication.
View all plugins

Gmail

Draft replies, summarize threads, & search your inbox

Add Gmail in Claude (opens in new tab)

Microsoft 365

Access SharePoint, OneDrive, Outlook, and Teams directly in Claude

Add Microsoft 365 in Claude (opens in new tab)

Slack

Auto-connect

Send messages, create canvases, and fetch Slack data

Add Slack in Claude (opens in new tab)

ClickUp

Auto-connect

Project management & collaboration for teams & agents

Add ClickUp in Claude (opens in new tab)

Small Business

Pre-built small business workflows to help you run and grow your business. Supports a majority of the tools you already use. You approve every step that touches money or customers. Install and then ask Claude to help you get onboarded.

Add Small Business in Claude (opens in new tab)

Marketing

Create content, plan campaigns, and analyze performance across marketing channels. Maintain brand voice consistency, track competitors, and report on what's working.

Add Marketing in Claude (opens in new tab)