Malwarebytes

Check links, phones, and emails for scams

Add to Claude
(opens in new tab)

Verify links, emails, phone numbers, and domains against Malwarebytes threat intelligence directly from Claude. Get instant scam verdicts, domain ownership details, and risk levels for unknown callers, shortened URLs, and suspicious messages before you click, call, or reply. Report suspicious indicators back to Malwarebytes to help protect others.

Tools

  • reputation-check_link
  • reputation-check_phone
  • reputation-check_email
  • reputation-whois
  • reputation-report
  • reputation-scan_all

Only use plugins from developers you trust. Anthropic does not control which tools developers make available and cannot verify that they will work as intended or that they won’t change.

View all plugins

Google Calendar

Manage your schedule and coordinate meetings effortlessly

By Google

Add Google Calendar in Claude (opens in new tab)

Google Drive

Search, read, and upload files instantly

By Google

Add Google Drive in Claude (opens in new tab)

Microsoft 365

Access SharePoint, OneDrive, Outlook, and Teams directly in Claude

By Anthropic

Add Microsoft 365 in Claude (opens in new tab)

monday.com

monday.com project management & CRM for projects, tasks, portfolios, boards, workflows, milestones, dependencies, forms, dashboards, cross-project portfolio status, and critical paths.

By monday.com

Add monday.com in Claude (opens in new tab)

Zoom for Claude

Search, recap, and act on your Zoom meetings

By Zoom

Add Zoom for Claude in Claude (opens in new tab)

ElevenLabs

Manage your ElevenAgents voice agents in your chat

By ElevenLabs

Add ElevenLabs in Claude (opens in new tab)