Manatal

Your AI recruiting assistant, inside Manatal

Add to Claude
(opens in new tab)

Bring Manatal into Claude. Search and add candidates, create and review jobs, and match candidates to open roles, all in plain language. With your recruiting data within reach, you can move faster on decisions that matter, from candidates shortlisting to meeting preparation to pipeline reviews.

Tools

  • add_candidate_education
  • add_candidate_experience
  • add_candidate_note
  • add_candidate_to_job
  • add_contact_note
  • add_job_note
  • add_organization_note
  • create_candidate
  • create_employer
  • create_job
  • create_organization
  • create_position
  • create_school
  • get_candidate
  • get_job
  • get_match
  • list_candidate_educations
  • list_candidate_experiences
  • list_candidate_notes
  • list_candidate_tags
  • list_contact_notes
  • list_industries
  • list_job_notes
  • list_match_stages

Only use plugins from developers you trust. Anthropic does not control which tools developers make available and cannot verify that they will work as intended or that they won’t change.

View all plugins

Gusto

Query and analyze your Gusto data

By Gusto

Add Gusto in Claude (opens in new tab)

Ashby

Search, analyze, and act on your recruiting data

By Ashby

Add Ashby in Claude (opens in new tab)

Lattice

Lattice, wherever you work.

By Lattice

Add Lattice in Claude (opens in new tab)

BambooHR

Look up employees, check time off, run reports, and manage goals and hiring

By BambooHR LLC

Add BambooHR in Claude (opens in new tab)

Deel

Manage your global workforce, right in Claude.

By Deel

Add Deel in Claude (opens in new tab)

Metaview

The AI platform for recruiting.

By Metaview

Add Metaview in Claude (opens in new tab)