Mantic

Explore judgemental forecasts

Add to Claude
(opens in new tab)

Mantic helps users find forecasting questions, inspect probabilistic forecasts and their reasoning, explore curated dashboards, review historical forecasts, and examine cumulative probability distributions.

Tools

  • add_question_to_dashboard
  • add_scenarios
  • compare_forecast_changes
  • create_question_draft
  • create_question_from_draft
  • draft_questions
  • explain_forecast_change
  • get_forecast
  • get_forecast_cdf
  • get_forecast_history
  • get_forecast_scenarios
  • get_forecast_structure
  • get_question_draft
  • get_question_forecasts
  • get_scenario_cdfs
  • inspect_forecast
  • list_dashboards
  • list_forecasts
  • list_question_drafts
  • propose_scenarios
  • remove_question_from_dashboard
  • replace_question_draft
  • search
  • search_dashboard_questions

Only use plugins from developers you trust. Anthropic does not control which tools developers make available and cannot verify that they will work as intended or that they won’t change.

View all plugins

Wispr Flow

Auto-connect

Your meetings, notes, and tasks from Wispr Flow — now native context for Claude.

By Wispr Flow

Add Wispr Flow in Claude (opens in new tab)

Notion

Auto-connect

Connect your Notion workspace to search, update, and power workflows across tools

By Notion

Add Notion in Claude (opens in new tab)

Atlassian

Auto-connect

Search, read and update Jira, Confluence, Bitbucket, Loom and other Atlassian apps with your existing Atlassian permissions.

By Atlassian

Add Atlassian in Claude (opens in new tab)

HubSpot

Auto-connect

CRM context for every answer, insight, and action

By HubSpot

Add HubSpot in Claude (opens in new tab)

Linear

Auto-connect

Manage issues, projects & team workflows in Linear

By Linear (Linear Orbit, Inc.)

Add Linear in Claude (opens in new tab)

Granola

Auto-connect

The AI notepad for meetings, now in Claude. Ask about your notes, transcripts and meeting context.

By Granola

Add Granola in Claude (opens in new tab)