Manufact

Deploy and monitor MCP servers

Add to Claude
(opens in new tab)

Manufact lets you deploy, monitor and manage MCP servers and MCP Apps in Manufact, the cloud built for MCP

Tools

  • cancel_org_invitation
  • deploy
  • get_deployment
  • get_deployment_build_logs
  • get_deployment_runtime_logs
  • get_observability_overview
  • get_organization_stats
  • get_server
  • get_server_client_breakdown
  • get_server_domain
  • get_server_tool_breakdown
  • invite_org_member
  • list_deployments
  • list_org_invitations
  • list_organizations
  • list_server_events
  • list_servers
  • stop_deployment

Only use plugins from developers you trust. Anthropic does not control which tools developers make available and cannot verify that they will work as intended or that they won’t change.

View all plugins

Supabase

Auto-connect

Manage databases, authentication, and storage

By Supabase

Add Supabase in Claude (opens in new tab)

Vercel

Auto-connect

Analyze, debug, and manage projects and deployments

By Vercel

Add Vercel in Claude (opens in new tab)

Datadog

Auto-connect

Debug and resolve issues using Datadog telemetry

By Datadog

Add Datadog in Claude (opens in new tab)

Netlify

Create, deploy, manage, and secure websites on Netlify.

By Netlify

Add Netlify in Claude (opens in new tab)

Cloudflare

Build websites and applications, and manage your Cloudflare account

By Cloudflare

Add Cloudflare in Claude (opens in new tab)

Sentry

Search, query, and debug errors intelligently

By Sentry.io

Add Sentry in Claude (opens in new tab)