Mapbox

Mapbox skills and MCP servers for building location-aware applications with AI. Includes geospatial tools, style mana...

  • Install in
  • Made by Mapbox
  • Plugin source View source
  • Installs 847

Mapbox skills and MCP servers for building location-aware applications with AI. Includes geospatial tools, style management, and patterns for web, iOS, Android, and AI agent frameworks.

Other plugins

Frontend Design

Frontend design skill for UI/UX implementation

Superpowers

Core skills library for Claude Code: TDD, debugging, collaboration patterns, and proven techniques

Code Review

Automated code review for pull requests using multiple specialized agents with confidence-based scoring

Context7

Upstash Context7 MCP server for up-to-date documentation lookup. Connects to Context7's hosted remote MCP server (https://mcp.context7.com/mcp) — no local Node.js or npx required — to pull version-specific documentation and code examples directly from source repositories into your LLM context. Authenticate with Context7 when prompted.

Code Simplifier

Agent that simplifies and refines code for clarity, consistency, and maintainability while preserving functionality

Playwright

Browser automation and end-to-end testing MCP server by Microsoft. Enables Claude to interact with web pages, take screenshots, fill forms, click elements, and perform automated browser testing workflows.