Mapbox

Location infrastructure for AI. Build maps, dashboards, and apps with live location data.

Add to Claude
(opens in new tab)

Mapbox provides location infrastructure for AI, enabling people to build agents and apps to understand the physical world with live maps, place search, routing, and current location data.

The Mapbox connector connects Claude to this infrastructure. Describe the map, dashboard or location app you want, and Claude builds it with live Mapbox data - from finding addresses and planning driving routes to calculating travel times and reachability areas for a given travel time. Explore an idea on an interactive map in Claude, then take it to Claude Code and turn it into something you can run, share and launch.

**What you can build**

- **A dispatch dashboard.** Put your technicians and today's jobs on one map, assign each job to whoever can actually get there fastest by real drive time, and draw every route.

- **A store locator.** Map each location with its 10-minute drive area, and let customers search any address to find the closest one.

- **An immersive 3D map.** Describe a place and a mood, like the Monza circuit at dusk, and get an interactive 3D scene with a camera that orbits the track.

- **Route plans that hold up.** Compare real drive times, plan multi-stop trips, and see how far you can get in X minutes from anywhere.

- **Location answers you can trust.** Addresses, places, coordinates and distances come from live Mapbox data instead of the model's memory.

**Example prompts**

> Using the Mapbox connector, build me a 3D terrain map of the hike from the base of Mount Fuji to the summit. When I click Fly through, take me along the trail from the start to the top of the mountain. When I am not flying through, slowly rotate the map around Mount Fuji.

> Using the Mapbox connector, plan a five-day road trip around the South Island of New Zealand. Start in Christchurch, make a big loop of the island, and end back in Christchurch. Show each day as its own route, turn on 3D terrain so I can explore the map in 3D, and show an elevation profile when I click on a day.

Tools

  • area_tool
  • bbox_tool
  • bearing_tool
  • buffer_tool
  • category_list_tool
  • category_search_tool
  • centroid_tool
  • convex_tool
  • destination_tool
  • difference_tool
  • directions_tool
  • distance_tool
  • elevation_tool
  • feedback_tool
  • ground_location_tool
  • intersect_tool
  • isochrone_tool
  • length_tool
  • list_public_tokens_tool
  • map_matching_tool
  • matrix_tool
  • midpoint_tool
  • nearest_point_on_line_tool
  • nearest_point_tool

Only use plugins from developers you trust. Anthropic does not control which tools developers make available and cannot verify that they will work as intended or that they won’t change.

View all plugins

Supabase

Auto-connect

Manage databases, authentication, and storage

By Supabase

Add Supabase in Claude (opens in new tab)

Cloudflare

Build websites and applications, and manage your Cloudflare account

By Cloudflare

Add Cloudflare in Claude (opens in new tab)

Google Cloud BigQuery

BigQuery: Advanced analytical insights for agents

By Google

Add Google Cloud BigQuery in Claude (opens in new tab)

Notion

Auto-connect

Connect your Notion workspace to search, update, and power workflows across tools

By Notion

Add Notion in Claude (opens in new tab)

Atlassian

Auto-connect

Search, read and update Jira, Confluence, Bitbucket, Loom and other Atlassian apps with your existing Atlassian permissions.

By Atlassian

Add Atlassian in Claude (opens in new tab)

Vercel

Auto-connect

Analyze, debug, and manage projects and deployments

By Vercel

Add Vercel in Claude (opens in new tab)