Markdown to Word

Turn Markdown into a Word document. Paste notes, a README or an answer from the chat, and get a .docx file with real headings, tables, footnotes and equations that you can go on editing in Word. An EPUB book of the same text is possible too.

Add to Claude
(opens in new tab)
  • Developer tierVerified plugins come from developers whose identity Anthropic has verified. Learn more. Verified
  • Made by Pagespool

What’s included

  • Pagespool for PandocConnects to api.pagespool.com

  • markdown-to-wordUse when someone wants text as a Word document (.docx) that they can edit, or as an EPUB book for an e-reader such as a Kobo or Kindle. Covers Markdown they already have, such as notes, a README, an O…
View all plugins

Google Drive

Search, read, and upload files instantly

Add Google Drive in Claude (opens in new tab)

Microsoft 365

Access SharePoint, OneDrive, Outlook, and Teams directly in Claude

Add Microsoft 365 in Claude (opens in new tab)

Slack

Auto-connect

Send messages, create canvases, and fetch Slack data

Add Slack in Claude (opens in new tab)

Notion

Auto-connect

Connect your Notion workspace to search, update, and power workflows across tools

Add Notion in Claude (opens in new tab)

Atlassian

Auto-connect

Search, read and update Jira, Confluence, Bitbucket, Loom and other Atlassian apps with your existing Atlassian permissions.

Add Atlassian in Claude (opens in new tab)

Linear

Auto-connect

Manage issues, projects & team workflows in Linear

Add Linear in Claude (opens in new tab)