Market Researcher

Sector or theme to industry overview, competitive landscape, peer comps, and ideas shortlist

Add to Claude
(opens in new tab)

What’s included

  • competitive-analysisFramework for building competitive landscape decks — market positioning, competitor deep-dives, comparative analysis, strategic synthesis. Use when the user asks for a competitive landscape, competito…
  • comps-analysisBuild institutional-grade comparable company analyses with operating metrics, valuation multiples, and statistical benchmarking in Excel/spreadsheet format. **Perfect for:** - Public company valuation…
  • idea-generationSystematic stock screening and investment idea sourcing. Combines quantitative screens, thematic research, and pattern recognition to surface new long and short ideas. Use when looking for new ideas,…
  • pptx-authorProduce a .pptx file on disk (headless) instead of driving a live PowerPoint document — for managed-agent sessions with no open Office app.
  • sector-overviewCreate comprehensive industry and sector landscape reports covering market dynamics, competitive positioning, key players, and thematic trends. Use for client requests, sector initiations, thematic re…

  • market-researcherProduces sector or thematic market research — industry overview, competitive landscape, trading-comps spread of the peer set, and a thematic ideas shortlist — packaged as a research note with optional…
View all plugins

Google Drive

Search, read, and upload files instantly

Add Google Drive in Claude (opens in new tab)

Microsoft 365

Access SharePoint, OneDrive, Outlook, and Teams directly in Claude

Add Microsoft 365 in Claude (opens in new tab)

Slack

Auto-connect

Send messages, create canvases, and fetch Slack data

Add Slack in Claude (opens in new tab)

Notion

Auto-connect

Connect your Notion workspace to search, update, and power workflows across tools

Add Notion in Claude (opens in new tab)

Atlassian

Auto-connect

Search, read and update Jira, Confluence, Bitbucket, Loom and other Atlassian apps with your existing Atlassian permissions.

Add Atlassian in Claude (opens in new tab)

Vercel

Auto-connect

Analyze, debug, and manage projects and deployments

Add Vercel in Claude (opens in new tab)