Marketing

Create content, plan campaigns, and analyze performance across marketing channels. Maintain brand voice consistency, track competitors, and report on what's working.

Add to Claude
(opens in new tab)

Marketing covers content creation, campaign planning, brand voice management, competitive analysis, and performance reporting. Draft blog posts, social media, email newsletters, landing pages, press releases, and case studies with /draft-content.

Plan full campaigns with /campaign-plan — get objectives, channel strategy, content calendars, and success metrics. Review any content against your brand voice and style guide with /brand-review, and generate competitive positioning briefs with /competitive-brief.

Build marketing performance reports with /performance-report, run comprehensive SEO audits with /seo-audit, and design multi-email nurture sequences with /email-sequence.

Configure your brand voice and style guide in local settings for automatic brand standards enforcement. Connect tools like Slack, Canva, Figma, HubSpot, Amplitude, Ahrefs, and Klaviyo via MCP for a richer workflow.

What’s included

  • brand-reviewReview content against your brand voice, style guide, and messaging pillars, flagging deviations by severity with specific before/after fixes. Use when checking a draft before it ships, when auditing…
  • campaign-planGenerate a full campaign brief with objectives, audience, messaging, channel strategy, content calendar, and success metrics. Use when planning a product launch, lead-gen push, or awareness campaign,…
  • competitive-briefResearch competitors and generate a positioning and messaging comparison with content gaps, opportunities, and threats. Use when building sales battlecards, when finding positioning gaps and messaging…
  • content-creationDraft marketing content across channels — blog posts, social media, email newsletters, landing pages, press releases, and case studies. Use when writing any marketing content, when you need channel-sp…
  • draft-contentDraft blog posts, social media, email newsletters, landing pages, press releases, and case studies with channel-specific formatting and SEO recommendations. Use when writing any marketing content, whe…
  • email-sequenceDesign and draft multi-email sequences with full copy, timing, branching logic, exit conditions, and performance benchmarks. Use when building onboarding, lead nurture, re-engagement, win-back, or pro…
  • performance-reportBuild a marketing performance report with key metrics, trend analysis, wins and misses, and prioritized optimization recommendations. Use when wrapping a campaign, when preparing weekly, monthly, or q…
  • seo-auditRun a comprehensive SEO audit — keyword research, on-page analysis, content gaps, technical checks, and competitor comparison. Use when assessing a site's SEO health, when finding keyword opportunitie…
View all plugins

Small Business

Pre-built small business workflows to help you run and grow your business. Supports a majority of the tools you already use. You approve every step that touches money or customers. Install and then ask Claude to help you get onboarded.

Add Small Business in Claude (opens in new tab)

Gmail

Draft replies, summarize threads, & search your inbox

Add Gmail in Claude (opens in new tab)

Microsoft 365

Access SharePoint, OneDrive, Outlook, and Teams directly in Claude

Add Microsoft 365 in Claude (opens in new tab)

Canva

Auto-connect

Search, create, autofill, and export Canva designs

Add Canva in Claude (opens in new tab)

Slack

Auto-connect

Send messages, create canvases, and fetch Slack data

Add Slack in Claude (opens in new tab)

Figma

Auto-connect

Generate diagrams and better code from Figma context

Add Figma in Claude (opens in new tab)