Marketing Brain - SaaS, eCommerce & Sales

Marketing expertise at your fingertips. Get two AI-simulated founder perspectives inspired by the public work of Tomer Aharon and Gal Dubinski. Explore SEO, content strategy, social media, growth hacks, positioning, lead generation, email automation, ecommerce CRO, SaaS onboarding, retention, live chat, and sales proposals. Leave with one priority, what to skip, and a test you can measure. Published by Poptin. The founders don’t participate.

Other plugins

Frontend Design

Frontend design skill for UI/UX implementation

Superpowers

Core skills library for Claude Code: TDD, debugging, collaboration patterns, and proven techniques

Code Review

Automated code review for pull requests using multiple specialized agents with confidence-based scoring

Context7

Upstash Context7 MCP server for up-to-date documentation lookup. Connects to Context7's hosted remote MCP server (https://mcp.context7.com/mcp) — no local Node.js or npx required — to pull version-specific documentation and code examples directly from source repositories into your LLM context. Authenticate with Context7 when prompted.

Code Simplifier

Agent that simplifies and refines code for clarity, consistency, and maintainability while preserving functionality

Playwright

Browser automation and end-to-end testing MCP server by Microsoft. Enables Claude to interact with web pages, take screenshots, fill forms, click elements, and perform automated browser testing workflows.