Mary

Organise, extract, draft, and verify the facts of your matter

Add to Claude
(opens in new tab)

Mary lets you extract, interrogate, and verify the complete fact record of a matter directly from Claude. Every answer comes from your documents with the source cited, including what was left out, and why.

Tools

  • analyze_bank_statements
  • ask_fact_explorer
  • assistant_reply_to_elicitation
  • assistant_wait_for_run
  • create_chronology
  • draft_document
  • export_workspace
  • get_audit_trail
  • get_document_index
  • get_draft_templates
  • get_matter_summary
  • get_workspace
  • query_workspace
  • render_search_results
  • render_workspace
  • search_matters
  • search_workspaces

Only use plugins from developers you trust. Anthropic does not control which tools developers make available and cannot verify that they will work as intended or that they won’t change.

View all plugins

Google Drive

Search, read, and upload files instantly

Add Google Drive in Claude (opens in new tab)

Microsoft 365

Access SharePoint, OneDrive, Outlook, and Teams directly in Claude

Add Microsoft 365 in Claude (opens in new tab)

Slack

Auto-connect

Send messages, create canvases, and fetch Slack data

Add Slack in Claude (opens in new tab)

Notion

Auto-connect

Connect your Notion workspace to search, update, and power workflows across tools

Add Notion in Claude (opens in new tab)

Atlassian

Auto-connect

Search, read and update Jira, Confluence, Bitbucket, Loom and other Atlassian apps with your existing Atlassian permissions.

Add Atlassian in Claude (opens in new tab)

Linear

Auto-connect

Manage issues, projects & team workflows in Linear

Add Linear in Claude (opens in new tab)