Maryland Community Compass

Maryland's neighborhood development data platform.

Add to Claude
(opens in new tab)

Maryland Community Compass is the State of Maryland's free neighborhood development platform that centralizes data insights, funding resources, and support to foster thriving businesses and communities statewide, built by the Maryland State Innovation Team in partnership with Anthropic. Since December 2025 it has served tens of thousands of users and helped guide millions of dollars in state funding.

Its MCP server exposes more than 20 read-only tools that let Claude answer questions about any Maryland address, parcel, or geography. No authentication is required, though requests must come from a US-based network.

Find Funding: thousands of federal, state, and philanthropic programs aggregated from more than 100 sources, spanning grants, loans, tax credits, and technical assistance. One of the most comprehensive databases of public and private funding in Maryland. Full-text search, filters, and profile-based recommendations that help assemble a capital stack for any project.

Site Feasibility: parcel-level evaluation across hundreds of federal, state, and local datasets. Property records, Maryland place-based program overlays (Opportunity Zone, Enterprise Zone, Sustainable Community, and more), environmental cleanup sites, historic register listings, conservation easements, green infrastructure, and Baltimore City Vacant Building Notices. Includes full zoning ordinance text for all 24 county-level jurisdictions and more than 100 municipalities with independent planning authority.

Community Plans: more than 150 published comprehensive, small-area, and neighborhood plans. Search inside any plan (for example, "what does Baltimore City's comprehensive plan say about affordable housing?") with citation-ready PDF URLs.

Neighborhood Insights: dozens of census-tract-level metrics (poverty, tenure, cost burden, rental vacancy, permits, and more) with state and county medians for comparison.

Tools

  • geocode_address
  • get_program_details
  • get_statistics
  • list_community_plans
  • list_filter_options
  • list_zoning_jurisdictions
  • list_zoning_sections
  • lookup_environmental
  • lookup_historic
  • lookup_natural_resources
  • lookup_neighborhood_indicators
  • lookup_parcel
  • lookup_vacancy_notices
  • lookup_zoning_and_context
  • read_community_plan
  • read_zoning_section
  • recommend_programs
  • search_community_plan_text
  • search_funding
  • search_zoning_text
  • get_data_sources

Only use plugins from developers you trust. Anthropic does not control which tools developers make available and cannot verify that they will work as intended or that they won’t change.

View all plugins

Notion

Auto-connect

Connect your Notion workspace to search, update, and power workflows across tools

By Notion

Add Notion in Claude (opens in new tab)

Wispr Flow

Auto-connect

Your meetings, notes, and tasks from Wispr Flow — now native context for Claude.

By Wispr Flow

Add Wispr Flow in Claude (opens in new tab)

Google Cloud BigQuery

BigQuery: Advanced analytical insights for agents

By Google

Add Google Cloud BigQuery in Claude (opens in new tab)

Atlassian

Auto-connect

Search, read and update Jira, Confluence, Bitbucket, Loom and other Atlassian apps with your existing Atlassian permissions.

By Atlassian

Add Atlassian in Claude (opens in new tab)

Supabase

Auto-connect

Manage databases, authentication, and storage

By Supabase

Add Supabase in Claude (opens in new tab)

HubSpot

Auto-connect

CRM context for every answer, insight, and action

By HubSpot

Add HubSpot in Claude (opens in new tab)