Masjidbox

Find a masjid (mosque) by name or near a place, then read its prayer times, its jumu'ah times, its details or the donation campaign it runs. Times come from the masjid itself, or are calculated with its method when it publishes none, and every answer says which. Building on the Masjidbox API? Search its docs from your editor. Read-only, no account needed.

Add to Claude
(opens in new tab)
  • Developer tierVerified plugins come from developers whose identity Anthropic has verified. Learn more. Verified
  • Made by Masjidbox
  • Categories Faith, Reference docs

What’s included

  • MasjidboxConnects to mcp.masjidbox.com
  • Masjidbox DocsConnects to mcp.masjidbox.com
View all plugins

Vercel

Auto-connect

Analyze, debug, and manage projects and deployments

Add Vercel in Claude (opens in new tab)

Context7

Up-to-date docs for LLMs and AI code editors

Add Context7 in Claude (opens in new tab)

Stripe

Payment processing and financial infrastructure tools

Add Stripe in Claude (opens in new tab)

Microsoft Learn

Search trusted Microsoft docs to power your development

Add Microsoft Learn in Claude (opens in new tab)

Marketing

Create content, plan campaigns, and analyze performance across marketing channels. Maintain brand voice consistency, track competitors, and report on what's working.

Add Marketing in Claude (opens in new tab)

Exa

Auto-connect

Web Search + Code Docs Search

Add Exa in Claude (opens in new tab)