Masnet

Compras públicas de Chile desde Claude: busque y evalúe licitaciones de Mercado Público, cite las bases y pregunte a KIM, consulte precios de mercado y órdenes de compra. Con su autorización, deje notas, recordatorios y marcas que se deshacen durante 24 horas, prepare correos, decisiones, líneas de oferta y cotizaciones que usted confirma en Masnet y, con Administración, proponga cambios en la configuración de la empresa. Incluye el conector MCP de Masnet y skills que enseñan cada flujo.

Add to Claude
(opens in new tab)

What’s included

  • MasnetConnects to mcp.masnet.com

  • masnet-acciones-y-propuestasHacer cosas en Masnet en nombre de la persona. Úsela cuando la persona pida anotar algo, recordarle algo, marcar o guardar licitaciones en una carpeta, guardar un filtro, deshacer algo que hizo el asi…
  • masnet-bases-y-kimLeer lo que exigen las bases, anexos y foro de una licitación y preguntar a KIM, el asistente de documentos de Masnet que responde con citas. Úsela cuando la persona pregunte qué dicen o exigen las ba…
  • masnet-configuracionProponer cambios en la configuración de la empresa en Masnet, solo con una conexión de Administración. Úsela cuando quien administra pida crear, cambiar o quitar algo de Configuración (etiquetas, equi…
  • masnet-licitacionesBuscar, revisar y evaluar licitaciones de Mercado Público en Masnet. Úsela cuando la persona pregunte por licitaciones u oportunidades (las que cierran pronto, las de una carpeta, etiqueta, filtro gua…
  • masnet-mercado-y-preciosAnalizar precios y mercado de las compras públicas de Chile con Masnet. Úsela cuando la persona pregunte a qué precio ofertar una línea, si su precio es competitivo, cuánto se paga por un producto, cu…
  • masnet-ordenes-de-compraConsultar órdenes de compra de Mercado Público con Masnet, las que recibe la empresa y las que emite un organismo. Úsela cuando la persona pregunte por sus órdenes de compra (cuántas llegaron, de qué…
  • masnet-primeros-pasosReglas comunes para trabajar con Masnet desde el asistente y primeros pasos de la conexión. Úsela antes de la primera consulta a Masnet en una conversación, cuando la persona pregunte qué puede hacer…
View all plugins

Small Business

Pre-built small business workflows to help you run and grow your business. Supports a majority of the tools you already use. You approve every step that touches money or customers. Install and then ask Claude to help you get onboarded.

Add Small Business in Claude (opens in new tab)

ClickUp

Auto-connect

Project management & collaboration for teams & agents

Add ClickUp in Claude (opens in new tab)

Microsoft 365

Access SharePoint, OneDrive, Outlook, and Teams directly in Claude

Add Microsoft 365 in Claude (opens in new tab)

Slack

Auto-connect

Send messages, create canvases, and fetch Slack data

Add Slack in Claude (opens in new tab)

Atlassian

Auto-connect

Search, read and update Jira, Confluence, Bitbucket, Loom and other Atlassian apps with your existing Atlassian permissions.

Add Atlassian in Claude (opens in new tab)

HubSpot

Auto-connect

CRM context for every answer, insight, and action

Add HubSpot in Claude (opens in new tab)