Mastercard Developers

Up-to-date Mastercard APIs, docs, and guides

Add to Claude
(opens in new tab)

Connect your AI assistant to Mastercard's developer platform. This server gives AI agents live access to Mastercard's full API catalog, including endpoint specs, request and response details, authentication guides for OAuth 1.0a, OAuth 2.0, and Open Finance, and structured documentation with code samples. Agents can discover services, retrieve integration guides, and generate accurate code without relying on stale training data.

Tools

  • get-services-list
  • get-documentation
  • get-documentation-section-content
  • get-documentation-page
  • get-api-operation-list
  • get-api-operation-details
  • get-oauth10a-integration-guide
  • get-oauth20-integration-guide
  • get-openfinance-integration-guide

Only use plugins from developers you trust. Anthropic does not control which tools developers make available and cannot verify that they will work as intended or that they won’t change.

View all plugins

Vercel

Auto-connect

Analyze, debug, and manage projects and deployments

By Vercel

Add Vercel in Claude (opens in new tab)

Context7

Up-to-date docs for LLMs and AI code editors

By Context7

Add Context7 in Claude (opens in new tab)

Microsoft Learn

Search trusted Microsoft docs to power your development

By Microsoft

Add Microsoft Learn in Claude (opens in new tab)

Atlassian

Auto-connect

Search, read and update Jira, Confluence, Bitbucket, Loom and other Atlassian apps with your existing Atlassian permissions.

By Atlassian

Add Atlassian in Claude (opens in new tab)

Supabase

Auto-connect

Manage databases, authentication, and storage

By Supabase

Add Supabase in Claude (opens in new tab)

Linear

Auto-connect

Manage issues, projects & team workflows in Linear

By Linear (Linear Orbit, Inc.)

Add Linear in Claude (opens in new tab)