Mastodon Posts Skills - Automations.app

12 practical Mastodon Agent Skills for organic fediverse posts, threads, instance rules, visibility, content warnings, alt text, hashtags, community calendars, polls, conversations, aggregate performance and moderation planning.

Add to Claude
(opens in new tab)
  • Developer tierVerified plugins come from developers whose identity Anthropic has verified. Learn more. Verified
  • Made by Automations.app

What’s included

  • mastodon-community-feedback-pollPrepare neutral Mastodon poll drafts and interpretation plans that respect instance limits, single/multiple choice semantics, participant privacy and self-selection bias.
  • mastodon-community-reply-draftsPrepare respectful, useful Mastodon reply drafts for user-provided conversations, preserving context, avoiding unsolicited promotion and protecting participant privacy.
  • mastodon-content-warning-reviewDraft accurate, respectful Mastodon content warnings and distinguish CW text, sensitive-media treatment, local expectations and true confidentiality boundaries.
  • mastodon-hashtag-discovery-planChoose a small, audience-relevant hashtag set and plan ethical organic discovery without scraping accounts, manufacturing trends or overclaiming fediverse reach.
  • mastodon-instance-norms-reviewReview whether an organic brand post fits the selected Mastodon server’s local rules, culture and moderation expectations before any human publication.
  • mastodon-media-alt-textWrite accurate image descriptions, accessible chart summaries and media notes for Mastodon drafts while avoiding sensitive details, accessibility omissions and invented visual content.
View all plugins

Gmail

Draft replies, summarize threads, & search your inbox

Add Gmail in Claude (opens in new tab)

Microsoft 365

Access SharePoint, OneDrive, Outlook, and Teams directly in Claude

Add Microsoft 365 in Claude (opens in new tab)

Slack

Auto-connect

Send messages, create canvases, and fetch Slack data

Add Slack in Claude (opens in new tab)

ClickUp

Auto-connect

Project management & collaboration for teams & agents

Add ClickUp in Claude (opens in new tab)

Small Business

Pre-built small business workflows to help you run and grow your business. Supports a majority of the tools you already use. You approve every step that touches money or customers. Install and then ask Claude to help you get onboarded.

Add Small Business in Claude (opens in new tab)

Marketing

Create content, plan campaigns, and analyze performance across marketing channels. Maintain brand voice consistency, track competitors, and report on what's working.

Add Marketing in Claude (opens in new tab)