Math Olympiad

Solve competition math (IMO, Putnam, USAMO) with adversarial verification that catches what self-verification misses. Fresh-context verifiers attack proofs with specific failure patterns. Calibrated abstention over bluffing.

  • Install in
  • Plugin source View source
  • Installs 3,392

Solve competition math (IMO, Putnam, USAMO) with adversarial verification that catches what self-verification misses. Fresh-context verifiers attack proofs with specific failure patterns. Calibrated abstention over bluffing.

Other plugins

Frontend Design

Frontend design skill for UI/UX implementation

Superpowers

Core skills library for Claude Code: TDD, debugging, collaboration patterns, and proven techniques

Code Review

Automated code review for pull requests using multiple specialized agents with confidence-based scoring

Context7

Upstash Context7 MCP server for up-to-date documentation lookup. Connects to Context7's hosted remote MCP server (https://mcp.context7.com/mcp) — no local Node.js or npx required — to pull version-specific documentation and code examples directly from source repositories into your LLM context. Authenticate with Context7 when prompted.

Code Simplifier

Agent that simplifies and refines code for clarity, consistency, and maintainability while preserving functionality

Playwright

Browser automation and end-to-end testing MCP server by Microsoft. Enables Claude to interact with web pages, take screenshots, fill forms, click elements, and perform automated browser testing workflows.