Maven Bio

Biopharma catalysts, pipelines, trials, deals, and the citable primary sources behind them

Add to Claude
(opens in new tab)

Maven Bio gives Claude real-time structured life sciences data. Drug products, companies, clinical trials, indications, deals, financings, mechanisms, and targets, linked to each other and to the source documents behind them.

Ask in plain language. Claude resolves the entity, pulls canonical records, then reads the primary source. "AZD6738" and "ceralasertib" land on the same drug. A landscape query returns the programs in a given indication. A claim about an approval traces back to the FDA letter itself.

The Maven Bio connector enables:

- Resolving messy names, aliases, and internal codes to canonical entities

- Proactively monitoring opportunities: FDA actions, trial readouts, and press releases scoped to the entities a monitor tracks, each signal carrying its source

- Discovery by criteria: "Phase 3 KRAS G12C inhibitors," "public oncology companies with late-stage pipelines"

- Competitive landscaping by indication, grouped by phase, company, or mechanism

- Evidence-based analysis: Search and read FDA filings, SEC filings, clinical papers, press releases, and conference abstracts as full text, structured sections, or extracted citations

- Deal benchmarking: Public-company financials, financing rounds, and BD deals filterable by indication

- Counts and aggregations across the entity graph

Maven Bio MCP server authenticates every call, enforces read-only access and response limits. Users sign in with OAuth 2.1 against their existing Maven Bio identity.

Tools

  • aggregate_records
  • fetch_related
  • get_artifact
  • get_deals
  • get_financials
  • get_financings
  • get_monitors
  • get_recent_events
  • list_artifacts
  • match_entity
  • read_document
  • research_bio_evidence
  • research_entity
  • research_landscape
  • search_documents
  • search_entities

Only use plugins from developers you trust. Anthropic does not control which tools developers make available and cannot verify that they will work as intended or that they won’t change.

View all plugins

PubMed

Search biomedical literature from PubMed

Add PubMed in Claude (opens in new tab)

Small Business

Pre-built small business workflows to help you run and grow your business. Supports a majority of the tools you already use. You approve every step that touches money or customers. Install and then ask Claude to help you get onboarded.

Add Small Business in Claude (opens in new tab)

Stripe

Payment processing and financial infrastructure tools

Add Stripe in Claude (opens in new tab)

Google Drive

Search, read, and upload files instantly

Add Google Drive in Claude (opens in new tab)

Microsoft 365

Access SharePoint, OneDrive, Outlook, and Teams directly in Claude

Add Microsoft 365 in Claude (opens in new tab)

Slack

Auto-connect

Send messages, create canvases, and fetch Slack data

Add Slack in Claude (opens in new tab)