McAfee

Instant scam protection for messages, links, and more

Add to Claude
(opens in new tab)

Steer clear of scams while you chat. McAfee brings real-time scam detection directly into Claude so you know what to trust before you click. Share suspicious emails, texts, social messages, or links for instant analysis, clear explanations of the risk, and guidance on what to do next.

Tools

  • check_email_for_scam
  • check_text_for_scam
  • check_website_url

Only use plugins from developers you trust. Anthropic does not control which tools developers make available and cannot verify that they will work as intended or that they won’t change.

View all plugins

Gmail

Draft replies, summarize threads, & search your inbox

By Google

Add Gmail in Claude (opens in new tab)

Microsoft 365

Access SharePoint, OneDrive, Outlook, and Teams directly in Claude

By Anthropic

Add Microsoft 365 in Claude (opens in new tab)

Slack

Auto-connect

Send messages, create canvases, and fetch Slack data

By Slack

Add Slack in Claude (opens in new tab)

Shopify

Build, manage, and analyze your Shopify store

By Shopify

Add Shopify in Claude (opens in new tab)

HubSpot

Auto-connect

CRM context for every answer, insight, and action

By HubSpot

Add HubSpot in Claude (opens in new tab)

Firecrawl

Search and extract web data

By Firecrawl

Add Firecrawl in Claude (opens in new tab)