MCP Apps
Anthropic verifiedClaude Code skill for building MCP Apps with interactive UIs
- Install in
- Installs 2,088
Skills for creating MCP Apps with the MCP Apps SDK
Other plugins
Frontend Design
Anthropic verifiedFrontend design skill for UI/UX implementation
Superpowers
Anthropic verifiedCore skills library for Claude Code: TDD, debugging, collaboration patterns, and proven techniques
Code Review
Anthropic verifiedAutomated code review for pull requests using multiple specialized agents with confidence-based scoring
Context7
Anthropic verifiedUpstash Context7 MCP server for up-to-date documentation lookup. Connects to Context7's hosted remote MCP server (https://mcp.context7.com/mcp) — no local Node.js or npx required — to pull version-specific documentation and code examples directly from source repositories into your LLM context. Authenticate with Context7 when prompted.
Code Simplifier
Anthropic verifiedAgent that simplifies and refines code for clarity, consistency, and maintainability while preserving functionality
Playwright
Anthropic verifiedBrowser automation and end-to-end testing MCP server by Microsoft. Enables Claude to interact with web pages, take screenshots, fill forms, click elements, and perform automated browser testing workflows.