BrowserStack

Plan, run, debug, and fix tests across web and mobile

Add to Claude
(opens in new tab)

Manage test cases, execute manual or automated tests, debug failures, and get suggested fixes.

Test from any AI tool: Connect the BrowserStack Test Platform to what you already such as IDEs, LLMs, or agentic workflows

Test with natural language: Create test cases and runs, launch sessions on real browsers and devices, run accessibility and visual checks, pull failure logs, and get AI root cause analysis, all from plain English prompts.

Less context switching: Keep all project context in one place and trigger actions directly from your IDE or LLM.

Tools

  • accessibilityExpert
  • addTestResult
  • createAccessibilityAuthConfig
  • createLCASteps
  • createProjectOrFolder
  • createTestCase
  • createTestRun
  • fetchAccessibilityIssues
  • fetchAutomationScreenshots
  • fetchBuildInsights
  • fetchRCA
  • fetchSelfHealedSelectors
  • getAccessibilityAuthConfig
  • getBuildId
  • getFailureLogs
  • getSubTestPlan
  • getTestPlan
  • help-asset-upload
  • listBuildId
  • listFolders
  • listSubTestPlans
  • listTestCaseTemplates
  • listTestCases
  • listTestIds

Only use plugins from developers you trust. Anthropic does not control which tools developers make available and cannot verify that they will work as intended or that they won’t change.

View all plugins

Atlassian

Auto-connect

Search, read and update Jira, Confluence, Bitbucket, Loom and other Atlassian apps with your existing Atlassian permissions.

By Atlassian

Add Atlassian in Claude (opens in new tab)

Linear

Auto-connect

Manage issues, projects & team workflows in Linear

By Linear (Linear Orbit, Inc.)

Add Linear in Claude (opens in new tab)

Wispr Flow

Auto-connect

Your meetings, notes, and tasks from Wispr Flow — now native context for Claude.

By Wispr Flow

Add Wispr Flow in Claude (opens in new tab)

Notion

Auto-connect

Connect your Notion workspace to search, update, and power workflows across tools

By Notion

Add Notion in Claude (opens in new tab)

Supabase

Auto-connect

Manage databases, authentication, and storage

By Supabase

Add Supabase in Claude (opens in new tab)

Vercel

Auto-connect

Analyze, debug, and manage projects and deployments

By Vercel

Add Vercel in Claude (opens in new tab)