MCP Connections - Automations.app

12 MCP connection skills for remote servers, OAuth, API keys, tool discovery, scoped agent access, safe gateway mapping, troubleshooting and revocation.

Add to Claude
(opens in new tab)
  • Developer tierVerified plugins come from developers whose identity Anthropic has verified. Learn more. Verified
  • Made by Automations.app

What’s included

  • mcp-agent-connection-planPrepare an MCP connection plan for an AI host using an authorized workspace connection, including supported host configuration, grant flow and read-only test.
  • mcp-auth-method-selectionChoose or review a documented external MCP authentication mechanism without exposing secrets, including OAuth, custom header API keys, bearer tokens and truly public tools.
  • mcp-error-and-rate-limit-triageDiagnose failed MCP connections and approved reads using sanitized HTTP/JSON-RPC evidence, protocol version, scopes, timeout, quota and bounded retry design.
  • mcp-gateway-mappingPlan how an authorized platform can act as MCP host/client to an external server and present explicitly approved capabilities to downstream agents without conflating credentials or server roles.
  • mcp-oauth-connection-reviewPlan or review an MCP OAuth authorization flow using resource and authorization-server metadata, issuer/resource binding, PKCE and explicit account selection.
  • mcp-read-only-tool-reviewReview MCP tools for actual read-only behavior, downstream effects, sensitive results and account isolation before approving narrowly scoped access.
View all plugins

Supabase

Auto-connect

Manage databases, authentication, and storage

Add Supabase in Claude (opens in new tab)

Vercel

Auto-connect

Analyze, debug, and manage projects and deployments

Add Vercel in Claude (opens in new tab)

Cloudflare

Build websites and applications, and manage your Cloudflare account

Add Cloudflare in Claude (opens in new tab)

Small Business

Pre-built small business workflows to help you run and grow your business. Supports a majority of the tools you already use. You approve every step that touches money or customers. Install and then ask Claude to help you get onboarded.

Add Small Business in Claude (opens in new tab)

Datadog

Auto-connect

Debug and resolve issues using Datadog telemetry

Add Datadog in Claude (opens in new tab)

Netlify

Create, deploy, manage, and secure websites on Netlify.

Add Netlify in Claude (opens in new tab)