Convex

Get Convex setup instructions, integration guidance, and scaling advice directly in Claude.

Add to Claude
(opens in new tab)

Connect Claude to official Convex guidance for building full-stack JavaScript and TypeScript applications.

The connector provides four tools:

• Start a Convex app: get a scaffold command, template recommendations, and setup steps.

• Add Convex to an existing project: get installation instructions, framework-specific client wiring, and authentication guidance.

• Get scaling guidance: explore indexes, pagination, realtime queries, workflows, storage, and multi-tenant architecture.

• Read the Convex runbook: retrieve the complete setup guide or a specific section.

Tools return instructions and reference material. They do not execute commands, modify projects, inspect customer databases, or deploy applications.

Tools

  • add_convex_to_existing_project
  • get_convex_scaling_guidance
  • get_runbook
  • start_convex_app

Only use plugins from developers you trust. Anthropic does not control which tools developers make available and cannot verify that they will work as intended or that they won’t change.

View all plugins

Atlassian

Auto-connect

Search, read and update Jira, Confluence, Bitbucket, Loom and other Atlassian apps with your existing Atlassian permissions.

By Atlassian

Add Atlassian in Claude (opens in new tab)

Supabase

Auto-connect

Manage databases, authentication, and storage

By Supabase

Add Supabase in Claude (opens in new tab)

Vercel

Auto-connect

Analyze, debug, and manage projects and deployments

By Vercel

Add Vercel in Claude (opens in new tab)

Linear

Auto-connect

Manage issues, projects & team workflows in Linear

By Linear (Linear Orbit, Inc.)

Add Linear in Claude (opens in new tab)

Context7

Up-to-date docs for LLMs and AI code editors

By Context7

Add Context7 in Claude (opens in new tab)

Cloudflare

Build websites and applications, and manage your Cloudflare account

By Cloudflare

Add Cloudflare in Claude (opens in new tab)