MCP Instana Server

MCP Instana Server for Observability

Add to Claude
(opens in new tab)
  • Developer tierVerified plugins come from developers whose identity Anthropic has verified. Learn more. Verified
  • Made by MCP Instana Team

MCP Instana Server for Observability

View all plugins

Google Drive

Search, read, and upload files instantly

Add Google Drive in Claude (opens in new tab)

Gmail

Draft replies, summarize threads, & search your inbox

Add Gmail in Claude (opens in new tab)

Google Calendar

Manage your schedule and coordinate meetings effortlessly

Add Google Calendar in Claude (opens in new tab)

Microsoft 365

Access SharePoint, OneDrive, Outlook, and Teams directly in Claude

Add Microsoft 365 in Claude (opens in new tab)

Canva

Auto-connect

Search, create, autofill, and export Canva designs

Add Canva in Claude (opens in new tab)

Slack

Auto-connect

Send messages, create canvases, and fetch Slack data

Add Slack in Claude (opens in new tab)