MCP Memory

Hosted persistent memory for AI agents that learns which facts help and lets the rest fade — one key across Claude Code, Cursor, VS Code & ChatGPT, no infra to run

Add to Claude
(opens in new tab)
  • Developer tierVerified plugins come from developers whose identity Anthropic has verified. Learn more. Verified
  • Made by Mnemoverse <hello@mnemoverse.com>

Hosted persistent memory for AI agents that learns which facts help and lets the rest fade — one key across Claude Code, Cursor, VS Code & ChatGPT, no infra to run

Tools

  • memory_write
  • memory_read
  • memory_list_recent
  • memory_feedback
  • memory_stats
  • memory_delete
  • memory_delete_domain
  • memory_create_room
  • memory_invite_to_room
  • memory_join_room
  • memory_list_rooms
  • vault_list

Only use plugins from developers you trust. Anthropic does not control which tools developers make available and cannot verify that they will work as intended or that they won’t change.

View all plugins

Google Drive

Search, read, and upload files instantly

By Google

Add Google Drive in Claude (opens in new tab)

Gmail

Draft replies, summarize threads, & search your inbox

By Google

Add Gmail in Claude (opens in new tab)

Google Calendar

Manage your schedule and coordinate meetings effortlessly

By Google

Add Google Calendar in Claude (opens in new tab)

Microsoft 365

Access SharePoint, OneDrive, Outlook, and Teams directly in Claude

By Anthropic

Add Microsoft 365 in Claude (opens in new tab)

Canva

Auto-connect

Search, create, autofill, and export Canva designs

By Canva

Add Canva in Claude (opens in new tab)

Slack

Auto-connect

Send messages, create canvases, and fetch Slack data

By Slack

Add Slack in Claude (opens in new tab)