MCP Server Dev

Skills for designing and building MCP servers that work seamlessly with Claude — guides you through deployment models (remote HTTP, MCPB, local), tool design patterns, auth, and interactive MCP apps.

  • Install in
  • Plugin source View source
  • Installs 33,959

A comprehensive guide for designing and building MCP (Model Context Protocol) servers that work seamlessly with Claude. This plugin provides three composable skills that walk you through the entire process — from choosing the right deployment model and tool design patterns to scaffolding code, adding authentication, and packaging for distribution. It covers remote streamable-HTTP servers, interactive MCP apps with embedded UI widgets, and MCPB bundles for local machine access.

The core build-mcp-server skill follows a structured five-phase workflow: it interrogates your use case, recommends a deployment model (remote HTTP, elicitation, MCP app, MCPB, or local stdio), selects a tool-design pattern (one-tool-per-action vs. search+execute for large APIs), picks a framework (TypeScript SDK or FastMCP for Python), and scaffolds your project. The build-mcp-app skill adds interactive UI capabilities — form widgets, searchable pickers, confirmation dialogs, charts, and live-updating status displays — rendered directly in chat via sandboxed iframes. The build-mcpb skill handles packaging local stdio servers with their runtime into installable bundles that require no Node.js or Python on the user's machine.

How to use: Invoke the entry skill with /mcp-server-dev:build-mcp-server or simply ask "help me build an MCP server" to start the guided workflow. Use /mcp-server-dev:build-mcp-app when you need to add interactive widgets like contact pickers or confirmation dialogs to your server. Use /mcp-server-dev:build-mcpb to package a local server into a distributable MCPB bundle. Each skill includes reference files covering auth flows, widget templates, iframe sandbox constraints, manifest schemas, and security hardening guidelines.

Other plugins

Frontend Design

Frontend design skill for UI/UX implementation

Superpowers

Core skills library for Claude Code: TDD, debugging, collaboration patterns, and proven techniques

Code Review

Automated code review for pull requests using multiple specialized agents with confidence-based scoring

Context7

Upstash Context7 MCP server for up-to-date documentation lookup. Connects to Context7's hosted remote MCP server (https://mcp.context7.com/mcp) — no local Node.js or npx required — to pull version-specific documentation and code examples directly from source repositories into your LLM context. Authenticate with Context7 when prompted.

Code Simplifier

Agent that simplifies and refines code for clarity, consistency, and maintainability while preserving functionality

Playwright

Browser automation and end-to-end testing MCP server by Microsoft. Enables Claude to interact with web pages, take screenshots, fill forms, click elements, and perform automated browser testing workflows.