Trainual

Search your training, operations, and performance data.

Add to Claude
(opens in new tab)

Connect Trainual to Claude to get answers grounded in how your company actually works, across Training, Operations, and Performance. Search processes, policies, and role responsibilities, and see who’s completed their training. Pull goals, scorecards, meetings, and team updates. Look up feedback, review cycles, and growth areas. Access follows your Trainual permissions.

Tools

  • fetch_curriculum_assignments
  • fetch_curriculums
  • fetch_goals
  • fetch_groups
  • fetch_meeting_items
  • fetch_meeting_transcripts
  • fetch_meetings
  • fetch_profile_documents
  • fetch_responsibilities
  • fetch_scorecards
  • fetch_softwares
  • fetch_update_assignments
  • fetch_update_templates
  • fetch_users
  • search_content

Only use plugins from developers you trust. Anthropic does not control which tools developers make available and cannot verify that they will work as intended or that they won’t change.

View all plugins

Wispr Flow

Auto-connect

Your meetings, notes, and tasks from Wispr Flow — now native context for Claude.

By Wispr Flow

Add Wispr Flow in Claude (opens in new tab)

Notion

Auto-connect

Connect your Notion workspace to search, update, and power workflows across tools

By Notion

Add Notion in Claude (opens in new tab)

Atlassian

Auto-connect

Search, read and update Jira, Confluence, Bitbucket, Loom and other Atlassian apps with your existing Atlassian permissions.

By Atlassian

Add Atlassian in Claude (opens in new tab)

HubSpot

Auto-connect

CRM context for every answer, insight, and action

By HubSpot

Add HubSpot in Claude (opens in new tab)

Linear

Auto-connect

Manage issues, projects & team workflows in Linear

By Linear (Linear Orbit, Inc.)

Add Linear in Claude (opens in new tab)

Granola

Auto-connect

The AI notepad for meetings, now in Claude. Ask about your notes, transcripts and meeting context.

By Granola

Add Granola in Claude (opens in new tab)