MCP Tunnels

Connect Claude to a private MCP server through an Anthropic MCP tunnel. Drives the Docker Compose quickstart end to end: certificates, proxy config, cloudflared, and a verifiable sample server.

  • Install in
  • Plugin source View source
  • Installs 1,525

Connect Claude to a private MCP server through an Anthropic MCP tunnel. The /create-docker-mcp-tunnel command drives the Docker Compose quickstart end to end: certificates, proxy config, cloudflared, and a verifiable sample server.

Other plugins

Frontend Design

Frontend design skill for UI/UX implementation

Superpowers

Core skills library for Claude Code: TDD, debugging, collaboration patterns, and proven techniques

Code Review

Automated code review for pull requests using multiple specialized agents with confidence-based scoring

Context7

Upstash Context7 MCP server for up-to-date documentation lookup. Connects to Context7's hosted remote MCP server (https://mcp.context7.com/mcp) — no local Node.js or npx required — to pull version-specific documentation and code examples directly from source repositories into your LLM context. Authenticate with Context7 when prompted.

Code Simplifier

Agent that simplifies and refines code for clarity, consistency, and maintainability while preserving functionality

Playwright

Browser automation and end-to-end testing MCP server by Microsoft. Enables Claude to interact with web pages, take screenshots, fill forms, click elements, and perform automated browser testing workflows.