MCPJam

Test MCP servers, manage evaluation suites, and investigate test results from Claude.

Add to Claude
(opens in new tab)

Connect Claude to your MCPJam projects to test and improve your MCP servers. Browse saved servers, inspect their tools, create and manage evaluation suites, launch evaluation runs, and investigate failures through results and traces.

An MCPJam account and access to a project are required. Evaluation runs consume your organization’s MCPJam credits or configured provider keys. This connector accesses hosted project resources; it does not launch local stdio servers on your computer.

Tools

  • archive_goal
  • archive_swarm
  • backtest_eval_run
  • backtest_eval_run_judge
  • call_server_tool
  • cancel_eval_run
  • cancel_goal_run
  • cancel_project_server_connection
  • cancel_study_insights
  • cancel_swarm_run_insights
  • check_host_compatibility
  • compare_eval_run
  • connect_project_server
  • create_client
  • create_eval_case
  • create_eval_cases
  • create_eval_suite
  • create_goal
  • create_persona
  • create_project
  • create_project_server
  • create_swarm
  • delete_eval_case
  • delete_eval_suite

Only use plugins from developers you trust. Anthropic does not control which tools developers make available and cannot verify that they will work as intended or that they won’t change.

View all plugins

Atlassian

Auto-connect

Search, read and update Jira, Confluence, Bitbucket, Loom and other Atlassian apps with your existing Atlassian permissions.

By Atlassian

Add Atlassian in Claude (opens in new tab)

Supabase

Auto-connect

Manage databases, authentication, and storage

By Supabase

Add Supabase in Claude (opens in new tab)

Vercel

Auto-connect

Analyze, debug, and manage projects and deployments

By Vercel

Add Vercel in Claude (opens in new tab)

Linear

Auto-connect

Manage issues, projects & team workflows in Linear

By Linear (Linear Orbit, Inc.)

Add Linear in Claude (opens in new tab)

Context7

Up-to-date docs for LLMs and AI code editors

By Context7

Add Context7 in Claude (opens in new tab)

Cloudflare

Build websites and applications, and manage your Cloudflare account

By Cloudflare

Add Cloudflare in Claude (opens in new tab)