MDN

Search & retrieval of MDN docs & browser compat data

Add to Claude
(opens in new tab)

Official MDN Claude Connector: provides up-to-date search and retrieval of MDN’s web platform documentation and Browser Compatibility Data.

Tools

  • get-compat
  • get-doc
  • search

Only use plugins from developers you trust. Anthropic does not control which tools developers make available and cannot verify that they will work as intended or that they won’t change.

View all plugins

Vercel

Auto-connect

Analyze, debug, and manage projects and deployments

Add Vercel in Claude (opens in new tab)

Context7

Up-to-date docs for LLMs and AI code editors

Add Context7 in Claude (opens in new tab)

Atlassian

Auto-connect

Search, read and update Jira, Confluence, Bitbucket, Loom and other Atlassian apps with your existing Atlassian permissions.

Add Atlassian in Claude (opens in new tab)

Superpowers

Core skills library for Claude Code: TDD, debugging, collaboration patterns, and proven techniques

Add Superpowers in Claude (opens in new tab)

Supabase

Auto-connect

Manage databases, authentication, and storage

Add Supabase in Claude (opens in new tab)

Linear

Auto-connect

Manage issues, projects & team workflows in Linear

Add Linear in Claude (opens in new tab)