Medidata

Medidata's MCP provides tools for Platform Help and Predictive Site Ranking. Platform Help allows users to query Medidata's platform documentation for answers about products like Rave EDC, Data Connect, and Clinical Data Studio. Predictive Site Ranking enables Intelligent Trials customers to predict which clinical trial sites align with enrollment goals during protocol planning, ranking sites based on indication, past performance, and various study criteria.

Add to Claude
(opens in new tab)

What’s included

View all plugins

Atlassian

Auto-connect

Search, read and update Jira, Confluence, Bitbucket, Loom and other Atlassian apps with your existing Atlassian permissions.

Add Atlassian in Claude (opens in new tab)

Vercel

Auto-connect

Analyze, debug, and manage projects and deployments

Add Vercel in Claude (opens in new tab)

HubSpot

Auto-connect

CRM context for every answer, insight, and action

Add HubSpot in Claude (opens in new tab)

Linear

Auto-connect

Manage issues, projects & team workflows in Linear

Add Linear in Claude (opens in new tab)

PubMed

Search biomedical literature from PubMed

Add PubMed in Claude (opens in new tab)

Asana

Auto-connect

Connect to Asana to coordinate tasks, projects, and goals

Add Asana in Claude (opens in new tab)