Medidata

Clinical trial software and site ranking tools

Add to Claude
(opens in new tab)

Medidata's MCP Connector for Claude provides two tools for Medidata users: Platform Help and Predictive Site Ranking.

Platform Help allows users to query Medidata's platform documentation for answers about products like Rave EDC, Data Connect, and Clinical Data Studio.

Predictive Site Ranking enables Intelligent Trials customers to predict which clinical trial sites align with enrollment goals during protocol planning, ranking sites based on indication, past performance, and various study criteria.

Tools

  • search_support_documentation
  • get_ranked_sites
  • get_supported_disease_areas

Only use plugins from developers you trust. Anthropic does not control which tools developers make available and cannot verify that they will work as intended or that they won’t change.

View all plugins

Vercel

Auto-connect

Analyze, debug, and manage projects and deployments

Add Vercel in Claude (opens in new tab)

PubMed

Search biomedical literature from PubMed

Add PubMed in Claude (opens in new tab)

Context7

Up-to-date docs for LLMs and AI code editors

Add Context7 in Claude (opens in new tab)

Stripe

Payment processing and financial infrastructure tools

Add Stripe in Claude (opens in new tab)

Clinical Trials

Access ClinicalTrials.gov data

Add Clinical Trials in Claude (opens in new tab)

ChEMBL

Access the ChEMBL Database

Add ChEMBL in Claude (opens in new tab)