Meerko

Meerko, the open-source outbound engine: find B2B leads, verify their work emails, send email sequences from your own Gmail or Outlook, and sort and answer the replies. By default every email waits for your approval.

Add to Claude
(opens in new tab)

What’s included

  • MeerkoConnects to api.meerko.ai

  • find-leadsBuild a lead list from your ideal customer, with verified emails. Uses the Meerko MCP server.
  • first-customersFrom your website, find 10 companies that could buy from you and who to talk to at each. Uses the Meerko MCP server.
  • pipelineSee who's interested, booked and won, and what needs you. Uses the Meerko MCP server.
  • triage-repliesSort new replies by intent and draft answers for you to approve. Uses the Meerko MCP server.
  • write-sequenceDraft a 3-step email sequence for a table, in your voice. Uses the Meerko MCP server.
View all plugins

HubSpot

Auto-connect

CRM context for every answer, insight, and action

Add HubSpot in Claude (opens in new tab)

Small Business

Pre-built small business workflows to help you run and grow your business. Supports a majority of the tools you already use. You approve every step that touches money or customers. Install and then ask Claude to help you get onboarded.

Add Small Business in Claude (opens in new tab)

Gmail

Draft replies, summarize threads, & search your inbox

Add Gmail in Claude (opens in new tab)

Microsoft 365

Access SharePoint, OneDrive, Outlook, and Teams directly in Claude

Add Microsoft 365 in Claude (opens in new tab)

Slack

Auto-connect

Send messages, create canvases, and fetch Slack data

Add Slack in Claude (opens in new tab)

Shopify

Build, manage, and analyze your Shopify store

Add Shopify in Claude (opens in new tab)