MeetGeek

MCP server for MeetGeek API integration, providing tools to manage meetings, transcripts, highlights, and insights.

Add to Claude
(opens in new tab)

MeetGeek MCP Server provides programmatic access to MeetGeek.ai’s meeting intelligence capabilities through a structured API interface. Built on top of the official MeetGeek API, it enables developers and organizations to integrate meeting data and AI-generated insights directly into their internal tools, workflows, and applications.

MeetGeek.ai is an AI-powered meeting assistant that records, transcribes, and analyzes meetings across major conferencing platforms, turning conversations into searchable, actionable knowledge. This server exposes core MeetGeek features such as meeting management, detailed metadata, full transcripts, summaries, highlights, insights, team-level views, and recording uploads, allowing teams to automate post-meeting workflows and extend MeetGeek’s value beyond its native interface.

Designed for self-hosting and secure operation, the server uses a user-provided MeetGeek API key and provides a reliable way to embed MeetGeek’s meeting intelligence into enterprise systems, automation pipelines, and AI-driven products.

Tools

  • meetings
  • meetingDetails
  • transcript
  • highlights
  • summary
  • insights
  • teamMeetings
  • uploadRecording

Only use plugins from developers you trust. Anthropic does not control which tools developers make available and cannot verify that they will work as intended or that they won’t change.

View all plugins

Google Drive

Search, read, and upload files instantly

By Google

Add Google Drive in Claude (opens in new tab)

Gmail

Draft replies, summarize threads, & search your inbox

By Google

Add Gmail in Claude (opens in new tab)

Google Calendar

Manage your schedule and coordinate meetings effortlessly

By Google

Add Google Calendar in Claude (opens in new tab)

Microsoft 365

Access SharePoint, OneDrive, Outlook, and Teams directly in Claude

By Anthropic

Add Microsoft 365 in Claude (opens in new tab)

Canva

Auto-connect

Search, create, autofill, and export Canva designs

By Canva

Add Canva in Claude (opens in new tab)

Slack

Auto-connect

Send messages, create canvases, and fetch Slack data

By Slack

Add Slack in Claude (opens in new tab)