Meeting.ai

Record, read, and share your meeting notes with Claude.

Add to Claude
(opens in new tab)

What’s included

  • meeting-ai-edit-notesUse when the user wants to edit, rewrite, tighten, or restructure the notes of a Meeting.ai meeting, rename a meeting, or combine several meetings into one summary, weekly digest, or project recap and…
  • meeting-ai-overviewUse when the user asks what Meeting.ai can do, or asks about their meetings, notes, transcripts, action items, contacts, Drive files, exports, tags, sharing, or workspaces in Meeting.ai. Covers the ev…
  • meeting-ai-record-meetingUse when the user wants Meeting.ai to record, join, or take notes for an online meeting (Zoom, Google Meet, Microsoft Teams), transcribe a recording, check whether a recording is done, or stop a recor…
  • meeting-ai-setupUse when the user wants to connect Meeting.ai, is asked to sign in or authorize, sees an authentication error from a meeting-ai tool, or asks how to switch the workspace the connector uses. Walks thro…
View all plugins

Small Business

Pre-built small business workflows to help you run and grow your business. Supports a majority of the tools you already use. You approve every step that touches money or customers. Install and then ask Claude to help you get onboarded.

Add Small Business in Claude (opens in new tab)

Microsoft 365

Access SharePoint, OneDrive, Outlook, and Teams directly in Claude

Add Microsoft 365 in Claude (opens in new tab)

Slack

Auto-connect

Send messages, create canvases, and fetch Slack data

Add Slack in Claude (opens in new tab)

Notion

Auto-connect

Connect your Notion workspace to search, update, and power workflows across tools

Add Notion in Claude (opens in new tab)

ClickUp

Auto-connect

Project management & collaboration for teams & agents

Add ClickUp in Claude (opens in new tab)

Zoom for Claude

Auto-connect

Search, recap, and act on your Zoom meetings

Add Zoom for Claude in Claude (opens in new tab)