Meeting.ai

Record, read, and share your meeting notes with Claude.

Add to Claude
(opens in new tab)

With meeting notes as context, Claude can get things done accurately from what was decide on your meetings.

Connect your Claude with your Meeting.ai account to get access to your meeting summary, transcript, and visual notes.

Once connected, ask Claude to...

- Brief me before my 3pm sync, find what we decided about pricing in last week update

- Send the Meeting.ai notetaker to my Google Meet and take notes

- Summarize the decisions and action items from my last meeting

- Create a slide based on our decision from yesterday project standup meeting

- Draft the follow-up email for my last client meeting, with decisions, owners and next steps

Claude can only sees meeting notes your Meeting.ai account can access. Sending notetaker to online meeting require subscription plan.

Tools

  • contacts_search
  • contacts_update
  • drive_rename
  • drive_search
  • drive_tag
  • meetings_create
  • meetings_export
  • meetings_notes
  • meetings_search
  • meetings_share
  • meetings_stop
  • meetings_tag
  • meetings_transcript
  • meetings_transcript_search
  • meetings_update_notes
  • workspace_list
  • workspace_set_active

Only use plugins from developers you trust. Anthropic does not control which tools developers make available and cannot verify that they will work as intended or that they won’t change.

View all plugins

Wispr Flow

Auto-connect

Your meetings, notes, and tasks from Wispr Flow — now native context for Claude.

Add Wispr Flow in Claude (opens in new tab)

Notion

Auto-connect

Connect your Notion workspace to search, update, and power workflows across tools

Add Notion in Claude (opens in new tab)

Atlassian

Auto-connect

Search, read and update Jira, Confluence, Bitbucket, Loom and other Atlassian apps with your existing Atlassian permissions.

Add Atlassian in Claude (opens in new tab)

HubSpot

Auto-connect

CRM context for every answer, insight, and action

Add HubSpot in Claude (opens in new tab)

Linear

Auto-connect

Manage issues, projects & team workflows in Linear

Add Linear in Claude (opens in new tab)

Granola

Auto-connect

The AI notepad for meetings, now in Claude. Ask about your notes, transcripts and meeting context.

Add Granola in Claude (opens in new tab)