Meeting Memory by Grain

Turn Grain meeting recordings into answers, follow-ups, prep, patterns, and shareable work product. Catch up on what changed, find the source behind a claim or decision, recover commitments, prepare for meetings, spot patterns across conversations, and draft evidence-backed briefs, updates, and emails.

Add to Claude
(opens in new tab)

What’s included

  • follow-upDraft sendable work product from Grain meetings — a follow-up email, client recap, internal update, brief, decision log, evidence pack, or ticket. Use when the user wants to send, post, or file anythi…
  • heads-upGive the user a heads-up from Grain meeting history when their work names a specific person, company, account, or project — even though they didn't ask about meetings. Use when an email, doc, or draft…
  • prep-mePrepare the user for an upcoming conversation using Grain meeting history. Use when the user asks for prep or a briefing on a meeting, person, or account.
  • what-did-we-sayAnswer from the Grain meeting record with cited evidence. Use when the user asks what was said or decided and why, whether someone actually said or agreed to something, or what keeps coming up across…
  • what-do-i-oweRecover open commitments from Grain meetings — a ledger of what the user owes, what others owe them, and unowned loose ends. Use when the user asks about their action items or promises, what others co…
  • where-things-standReconstruct current state from Grain meetings over time. Use when the user asks where things stand or what the latest is on an account, project, topic, or person, wants to catch up after time away, or…
View all plugins

ClickUp

Auto-connect

Project management & collaboration for teams & agents

Add ClickUp in Claude (opens in new tab)

Small Business

Pre-built small business workflows to help you run and grow your business. Supports a majority of the tools you already use. You approve every step that touches money or customers. Install and then ask Claude to help you get onboarded.

Add Small Business in Claude (opens in new tab)

Wispr Flow

Auto-connect

Your meetings, notes, and tasks from Wispr Flow — now native context for Claude.

Add Wispr Flow in Claude (opens in new tab)

Gmail

Draft replies, summarize threads, & search your inbox

Add Gmail in Claude (opens in new tab)

Microsoft 365

Access SharePoint, OneDrive, Outlook, and Teams directly in Claude

Add Microsoft 365 in Claude (opens in new tab)

Slack

Auto-connect

Send messages, create canvases, and fetch Slack data

Add Slack in Claude (opens in new tab)