Meeting Prep Agent

Briefing pack before every client meeting

Add to Claude
(opens in new tab)

What’s included

  • client-reportGenerate professional client-facing performance reports with portfolio returns, allocation breakdowns, and market commentary. Suitable for quarterly or annual distribution. Triggers on "client report"…
  • client-reviewPrepare for client review meetings with portfolio performance summary, allocation analysis, talking points, and action items. Pulls together account data into a concise meeting-ready format. Use befor…
  • investment-proposalCreate professional investment proposals for prospective clients. Covers the firm's approach, proposed allocation, expected outcomes, and fee structure. Use when pitching new clients or presenting a n…
  • pptx-authorProduce a .pptx file on disk (headless) instead of driving a live PowerPoint document — for managed-agent sessions with no open Office app.

  • meeting-prep-agentBuilds a briefing pack before a client or prospect meeting — relationship history from CRM, holdings and recent activity, market context, and a suggested agenda. Use ahead of any client meeting; pairs…
View all plugins

Small Business

Pre-built small business workflows to help you run and grow your business. Supports a majority of the tools you already use. You approve every step that touches money or customers. Install and then ask Claude to help you get onboarded.

Add Small Business in Claude (opens in new tab)

HubSpot

Auto-connect

CRM context for every answer, insight, and action

Add HubSpot in Claude (opens in new tab)

Canva

Auto-connect

Search, create, autofill, and export Canva designs

Add Canva in Claude (opens in new tab)

Figma

Auto-connect

Generate diagrams and better code from Figma context

Add Figma in Claude (opens in new tab)

Shopify

Build, manage, and analyze your Shopify store

Add Shopify in Claude (opens in new tab)

Frontend Design

Frontend design skill for UI/UX implementation

Add Frontend Design in Claude (opens in new tab)