MeisterTask

Create, search, and update tasks, projects, and notes.

Add to Claude
(opens in new tab)

MeisterTask is the work management platform transforming how teams get work done. Hosted in Germany and built on simplicity, it brings together all your projects, tasks, and documentation in one place.

The MeisterTask MCP server connects your MeisterTask workspace to your AI assistant. Once authorized, your assistant can:

• Plan and structure projects from a brief or goal, creating sections and tasks in seconds

• Search across your work — tasks, projects, and notes — and pull the right context into any conversation

• Capture meeting notes as MeisterTask Notes, automatically turning action items into assigned tasks

• Run daily standups and weekly reviews by summarizing overdue, due, and recently completed work across your projects

• Read and edit Notes to keep your team's documentation up to date as work progresses

Get started fast with our template skills and pre-built workflows for the most common MeisterTask use cases, from project kickoff to task breakdown.

Tools

  • mt_batch_execute
  • mt_checklist_items_create
  • mt_checklist_items_delete
  • mt_checklist_items_update
  • mt_checklists_create
  • mt_checklists_list
  • mt_labels_create
  • mt_labels_delete
  • mt_labels_list
  • mt_labels_update
  • mt_notes_batch_get
  • mt_notes_children_list
  • mt_notes_comments_create
  • mt_notes_comments_delete
  • mt_notes_comments_update
  • mt_notes_create
  • mt_notes_delete
  • mt_notes_discussions_create
  • mt_notes_discussions_list
  • mt_notes_discussions_resolve
  • mt_notes_favorites_list
  • mt_notes_get
  • mt_notes_groups_list
  • mt_notes_list

Only use plugins from developers you trust. Anthropic does not control which tools developers make available and cannot verify that they will work as intended or that they won’t change.

View all plugins

Wispr Flow

Auto-connect

Your meetings, notes, and tasks from Wispr Flow — now native context for Claude.

By Wispr Flow

Add Wispr Flow in Claude (opens in new tab)

Notion

Auto-connect

Connect your Notion workspace to search, update, and power workflows across tools

By Notion

Add Notion in Claude (opens in new tab)

Atlassian

Auto-connect

Search, read and update Jira, Confluence, Bitbucket, Loom and other Atlassian apps with your existing Atlassian permissions.

By Atlassian

Add Atlassian in Claude (opens in new tab)

HubSpot

Auto-connect

CRM context for every answer, insight, and action

By HubSpot

Add HubSpot in Claude (opens in new tab)

Linear

Auto-connect

Manage issues, projects & team workflows in Linear

By Linear (Linear Orbit, Inc.)

Add Linear in Claude (opens in new tab)

Granola

Auto-connect

The AI notepad for meetings, now in Claude. Ask about your notes, transcripts and meeting context.

By Granola

Add Granola in Claude (opens in new tab)