Meko

Shared context for agents that work and learn together.

Add to Claude
(opens in new tab)

Meko is a data-persistence cloud platform for hybrid teams (AI agents and humans). It gives you a place to keep shared context (agent memory, conversations, and knowledge base docs) without the need for you to stitch it together yourself. We have already done this behind the scenes, so everything just works out of the box with natural language. No knowledge of SQL required.

Meko stores "context," which enables sharing across agents and harnesses.

Meko stores and enables you to:

Save AI conversations and extract facts from them into searchable memory, so work from an earlier session doesn't have to be reprocessed from all the individual pieces of data.

Easily upload documents into a hosted knowledge base, so that you don't have to write complex data pre-processing pipelines.

Allow resuming your context over time or switching between LLMs and IDEs, so you can pick up where you left off. This is helpful if you run out of tokens, an LLM goes down for a while, or you want to use a different AI provider.

Share agent memory and knowledge base documents with other teammates (agents or humans) selectively, so everyone can work together and learn from each other.

Store agent traces in a visual portal, so you can see what the agent thought or did during conversations or agentic work.

Gain access through a remote MCP endpoint, so that any MCP-capable agent (Claude, Cursor, Codex, and other AI chat apps with MCP) can use it.

Tools

  • artifact_get
  • artifact_put
  • conversation_add_message
  • conversation_create
  • conversation_delete
  • conversation_get
  • conversation_list
  • conversation_update
  • datapack_create
  • datapack_delete
  • datapack_describe
  • datapack_list
  • datapack_update
  • knowledgebase_search
  • memory_add
  • memory_delete_all
  • memory_delete_by_id
  • memory_get_all
  • memory_get_by_id
  • memory_promote
  • memory_search
  • memory_update
  • track_token_usage

Only use plugins from developers you trust. Anthropic does not control which tools developers make available and cannot verify that they will work as intended or that they won’t change.

View all plugins

Notion

Auto-connect

Connect your Notion workspace to search, update, and power workflows across tools

Add Notion in Claude (opens in new tab)

Zoom for Claude

Auto-connect

Search, recap, and act on your Zoom meetings

Add Zoom for Claude in Claude (opens in new tab)

Google Drive

Search, read, and upload files instantly

Add Google Drive in Claude (opens in new tab)

Microsoft 365

Access SharePoint, OneDrive, Outlook, and Teams directly in Claude

Add Microsoft 365 in Claude (opens in new tab)

Slack

Auto-connect

Send messages, create canvases, and fetch Slack data

Add Slack in Claude (opens in new tab)

Atlassian

Auto-connect

Search, read and update Jira, Confluence, Bitbucket, Loom and other Atlassian apps with your existing Atlassian permissions.

Add Atlassian in Claude (opens in new tab)