Melon

Browse music charts & your personalized music picks

Add to Claude
(opens in new tab)

Explore a variety of Melon charts, get personalized music recommendations just for you, and discover your listening habits. All in one place. You can even play songs directly in the Melon app.

• Browse detailed information about artists, albums, and tracks.

• Search for songs and playlists using Melon charts and trending keywords.

• Enjoy personalized recommendations based on the songs you love and listen to most. The service is currently available in Korean only.

An English version is scheduled to be made available within this year, with an anticipated release in October.

Tools

  • chart_get
  • detail_get_playlist_songs
  • detail_get_content
  • detail_get_artist_songs
  • detail_get_artist_albums
  • detail_get_musicstory
  • detail_get_content_detail_url
  • genre_get_main_genres
  • genre_get_sub_genres
  • genre_get_content
  • mymusic_get_recent_content
  • mymusic_get_playlists
  • mymusic_get_most_listened_songs
  • mymusic_get_liked_list
  • mymusic_get_fan_artists_with_temperature
  • mymusic_get_my_fan_artist_temperature_history
  • newest_get_content
  • player_play_content
  • playlist_get_recommended
  • search_content
  • search_get_suggestions
  • search_musicstories
  • recomm_dj_mallang_songs
  • recomm_similar_songs

Only use plugins from developers you trust. Anthropic does not control which tools developers make available and cannot verify that they will work as intended or that they won’t change.

View all plugins

Spotify

Music and podcast recommendations, just for you.

By Spotify

Add Spotify in Claude (opens in new tab)

Sonos

Control your Sonos system

By Sonos, Inc.

Add Sonos in Claude (opens in new tab)

Splice

Search Splice's sounds catalog, build stacks & more!

By Splice

Add Splice in Claude (opens in new tab)

Play Sheet Music

Ask Claude to generate and play some sheet music for you with a visual component

By Model Context Protocol Community

Add Play Sheet Music in Claude (opens in new tab)

Descript

Transcribe, edit, clean up, and clip videos and podcasts

By Descript

Add Descript in Claude (opens in new tab)

beehiiv

Connect your beehiiv workspace to draft, design, analyze, and more.

By beehiiv

Add beehiiv in Claude (opens in new tab)