Melso
Anthropic verifiedWork with your company's expenses, income, taxes and Gestiones in Melso.
- Made by Melso
Other plugins
Frontend Design
Anthropic verifiedFrontend design skill for UI/UX implementation
Superpowers
Anthropic verifiedCore skills library for Claude Code: TDD, debugging, collaboration patterns, and proven techniques
Code Review
Anthropic verifiedAutomated code review for pull requests using multiple specialized agents with confidence-based scoring
Context7
Anthropic verifiedUpstash Context7 MCP server for up-to-date documentation lookup. Connects to Context7's hosted remote MCP server (https://mcp.context7.com/mcp) — no local Node.js or npx required — to pull version-specific documentation and code examples directly from source repositories into your LLM context. Authenticate with Context7 when prompted.
Code Simplifier
Anthropic verifiedAgent that simplifies and refines code for clarity, consistency, and maintainability while preserving functionality
Playwright
Anthropic verifiedBrowser automation and end-to-end testing MCP server by Microsoft. Enables Claude to interact with web pages, take screenshots, fill forms, click elements, and perform automated browser testing workflows.