Meltwater

Search and analyze billions of news articles and social posts

Add to Claude
(opens in new tab)

The Meltwater MCP server connects AI tools and workflows to Meltwater’s media and social intelligence. Search billions of news articles and social posts, retrieve live metrics, trends, and sentiment, generate Boolean queries, and manage saved searches — all through natural language. Requires an active Meltwater subscription.

Tools

  • explore_plus_list_searches
  • listening_create_search
  • listening_delete_search
  • listening_get_search
  • listening_list_filter_sets
  • listening_list_searches
  • listening_update_search
  • unified_retrieval_document_retrieval_tool
  • unified_retrieval_query_gen_tool
  • unified_retrieval_statistics_retrieval_tool

Only use plugins from developers you trust. Anthropic does not control which tools developers make available and cannot verify that they will work as intended or that they won’t change.

View all plugins

PubMed

Search biomedical literature from PubMed

By Anthropic

Add PubMed in Claude (opens in new tab)

Firecrawl

Search and extract web data

By Firecrawl

Add Firecrawl in Claude (opens in new tab)

Schedule posts, analyze, and manage social media with AI

By Metricool

Add Metricool Social Media Management in Claude (opens in new tab)

Windsor.ai

Instagram, Meta Ads, Google Ads, Google Analytics, Google Search Console, Google Business Profile, YouTube, TikTok, LinkedIn & 350+ sources. Report on them and manage ads and posts.

By Windsor.ai

Add Windsor.ai in Claude (opens in new tab)

Windsor.ai for Social Media

Analyze and post organic social content across Instagram, Facebook, TikTok, YouTube, LinkedIn, Threads and Google Business Profile. Reply to comments and reviews, update videos and listings.

By Windsor.ai

Add Windsor.ai for Social Media in Claude (opens in new tab)

Consensus

Explore scientific research

By Consensus

Add Consensus in Claude (opens in new tab)