Mem

The AI notebook for everything on your mind

Add to Claude
(opens in new tab)

Give Claude the full context of your second brain by connecting your Mem knowledge base. Search your AI notebook for context, capture and recall ideas, save chats into new notes, edit and update living docs, and organize your AI workspace — simply by asking Claude. Use for: synthesizing and pulling actions items from meeting notes, deep research, personal knowledge management (PKM), knowledge repository building, task management, prioritization, and content development. Example prompts: "Search my notes for pricing strategy and validate our thinking with research." "Create a note from this chat and add it to our GTM collection." "List all open tasks from this week's notes and add to my to-do list."

Tools

  • list_notes
  • create_note
  • search_notes
  • get_note
  • update_note
  • trash_note
  • restore_note
  • delete_note
  • list_collections
  • create_collection
  • search_collections
  • get_collection
  • delete_collection
  • add_note_to_collection
  • remove_note_from_collection

Only use plugins from developers you trust. Anthropic does not control which tools developers make available and cannot verify that they will work as intended or that they won’t change.

View all plugins

Notion

Auto-connect

Connect your Notion workspace to search, update, and power workflows across tools

By Notion

Add Notion in Claude (opens in new tab)

Granola

Auto-connect

The AI notepad for meetings, now in Claude. Ask about your notes, transcripts and meeting context.

By Granola

Add Granola in Claude (opens in new tab)

Zoom for Claude

Auto-connect

Search, recap, and act on your Zoom meetings

By Zoom

Add Zoom for Claude in Claude (opens in new tab)

Wispr Flow

Auto-connect

Your meetings, notes, and tasks from Wispr Flow — now native context for Claude.

By Wispr Flow

Add Wispr Flow in Claude (opens in new tab)

Your meeting notes, transcripts, and context – now part of every Claude conversation

By Fathom

Add Fathom – Your Meeting Intelligence Layer in Claude (opens in new tab)

Plaud

Search and extract insights from your Plaud recordings.

By Plaud

Add Plaud in Claude (opens in new tab)