Mem0

Persistent memory for AI agents & assistants

Add to Claude
(opens in new tab)

Connect Mem0 to Claude to give your agent persistent memory across sessions. Claude can store user preferences, project context, and conversation history, then search, update, or forget them as new information comes in. Useful for coding assistants that remember your codebase conventions, support agents that recall customer history, research workflows that build context over weeks, or any use case where Claude resets back to zero today. Memories are scoped per user, agent, or session. Cloud-hosted, no local install.

Tools

  • add_memory
  • search_memories
  • get_memories
  • get_memory
  • update_memory
  • delete_memory
  • delete_all_memories
  • list_entities
  • delete_entities
  • list_events
  • get_event_status

Only use plugins from developers you trust. Anthropic does not control which tools developers make available and cannot verify that they will work as intended or that they won’t change.

View all plugins

Notion

Auto-connect

Connect your Notion workspace to search, update, and power workflows across tools

Add Notion in Claude (opens in new tab)

Granola

Auto-connect

The AI notepad for meetings, now in Claude. Ask about your notes, transcripts and meeting context.

Add Granola in Claude (opens in new tab)

Zoom for Claude

Auto-connect

Search, recap, and act on your Zoom meetings

Add Zoom for Claude in Claude (opens in new tab)

Wispr Flow

Auto-connect

Your meetings, notes, and tasks from Wispr Flow — now native context for Claude.

Add Wispr Flow in Claude (opens in new tab)

Your meeting notes, transcripts, and context – now part of every Claude conversation

Add Fathom – Your Meeting Intelligence Layer in Claude (opens in new tab)

Plaud

Search and extract insights from your Plaud recordings.

Add Plaud in Claude (opens in new tab)