Mend AppSec MCP

Secure code as it’s created, resolve risk faster, and make better AppSec decisions with the Mend AppSec MCP

Add to Claude
(opens in new tab)

Bring Mend.io AppSec intelligence directly into Claude to help developers secure software as they build and security teams understand and act on risk across the organization.

For developers, Mend AppSec MCP brings security into AI-assisted development workflows. Use Claude to help validate AI-generated code, check libraries before an agent installs them, investigate findings detected by Mend.io, and work through remediation using the security context Mend already has about your application.

For security teams, Mend AppSec MCP provides a direct way to query Mend.io platform data without digging through dashboards or building manual reports. Ask Claude to summarize critical findings, identify overdue or blocked remediation work, compare risk across applications or teams, surface trends, and generate executive-ready security updates from your data.

From the individual developer fixing an issue to the security leader managing an AppSec program, Mend AppSec MCP puts the right Mend context into the workflow where decisions are being made — helping teams prevent new risk, resolve existing findings faster, prioritize what matters, and demonstrate measurable security progress.

Tools

  • mend-code-security-assistant
  • mend-dependencies-assistant
  • mend-findings
  • mend-get-finding-details
  • mend-get-mcp-rules
  • mend-get-projects-tree
  • search_docs
  • mend-custom-sast-protocol-guide
  • mend-custom-sast-protocol-validate
  • mend-custom-sast-protocol-upload
  • mend-custom-sast-protocol-download
  • mend-custom-sast-protocol-approve
  • mend-cli
  • mend-suppress

Only use plugins from developers you trust. Anthropic does not control which tools developers make available and cannot verify that they will work as intended or that they won’t change.

View all plugins

Atlassian

Auto-connect

Search, read and update Jira, Confluence, Bitbucket, Loom and other Atlassian apps with your existing Atlassian permissions.

By Atlassian

Add Atlassian in Claude (opens in new tab)

Linear

Auto-connect

Manage issues, projects & team workflows in Linear

By Linear (Linear Orbit, Inc.)

Add Linear in Claude (opens in new tab)

Wispr Flow

Auto-connect

Your meetings, notes, and tasks from Wispr Flow — now native context for Claude.

By Wispr Flow

Add Wispr Flow in Claude (opens in new tab)

Notion

Auto-connect

Connect your Notion workspace to search, update, and power workflows across tools

By Notion

Add Notion in Claude (opens in new tab)

Supabase

Auto-connect

Manage databases, authentication, and storage

By Supabase

Add Supabase in Claude (opens in new tab)

Vercel

Auto-connect

Analyze, debug, and manage projects and deployments

By Vercel

Add Vercel in Claude (opens in new tab)