Menti

Make Mentimeter presentations

Add to Claude
(opens in new tab)

Create interactive presentations for free with Menti. Engage your audience – online or in-person – with real-time polls, live quizzes, Q&As and word clouds.

Participants can join from their phone or laptop to answer questions, share ideas and contribute in the moment.

Turn an idea for your next meeting into a Menti in seconds. From town halls and workshops to lectures and classes, simply describe what you want to ask your audience and Menti will create the right interactive slides. Edit and reorder them as much as you like, then choose whether responses should be visible to everyone or kept private to reduce bias.

Turn presentations into conversations with Menti by Mentimeter.

Tools

  • create_presentation
  • get_presentation
  • get_presentation_results
  • list_presentations
  • list_themes
  • modify_presentation
  • modify_presentation_settings
  • show_presentation_preview

Only use plugins from developers you trust. Anthropic does not control which tools developers make available and cannot verify that they will work as intended or that they won’t change.

View all plugins

Small Business

Pre-built small business workflows to help you run and grow your business. Supports a majority of the tools you already use. You approve every step that touches money or customers. Install and then ask Claude to help you get onboarded.

Add Small Business in Claude (opens in new tab)

Canva

Auto-connect

Search, create, autofill, and export Canva designs

Add Canva in Claude (opens in new tab)

Notion

Auto-connect

Connect your Notion workspace to search, update, and power workflows across tools

Add Notion in Claude (opens in new tab)

Figma

Auto-connect

Generate diagrams and better code from Figma context

Add Figma in Claude (opens in new tab)

Frontend Design

Frontend design skill for UI/UX implementation

Add Frontend Design in Claude (opens in new tab)

Adobe

Design, combine, and edit with Adobe pro tools

Add Adobe in Claude (opens in new tab)