Mercado Pago

Mercado Pago integration toolkit for Claude Code. One agent routes to four skills: mp-integrate (wizard for Checkout Pro, Checkout API, Bricks, QR Code, Point, Subscriptions, Marketplace, Wallet Connect, Payouts, and SmartApps — plus migration of legacy Instore integrations to the Orders API), mp-webhooks (HMAC-validated receiver scaffold and diagnostics), mp-test-setup (test users, credentials, and test cards), and mp-review (quality and security checks). Scaffolding works offline where possibl

  • Install in
  • Plugin source View source
  • Installs 849

Mercado Pago full-product integration toolkit. Covers online checkout (Pro, Bricks, API), in-store (QR, Point), subscriptions, marketplace, wallet, money-out, security (3DS, PCI), reporting, SDKs, and specialized integrations. Hybrid architecture: 13 skills provide stable integration intelligence, MCP provides live API data.

Other plugins

Frontend Design

Frontend design skill for UI/UX implementation

Superpowers

Core skills library for Claude Code: TDD, debugging, collaboration patterns, and proven techniques

Code Review

Automated code review for pull requests using multiple specialized agents with confidence-based scoring

Context7

Upstash Context7 MCP server for up-to-date documentation lookup. Connects to Context7's hosted remote MCP server (https://mcp.context7.com/mcp) — no local Node.js or npx required — to pull version-specific documentation and code examples directly from source repositories into your LLM context. Authenticate with Context7 when prompted.

Code Simplifier

Agent that simplifies and refines code for clarity, consistency, and maintainability while preserving functionality

Playwright

Browser automation and end-to-end testing MCP server by Microsoft. Enables Claude to interact with web pages, take screenshots, fill forms, click elements, and perform automated browser testing workflows.