Merch Maker

Turn an idea into merch

Add to Claude
(opens in new tab)

Merch Maker designs custom merch with you, right in the chat. Tell it what you need, such as shirts for your team, hoodies for an event or a gift with your logo, and it suggests products, reads your brand from your website or a logo you upload, and prepares design options on real products, each with a price.

Pick the ones you like, refine them in plain words, and save them to a collection. When you're ready, order for yourself or the team, share a group-buy link so everyone picks their own size, or publish a small storefront. Payment and checkout happen securely on merchmaker.ai, never in the chat.

Who it is for: people and teams who want branded merch without a design tool or a print vendor, such as a company ordering for staff, a club or event organiser, or someone making a gift.

What to know: you sign in to Merch Maker with an email code when you connect. Merch Maker only offers products and designs it can actually make, so a request for something it does not sell gets a plain answer and the closest products it does sell. It never places an order or takes payment on its own; you confirm and pay on the checkout page.

Tools

  • account.profile
  • shop.browse
  • shop.cart
  • shop.choose_product
  • shop.collections
  • shop.open_link
  • shop.orders
  • shop.pick_design
  • shop.preview_collection
  • shop.products
  • shop.proposals
  • shop.propose
  • shop.publish_collection
  • shop.report_feedback
  • shop.round_status
  • shop.set_destination
  • shop.unpublish_collection
  • shop.update_cart
  • shop.update_collection

Only use plugins from developers you trust. Anthropic does not control which tools developers make available and cannot verify that they will work as intended or that they won’t change.

View all plugins

Canva

Auto-connect

Search, create, autofill, and export Canva designs

By Canva

Add Canva in Claude (opens in new tab)

Figma

Auto-connect

Generate diagrams and better code from Figma context

By Figma

Add Figma in Claude (opens in new tab)

Adobe

Design, combine, and edit with Adobe pro tools

By Adobe Inc.

Add Adobe in Claude (opens in new tab)

Shopify

Build, manage, and analyze your Shopify store

By Shopify

Add Shopify in Claude (opens in new tab)

vidIQ

Research and create for YouTube, Instagram & TikTok

By vidIQ

Add vidIQ in Claude (opens in new tab)

Miro

Access and create new content on Miro boards

By Miro

Add Miro in Claude (opens in new tab)