Merchkit

AI-Native Product Catalog (PIM / PXM / Product Feed / Agentic Commerce Optimization)

Add to Claude
(opens in new tab)

Merchkit is an AI-Native product catalog built for agentic commerce. Connect it to Claude and work on your live catalog in conversation - no exports, no spreadsheets, no switching tabs.

WHAT YOU CAN DO

• Search and inspect your catalog. Find products & data gaps by SKU, attribute value, or missing data across products, variants, images, vendors, categories.

• Enrich at scale. Create and update products and attribute values one at a time or in bulk, and let Claude fill the gaps that make products invisible to shoppers and AI agents.

• Audit channel readiness. See exactly which attributes a product is missing for Wayfair, Amazon, Google Shopping, or any channel you sell on - with the specific issues to fix.

• Manage your taxonomy & schema. Inspect and edit attribute definitions, acceptable values, AI generation instructions, and attribute classes.

• Track and audit changes to your product catalog across team members.

BUILT FOR SAFE AGENT OPERATION

Every write tool previews the exact change before it applies — nothing is written until you confirm. Permissions are scoped when you connect, so you can grant read-only access to an agent that should only inspect the catalog. Every tool is workspace-scoped and runs the same validation as the Merchkit API.

WHO IT'S FOR

Ecommerce teams at brands, distributors or retailers managing 500 to 5M SKUs across marketplaces, retail partners, and AI shopping surfaces.

REQUIREMENTS

A Merchkit account. Connect in one click with OAuth — there's no API key to create or paste, and you can revoke access anytime from Settings → API keys → Connected apps.

Full documentation: https://docs.merchkit.com/developers/mcp

Tools

  • create_attribute
  • create_attribute_class
  • create_entity
  • create_grid_view
  • get_attribute
  • get_attribute_class
  • get_completeness
  • get_entity
  • get_grid_view
  • get_job
  • get_references
  • list_attribute_classes
  • list_attributes
  • list_channels
  • list_entities
  • list_events
  • list_grid_views
  • list_jobs
  • list_variants
  • reorder_grid_views
  • set_grid_view_column_visibility
  • update_attribute
  • update_attribute_class
  • update_entity

Only use plugins from developers you trust. Anthropic does not control which tools developers make available and cannot verify that they will work as intended or that they won’t change.

View all plugins

Notion

Auto-connect

Connect your Notion workspace to search, update, and power workflows across tools

By Notion

Add Notion in Claude (opens in new tab)

HubSpot

Auto-connect

CRM context for every answer, insight, and action

By HubSpot

Add HubSpot in Claude (opens in new tab)

Wispr Flow

Auto-connect

Your meetings, notes, and tasks from Wispr Flow — now native context for Claude.

By Wispr Flow

Add Wispr Flow in Claude (opens in new tab)

Google Cloud BigQuery

BigQuery: Advanced analytical insights for agents

By Google

Add Google Cloud BigQuery in Claude (opens in new tab)

Atlassian

Auto-connect

Search, read and update Jira, Confluence, Bitbucket, Loom and other Atlassian apps with your existing Atlassian permissions.

By Atlassian

Add Atlassian in Claude (opens in new tab)

Supabase

Auto-connect

Manage databases, authentication, and storage

By Supabase

Add Supabase in Claude (opens in new tab)