Mercury
Understand your finances, organize/categorize transactions, and set up payments and transfers for approval in Mercury.
Add to Claude (opens in new tab)Connect your Mercury account to Claude to analyze your finances, organize transactions, and move money right from where you're already working.
*Mercury is a fintech company, not an FDIC-insured bank. Banking services provided through Choice Financial Group and Column N.A., Members FDIC. AI-generated responses and suggested actions may vary and are not guaranteed. Please review outputs before taking action.
Tools
- getAccounts
- listTransactions
- requestSendMoney
- requestTransferMoney
- getCashflowSummary
- getAccount
- getTransactionById
- updateTransaction
- getRecipients
- getRecipient
- listSendMoneyApprovalRequests
- listTransferMoneyApprovalRequests
- getTransferMoneyApprovalRequest
- listCards
- getCard
- getAccountCards
- listCredit
- getAccountStatements
- getTreasury
- getTreasuryTransactions
- getInvest
- getInvestActivity
- listInvoices
- getInvoice
Only use plugins from developers you trust. Anthropic does not control which tools developers make available and cannot verify that they will work as intended or that they won’t change.
