Mergify

Mergify CLI: manage merge queues, stacked PRs, Test Insights, merge protections, and config from the terminal.

  • Install in
  • Made by Mergify
  • Installs 108

Skills for the Mergify CLI: manage merge queues, stacked pull requests, Test Insights (flaky tests, quarantine), merge protections, and Mergify configuration directly from the terminal.

View all plugins

Google Drive

Search, read, and upload files instantly

Add Google Drive in Claude (opens in new tab)

Gmail

Draft replies, summarize threads, & search your inbox

Add Gmail in Claude (opens in new tab)

Google Calendar

Manage your schedule and coordinate meetings effortlessly

Add Google Calendar in Claude (opens in new tab)

Microsoft 365

Access SharePoint, OneDrive, Outlook, and Teams directly in Claude

Add Microsoft 365 in Claude (opens in new tab)

Canva

Auto-connect

Search, create, autofill, and export Canva designs

Add Canva in Claude (opens in new tab)

Slack

Auto-connect

Send messages, create canvases, and fetch Slack data

Add Slack in Claude (opens in new tab)