Meridian AI

Query your deals, companies, documents, and more.

Add to Claude
(opens in new tab)

Access Meridian data directly from Claude, without spreadsheet exports or copy/pasting context. Query deal history, IC decisions, relationships, documents, and reports. Your firm’s data security and granular privacy settings remain intact.

Tools

  • get_report_data
  • list_filter_attributes
  • search_companies
  • search_deals
  • search_document_content
  • search_documents
  • search_emails
  • search_interactions
  • search_meetings
  • search_notes
  • search_people
  • search_reports
  • whoami

Only use plugins from developers you trust. Anthropic does not control which tools developers make available and cannot verify that they will work as intended or that they won’t change.

View all plugins

monday.com

Auto-connect

monday.com project management & CRM for projects, tasks, portfolios, boards, workflows, milestones, dependencies, forms, dashboards, cross-project portfolio status, and critical paths.

By monday.com

Add monday.com in Claude (opens in new tab)

Google Drive

Search, read, and upload files instantly

By Google

Add Google Drive in Claude (opens in new tab)

Microsoft 365

Access SharePoint, OneDrive, Outlook, and Teams directly in Claude

By Anthropic

Add Microsoft 365 in Claude (opens in new tab)

Slack

Auto-connect

Send messages, create canvases, and fetch Slack data

By Slack

Add Slack in Claude (opens in new tab)

Notion

Auto-connect

Connect your Notion workspace to search, update, and power workflows across tools

By Notion

Add Notion in Claude (opens in new tab)

Atlassian

Auto-connect

Search, read and update Jira, Confluence, Bitbucket, Loom and other Atlassian apps with your existing Atlassian permissions.

By Atlassian

Add Atlassian in Claude (opens in new tab)