Meridian Connector for QuickBooks

Make changes to QuickBooks Online from within Claude.

Add to Claude
(opens in new tab)

This connector lets Claude securely read from and write to QuickBooks Online.

Some things you can do:

• Connect multiple QuickBooks Online companies to the same agent (great for booking intercompany JEs)

• Choose read-only or read-write access separately for each company

• Create arbitrary QuickBooks transactions, including journal entries

• Bulk-create invoices or import credit card transactions

• Upload and attach receipts and supporting files to QuickBooks transactions

• Automatically fill in your firm-specific reporting template

• The craziest use case I tried was "Clone the contents of QBO A into QBO B", and… it worked

Tools

  • batch_entity_operations
  • create_attachment_upload
  • create_bill
  • create_bill_payment
  • create_customer
  • create_deposit
  • create_entity
  • create_expense
  • create_invoice
  • create_journal_entry
  • create_payload_upload
  • create_sales_receipt
  • create_tax_code_with_rates
  • create_vendor_credit
  • deactivate_customer
  • delete_attachment
  • delete_entity
  • delete_transaction
  • describe_entity
  • fetch_quickbooks_report
  • get_aged_payables
  • get_aged_receivables
  • get_attachment
  • get_balance_sheet

Only use plugins from developers you trust. Anthropic does not control which tools developers make available and cannot verify that they will work as intended or that they won’t change.

View all plugins

Stripe

Payment processing and financial infrastructure tools

Add Stripe in Claude (opens in new tab)

Retiring January 2027. Send QuickBooks invoices, estimates, payment links; get reports, bills, customers, leads, payroll, benchmarks and loans. Move to Intuit QuickBooks to keep working in Claude.

Add [Retiring] Intuit QuickBooks in Claude (opens in new tab)

Small Business

Pre-built small business workflows to help you run and grow your business. Supports a majority of the tools you already use. You approve every step that touches money or customers. Install and then ask Claude to help you get onboarded.

Add Small Business in Claude (opens in new tab)

Xero

Access your Xero financials from any conversation

Add Xero in Claude (opens in new tab)

NetSuite

Connect Claude to NetSuite data for analysis & insights

Add NetSuite in Claude (opens in new tab)

freee

freeeの各種プロダクトへのデータ下書作成、自動登録、登録済みデータの分析 / Draft, register, and analyze data across freee products

Add freee in Claude (opens in new tab)