Meridian Connector for Xero

Delegate client accounting work to Meridian Starter from Claude or Cowork.

Add to Claude
(opens in new tab)

Delegate client production work to Meridian Starter from Claude or Cowork and free up your accounting team's time. Work across your authorized Xero clients using reusable checklists and client-specific context, with progress your team can review and reuse on the next run.

Use it for work such as month-end close, books review, new client onboarding and weekly accounts payable, or build checklists for the other deliverables your firm produces. Keep progress and client-specific instructions available for the next run.

Turn your firm's procedures into reusable checklists, keep client context with the work, and have your agent carry out the steps in the client's books. Your team can focus on reviewing the work, resolving exceptions and advising clients.

Connect the clients you authorize, choose read-only or read-write ledger access for each client, and work from the AI tool your team uses. Review the results and any items that need your judgment.

Tools

  • add-contact-group-contacts
  • allocate-credit-note
  • approve-credit-note
  • approve-invoice
  • create-account
  • create-attachment-upload
  • create-bank-transaction
  • create-contact
  • create-contact-group
  • create-credit-note
  • create-fixed-asset
  • create-fixed-asset-type
  • create-invoice
  • create-item
  • create-manual-journal
  • create-payment
  • create-purchase-order
  • create-quote
  • create-tracking-category
  • create-tracking-options
  • delete-manual-journal
  • download-attachment
  • download-invoice-pdf
  • download-purchase-order-pdf

Only use plugins from developers you trust. Anthropic does not control which tools developers make available and cannot verify that they will work as intended or that they won’t change.

View all plugins

Notion

Auto-connect

Connect your Notion workspace to search, update, and power workflows across tools

Add Notion in Claude (opens in new tab)

Small Business

Pre-built small business workflows to help you run and grow your business. Supports a majority of the tools you already use. You approve every step that touches money or customers. Install and then ask Claude to help you get onboarded.

Add Small Business in Claude (opens in new tab)

Wispr Flow

Auto-connect

Your meetings, notes, and tasks from Wispr Flow — now native context for Claude.

Add Wispr Flow in Claude (opens in new tab)

Atlassian

Auto-connect

Search, read and update Jira, Confluence, Bitbucket, Loom and other Atlassian apps with your existing Atlassian permissions.

Add Atlassian in Claude (opens in new tab)

Supabase

Auto-connect

Manage databases, authentication, and storage

Add Supabase in Claude (opens in new tab)

HubSpot

Auto-connect

CRM context for every answer, insight, and action

Add HubSpot in Claude (opens in new tab)