Mermaid Chart
Validates Mermaid syntax, renders diagrams as high-quality SVG, and displays them instantly in an interactive UI where users can preview, zoom, and iterate in real time.
Add to Claude (opens in new tab)Validates Mermaid syntax, renders diagrams as high-quality SVG, and displays them instantly in an interactive UI where users can preview, zoom, and iterate in real time.
Tools
- display_mermaid
- list_personal_diagrams
- save_diagram
- update_diagram
- repair_diagram
- sign_in
- get_diagram_by_url
Only use plugins from developers you trust. Anthropic does not control which tools developers make available and cannot verify that they will work as intended or that they won’t change.

