Meshy
Anthropic verifiedGenerate 3D models, textures, and images, rig and animate characters, and prepare models for 3D printing with the Meshy AI API.
Other plugins
Frontend Design
Anthropic verifiedFrontend design skill for UI/UX implementation
Superpowers
Anthropic verifiedCore skills library for Claude Code: TDD, debugging, collaboration patterns, and proven techniques
Code Review
Anthropic verifiedAutomated code review for pull requests using multiple specialized agents with confidence-based scoring
Context7
Anthropic verifiedUpstash Context7 MCP server for up-to-date documentation lookup. Connects to Context7's hosted remote MCP server (https://mcp.context7.com/mcp) — no local Node.js or npx required — to pull version-specific documentation and code examples directly from source repositories into your LLM context. Authenticate with Context7 when prompted.
Code Simplifier
Anthropic verifiedAgent that simplifies and refines code for clarity, consistency, and maintainability while preserving functionality
Playwright
Anthropic verifiedBrowser automation and end-to-end testing MCP server by Microsoft. Enables Claude to interact with web pages, take screenshots, fill forms, click elements, and perform automated browser testing workflows.