Meta Ads by Markifact

Create, manage and report on Meta Ads in Claude. Markifact's Meta Ads MCP builds Facebook and Instagram campaigns, ad sets and ads, manages budgets, bids, audiences and creatives, and pulls reports with breakdowns. Every change waits for your approval.

Add to Claude
(opens in new tab)
  • Developer tierVerified plugins come from developers whose identity Anthropic has verified. Learn more. Verified
  • Made by Markifact
  • Categories Marketing, APIs

What’s included

  • MarkifactConnects to api.markifact.com

  • getting-startedLearn how to use the Markifact plugin to discover and run marketing operations, select connections and accounts, and work with files. Use for onboarding or guidance on the plugin's workflow.
  • meta-adsWork with Meta Ads (Facebook and Instagram ads) through Markifact. Use for Meta Ads reports, account audits, creative fatigue and wasted spend reviews, audiences, lead forms, and changes to campaigns,…
View all plugins

Schedule posts, analyze, and manage social media with AI

Add Metricool Social Media Management in Claude (opens in new tab)

Windsor.ai

Instagram, Meta Ads, Google Ads, Google Analytics, Google Search Console, Google Business Profile, YouTube, TikTok, LinkedIn & 350+ sources. Report on them and manage ads and posts.

Add Windsor.ai in Claude (opens in new tab)

Small Business

Pre-built small business workflows to help you run and grow your business. Supports a majority of the tools you already use. You approve every step that touches money or customers. Install and then ask Claude to help you get onboarded.

Add Small Business in Claude (opens in new tab)

Windsor.ai for Social Media

Analyze and post organic social content across Instagram, Facebook, TikTok, YouTube, LinkedIn, Threads and Google Business Profile. Reply to comments and reviews, update videos and listings.

Add Windsor.ai for Social Media in Claude (opens in new tab)

Analyze Instagram, Meta Ads (Facebook Ads), Google Ads, Google Analytics 4, YouTube, Search Console, TikTok, Google Business Profile and Facebook Pages in Claude, Cowork and Claude Code through Windsor.ai, along with LinkedIn, Shopify, Google Merchant Center, Amazon, Threads, Microsoft Ads, GoHighLevel, HubSpot, Salesforce, Stripe and the rest of Windsor.ai's 350+ sources, and make changes on many of them. Report on campaigns, keywords, search terms, quality score, impression share, ROAS and

Add Windsor.ai Ads and Marketing Data in Claude (opens in new tab)

Adspirer

Cross-platform ad management for Google Ads, Meta Ads, TikTok Ads, and LinkedIn Ads. 91 tools for keyword research, campaign creation, performance analysis, and budget optimization.

Add Adspirer in Claude (opens in new tab)