Meta Ads by OG: Facebook & Instagram Ads

Connect your Meta ad account and run Facebook Ads and Instagram ads from Claude: create campaigns, ad sets and ads, manage budgets, audiences and creatives, get live performance reports by age, country and placement, see where ads cost more or were rejected, and check your Meta Pixel. New campaigns start paused, and account changes show a preview first.

Add to Claude
(opens in new tab)

What’s included

  • meta-adsMeta Ads (Facebook and Instagram) with Opus Growth - campaigns, ad sets, ads, Instagram post ads, click-to-WhatsApp, Messenger and Instagram Direct ads, lead forms, audiences, pixels and conversions,…
View all plugins

Small Business

Pre-built small business workflows to help you run and grow your business. Supports a majority of the tools you already use. You approve every step that touches money or customers. Install and then ask Claude to help you get onboarded.

Add Small Business in Claude (opens in new tab)

Canva

Auto-connect

Search, create, autofill, and export Canva designs

Add Canva in Claude (opens in new tab)

Figma

Auto-connect

Generate diagrams and better code from Figma context

Add Figma in Claude (opens in new tab)

Shopify

Build, manage, and analyze your Shopify store

Add Shopify in Claude (opens in new tab)

Frontend Design

Frontend design skill for UI/UX implementation

Add Frontend Design in Claude (opens in new tab)

vidIQ

Research and create for YouTube, Instagram & TikTok

Add vidIQ in Claude (opens in new tab)