Meta Ads Skills - Automations.app

Twelve AI agent skills for cross-platform Meta advertising: Business Portfolio, Facebook and Instagram placements, creative QA, Meta Pixel and Conversions API, catalog ads, lead quality, attribution, and experiments.

Add to Claude
(opens in new tab)
  • Developer tierVerified plugins come from developers whose identity Anthropic has verified. Learn more. Verified
  • Made by Automations.app
  • Categories Marketing, APIs

What’s included

  • meta-ads-ab-test-designDesign a Meta Ads experiment with a single variable, meaningful conversion metric, and guardrails.
  • meta-ads-attribution-reconciliationReconcile Meta-attributed conversions with analytics and CRM using explicit windows, conversion definitions, and time zones.
  • meta-ads-campaign-planningPlan a Meta Ads Manager campaign across Facebook and Instagram aligned to one objective, conversion location, and measurable business outcome.
  • meta-ads-catalog-adsReview Meta catalog ads feed health, item-set eligibility and product ID joins before dynamic creative tests.
  • meta-ads-creative-placement-qaPlan and QA Meta creative variants for feeds, Stories and Reels without assuming one crop or format works everywhere.
  • meta-ads-cross-platform-reportingBuild a Meta performance scorecard for Facebook and Instagram with stable metrics, breakouts, and freshness.
View all plugins

Schedule posts, analyze, and manage social media with AI

Add Metricool Social Media Management in Claude (opens in new tab)

Windsor.ai

Instagram, Meta Ads, Google Ads, Google Analytics, Google Search Console, Google Business Profile, YouTube, TikTok, LinkedIn & 350+ sources. Report on them and manage ads and posts.

Add Windsor.ai in Claude (opens in new tab)

Small Business

Pre-built small business workflows to help you run and grow your business. Supports a majority of the tools you already use. You approve every step that touches money or customers. Install and then ask Claude to help you get onboarded.

Add Small Business in Claude (opens in new tab)

Windsor.ai for Social Media

Analyze and post organic social content across Instagram, Facebook, TikTok, YouTube, LinkedIn, Threads and Google Business Profile. Reply to comments and reviews, update videos and listings.

Add Windsor.ai for Social Media in Claude (opens in new tab)

Analyze Instagram, Meta Ads (Facebook Ads), Google Ads, Google Analytics 4, YouTube, Search Console, TikTok, Google Business Profile and Facebook Pages in Claude, Cowork and Claude Code through Windsor.ai, along with LinkedIn, Shopify, Google Merchant Center, Amazon, Threads, Microsoft Ads, GoHighLevel, HubSpot, Salesforce, Stripe and the rest of Windsor.ai's 350+ sources, and make changes on many of them. Report on campaigns, keywords, search terms, quality score, impression share, ROAS and

Add Windsor.ai Ads and Marketing Data in Claude (opens in new tab)

Adspirer

Cross-platform ad management for Google Ads, Meta Ads, TikTok Ads, and LinkedIn Ads. 91 tools for keyword research, campaign creation, performance analysis, and budget optimization.

Add Adspirer in Claude (opens in new tab)