Meta Ads Skills by PaidSync.ai

Meta Ads skills for Facebook and Instagram ads: account audit, creative fatigue, audience overlap, pixel and Conversions API check, campaign build, budget and bid review, and lead ads. Work from your Ads Manager exports, or live through the bundled PaidSync connector and the skills ask for your approval before any change.

Add to Claude
(opens in new tab)

What’s included

  • PaidsyncConnects to mcp.paidsync.ai

  • meta-account-auditAudits a Meta (Facebook and Instagram) ad account end to end: whether each ad set can exit learning on its optimisation event, attribution settings, campaign structure, budget split, audience and plac…
  • meta-audience-overlapFinds Meta ad sets that aim at the same people: compares each active ad set's locations, ages, custom and lookalike audiences, exclusions and interests, flags pairs that compete in the same auction, r…
  • meta-budget-bid-reviewReviews Meta budgets and bid strategies: month-end pacing against the monthly budget, campaign or ad set budgets, budget spread against results, bid strategy and cost or ROAS goals against the account…
  • meta-campaign-buildPlans a complete Meta (Facebook and Instagram) campaign from a short brief: objective, optimisation event, budget and bid strategy, ad sets with audiences and placements, ads with copy counted to Meta…
  • meta-creative-fatigueFinds Facebook and Instagram ads that are wearing out: compares each ad's first and second half on CPM, link click rate, frequency and cost per result, adds Meta's own fatigue flag and ad rankings whe…
  • meta-lead-adsReviews and builds Meta lead ads (instant forms): cost per lead by ad and form, form type and questions against lead quality, how leads reach the CRM and how fast, whether lead quality is fed back to…
  • meta-pixel-capi-checkChecks a Meta pixel and Conversions API setup: whether each key event is received, browser against server counts, deduplication keys, event match quality and Meta's own fixes, how fresh server events…
View all plugins

Schedule posts, analyze, and manage social media with AI

Add Metricool Social Media Management in Claude (opens in new tab)

Windsor.ai

Instagram, Meta Ads, Google Ads, Google Analytics, Google Search Console, Google Business Profile, YouTube, TikTok, LinkedIn & 350+ sources. Report on them and manage ads and posts.

Add Windsor.ai in Claude (opens in new tab)

Small Business

Pre-built small business workflows to help you run and grow your business. Supports a majority of the tools you already use. You approve every step that touches money or customers. Install and then ask Claude to help you get onboarded.

Add Small Business in Claude (opens in new tab)

Windsor.ai for Social Media

Analyze and post organic social content across Instagram, Facebook, TikTok, YouTube, LinkedIn, Threads and Google Business Profile. Reply to comments and reviews, update videos and listings.

Add Windsor.ai for Social Media in Claude (opens in new tab)

Microsoft Docs

Access official Microsoft documentation, API references, and code samples for Azure, .NET, Windows, and more.

Add Microsoft Docs in Claude (opens in new tab)

Analyze Instagram, Meta Ads (Facebook Ads), Google Ads, Google Analytics 4, YouTube, Search Console, TikTok, Google Business Profile and Facebook Pages in Claude, Cowork and Claude Code through Windsor.ai, along with LinkedIn, Shopify, Google Merchant Center, Amazon, Threads, Microsoft Ads, GoHighLevel, HubSpot, Salesforce, Stripe and the rest of Windsor.ai's 350+ sources, and make changes on many of them. Report on campaigns, keywords, search terms, quality score, impression share, ROAS and

Add Windsor.ai Ads and Marketing Data in Claude (opens in new tab)