Meta VR

Agent skills for Meta VR and Horizon OS development. Helps your coding agent with Meta VR app debugging, performance analysis, project setup, Unity and WebXR workflows, Spatial SDK and Platform SDK integration, store submission checks, and metavr device workflows.

Add to Claude
(opens in new tab)

What’s included

  • MetavrRuns on your computer

  • hz-android-2d-portingGuides porting existing Android 2D apps to Meta VR and Horizon OS — input adaptation, panel layout, and design requirements. Use when adapting a mobile Android app for Meta VR. For UI design decisions…
  • hz-api-upgradeUpgrades Meta VR apps to newer Horizon OS SDK versions — migration guides, deprecated API replacements, changelog. Use when updating SDK versions or fixing deprecated API warnings. Build paths: all Me…
  • hz-immersive-designerGuides design of comfortable, intuitive VR/MR experiences for Meta VR and Horizon OS — comfort guidelines, interaction patterns, spatial layout, accessibility. Use during UX design review or when eval…
  • hz-iwsdk-webxrBuilds WebXR experiences for Meta VR and Horizon OS using the Immersive Web SDK (IWSDK) — ECS architecture, Three.js integration, spatial UI. Use when creating web-based VR/MR apps for Quest Browser.
  • hz-metavrx-layout-sdkBuild multi-window Meta Horizon OS experiences with the MetaVrx Layout SDK in Jetpack Compose or React Native. Covers framework selection, setup, anchoring, semantic offsets, window promotion, fallbac…
  • hz-metavrx-ui-setBuilds app UI for Meta VR and Horizon OS with the MetaVrx UI Set, a Jetpack Compose component library and design system. Covers UiSetTheme, buttons, cards, controls, dialogs, dropdowns, inputs, side n…
View all plugins

Supabase

Auto-connect

Manage databases, authentication, and storage

Add Supabase in Claude (opens in new tab)

Vercel

Auto-connect

Analyze, debug, and manage projects and deployments

Add Vercel in Claude (opens in new tab)

Cloudflare

Build websites and applications, and manage your Cloudflare account

Add Cloudflare in Claude (opens in new tab)

Datadog

Auto-connect

Debug and resolve issues using Datadog telemetry

Add Datadog in Claude (opens in new tab)

Figma

Auto-connect

Generate diagrams and better code from Figma context

Add Figma in Claude (opens in new tab)

Superpowers

Core skills library for Claude Code: TDD, debugging, collaboration patterns, and proven techniques

Add Superpowers in Claude (opens in new tab)