Metabase

Query and explore your Metabase data

Add to Claude
(opens in new tab)

Search tables and metrics, explore field values, and construct or run queries against your data.

Tools

  • search
  • get_table
  • get_table_field_values
  • get_metric
  • get_metric_field_values
  • construct_query
  • execute_query
  • query
  • visualize_query
  • create_question
  • create_dashboard

Only use plugins from developers you trust. Anthropic does not control which tools developers make available and cannot verify that they will work as intended or that they won’t change.

View all plugins

Google Cloud BigQuery

BigQuery: Advanced analytical insights for agents

By Google

Add Google Cloud BigQuery in Claude (opens in new tab)

Notion

Auto-connect

Connect your Notion workspace to search, update, and power workflows across tools

By Notion

Add Notion in Claude (opens in new tab)

Supabase

Auto-connect

Manage databases, authentication, and storage

By Supabase

Add Supabase in Claude (opens in new tab)

Airtable

Bring your structured data to Claude

By Airtable

Add Airtable in Claude (opens in new tab)

Cloudflare

Build websites and applications, and manage your Cloudflare account

By Cloudflare

Add Cloudflare in Claude (opens in new tab)

Lovable

Auto-connect

Build, iterate, inspect, and deploy Lovable apps

By Lovable

Add Lovable in Claude (opens in new tab)