Metal

Access your deal intelligence

Add to Claude
(opens in new tab)

Use Metal to search your firm’s companies, deals, documents, people, activities, lists, and workflows. Find relevant firm history, inspect source documents, review deal context, map contacts, and run approved workflows while respecting each user’s Metal permissions.

Tools

  • list_companies
  • search_companies
  • list_company_tags
  • get_company
  • get_document
  • search_documents
  • search_people
  • search_users
  • get_user
  • list_teams
  • get_team
  • list_workflows
  • get_workflow
  • list_workflow_runs
  • get_workflow_run
  • run_workflow
  • search_deals
  • get_deal
  • get_person
  • list_lists
  • get_list
  • get_list_entries
  • get_activities
  • get_activity

Only use plugins from developers you trust. Anthropic does not control which tools developers make available and cannot verify that they will work as intended or that they won’t change.

View all plugins

monday.com

Auto-connect

monday.com project management & CRM for projects, tasks, portfolios, boards, workflows, milestones, dependencies, forms, dashboards, cross-project portfolio status, and critical paths.

By monday.com

Add monday.com in Claude (opens in new tab)

Google Drive

Search, read, and upload files instantly

By Google

Add Google Drive in Claude (opens in new tab)

Microsoft 365

Access SharePoint, OneDrive, Outlook, and Teams directly in Claude

By Anthropic

Add Microsoft 365 in Claude (opens in new tab)

Slack

Auto-connect

Send messages, create canvases, and fetch Slack data

By Slack

Add Slack in Claude (opens in new tab)

Notion

Auto-connect

Connect your Notion workspace to search, update, and power workflows across tools

By Notion

Add Notion in Claude (opens in new tab)

Atlassian

Auto-connect

Search, read and update Jira, Confluence, Bitbucket, Loom and other Atlassian apps with your existing Atlassian permissions.

By Atlassian

Add Atlassian in Claude (opens in new tab)