Metaview

The AI platform for recruiting.

Add to Claude
(opens in new tab)

Bring Metaview's hiring intelligence into Claude. Search, analyze, and extract insights from your recruiting data. Query conversations, source candidates, and start outreach. Use Claude alongside Metaview's AI agents to turn every conversation and signal into faster, better hiring decisions.

Tools

  • get_user_context
  • search_conversations
  • group_conversations
  • get_chart_data
  • list_fields
  • list_field_values
  • create_ai_field
  • create_report
  • search_reports
  • get_enrichment_status
  • list_sequences
  • manage_sequence
  • list_sequence_candidates
  • manage_candidate_sequence
  • find_candidate_in_sequences
  • list_send_on_behalf_permissions

Only use plugins from developers you trust. Anthropic does not control which tools developers make available and cannot verify that they will work as intended or that they won’t change.

View all plugins

Small Business

Pre-built small business workflows to help you run and grow your business. Supports a majority of the tools you already use. You approve every step that touches money or customers. Install and then ask Claude to help you get onboarded.

Add Small Business in Claude (opens in new tab)

Gmail

Draft replies, summarize threads, & search your inbox

Add Gmail in Claude (opens in new tab)

Microsoft 365

Access SharePoint, OneDrive, Outlook, and Teams directly in Claude

Add Microsoft 365 in Claude (opens in new tab)

Slack

Auto-connect

Send messages, create canvases, and fetch Slack data

Add Slack in Claude (opens in new tab)

Shopify

Build, manage, and analyze your Shopify store

Add Shopify in Claude (opens in new tab)

HubSpot

Auto-connect

CRM context for every answer, insight, and action

Add HubSpot in Claude (opens in new tab)