MethodSeal

Pre-register your methodology, hash-seal it, and a pre-tool-use hook blocks any edit to the frozen files unless the change is logged in the open first. Any model, any field. Pure Python standard library, no network.

Add to Claude
(opens in new tab)

What’s included

  • experimentHashed/sealed experiment workflow framework. Auto-invoke when the operator asks to — "start an experiment", "pre-register", "design an experiment", "seal the pre-reg", "run the eval/ablation", "log a…

  • PreToolUseRuns before a tool call
View all plugins

Google Drive

Search, read, and upload files instantly

Add Google Drive in Claude (opens in new tab)

Microsoft 365

Access SharePoint, OneDrive, Outlook, and Teams directly in Claude

Add Microsoft 365 in Claude (opens in new tab)

Slack

Auto-connect

Send messages, create canvases, and fetch Slack data

Add Slack in Claude (opens in new tab)

Notion

Auto-connect

Connect your Notion workspace to search, update, and power workflows across tools

Add Notion in Claude (opens in new tab)

Atlassian

Auto-connect

Search, read and update Jira, Confluence, Bitbucket, Loom and other Atlassian apps with your existing Atlassian permissions.

Add Atlassian in Claude (opens in new tab)

Figma

Auto-connect

Generate diagrams and better code from Figma context

Add Figma in Claude (opens in new tab)