Metricool Social Media Management

Guided skills for Metricool in Claude: schedule a first post, read how your social accounts did in the last 30 days, and find the best times to post on each network. They work through the Metricool connector and your Metricool sign-in.

Add to Claude
(opens in new tab)
  • Developer tierVerified plugins come from developers whose identity Anthropic has verified. Learn more. Verified
  • Made by Metricool Software S.L.

What’s included

  • metricool-best-timeThe best days and hours to post on each of the user's networks, from Metricool. Shows the top three slots per network in the brand's time zone and offers to schedule a post in the top one. Use when th…
  • metricool-get-startedSet up Metricool and get to a first result. Check the connection, see which brands and networks are connected, connect or reconnect a network, resolve which brand a request means, and schedule a first…
  • metricool-insightsHow the user's accounts are doing in Metricool. Reads the last 30 days of every connected network, starts with the whole brand at a glance, names the best post and the one thing to fix first. Use when…
View all plugins

Google Drive

Search, read, and upload files instantly

Add Google Drive in Claude (opens in new tab)

Gmail

Draft replies, summarize threads, & search your inbox

Add Gmail in Claude (opens in new tab)

Google Calendar

Manage your schedule and coordinate meetings effortlessly

Add Google Calendar in Claude (opens in new tab)

Microsoft 365

Access SharePoint, OneDrive, Outlook, and Teams directly in Claude

Add Microsoft 365 in Claude (opens in new tab)

Canva

Auto-connect

Search, create, autofill, and export Canva designs

Add Canva in Claude (opens in new tab)

Slack

Auto-connect

Send messages, create canvases, and fetch Slack data

Add Slack in Claude (opens in new tab)