mgdb: metagenomic database

Explore proteins and genomes from public archives

Add to Claude
(opens in new tab)

mgdb gives Claude read-only access to a database of proteins from genomes and metagenomes in public sequence archives. Look up a protein by its sequence or match it to close known relatives. Then see its family, Pfam domains, neighboring genes, nearby DNA and the samples it came from. You can also search for distant relatives by sequence or structure.

mgdb is in beta. Sign in with your Claude account on a Free, Pro, Max, Ultra, Team or Enterprise plan. Hourly limits apply. To use it in Claude Code, add it on claude.ai first.

mgdb doesn't accept sign-ins from Claude Console accounts, K-12 schools, Claude for Teachers accounts, or organizations with the HIPAA-ready configuration, zero data retention, customer-managed encryption keys, Access Transparency, IP allowlisting or other special data-handling terms. Admins of these organizations shouldn't add it.

Data from GTDB, SPIRE and Biohub's ESM Atlas is under CC BY-SA 4.0, and some data comes from the DOE Joint Genome Institute. Results show the license or credit where the source is known. The data is a fixed snapshot: genomes released after early February 2026 are not included.

Tools

  • search_fast
  • expand_clusters
  • protein_hash
  • protein_get
  • protein_pfam
  • protein_dnds
  • protein_loci
  • contig_get
  • contig_samples
  • sample_get
  • gtdbvr_get
  • gtdbvr_by_genome
  • seq_search
  • seq_search_status
  • foldseek_search
  • foldseek_search_afdb
  • foldseek_search_esmatlas
  • foldseek_search_all
  • foldseek_to_3di
  • foldseek_afdb_status
  • afdb_structure
  • expand_uniref50
View all plugins

Vercel

Auto-connect

Analyze, debug, and manage projects and deployments

By Vercel

Add Vercel in Claude (opens in new tab)

PubMed

Search biomedical literature from PubMed

By Anthropic

Add PubMed in Claude (opens in new tab)

Context7

Up-to-date docs for LLMs and AI code editors

By Context7

Add Context7 in Claude (opens in new tab)

Stripe

Payment processing and financial infrastructure tools

By Stripe

Add Stripe in Claude (opens in new tab)

ChEMBL

Access the ChEMBL Database

By Anthropic

Add ChEMBL in Claude (opens in new tab)

Clinical Trials

Access ClinicalTrials.gov data

By Anthropic

Add Clinical Trials in Claude (opens in new tab)