MGT Quoting

For insurance agents: quote MGT small-business commercial insurance from Claude. Check appetite, classify the business, and create, edit, and validate quotes

Add to Claude
(opens in new tab)

MGT Quoting lets licensed insurance agents quote MGT small-business commercial insurance without leaving Claude. Describe the business in plain language, and Claude classifies it, checks it against MGT's appetite, and builds the quote with you. It covers all products you can quote through the MGT platform.

Claude works through MGT's quoting steps for the product you ask for. It classifies the business, asks only for the details that product needs, creates a draft quote, and validates it before rating. You can change limits, coverages, or business details in conversation, and Claude re-validates and re-rates the quote. Quotes are saved to your MGT agency account, so you can pick them up in the MGT agent portal.

Claude doesn't bind coverage or take payment. Every quote stays subject to MGT underwriting review. You need an MGT agency account with quoting access; sign in with your existing MGT credentials.

Quoting output is not insurance advice. For licensed insurance professionals only.

Tools

  • appetite_check
  • create_quote
  • edit_quote
  • get_product_create_schema
  • get_quote_schema_catalog
  • get_quoting_plan
  • resolve_business_classification
  • validate_quote

Only use plugins from developers you trust. Anthropic does not control which tools developers make available and cannot verify that they will work as intended or that they won’t change.

View all plugins

Wispr Flow

Auto-connect

Your meetings, notes, and tasks from Wispr Flow — now native context for Claude.

By Wispr Flow

Add Wispr Flow in Claude (opens in new tab)

Notion

Auto-connect

Connect your Notion workspace to search, update, and power workflows across tools

By Notion

Add Notion in Claude (opens in new tab)

Atlassian

Auto-connect

Search, read and update Jira, Confluence, Bitbucket, Loom and other Atlassian apps with your existing Atlassian permissions.

By Atlassian

Add Atlassian in Claude (opens in new tab)

HubSpot

Auto-connect

CRM context for every answer, insight, and action

By HubSpot

Add HubSpot in Claude (opens in new tab)

Linear

Auto-connect

Manage issues, projects & team workflows in Linear

By Linear (Linear Orbit, Inc.)

Add Linear in Claude (opens in new tab)

Granola

Auto-connect

The AI notepad for meetings, now in Claude. Ask about your notes, transcripts and meeting context.

By Granola

Add Granola in Claude (opens in new tab)