Microsoft 365

Access SharePoint, OneDrive, Outlook, and Teams directly in Claude

Add to Claude
(opens in new tab)

Access SharePoint, OneDrive, Outlook, and Teams directly in Claude. Search and analyze documents across sites and libraries, review email threads and communications, and extract insights from calendar and chat data. Make Microsoft 365 a native part of your Claude workflows while respecting all existing permissions and security controls. On Free, Pro, Max, and Ultra plans, you can connect a work or school account (you@yourcompany.com) or a personal account (outlook.com, hotmail.com, or live.com). Team and Enterprise plans support work or school accounts only.

Tools

  • sharepoint_search
  • sharepoint_folder_search
  • outlook_email_search
  • outlook_calendar_search
  • find_meeting_availability
  • chat_message_search
  • read_resource
View all plugins

Slack

Auto-connect

Send messages, create canvases, and fetch Slack data

By Slack

Add Slack in Claude (opens in new tab)

ClickUp

Auto-connect

Project management & collaboration for teams & agents

By ClickUp

Add ClickUp in Claude (opens in new tab)

Google Drive

Search, read, and upload files instantly

By Google

Add Google Drive in Claude (opens in new tab)

Gmail

Draft replies, summarize threads, & search your inbox

By Google

Add Gmail in Claude (opens in new tab)

Google Calendar

Manage your schedule and coordinate meetings effortlessly

By Google

Add Google Calendar in Claude (opens in new tab)

Notion

Auto-connect

Connect your Notion workspace to search, update, and power workflows across tools

By Notion

Add Notion in Claude (opens in new tab)