Microsoft Ads by Markifact

Create, manage and report on Microsoft Ads in Claude. Markifact's Microsoft Ads (Bing Ads) MCP builds Search and Performance Max campaigns, imports from Google Ads, manages budgets, bids, keywords and negatives, and runs reports and audits. Every change waits for your approval.

Add to Claude
(opens in new tab)
  • Developer tierVerified plugins come from developers whose identity Anthropic has verified. Learn more. Verified
  • Made by Markifact
  • Categories Marketing, APIs

What’s included

  • MarkifactConnects to api.markifact.com

  • getting-startedLearn how to use the Markifact plugin to discover and run marketing operations, select connections and accounts, and work with files. Use for onboarding or guidance on the plugin's workflow.
  • microsoft-adsWork with Microsoft Advertising (Bing Ads) through Markifact. Use for Microsoft Ads reports, account audits, search terms and negatives, keyword research, Google Ads imports, recommendations, and chan…
View all plugins

Schedule posts, analyze, and manage social media with AI

Add Metricool Social Media Management in Claude (opens in new tab)

Windsor.ai

Instagram, Meta Ads, Google Ads, Google Analytics, Google Search Console, Google Business Profile, YouTube, TikTok, LinkedIn & 350+ sources. Report on them and manage ads and posts.

Add Windsor.ai in Claude (opens in new tab)

Small Business

Pre-built small business workflows to help you run and grow your business. Supports a majority of the tools you already use. You approve every step that touches money or customers. Install and then ask Claude to help you get onboarded.

Add Small Business in Claude (opens in new tab)

Windsor.ai for Social Media

Analyze and post organic social content across Instagram, Facebook, TikTok, YouTube, LinkedIn, Threads and Google Business Profile. Reply to comments and reviews, update videos and listings.

Add Windsor.ai for Social Media in Claude (opens in new tab)

Analyze Instagram, Meta Ads (Facebook Ads), Google Ads, Google Analytics 4, YouTube, Search Console, TikTok, Google Business Profile and Facebook Pages in Claude, Cowork and Claude Code through Windsor.ai, along with LinkedIn, Shopify, Google Merchant Center, Amazon, Threads, Microsoft Ads, GoHighLevel, HubSpot, Salesforce, Stripe and the rest of Windsor.ai's 350+ sources, and make changes on many of them. Report on campaigns, keywords, search terms, quality score, impression share, ROAS and

Add Windsor.ai Ads and Marketing Data in Claude (opens in new tab)

Adspirer

Cross-platform ad management for Google Ads, Meta Ads, TikTok Ads, and LinkedIn Ads. 91 tools for keyword research, campaign creation, performance analysis, and budget optimization.

Add Adspirer in Claude (opens in new tab)