Microsoft Ads Optimizer - Automations.app

Audit Microsoft Advertising (Bing Ads) campaigns, find search-term waste, validate UET and conversion tracking, and draft PPC improvements for Search, Shopping, and Performance Max. Includes 11 read-only agent skills.

Add to Claude
(opens in new tab)
  • Developer tierVerified plugins come from developers whose identity Anthropic has verified. Learn more. Verified
  • Made by Automations.app
  • Categories Marketing, APIs

What’s included

  • microsoft-ads-account-auditAudit Microsoft Advertising (Bing Ads) accounts and diagnose material PPC performance changes across Search, Shopping, Performance Max and Audience campaigns.
  • microsoft-ads-action-planTurn a Microsoft Ads audit into a prioritized Bing PPC optimization roadmap with evidence, owners, proposed tests and check dates.
  • microsoft-ads-ad-copyDraft Bing Search responsive ad headlines and descriptions and review landing pages for message match, mobile usability and conversion clarity.
  • microsoft-ads-budget-biddingEvaluate Microsoft Ads budgets, automated bidding, target CPA, target ROAS, and marginal efficiency without spending money.
  • microsoft-ads-conversion-qaAudit Microsoft Ads Universal Event Tracking (UET), conversion goals, Microsoft Click ID (MSCLKID), CAPI, and offline conversion readiness.
  • microsoft-ads-experimentsDesign controlled Microsoft Advertising experiments to test bidding, messaging, landing pages or targeting without launching any campaign.
View all plugins

Schedule posts, analyze, and manage social media with AI

Add Metricool Social Media Management in Claude (opens in new tab)

Windsor.ai

Instagram, Meta Ads, Google Ads, Google Analytics, Google Search Console, Google Business Profile, YouTube, TikTok, LinkedIn & 350+ sources. Report on them and manage ads and posts.

Add Windsor.ai in Claude (opens in new tab)

Small Business

Pre-built small business workflows to help you run and grow your business. Supports a majority of the tools you already use. You approve every step that touches money or customers. Install and then ask Claude to help you get onboarded.

Add Small Business in Claude (opens in new tab)

Windsor.ai for Social Media

Analyze and post organic social content across Instagram, Facebook, TikTok, YouTube, LinkedIn, Threads and Google Business Profile. Reply to comments and reviews, update videos and listings.

Add Windsor.ai for Social Media in Claude (opens in new tab)

Analyze Instagram, Meta Ads (Facebook Ads), Google Ads, Google Analytics 4, YouTube, Search Console, TikTok, Google Business Profile and Facebook Pages in Claude, Cowork and Claude Code through Windsor.ai, along with LinkedIn, Shopify, Google Merchant Center, Amazon, Threads, Microsoft Ads, GoHighLevel, HubSpot, Salesforce, Stripe and the rest of Windsor.ai's 350+ sources, and make changes on many of them. Report on campaigns, keywords, search terms, quality score, impression share, ROAS and

Add Windsor.ai Ads and Marketing Data in Claude (opens in new tab)

Adspirer

Cross-platform ad management for Google Ads, Meta Ads, TikTok Ads, and LinkedIn Ads. 91 tools for keyword research, campaign creation, performance analysis, and budget optimization.

Add Adspirer in Claude (opens in new tab)