Microsoft Ads Skills by PaidSync.ai

Microsoft Advertising (Bing Ads) skills: account audit, search terms and negatives, UET and conversion goal check, Google Ads import check, Search campaign build and results recap. Work from your Microsoft Advertising reports, or live through the bundled PaidSync connector and the skills ask for your approval before any change.

Add to Claude
(opens in new tab)

What’s included

  • PaidsyncConnects to mcp.paidsync.ai

  • microsoft-ads-auditAudits a Microsoft Advertising (Bing Ads) account end to end: conversion tracking first, then campaign structure, bid strategy against conversion volume, budgets and lost impression share, search term…
  • microsoft-campaign-buildPlans a complete Microsoft Advertising (Bing Ads) Search campaign from a short brief: conversion goal, budget and bid strategy, locations and location intent, networks, ad groups by theme with keyword…
  • microsoft-google-import-checkPlans and checks a Google Ads import into Microsoft Advertising: what comes over under the options chosen (goals, audiences, account negatives, URL settings), the settings to recheck afterwards (budge…
  • microsoft-results-recapWrites a plain-words recap of Microsoft Advertising (Bing Ads) results for a week or month: spend, clicks, conversions, cost per conversion and revenue against target and the period before, what moved…
  • microsoft-search-terms-wasteFinds wasted spend in a Microsoft Advertising (Bing Ads) account: search terms that cost money and never convert, irrelevant themes grouped by word, weak syndicated search partner sites, and negatives…
  • microsoft-uet-conversion-checkChecks Microsoft Advertising conversion tracking: whether the UET tag is installed and recording, each conversion goal's type, tracking status, count type, window and revenue setting, which goals coun…
View all plugins

Schedule posts, analyze, and manage social media with AI

Add Metricool Social Media Management in Claude (opens in new tab)

Windsor.ai

Instagram, Meta Ads, Google Ads, Google Analytics, Google Search Console, Google Business Profile, YouTube, TikTok, LinkedIn & 350+ sources. Report on them and manage ads and posts.

Add Windsor.ai in Claude (opens in new tab)

Small Business

Pre-built small business workflows to help you run and grow your business. Supports a majority of the tools you already use. You approve every step that touches money or customers. Install and then ask Claude to help you get onboarded.

Add Small Business in Claude (opens in new tab)

Windsor.ai for Social Media

Analyze and post organic social content across Instagram, Facebook, TikTok, YouTube, LinkedIn, Threads and Google Business Profile. Reply to comments and reviews, update videos and listings.

Add Windsor.ai for Social Media in Claude (opens in new tab)
New

Meta Ads skills for Facebook and Instagram ads: account audit, creative fatigue, audience overlap, pixel and Conversions API check, campaign build, budget and bid review, and lead ads. Work from your Ads Manager exports, or live through the bundled PaidSync connector and the skills ask for your approval before any change.

Add Meta Ads Skills by PaidSync.ai in Claude (opens in new tab)

Microsoft Docs

Access official Microsoft documentation, API references, and code samples for Azure, .NET, Windows, and more.

Add Microsoft Docs in Claude (opens in new tab)