Microsoft Clarity

MCP Server for Microsoft Clarity

Add to Claude
(opens in new tab)

This extension enables integration between AI systems and Microsoft Clarity, providing access to project analytics, documentation, and session recordings.

Tools

  • list-session-recordings
  • query-documentation-data
  • query-analytics-data

Only use plugins from developers you trust. Anthropic does not control which tools developers make available and cannot verify that they will work as intended or that they won’t change.

View all plugins

Google Drive

Search, read, and upload files instantly

By Google

Add Google Drive in Claude (opens in new tab)

Gmail

Draft replies, summarize threads, & search your inbox

By Google

Add Gmail in Claude (opens in new tab)

Google Calendar

Manage your schedule and coordinate meetings effortlessly

By Google

Add Google Calendar in Claude (opens in new tab)

Microsoft 365

Access SharePoint, OneDrive, Outlook, and Teams directly in Claude

By Anthropic

Add Microsoft 365 in Claude (opens in new tab)

Canva

Auto-connect

Search, create, autofill, and export Canva designs

By Canva

Add Canva in Claude (opens in new tab)

Slack

Auto-connect

Send messages, create canvases, and fetch Slack data

By Slack

Add Slack in Claude (opens in new tab)