Microsoft Clarity Skills - Automations.app

14 practical Microsoft Clarity Agent Skills for aggregate click and scroll heatmaps, session-review planning, segmentation, rage and dead clicks, mobile UX, accessibility, privacy, CRO, GA4 comparison, funnel diagnosis, experiments and reporting.

Add to Claude
(opens in new tab)
  • Developer tierVerified plugins come from developers whose identity Anthropic has verified. Learn more. Verified
  • Made by Automations.app
  • Categories Product, Websites

What’s included

  • clarity-accessibilityTurn behavior signals into accessibility review hypotheses while distinguishing analytics clues from direct accessibility testing.
  • clarity-audit-briefScope a Clarity website behavior audit, define evidence and success metrics, and produce a focused evidence collection plan.
  • clarity-click-heatmapsInterpret aggregate Clarity click heatmaps and element-level click distributions without confusing clicks with users or conversions.
  • clarity-cro-prioritizationTurn aggregate behavioral clues from Clarity into an evidence-ranked conversion optimization backlog.
  • clarity-experiment-designDesign a controlled UX experiment from Clarity aggregate observations with explicit outcomes, sample assumptions and guardrails.
  • clarity-ga4-comparisonCompare separate sanitized GA4 and Clarity aggregates without conflating sessions, attribution, coverage or conversion metrics.
View all plugins

Shopify

Build, manage, and analyze your Shopify store

Add Shopify in Claude (opens in new tab)

HubSpot

Auto-connect

CRM context for every answer, insight, and action

Add HubSpot in Claude (opens in new tab)

Firecrawl

Search and extract web data

Add Firecrawl in Claude (opens in new tab)

Playwright

Browser automation and end-to-end testing MCP server by Microsoft. Enables Claude to interact with web pages, take screenshots, fill forms, click elements, and perform automated browser testing workflows.

Add Playwright in Claude (opens in new tab)

Netlify

Create, deploy, manage, and secure websites on Netlify.

Add Netlify in Claude (opens in new tab)

Lovable

Auto-connect

Build, iterate, inspect, and deploy Lovable apps

Add Lovable in Claude (opens in new tab)