Microsoft Docs

Access official Microsoft documentation, API references, and code samples for Azure, .NET, Windows, and more.

  • Install in
  • Plugin source View source
  • Installs 26,765

Connects Claude directly to official Microsoft documentation on learn.microsoft.com, giving you accurate, up-to-date technical information for Azure, .NET, Windows, Microsoft 365, Power Platform, and more. The plugin provides three core tools: semantic search across Microsoft's documentation library, full-page fetching that converts docs to markdown, and a dedicated code sample search with language filtering. This helps prevent hallucinations by grounding responses in first-party Microsoft content.

The plugin includes three skills. The microsoft-docs skill guides documentation lookups for concepts, tutorials, configuration, and best practices. The microsoft-code-reference skill validates SDK code against official API references and working examples — confirming method signatures, parameter types, and deprecation status before you ship. The microsoft-skill-creator skill helps you build custom hybrid knowledge packages for specific Microsoft technologies, combining local reference content with dynamic documentation lookups.

How to use: Ask Claude to look up any Microsoft technology topic and it will automatically search official docs. Try prompts like "How does Cosmos DB partitioning work?", "Find the quickstart guide for Azure Functions in Python", "Show me code samples for the Azure Blob Storage SDK in C#", or "Verify that the method HttpClient.GetStringAsync exists in .NET 8". You can also ask Claude to fetch full documentation pages when you need complete tutorials or detailed API references.

Other plugins

Frontend Design

Frontend design skill for UI/UX implementation

Superpowers

Core skills library for Claude Code: TDD, debugging, collaboration patterns, and proven techniques

Code Review

Automated code review for pull requests using multiple specialized agents with confidence-based scoring

Context7

Upstash Context7 MCP server for up-to-date documentation lookup. Connects to Context7's hosted remote MCP server (https://mcp.context7.com/mcp) — no local Node.js or npx required — to pull version-specific documentation and code examples directly from source repositories into your LLM context. Authenticate with Context7 when prompted.

Code Simplifier

Agent that simplifies and refines code for clarity, consistency, and maintainability while preserving functionality

Playwright

Browser automation and end-to-end testing MCP server by Microsoft. Enables Claude to interact with web pages, take screenshots, fill forms, click elements, and perform automated browser testing workflows.