Microsoft Learn

Search trusted Microsoft docs to power your development

Add to Claude
(opens in new tab)

The Microsoft Learn MCP Server enables clients like GitHub Copilot and other AI agents to bring trusted and up-to-date information directly from Microsoft's official documentation. It is a remote MCP server that uses streamable http. It allows to search through documentation, fetch a complete article, and search through code samples.

Tools

  • microsoft_docs_search
  • microsoft_docs_fetch
  • microsoft_code_sample_search

Only use plugins from developers you trust. Anthropic does not control which tools developers make available and cannot verify that they will work as intended or that they won’t change.

View all plugins

Vercel

Auto-connect

Analyze, debug, and manage projects and deployments

Add Vercel in Claude (opens in new tab)

Context7

Up-to-date docs for LLMs and AI code editors

Add Context7 in Claude (opens in new tab)

Atlassian

Auto-connect

Search, read and update Jira, Confluence, Bitbucket, Loom and other Atlassian apps with your existing Atlassian permissions.

Add Atlassian in Claude (opens in new tab)

Superpowers

Core skills library for Claude Code: TDD, debugging, collaboration patterns, and proven techniques

Add Superpowers in Claude (opens in new tab)

Supabase

Auto-connect

Manage databases, authentication, and storage

Add Supabase in Claude (opens in new tab)

Linear

Auto-connect

Manage issues, projects & team workflows in Linear

Add Linear in Claude (opens in new tab)