Middesk

Business verification, orders, and instant risk signals from Middesk, via Middesk's hosted MCP server.

Add to Claude
(opens in new tab)

What’s included

  • MiddeskConnects to mcp.middesk.com

  • lookupFind businesses in the user's Middesk account and report on them — search by name, tag, or external ID, then give full detail on whichever one they mean, including status, addresses, formation, review…
  • verifyRun a Middesk verification end to end — work out which checks the decision calls for, create or find the business, place the orders in the right sequence, and report the result against the question be…
View all plugins

HubSpot

Auto-connect

CRM context for every answer, insight, and action

Add HubSpot in Claude (opens in new tab)

Shopify

Build, manage, and analyze your Shopify store

Add Shopify in Claude (opens in new tab)

monday.com

Auto-connect

monday.com project management & CRM for projects, tasks, portfolios, boards, workflows, milestones, dependencies, forms, dashboards, cross-project portfolio status, and critical paths.

Add monday.com in Claude (opens in new tab)

Small Business

Pre-built small business workflows to help you run and grow your business. Supports a majority of the tools you already use. You approve every step that touches money or customers. Install and then ask Claude to help you get onboarded.

Add Small Business in Claude (opens in new tab)

Apollo.io

Auto-connect

Find leads by hiring and funding signals, enrich contacts, and manage outreach sequences

Add Apollo.io in Claude (opens in new tab)

Salesforce - Beta

Sell, serve, and operate at scale with Salesforce.

Add Salesforce - Beta in Claude (opens in new tab)