Midpage Legal Research

Research US case law, statutes, and regulations, plus live dockets from federal and state courts.

Add to Claude
(opens in new tab)

Midpage connects Claude to US case law, statutes, regulations and agency guidance for legal research and litigation work.

Search court opinions by legal issue, citation or keywords. Analyze case law, examine reasoning and retrieve supporting quotations with links to the source. Research federal and state law, identify governing standards, and review PACER and state court dockets and filings.

Use the research to develop arguments and draft briefs, motions and legal memoranda grounded in primary law.

A Midpage account is required.

Tools

  • search
  • getCaseDocument
  • analyzeCaseDocument
  • analyzeCaseDocket
  • searchLaws
  • analyzeLaw

Only use plugins from developers you trust. Anthropic does not control which tools developers make available and cannot verify that they will work as intended or that they won’t change.

View all plugins

Vercel

Auto-connect

Analyze, debug, and manage projects and deployments

By Vercel

Add Vercel in Claude (opens in new tab)

Context7

Up-to-date docs for LLMs and AI code editors

By Context7

Add Context7 in Claude (opens in new tab)

Stripe

Payment processing and financial infrastructure tools

By Stripe

Add Stripe in Claude (opens in new tab)

Microsoft Learn

Search trusted Microsoft docs to power your development

By Microsoft

Add Microsoft Learn in Claude (opens in new tab)

CoCounsel Legal

Thomson Reuters CoCounsel Legal, in Claude

By Thomson Reuters

Add CoCounsel Legal in Claude (opens in new tab)

Descrybe Legal Engine

Ground your work in clean, structured U.S. primary law

By Descrybe

Add Descrybe Legal Engine in Claude (opens in new tab)