Miggo

MCP server for Miggo's public API - query services, endpoints, vulnerabilities, findings, dependencies, and third-party integrations

Add to Claude
(opens in new tab)

Connect Claude to your Miggo security environment. This extension provides 25 tools to explore and analyze your application security posture including services, endpoints, vulnerabilities, findings, dependencies, and third-party integrations. Use natural language to assess risk, investigate threats, onboard security teams, and prioritize remediation across your entire environment.

Tools

  • services_search
  • services_get
  • services_count
  • services_facets
  • endpoints_search
  • endpoints_get
  • endpoints_count
  • endpoints_facets
  • third_parties_search
  • third_parties_get
  • third_parties_count
  • third_parties_facets
  • findings_search
  • findings_get
  • findings_count
  • findings_facets
  • vulnerabilities_search
  • vulnerabilities_get
  • vulnerabilities_count
  • vulnerabilities_facets
  • dependencies_search
  • dependencies_get
  • dependencies_count
  • dependencies_facets

Only use plugins from developers you trust. Anthropic does not control which tools developers make available and cannot verify that they will work as intended or that they won’t change.

View all plugins

Google Drive

Search, read, and upload files instantly

By Google

Add Google Drive in Claude (opens in new tab)

Gmail

Draft replies, summarize threads, & search your inbox

By Google

Add Gmail in Claude (opens in new tab)

Google Calendar

Manage your schedule and coordinate meetings effortlessly

By Google

Add Google Calendar in Claude (opens in new tab)

Microsoft 365

Access SharePoint, OneDrive, Outlook, and Teams directly in Claude

By Anthropic

Add Microsoft 365 in Claude (opens in new tab)

Canva

Auto-connect

Search, create, autofill, and export Canva designs

By Canva

Add Canva in Claude (opens in new tab)

Slack

Auto-connect

Send messages, create canvases, and fetch Slack data

By Slack

Add Slack in Claude (opens in new tab)