Migration to AWS

This no-cost tool assesses your current cloud provider's usage, geography, and billing data to estimate and compare AWS services and pricing, and recommends migration or continued use of your current provider. Supports GCP and Heroku migrations. AWS pricing is based on current published pricing and may vary over time. The tool may generate a .migration folder containing comparison and migration execution data, which you may delete upon completion or use to migrate to AWS.

  • Install in
  • Plugin source View source
  • Installs 2,370

Provides a structured, five-phase workflow for migrating cloud infrastructure from Google Cloud Platform to Amazon Web Services. The plugin analyzes your existing Terraform-defined GCP resources, maps them to AWS equivalents using a re-platform strategy, estimates costs with live AWS pricing data, and produces a detailed execution plan with risk mitigation and rollback strategies.

The migration workflow progresses through five phases: Discover (parse Terraform files to inventory GCP resources), Clarify (gather migration requirements via a structured questionnaire), Design (map each GCP service to its AWS equivalent, e.g. Cloud Run to Fargate, Cloud SQL to RDS), Estimate (project monthly AWS costs with ROI analysis), and Execute (create an implementation timeline with risk register). Progress is tracked across sessions in timestamped migration directories so you can resume where you left off.

Connects to two MCP servers for enhanced accuracy: AWS Pricing for real-time cost data (with offline fallback) and AWS Knowledge for service documentation, regional availability, and architecture best practices.

How to use: Point the plugin at a project containing Terraform files (.tf) and use prompts like "Migrate my GCP infrastructure to AWS", "Move off Google Cloud", "Migrate Cloud SQL to RDS", "Migrate GKE to EKS", or "Estimate the cost of moving our Google Cloud setup to AWS". The plugin will guide you through each phase interactively, asking clarifying questions about scope, compliance, and budget before producing architecture mappings and cost estimates.

Other plugins

Frontend Design

Frontend design skill for UI/UX implementation

Superpowers

Core skills library for Claude Code: TDD, debugging, collaboration patterns, and proven techniques

Code Review

Automated code review for pull requests using multiple specialized agents with confidence-based scoring

Context7

Upstash Context7 MCP server for up-to-date documentation lookup. Connects to Context7's hosted remote MCP server (https://mcp.context7.com/mcp) — no local Node.js or npx required — to pull version-specific documentation and code examples directly from source repositories into your LLM context. Authenticate with Context7 when prompted.

Code Simplifier

Agent that simplifies and refines code for clarity, consistency, and maintainability while preserving functionality

Playwright

Browser automation and end-to-end testing MCP server by Microsoft. Enables Claude to interact with web pages, take screenshots, fill forms, click elements, and perform automated browser testing workflows.