Military and Veteran Family Assistant

An assistant to help military and veteran families find and access resources.

Add to Claude
(opens in new tab)

Military and Veteran Family Assistant gives Claude a reviewed list of programs for military and veteran families. It can help with child care, schools and special education, jobs and training, food, kids' programs and more, and it points you to where to start and how to reach each program.

This connector is currently in pilot. It includes local resources for the Hampton Roads region of Virginia, along with programs that work from anywhere.

This connector was built in partnership with Blue Star Families: https://bluestarfam.org/

When you ask for this kind of help, Claude first loads notes written by the team that built this connector, and you can ask Claude what they say. It is free, needs no sign-in and only looks things up. It is not the VA or the military.

Tools

  • get_program
  • search_programs
  • start_here

Only use plugins from developers you trust. Anthropic does not control which tools developers make available and cannot verify that they will work as intended or that they won’t change.

View all plugins

Jotform

Create forms, surveys, quizzes & analyze submissions

Add Jotform in Claude (opens in new tab)

Jotform App Builder

Build and manage no-code apps with AI. Create CRM apps, event apps, school apps, and internal tools. Customize layouts, automate workflows, and publish and share apps.

Add Jotform App Builder in Claude (opens in new tab)

Turn your fundraising data into actionable insights, right in your AI chat

Add Fundraise Up for Organizations in Claude (opens in new tab)

Salesforce

New

Sell, serve, and operate at scale with Salesforce.

Add Salesforce in Claude (opens in new tab)

Blackthorn's MCP server for Salesforce events: create, query, and report on events, attendees, tickets, sessions, forms, and email campaigns, over 100 available tools, live against your org.

Add Blackthorn Forge MCP for Native Salesforce Event Management in Claude (opens in new tab)

Community Funding NZ

Search 380+ New Zealand community grant funders, with deadlines, priorities and application questions, so your AI can find funders and draft applications.

Add Community Funding NZ in Claude (opens in new tab)