MindMeister

Build, search, and edit mind maps in Claude.

Add to Claude
(opens in new tab)

MindMeister is the refreshingly simple mind map tool to explore ideas and visualize information. Map them, store them, share them — trusted by millions since 2007.

The MindMeister MCP server connects your MindMeister workspace to your AI assistant. Once authorized, your assistant can:

• Build mind maps from any prompt — turn a topic, outline, or brain dump into a structured visual map

• Search and summarize existing maps so you can bring map insight into any conversation

• Convert documents and notes into maps — upload a file or paste an outline and get a clean, organized structure

• Run planning frameworks visually — SWOT, OKRs, lesson plans, meeting agendas, concept maps, and more

• Share and export maps as view-only links or as PDF, PNG, DOCX, or TXT

Get started fast with our template skills — pre-built workflows for brainstorming, OKR planning, strategic frameworks, lesson plans, team meetings, and more.

Tools

  • mm_attachments_delete
  • mm_attachments_list
  • mm_attachments_upload
  • mm_changes_apply
  • mm_collaborators_list
  • mm_folders_create
  • mm_folders_delete
  • mm_folders_list
  • mm_folders_move
  • mm_folders_rename
  • mm_images_delete
  • mm_images_list
  • mm_images_update
  • mm_images_upload
  • mm_maps_create
  • mm_maps_create_from_template
  • mm_maps_delete
  • mm_maps_duplicate
  • mm_maps_export
  • mm_maps_get
  • mm_maps_list
  • mm_maps_move
  • mm_share_links_create
  • mm_share_links_delete

Only use plugins from developers you trust. Anthropic does not control which tools developers make available and cannot verify that they will work as intended or that they won’t change.

View all plugins

Wispr Flow

Auto-connect

Your meetings, notes, and tasks from Wispr Flow — now native context for Claude.

By Wispr Flow

Add Wispr Flow in Claude (opens in new tab)

Notion

Auto-connect

Connect your Notion workspace to search, update, and power workflows across tools

By Notion

Add Notion in Claude (opens in new tab)

Atlassian

Auto-connect

Search, read and update Jira, Confluence, Bitbucket, Loom and other Atlassian apps with your existing Atlassian permissions.

By Atlassian

Add Atlassian in Claude (opens in new tab)

HubSpot

Auto-connect

CRM context for every answer, insight, and action

By HubSpot

Add HubSpot in Claude (opens in new tab)

Linear

Auto-connect

Manage issues, projects & team workflows in Linear

By Linear (Linear Orbit, Inc.)

Add Linear in Claude (opens in new tab)

Granola

Auto-connect

The AI notepad for meetings, now in Claude. Ask about your notes, transcripts and meeting context.

By Granola

Add Granola in Claude (opens in new tab)