Mintlify

Build beautiful documentation sites with Mintlify. Convert non-markdown files into properly formatted MDX pages, add and modify content with correct component use, and automate documentation updates.

  • Install in
  • Plugin source View source
  • Installs 6,930

The Mintlify plugin gives Claude accurate knowledge of the Mintlify platform and direct access to your project. The plugin gives Claude component syntax and configuration options from precise reference knowledge that covers every Mintlify component, navigation pattern, and configuration setting. Claude can read and edit your content directly through Mintlify's MCP server.

Key capabilities include creating and editing pages with correct MDX and component syntax, restructuring navigation, updating site configuration, and opening pull requests with your changes. A live documentation lookup connects Claude to Mintlify's published docs for real-time reference if the built-in knowledge is ever insufficient to complete a task.

How to use: Ask Claude to help with any Mintlify task and the skill activates automatically. Try prompts like "Update the quickstart guide based on this user feedback", "Set up a changelog", or "Use the mint CLI to get recent user comments and identify any pages to update." For live editing sessions, start with "check out my Mintlify project." Claude will authenticate and open a preview so you can watch changes render in real time.

Other plugins

Frontend Design

Frontend design skill for UI/UX implementation

Superpowers

Core skills library for Claude Code: TDD, debugging, collaboration patterns, and proven techniques

Code Review

Automated code review for pull requests using multiple specialized agents with confidence-based scoring

Context7

Upstash Context7 MCP server for up-to-date documentation lookup. Connects to Context7's hosted remote MCP server (https://mcp.context7.com/mcp) — no local Node.js or npx required — to pull version-specific documentation and code examples directly from source repositories into your LLM context. Authenticate with Context7 when prompted.

Code Simplifier

Agent that simplifies and refines code for clarity, consistency, and maintainability while preserving functionality

Playwright

Browser automation and end-to-end testing MCP server by Microsoft. Enables Claude to interact with web pages, take screenshots, fill forms, click elements, and perform automated browser testing workflows.