Mintlify

Search, read, and edit your documentation

Add to Claude
(opens in new tab)

Connect Mintlify to Claude to keep your documentation accurate and up to date without leaving your conversations. Claude can search across every page, read and edit content directly, and ship changes. Perfect for fixing outdated pages after a product change, reorganizing sections as your product grows, or drafting new content alongside the code it documents.

Tools

  • checkout
  • save
  • discard_session
  • read
  • search
  • list_nodes
  • get_session_state
  • diff
  • edit_page
  • write_page
  • create_node
  • update_node
  • move_node
  • delete_node
  • update_config

Only use plugins from developers you trust. Anthropic does not control which tools developers make available and cannot verify that they will work as intended or that they won’t change.

View all plugins

Vercel

Auto-connect

Analyze, debug, and manage projects and deployments

Add Vercel in Claude (opens in new tab)

Context7

Up-to-date docs for LLMs and AI code editors

Add Context7 in Claude (opens in new tab)

Atlassian

Auto-connect

Search, read and update Jira, Confluence, Bitbucket, Loom and other Atlassian apps with your existing Atlassian permissions.

Add Atlassian in Claude (opens in new tab)

Superpowers

Core skills library for Claude Code: TDD, debugging, collaboration patterns, and proven techniques

Add Superpowers in Claude (opens in new tab)

Supabase

Auto-connect

Manage databases, authentication, and storage

Add Supabase in Claude (opens in new tab)

Linear

Auto-connect

Manage issues, projects & team workflows in Linear

Add Linear in Claude (opens in new tab)