Minutes Conversation Memory

The private, owned conversation-memory layer for AI. Record, transcribe, and search every meeting, voice memo, and dictation entirely on your own machine — nothing uploaded — then let any AI you connect recall it. Plain-markdown output you keep forever; no cloud, no API key, no vendor to outlive.

Add to Claude
(opens in new tab)

Minutes is the private, owned conversation-memory layer. Record meetings, voice memos, and dictation; transcribe them on your own machine; and get structured markdown in `~/meetings/` that policy-aware local tools expose to Claude Desktop, Claude Code, Codex, Gemini CLI, Cursor, OpenCode, Pi, and MCP-compatible clients — no proprietary SDK, no API key. Restricted meetings are excluded from agent results by default; explicit access requires a trusted launch policy, a per-call request, and a durable audit record. Minutes never uploads your audio; meeting text leaves your device only when you explicitly send policy-authorized context to a connected cloud agent or summarizer. When a cloud memory tool gets acquired or subpoenaed, your recordings aren't theirs to hand over. No vendor to outlive — ten years from now, `grep` still works on your corpus.

34 tools • 11 resources • Interactive MCP App dashboard • 6 prompt templates

What you get:

• On-device transcription with sealed local whisper.cpp and optional on-device summarization (Apple Foundation Models on macOS 26+) — your audio never leaves the machine. Retained Parakeet and Apple Speech preferences resolve to Whisper until those helpers support secure byte transport.

• Re-run the AI pass on edited meetings and memos with preview-first output, backup-on-apply writes, and edit-preserving merges.

• A native chat panel that recalls policy-authorized meetings, with token streaming and read-only policy-bound search.

• Dictation that types straight at your cursor, on the same local engine.

• Live sessions that promote into diarized, summarized meetings when you stop.

• Consent provenance in every file, and sensitivity gating agents must respect.

• Diarized speaker labels, structured action items and decisions, and policy-safe search over owned markdown. Cross-meeting relationship answers are rebuilt from bounded live policy-authorized snapshots; compatibility-only derived insight and annotation reads still fail explicitly until their source provenance can be revalidated.

**Before you start.** Minutes runs entirely on your own machine, so it needs the Minutes engine installed locally. The extension normally downloads it for you the first time it runs. If your machine cannot reach the internet, or you are on a platform we do not publish a binary for, install it yourself: on macOS and Windows get the free desktop app from https://useminutes.app, which includes the engine and keeps it updated; on Linux install the CLI from the same page. Until the engine is present the extension still starts and lists its tools, and each tool will tell you what is missing.

Tools

  • start_recording
  • stop_recording
  • get_status
  • list_processing_jobs
  • list_meetings
  • search_meetings
  • get_meeting
  • activity_summary
  • search_context
  • get_moment
  • get_screen_context
  • process_audio
  • add_note
  • consistency_report
  • get_person_profile
  • research_topic
  • start_dictation
  • stop_dictation
  • track_commitments
  • relationship_map
  • list_voices
  • confirm_speaker
  • get_meeting_insights
  • start_live_transcript

Only use plugins from developers you trust. Anthropic does not control which tools developers make available and cannot verify that they will work as intended or that they won’t change.

View all plugins

Google Drive

Search, read, and upload files instantly

By Google

Add Google Drive in Claude (opens in new tab)

Gmail

Draft replies, summarize threads, & search your inbox

By Google

Add Gmail in Claude (opens in new tab)

Google Calendar

Manage your schedule and coordinate meetings effortlessly

By Google

Add Google Calendar in Claude (opens in new tab)

Microsoft 365

Access SharePoint, OneDrive, Outlook, and Teams directly in Claude

By Anthropic

Add Microsoft 365 in Claude (opens in new tab)

Canva

Auto-connect

Search, create, autofill, and export Canva designs

By Canva

Add Canva in Claude (opens in new tab)

Slack

Auto-connect

Send messages, create canvases, and fetch Slack data

By Slack

Add Slack in Claude (opens in new tab)