Miro

Secure access to Miro boards. Read board context, create new boards, generate diagrams, docs, and tables, and turn designs into code from Claude Code.

The Miro plugin connects Claude Code directly to your Miro boards. Point Claude at any board URL and it can read the structure and content, summarize it, turn it into polished deliverables, or generate working code from your designs.

The plugin includes custom skills. Use /miro-browse to explore and summarize what's on a board, /miro-diagram to create and update diagrams, /miro-doc to write documents on the canvas, and /miro-table to build structured tables. For development workflows, /miro-code-spec extracts board content into local spec files for planning and implementation, and /miro-code-review turns any pull request into a visual code review on a board with a file-changes table, architecture diagrams, and summary docs, linked back from the PR. The plugin also includes the Miro connector, which links Claude to your boards through the Miro MCP server with OAuth.

How to use: After connecting your Miro workspace, share a board URL and describe what you need in natural language — the right skill loads automatically. Try prompts like "Summarize the board [board URL]", "Create a flowchart for the login flow", "Extract specs from the board", or "Review PR 123 on the board". The plugin handles authentication, permissions, and board formatting automatically.

Other plugins

Frontend Design

Frontend design skill for UI/UX implementation

Superpowers

Core skills library for Claude Code: TDD, debugging, collaboration patterns, and proven techniques

Code Review

Automated code review for pull requests using multiple specialized agents with confidence-based scoring

Context7

Upstash Context7 MCP server for up-to-date documentation lookup. Connects to Context7's hosted remote MCP server (https://mcp.context7.com/mcp) — no local Node.js or npx required — to pull version-specific documentation and code examples directly from source repositories into your LLM context. Authenticate with Context7 when prompted.

Code Simplifier

Agent that simplifies and refines code for clarity, consistency, and maintainability while preserving functionality

Playwright

Browser automation and end-to-end testing MCP server by Microsoft. Enables Claude to interact with web pages, take screenshots, fill forms, click elements, and perform automated browser testing workflows.