Miro

Access and create new content on Miro boards

Add to Claude
(opens in new tab)

Connect Claude to Miro to summarize existing boards or build new ones from scratch. Run sharper workshops, sprint planning, and product strategy sessions with Claude-generated layouts, frames, sticky notes, images, docs, diagrams, tables, and more.

Key use cases:

• Summarize and search boards: Drop a board URL into Claude to pull out themes, decisions, and open questions from retros, planning sessions, and strategy maps. Search across every board you have access to.

• Build new boards from scratch: Generate ready-to-run layouts for retros, sprint planning, and product strategy with frames, sticky notes, cards, tables, docs, and images.

• Bring research onto the canvas: Have Claude research a topic — competitors, user feedback, market trends, prior art — and lay the findings out on a fresh board as diagrams, sticky notes, tables, docs, and images, ready to share with your team.

• Visualize complex ideas: Turn a prompt, PR, or spec into architecture, sequence-flow, ERD, or user-journey diagrams directly on the canvas.

• Act on feedback agentically: Read and resolve comments, reply in-thread, and convert scattered team discussion into a clear list of action items right on the board.

Tools

  • board_list_items
  • context_explore
  • context_get
  • diagram_create
  • diagram_get_dsl
  • doc_create
  • doc_get
  • doc_update
  • image_get_data
  • image_get_upload_url
  • image_get_url
  • table_create
  • table_list_rows
  • table_sync_rows
  • board_create
  • board_search_boards
  • code_widget_create
  • code_widget_delete
  • code_widget_get
  • code_widget_list_items
  • code_widget_update
  • comment_list_comments
  • comment_reply
  • comment_resolve

Only use plugins from developers you trust. Anthropic does not control which tools developers make available and cannot verify that they will work as intended or that they won’t change.

View all plugins

Adobe

Design, combine, and edit with Adobe pro tools

By Adobe Inc.

Add Adobe in Claude (opens in new tab)

Google Drive

Search, read, and upload files instantly

By Google

Add Google Drive in Claude (opens in new tab)

Microsoft 365

Access SharePoint, OneDrive, Outlook, and Teams directly in Claude

By Anthropic

Add Microsoft 365 in Claude (opens in new tab)

Canva

Auto-connect

Search, create, autofill, and export Canva designs

By Canva

Add Canva in Claude (opens in new tab)

Slack

Auto-connect

Send messages, create canvases, and fetch Slack data

By Slack

Add Slack in Claude (opens in new tab)

Notion

Auto-connect

Connect your Notion workspace to search, update, and power workflows across tools

By Notion

Add Notion in Claude (opens in new tab)