Mixpanel
Anthropic verifiedMixpanel skills for AI coding agents — analytics, dashboards, experiments, lexicon, and tracking implementation. Works with the Mixpanel MCP server or the mixpanel-headless SDK.
Other plugins
Frontend Design
Anthropic verifiedFrontend design skill for UI/UX implementation
Superpowers
Anthropic verifiedCore skills library for Claude Code: TDD, debugging, collaboration patterns, and proven techniques
Code Review
Anthropic verifiedAutomated code review for pull requests using multiple specialized agents with confidence-based scoring
Context7
Anthropic verifiedUpstash Context7 MCP server for up-to-date documentation lookup. Connects to Context7's hosted remote MCP server (https://mcp.context7.com/mcp) — no local Node.js or npx required — to pull version-specific documentation and code examples directly from source repositories into your LLM context. Authenticate with Context7 when prompted.
Code Simplifier
Anthropic verifiedAgent that simplifies and refines code for clarity, consistency, and maintainability while preserving functionality
Playwright
Anthropic verifiedBrowser automation and end-to-end testing MCP server by Microsoft. Enables Claude to interact with web pages, take screenshots, fill forms, click elements, and perform automated browser testing workflows.