Mixpanel

Analyze, query, and manage your Mixpanel data

Add to Claude
(opens in new tab)

Query and analyze your Mixpanel data directly in Claude. Run segmentation, funnel, and retention analyses, explore your event taxonomy, manage Lexicon metadata, analyze session replays, and resolve data quality issues. With Mixpanel as persistent context, Claude can reason about your product data alongside your code, documents, and decisions, across any conversation.

Tools

  • Get-Projects
  • Get-Events
  • Get-Event-Details
  • Get-Property-Names
  • Get-Property-Values
  • Edit-Event
  • Edit-Property
  • Create-Tag
  • Rename-Tag
  • Delete-Tag
  • Dismiss-Issues
  • Get-Issues
  • Get-Lexicon-URL
  • Get-Query-Schema
  • Run-Query
  • Get-Report
  • List-Dashboards
  • Get-Dashboard
  • Create-Dashboard
  • Get-User-Replays-Data

Only use plugins from developers you trust. Anthropic does not control which tools developers make available and cannot verify that they will work as intended or that they won’t change.

View all plugins

PostHog

Auto-connect

Query, analyze, and manage your PostHog insights

By PostHog

Add PostHog in Claude (opens in new tab)

Amplitude

Auto-connect

Search, access, and get insights on your Amplitude data

By Amplitude

Add Amplitude in Claude (opens in new tab)

Pendo

Auto-connect

Connect to Pendo for product and user insights

By Pendo

Add Pendo in Claude (opens in new tab)

Fullstory

Product analytics with receipts. Build segments, compute metrics, and analyze conversions from your Fullstory behavioral data. Then pull the real sessions to back it up.

By Fullstory

Add Fullstory in Claude (opens in new tab)

Enterpret

Get answers from unified feedback of your customers.

By Enterpret Inc

Add Enterpret in Claude (opens in new tab)

Craft.io

Manage your end-to-end product lifecycle - backlog, PRDs, customer feedback, roadmaps, and strategic OKRs - with Claude connected directly to your Craft.io data.

By Craft.io

Add Craft.io in Claude (opens in new tab)