MLflow Skills

Skills for tracing, evaluating, and improving AI agents with MLflow. Supports the full agent improvement loop: instrument → trace → evaluate → iterate → validate.

  • Install in
  • Plugin source View source
  • Installs 60

Instrument, trace, evaluate, and improve AI agents directly from Claude Code using MLflow's open-source observability and evaluation platform. This plugin provides 11 specialized skills that cover the full agent improvement loop — from adding tracing to your code, through systematic evaluation, to targeted issue fixing with regression tests.

Key capabilities include automatic tracing instrumentation for Python and TypeScript across popular frameworks (LangGraph, LangChain, OpenAI, CrewAI, and more), trace analysis and debugging to root-cause agent failures, structured agent evaluation with custom and built-in scorers, and a disciplined fix workflow that writes regression tests before making changes. An intelligent dispatcher skill automatically routes your MLflow requests to the right specialist.

How to use: Ask Claude to work with MLflow naturally — the plugin routes requests to the appropriate skill. Try prompts like: "instrument my agent with MLflow tracing", "evaluate my agent's response quality", "analyze this trace — why did it fail?", "fix this agent issue", or "set up MLflow for my project". You can also use "search MLflow docs for [topic]" to query the official documentation, or "query my MLflow metrics" to fetch aggregated performance data. Requires MLflow 3.8+.

Other plugins

Frontend Design

Frontend design skill for UI/UX implementation

Superpowers

Core skills library for Claude Code: TDD, debugging, collaboration patterns, and proven techniques

Code Review

Automated code review for pull requests using multiple specialized agents with confidence-based scoring

Context7

Upstash Context7 MCP server for up-to-date documentation lookup. Connects to Context7's hosted remote MCP server (https://mcp.context7.com/mcp) — no local Node.js or npx required — to pull version-specific documentation and code examples directly from source repositories into your LLM context. Authenticate with Context7 when prompted.

Code Simplifier

Agent that simplifies and refines code for clarity, consistency, and maintainability while preserving functionality

Playwright

Browser automation and end-to-end testing MCP server by Microsoft. Enables Claude to interact with web pages, take screenshots, fill forms, click elements, and perform automated browser testing workflows.