Mobbin

Give your AI agent 600,000+ real app screens, and the skills to use them. Includes the Mobbin MCP and a skill that redesigns your screen from patterns real apps ship, in your own design system, with the references behind every change.

Other plugins

Frontend Design

Frontend design skill for UI/UX implementation

Superpowers

Core skills library for Claude Code: TDD, debugging, collaboration patterns, and proven techniques

Code Review

Automated code review for pull requests using multiple specialized agents with confidence-based scoring

Context7

Upstash Context7 MCP server for up-to-date documentation lookup. Connects to Context7's hosted remote MCP server (https://mcp.context7.com/mcp) — no local Node.js or npx required — to pull version-specific documentation and code examples directly from source repositories into your LLM context. Authenticate with Context7 when prompted.

Code Simplifier

Agent that simplifies and refines code for clarity, consistency, and maintainability while preserving functionality

Playwright

Browser automation and end-to-end testing MCP server by Microsoft. Enables Claude to interact with web pages, take screenshots, fill forms, click elements, and perform automated browser testing workflows.