Mobbin

Find UI & UX design references

Add to Claude
(opens in new tab)

Mobbin is the industry standard in UI & UX design references for mobile apps, web apps, and websites. The platform serves millions of product builders and designers across the world to help them design better digital experiences. Connect Mobbin with Claude to better research and explore UI & UX design ideas.

Tools

  • search_flows
  • search_screens
  • search_sections

Only use plugins from developers you trust. Anthropic does not control which tools developers make available and cannot verify that they will work as intended or that they won’t change.

View all plugins

Canva

Auto-connect

Search, create, autofill, and export Canva designs

By Canva

Add Canva in Claude (opens in new tab)

Figma

Auto-connect

Generate diagrams and better code from Figma context

By Figma

Add Figma in Claude (opens in new tab)

Frontend Design

Frontend design skill for UI/UX implementation

Skills · anthropics/claude-plugins-official

Add Frontend Design in Claude (opens in new tab)

Adobe

Design, combine, and edit with Adobe pro tools

By Adobe Inc.

Add Adobe in Claude (opens in new tab)

Design

Accelerate design workflows — critique, design system management, UX writing, accessibility audits, research synthesis, and dev handoff. From exploration to pixel-perfect specs.

Skills · anthropics/knowledge-work-plugins

Add Design in Claude (opens in new tab)

vidIQ

Research and create for YouTube, Instagram & TikTok

By vidIQ

Add vidIQ in Claude (opens in new tab)