Moda - Slides and Designs

Fully editable PowerPoints, Meta ads, motion graphics & social.

Add to Claude
(opens in new tab)

Moda gives Claude a real design canvas for presentations, sales collateral, and marketing assets.

Create polished, on-brand work with fully editable text and layers - not flat images or HTML.

Connect Moda, add your brand, and create:

- Presentations that export natively to PowerPoint or Google Slides

- Sales one-pagers, ebooks, reports, and proposals PDFs

- Meta ads, social posts, carousels, images, and banners

- Print-ready flyers, posters, and event collateral

- Websites and landing pages you can edit and publish

- Animated posts, motion graphics and video overlays

Edit any element directly or ask Claude to revise the whole design. Every layer stays under your control, like Figma or Canva. No design skills needed.

Try: "Turn this sales call into a follow-up deck," "Make three Meta ad concepts in our brand," or "Create a one-page PDF from this brief."

Trusted by thousands of teams, from small businesses to large enterprises. Organize your work with team templates, sharing and permissions, and realtime collaboration.

Tools

  • ask_expert
  • brand_create
  • brand_list
  • brand_show
  • brand_update
  • canvas_apply_markup
  • canvas_create
  • canvas_delete
  • canvas_edit
  • canvas_edit_image
  • canvas_import_pages
  • canvas_list
  • canvas_read
  • canvas_screenshot
  • canvas_search
  • canvas_share
  • canvas_update
  • drive_delete
  • drive_organize
  • drive_tree
  • edit_apply
  • edit_read
  • export
  • file_list

Only use plugins from developers you trust. Anthropic does not control which tools developers make available and cannot verify that they will work as intended or that they won’t change.

View all plugins

Adobe

Design, combine, and edit with Adobe pro tools

Add Adobe in Claude (opens in new tab)

Small Business

Pre-built small business workflows to help you run and grow your business. Supports a majority of the tools you already use. You approve every step that touches money or customers. Install and then ask Claude to help you get onboarded.

Add Small Business in Claude (opens in new tab)

Miro

Access and create new content on Miro boards

Add Miro in Claude (opens in new tab)

Google Drive

Search, read, and upload files instantly

Add Google Drive in Claude (opens in new tab)

Microsoft 365

Access SharePoint, OneDrive, Outlook, and Teams directly in Claude

Add Microsoft 365 in Claude (opens in new tab)

Canva

Auto-connect

Search, create, autofill, and export Canva designs

Add Canva in Claude (opens in new tab)