Modal

Train models, build agents, and serve AI applications at scale on Modal

Add to Claude
(opens in new tab)

The Modal connector lets Claude work with your Modal workspace directly.

Claude can run code on GPUs and CPUs, deploy and update apps, start Sandboxes, build images, and move files in and out of Volumes. It can also list your apps, check on running function calls and Sandboxes, and search the Modal docs while it works.

Everything is scoped to the workspace and environments you authorize when you sign in, and usage is billed to that workspace.

Tools

  • modal_docs_fetch
  • modal_docs_list
  • modal_docs_search
  • modal_environment_info
  • modal_exec_bash
  • modal_exec_python

Only use plugins from developers you trust. Anthropic does not control which tools developers make available and cannot verify that they will work as intended or that they won’t change.

View all plugins

PubMed

Search biomedical literature from PubMed

By Anthropic

Add PubMed in Claude (opens in new tab)

athletedata

Connect Garmin, WHOOP, Oura, Apple Health and 40+ apps so Claude can analyse your training, sleep and HRV and send workouts straight to your watch.

By HealthspanOS AG

Add athletedata in Claude (opens in new tab)

Clinical Trials

Access ClinicalTrials.gov data

By Anthropic

Add Clinical Trials in Claude (opens in new tab)

OpenAlex

Search 250M+ research papers, citations and authors

By OurResearch

Add OpenAlex in Claude (opens in new tab)

Hevy

Hevy is a mobile app for tracking gym workouts. Analyse your workouts, build programs and save them to Hevy.

By Hevy Studios S.L.

Add Hevy in Claude (opens in new tab)

bioRxiv

Access bioRxiv and medRxiv preprint data

By Anthropic

Add bioRxiv in Claude (opens in new tab)