Model Builder

DCF, LBO, 3-statement, comps - live in Excel

Add to Claude
(opens in new tab)

What’s included

  • 3-statement-modelComplete, populate and fill out 3-statement financial model templates (Income Statement, Balance Sheet, Cash Flow Statement) . Use when asked to fill out model templates, complete existing model frame…
  • audit-xlsAudit a spreadsheet for formula accuracy, errors, and common mistakes. Scopes to a selected range, a single sheet, or the entire model (including financial-model integrity checks like BS balance, cash…
  • comps-analysisBuild institutional-grade comparable company analyses with operating metrics, valuation multiples, and statistical benchmarking in Excel/spreadsheet format. **Perfect for:** - Public company valuation…
  • dcf-modelReal DCF (Discounted Cash Flow) model creation for equity valuation. Retrieves financial data from SEC filings and analyst reports, builds comprehensive cash flow projections with proper WACC calculat…
  • lbo-modelThis skill should be used when completing LBO (Leveraged Buyout) model templates in Excel for private equity transactions, deal materials, or investment committee presentations. The skill fills in for…
  • xlsx-authorProduce a .xlsx file on disk (headless) instead of driving a live Excel workbook — for managed-agent sessions with no open Office app.

  • model-builderBuilds DCF, LBO, three-statement, and trading-comps models live in Excel from a ticker and assumption set. Use when you need a clean model from scratch — not for updating an existing coverage model (u…
View all plugins

Small Business

Pre-built small business workflows to help you run and grow your business. Supports a majority of the tools you already use. You approve every step that touches money or customers. Install and then ask Claude to help you get onboarded.

Add Small Business in Claude (opens in new tab)

Stripe

Payment processing and financial infrastructure tools

Add Stripe in Claude (opens in new tab)

Google Drive

Search, read, and upload files instantly

Add Google Drive in Claude (opens in new tab)

Microsoft 365

Access SharePoint, OneDrive, Outlook, and Teams directly in Claude

Add Microsoft 365 in Claude (opens in new tab)

Slack

Auto-connect

Send messages, create canvases, and fetch Slack data

Add Slack in Claude (opens in new tab)

Notion

Auto-connect

Connect your Notion workspace to search, update, and power workflows across tools

Add Notion in Claude (opens in new tab)