ModelMancer

Picks the right Claude model and effort for every task and helper agent: best quality at the lowest cost, learning from your outcomes.

Add to Claude
(opens in new tab)

What’s included

register.tsHook
View all plugins

Superpowers

Core skills library for Claude Code: TDD, debugging, collaboration patterns, and proven techniques

Add Superpowers in Claude (opens in new tab)

Atlassian

Auto-connect

Search, read and update Jira, Confluence, Bitbucket, Loom and other Atlassian apps with your existing Atlassian permissions.

Add Atlassian in Claude (opens in new tab)

Supabase

Auto-connect

Manage databases, authentication, and storage

Add Supabase in Claude (opens in new tab)

ElevenLabs

Manage your ElevenAgents voice agents in your chat

Add ElevenLabs in Claude (opens in new tab)

Vercel

Auto-connect

Analyze, debug, and manage projects and deployments

Add Vercel in Claude (opens in new tab)

Linear

Auto-connect

Manage issues, projects & team workflows in Linear

Add Linear in Claude (opens in new tab)