Modern Web Guidance

Keep your coding agent up to date with the latest web best practices

Modern Web Guidance embeds up-to-date web platform expertise directly into your coding agent's context. Backed by the Google Chrome team, it covers 102 modern web features across CSS & Layout, HTML & DOM, and JavaScript & APIs, plus 129 real-world developer use cases spanning accessibility, forms, performance, and UI components. The plugin steers your agent toward native browser APIs and modern standards instead of legacy patterns or unnecessary dependencies.

The skill uses an offline, CPU-efficient search model to find relevant guides — no API keys required. It distinguishes between "Baseline Widely available" features that need no fallbacks and newer features that require progressive enhancement, providing nuanced fallback recommendations for each. Evaluation results show agents improve from roughly 50–57% accuracy without guidance to 78–88% with it.

How to use: The skill activates automatically when your agent works on web UI, layout, scroll/motion features, performance optimization, or Web APIs. You can also invoke it directly:

  • Ask your agent to implement a feature — e.g., "Add a popover menu using modern web APIs" — and the skill will search for and retrieve the latest best-practice guide before writing code.
  • Use /modern-web-guidance to explicitly trigger a search for guidance on a specific web feature or use case.
  • Ask about specific modern features like View Transitions, Container Queries, Popover API, Anchor Positioning, or scroll-driven animations, and the agent will consult the latest standards-based patterns.

Works across frameworks (React, Vue, Angular) by adapting framework-agnostic guidance to your specific setup. Runs entirely offline with no external API calls — anonymous telemetry can be disabled via DISABLE_TELEMETRY=1.

Other plugins

Frontend Design

Craft production-grade frontends with distinctive design. Generates polished code that avoids generic AI aesthetics.

Claude learns brainstorming, subagent development with code review, debugging, TDD, and skill authoring through Superpowers.

Code Review

AI code review with specialized agents and confidence-based filtering for pull requests

Upstash Context7 MCP server for live docs lookup. Pull version-specific docs and code examples from source repos into LLM context.

Code Simplifier

Code clarity agent: simplifies and refines recently modified code while preserving functionality and consistency.

Browser automation and end-to-end testing MCP server by Microsoft. Enables Claude to interact with web pages, take screenshots, fill forms, and automate testing workflows.