Modify Your Claude Code Desktop by MakeBox

Customize how Claude Code looks in the Claude desktop app: 39 themes with moving backgrounds, or your own design with your colors, logo, sound, buttons and links. This plugin is a mod: it loads its own code inside Claude Code.

Add to Claude
(opens in new tab)
  • Developer tierVerified plugins come from developers whose identity Anthropic has verified. Learn more. Verified
  • Made by MakeBox AI
  • Categories Claude settings

What’s included

  • personalizeGuides a person step by step through Modify Your Claude Code Desktop by MakeBox, from connecting this computer to choosing a ready design and building their own theme, moving background, buttons and l…

  • register.tsx
View all plugins

Desktop Commander

MCP server for terminal commands, process management, and file operations across text, code, PDF, DOCX, Excel, images, and structured data.

Add Desktop Commander in Claude (opens in new tab)

Plugin Management

Create, customize, and manage plugins tailored to your organization's tools and workflows. Configure MCP servers, adjust plugin behavior, and adapt templates to match how your team works.

Add Plugin Management in Claude (opens in new tab)

Hookify

Easily create hooks to prevent unwanted behaviors by analyzing conversation patterns

Add Hookify in Claude (opens in new tab)

Lawve AI

Discover expert-written skills for legal work

Add Lawve AI in Claude (opens in new tab)

Provision direct cloud access (Vertex AI, Bedrock, Azure AI Foundry, or LLM gateway) for the Claude Office add-in. Generates the customized add-in manifest, walks through Azure admin consent, and writes per-user config via Microsoft Graph extension attributes.

Add Claude for Microsoft 365 Install in Claude (opens in new tab)

pg-aiguide

Search pg and Tiger docs, learn database skills

Add pg-aiguide in Claude (opens in new tab)