Mollie

Online and in-person payments, subscriptions, funding, reconciliation, and fraud prevention – so growth never means more providers.

Add to Claude
(opens in new tab)

The Mollie MCP server turns the Mollie API into a toolkit AI agents can use fluently – handling payments, subscriptions, and account data, while instantly searching Mollie's documentation and support library for accurate answers on demand.

Tools

  • AggregatePaymentLinks
  • AggregatePayments
  • CancelSubscription
  • CreateCapture
  • CreateCustomer
  • CreateMandate
  • CreatePayment
  • CreatePaymentForCustomer
  • CreatePaymentLink
  • CreateSalesInvoice
  • CreateSubscription
  • CreateWebhook
  • GetBalance
  • GetBalanceReport
  • GetCapture
  • GetClientDocs
  • GetInvoice
  • GetMandate
  • GetNextSettlement
  • GetOpenSettlement
  • GetOrganizationDetails
  • GetPayment
  • GetPaymentLink
  • GetPaymentMethod

Only use plugins from developers you trust. Anthropic does not control which tools developers make available and cannot verify that they will work as intended or that they won’t change.

View all plugins

Intuit QuickBooks

Categorize bank transactions, reconcile accounts, send invoices, and run reports with QuickBooks in Claude.

By Intuit QuickBooks

Add Intuit QuickBooks in Claude (opens in new tab)

Intuit Accountant Suite

Beta

Categorize, reconcile, close and report on QuickBooks client books, built for accounting and bookkeeping firms.

By Intuit QuickBooks

Add Intuit Accountant Suite in Claude (opens in new tab)

Pennylane

Ask Claude about your Pennylane data: invoices, bank transactions, ledger, financial statements and VAT, read-only.

By Pennylane

Add Pennylane in Claude (opens in new tab)

AnythingMCP

Connect Claude to SAP, weclapp, DATEV, Odoo, Etsy, Shopware, Billbee, Sendcloud, Deutsche Bahn, Telegram, Bundesbank & 180+ business APIs — or turn any REST, SOAP, GraphQL or SQL API into MCP tools.

By helpcode.ai

Add AnythingMCP in Claude (opens in new tab)

Gemini

Connect AI assistants to live crypto markets, prediction markets, your trading accounts, all through our secure read-only plugin

By Gemini Space Station, LLC

Add Gemini in Claude (opens in new tab)

etoro

etoro. Where Our Collective Intelligence Meets Your Claude

By etoro

Add etoro in Claude (opens in new tab)