monday.com

monday.com project management & CRM for projects, tasks, portfolios, boards, workflows, milestones, dependencies, forms, dashboards, cross-project portfolio status, and critical paths.

Add to Claude
(opens in new tab)

The monday.com AI Connector brings core platform capabilities directly to agents and AI assistants. It supports searching boards, creating and updating items and columns, assigning owners, setting timelines, and posting updates — enabling a wide range of work management and CRM use cases across teams and departments.

Teams of people and agents use monday.com as a task tracker and project tracking hub: planning campaigns and events, tracking milestones, dependencies, and workload, managing approval workflows and request intake, and sharing status updates across projects and portfolios — as well as a CRM for managing leads, contacts, and deals.

Beyond day-to-day work management, the connector lets agents answer questions using monday.com's official knowledge base, plan and build automations and multi-step workflows, run and save reusable code actions, and configure other monday.com agents.

Agents can convert meeting content into meeting tasks, create a campaign brief, produce a sprint summary, perform request triage, monitor SLA performance, and surface overdue work, at-risk work, and deadline risk across monday.com boards, items, owners, projects, and portfolios.

Tools

  • create_items_and_tasks
  • create_workflows_and_approvals
  • create_dashboards_and_portfolios
  • create_notifications_and_updates
  • create_forms_and_intake
  • get_board_and_project_status_insights
  • update_items_owners_and_status
  • create_boards_and_projects
  • get_board_items
  • list_users_and_teams
  • get_updates
  • create_update
  • list_automations
  • move_object
  • create_workspace
  • create_folder
  • list_workspaces
  • get_user_context
  • search
  • create-sequence
  • get-timeline-items
  • create-timeline-item
  • manage_agent
  • get_monday_knowledge

Only use plugins from developers you trust. Anthropic does not control which tools developers make available and cannot verify that they will work as intended or that they won’t change.

View all plugins

Atlassian

Auto-connect

Search, read and update Jira, Confluence, Bitbucket, Loom and other Atlassian apps with your existing Atlassian permissions.

By Atlassian

Add Atlassian in Claude (opens in new tab)

HubSpot

Auto-connect

CRM context for every answer, insight, and action

By HubSpot

Add HubSpot in Claude (opens in new tab)

Linear

Auto-connect

Manage issues, projects & team workflows in Linear

By Linear (Linear Orbit, Inc.)

Add Linear in Claude (opens in new tab)

ClickUp

Auto-connect

Project management & collaboration for teams & agents

By ClickUp

Add ClickUp in Claude (opens in new tab)

Google Drive

Search, read, and upload files instantly

By Google

Add Google Drive in Claude (opens in new tab)

Microsoft 365

Access SharePoint, OneDrive, Outlook, and Teams directly in Claude

By Anthropic

Add Microsoft 365 in Claude (opens in new tab)