monday.com

The official monday.com plugin for Claude Cowork. Manage boards, items, docs, and forms across work management, CRM, dev, service, and campaigns. Full read and write access via OAuth.

Bring your monday.com work into every Cowork conversation. Manage tasks, surface project status, collaborate on docs with live data, and build forms - across work management, CRM, dev and service. All through natural language, secured with OAuth.

How to use: Ask in plain language. Try:

  • "What's overdue on my sprint board - show a status breakdown and flag any blockers"
  • "Create a project tracker for the product launch with groups for Planning, In Progress, Review, and Done"
  • "Add a high-priority task to the tracker, assign it to me, and move it to In Progress"
  • "Summarize this week's activity on the Product board and flag anything that's stuck"
  • "Build a request form for the design team - project name, deadline, and type of asset needed"

Other plugins

Slack

Slack AI tools for users and developers: interact with your workspace via the Slack MCP server and use skills to develop Slack apps.

Data

Write SQL, explore datasets, and generate insights faster. Build visualizations and dashboards, and turn raw data into clear stories for stakeholders.

Adobe

Brings together Adobe Creative Cloud tools for images, vectors, design, and video. Edit multiple assets at once, adapt for different platforms, and complete multi-step creative workflows for polished results.

ZoomInfo

Search companies and contacts, enrich leads, find lookalikes, and get AI-ranked contact recommendations. Pre-built skills chain multiple ZoomInfo tools into complete B2B sales workflows.

Apollo

Prospect, enrich leads, load outreach sequences, and query sales analytics with Apollo.io — one-click MCP server integration for Claude Code and Cowork.

Dropbox

The Dropbox plugin for Claude connects your Dropbox files directly to Claude, so you can search, organize, save generated content, and create sharing links without switching tools. It respects your existing Dropbox permissions, and Claude only works with files you already have access to.