monday CRM

Run your monday CRM in plain language. Build a pipeline from scratch, start the day with a ranked deal briefing, spin up a forecast dashboard, audit board health, clean up messy data in bulk, and turn meeting notes into deal updates. Every skill writes back into monday as a real update, doc, or dashboard. Built on the official monday MCP connector.

  • Install in
  • Plugin source View source
  • Installs 247

Run your monday CRM in plain language. Build a pipeline from scratch, start the day with a ranked deal briefing, spin up a forecast dashboard, audit board health, clean up messy data in bulk, and turn meeting notes into deal updates. Every skill writes back into monday as a real update, doc, or dashboard. Built on the official monday MCP connector.

Other plugins

Frontend Design

Frontend design skill for UI/UX implementation

Superpowers

Core skills library for Claude Code: TDD, debugging, collaboration patterns, and proven techniques

Code Review

Automated code review for pull requests using multiple specialized agents with confidence-based scoring

Context7

Upstash Context7 MCP server for up-to-date documentation lookup. Connects to Context7's hosted remote MCP server (https://mcp.context7.com/mcp) — no local Node.js or npx required — to pull version-specific documentation and code examples directly from source repositories into your LLM context. Authenticate with Context7 when prompted.

Code Simplifier

Agent that simplifies and refines code for clarity, consistency, and maintainability while preserving functionality

Playwright

Browser automation and end-to-end testing MCP server by Microsoft. Enables Claude to interact with web pages, take screenshots, fill forms, click elements, and perform automated browser testing workflows.