Moneytree

Explore your financial data through conversation

Add to Claude
(opens in new tab)

Connect Moneytree to Claude to bring all your finances into one place, ready to explore by asking.

- Track spending and save: See exactly where your money goes across every account, and cut back on what you don't need.

- Plan ahead with confidence: Know whether you're on track to stay financially healthy, and prepare for the milestones that matter, from marriage to kids to retirement.

- Make the most of your investments: See how your portfolio is performing, then explore how rebalancing could change your risk and return.

- Keep sight of the whole picture: Never miss the small things, like a subscription that quietly gets more expensive over time.

Tools

  • list-accounts
  • list-balances
  • list-categories
  • list-institutions
  • list-investments
  • list-transactions
  • list-unusual-transactions
  • list-utilities-insights

Only use plugins from developers you trust. Anthropic does not control which tools developers make available and cannot verify that they will work as intended or that they won’t change.

View all plugins

Intuit QuickBooks

Categorize bank transactions, reconcile accounts, send invoices, and run reports with QuickBooks in Claude.

Add Intuit QuickBooks in Claude (opens in new tab)

Intuit Accountant Suite

Beta

Categorize, reconcile, close and report on QuickBooks client books, built for accounting and bookkeeping firms.

Add Intuit Accountant Suite in Claude (opens in new tab)

Pennylane

Ask Claude about your Pennylane data: invoices, bank transactions, ledger, financial statements and VAT, read-only.

Add Pennylane in Claude (opens in new tab)

AnythingMCP

Connect Claude to SAP, weclapp, DATEV, Odoo, Etsy, Shopware, Billbee, Sendcloud, Deutsche Bahn, Telegram, Bundesbank & 180+ business APIs — or turn any REST, SOAP, GraphQL or SQL API into MCP tools.

Add AnythingMCP in Claude (opens in new tab)

Gemini

Connect AI assistants to live crypto markets, prediction markets, your trading accounts, all through our secure read-only plugin

Add Gemini in Claude (opens in new tab)

etoro

etoro. Where Our Collective Intelligence Meets Your Claude

Add etoro in Claude (opens in new tab)