MongoDB

Official Claude plugin for MongoDB (MCP Server + Skills). Connect to databases, explore data, manage collections, opt...

  • Install in
  • Installs 8,702

Official Claude plugin for MongoDB (MCP Server + Skills). Connect to databases, explore data, manage collections, optimize queries, generate reliable code, implement best practices, develop advanced features, and more.

View all plugins

Google Drive

Search, read, and upload files instantly

Add Google Drive in Claude (opens in new tab)

Gmail

Draft replies, summarize threads, & search your inbox

Add Gmail in Claude (opens in new tab)

Google Calendar

Manage your schedule and coordinate meetings effortlessly

Add Google Calendar in Claude (opens in new tab)

Microsoft 365

Access SharePoint, OneDrive, Outlook, and Teams directly in Claude

Add Microsoft 365 in Claude (opens in new tab)

Canva

Auto-connect

Search, create, autofill, and export Canva designs

Add Canva in Claude (opens in new tab)

Slack

Auto-connect

Send messages, create canvases, and fetch Slack data

Add Slack in Claude (opens in new tab)