MongoDB Atlas

Manage MongoDB Atlas resources and read & write cluster data

Add to Claude
(opens in new tab)

Manage MongoDB Atlas and query your data directly through Claude. Connect to any MongoDB cluster or Atlas project to run queries and aggregations, inspect schemas and indexes, and read/write documents - all through natural language.

Key features:

* Query and manage data - Run finds, aggregations, and counts; insert, update, or delete documents; create collections and indexes.

* Manage Atlas infrastructure - Create and upgrade clusters, manage database users and IP access lists, and inspect cluster metadata across your projects and organizations.

* Optimize performance - Get index suggestions, schema recommendations, and slow query analysis from the Atlas Performance Advisor.

* Build streaming pipelines - Create, monitor, and manage Atlas Stream Processing workspaces, connections, and processors.

* Search MongoDB knowledge - Query official MongoDB documentation and expert guidance directly from the assistant knowledge base.

Tools

  • aggregate
  • aggregate-db
  • atlas-create-access-list
  • atlas-create-cluster
  • atlas-create-db-user
  • atlas-create-free-cluster
  • atlas-create-project
  • atlas-get-performance-advisor
  • atlas-inspect-access-list
  • atlas-inspect-cluster
  • atlas-list-alerts
  • atlas-list-clusters
  • atlas-list-db-users
  • atlas-list-orgs
  • atlas-list-projects
  • atlas-load-sample-dataset
  • atlas-pause-resume-cluster
  • atlas-streams-build
  • atlas-streams-discover
  • atlas-streams-manage
  • atlas-streams-teardown
  • atlas-upgrade-cluster
  • collection-indexes
  • collection-schema

Only use plugins from developers you trust. Anthropic does not control which tools developers make available and cannot verify that they will work as intended or that they won’t change.

View all plugins

Supabase

Auto-connect

Manage databases, authentication, and storage

By Supabase

Add Supabase in Claude (opens in new tab)

Vercel

Auto-connect

Analyze, debug, and manage projects and deployments

By Vercel

Add Vercel in Claude (opens in new tab)

Cloudflare

Build websites and applications, and manage your Cloudflare account

By Cloudflare

Add Cloudflare in Claude (opens in new tab)

Netlify

Create, deploy, manage, and secure websites on Netlify.

By Netlify

Add Netlify in Claude (opens in new tab)

Context7

Up-to-date docs for LLMs and AI code editors

By Context7

Add Context7 in Claude (opens in new tab)

Datadog

Auto-connect

Debug and resolve issues using Datadog telemetry

By Datadog

Add Datadog in Claude (opens in new tab)