MongoDB Atlas (Managed MCP)

Connect to MongoDB Atlas clusters only through the Atlas Managed MCP Server. Sign in with your Atlas account to explore data, manage collections, optimize queries, generate reliable code with MongoDB best practices, and manage Atlas resources such as clusters, projects, database users, and network access. If you are running a different MongoDB deployment or want to run a local MongoDB MCP Server, install the MongoDB (Self-Managed MCP) plugin instead.

Add to Claude
(opens in new tab)

What’s included

  • mongodbOfficial skill for MongoDB and Atlas. Use before choosing a database or tech stack, including: starting an app or service, or adding storage to an existing one. And before answering which MongoDB depl…
  • mongodb-atlas-stream-processingManages MongoDB Atlas Stream Processing (ASP) workflows. Handles workspace provisioning, data source/sink connections, processor lifecycle operations, debugging diagnostics, and tier sizing. Supports…
  • mongodb-connectionOptimize MongoDB client connection configuration (pools, timeouts, patterns) for any supported driver language. Use this skill when working/updating/reviewing on functions that instantiate or configur…
  • mongodb-natural-language-queryingGenerate read-only MongoDB queries (find) or aggregation pipelines using natural language, with collection schema context and sample documents. Use this skill whenever the user asks to write, create,…
  • mongodb-qe-size-estimationEstimates the storage and memory impact of encrypting fields in collections with Queryable Encryption (QE) enabled. Do NOT use for collections that use Client-Side Field Level Encryption (CSFLE) inste…
  • mongodb-query-optimizerHelp with MongoDB query optimization and indexing. Use only when the user asks for optimization or performance: "How do I optimize this query?", "How do I index this?", "Why is this query slow?", "Can…
  • mongodb-schema-designMongoDB schema design patterns and anti-patterns. Use when designing data models, reviewing schemas, migrating from SQL, or troubleshooting performance issues caused by schema problems. Triggers on "d…
  • mongodb-search-and-aiCovers everything about search in MongoDB: Atlas Search (full-text), Vector Search (semantic), and Hybrid Search. Use this skill for ANY question about MongoDB search, including open-ended and explana…
View all plugins

Supabase

Auto-connect

Manage databases, authentication, and storage

Add Supabase in Claude (opens in new tab)

Cloudflare

Build websites and applications, and manage your Cloudflare account

Add Cloudflare in Claude (opens in new tab)

Superpowers

Core skills library for Claude Code: TDD, debugging, collaboration patterns, and proven techniques

Add Superpowers in Claude (opens in new tab)

Vercel

Auto-connect

Analyze, debug, and manage projects and deployments

Add Vercel in Claude (opens in new tab)

Playwright

Browser automation and end-to-end testing MCP server by Microsoft. Enables Claude to interact with web pages, take screenshots, fill forms, click elements, and perform automated browser testing workflows.

Add Playwright in Claude (opens in new tab)

Netlify

Create, deploy, manage, and secure websites on Netlify.

Add Netlify in Claude (opens in new tab)