MongoDB (Self-Managed MCP)

Connect to any MongoDB deployment (Community, Enterprise Advanced, local dev container via Atlas CLI or Atlas clusters) through a self-managed MongoDB MCP Server using your connection string. Explore data, manage collections, optimize queries, and generate reliable code with MongoDB best practices.

Add to Claude
(opens in new tab)

What’s included

  • MongoDBRuns on your computer

  • mongodb-atlas-stream-processingManages MongoDB Atlas Stream Processing (ASP) workflows. Handles workspace provisioning, data source/sink connections, processor lifecycle operations, debugging diagnostics, and tier sizing. Supports…
  • mongodb-connectionOptimize MongoDB client connection configuration (pools, timeouts, patterns) for any supported driver language. Use this skill when working/updating/reviewing on functions that instantiate or configur…
  • mongodb-mcp-setupGuide users through configuring key MongoDB MCP server options. Use this skill when a user has the MongoDB MCP server installed but hasn't configured the required environment variables, or when they a…
  • mongodb-natural-language-queryingGenerate read-only MongoDB queries (find) or aggregation pipelines using natural language, with collection schema context and sample documents. Use this skill whenever the user asks to write, create,…
  • mongodb-query-optimizerHelp with MongoDB query optimization and indexing. Use only when the user asks for optimization or performance: "How do I optimize this query?", "How do I index this?", "Why is this query slow?", "Can…
  • mongodb-schema-designMongoDB schema design patterns and anti-patterns. Use when designing data models, reviewing schemas, migrating from SQL, or troubleshooting performance issues caused by schema problems. Triggers on "d…
  • mongodb-search-and-aiGuides MongoDB users through implementing and optimizing Atlas Search (full-text), Vector Search (semantic), and Hybrid Search solutions. Use this skill when users need to build search functionality f…
View all plugins

Supabase

Auto-connect

Manage databases, authentication, and storage

Add Supabase in Claude (opens in new tab)

Cloudflare

Build websites and applications, and manage your Cloudflare account

Add Cloudflare in Claude (opens in new tab)

Superpowers

Core skills library for Claude Code: TDD, debugging, collaboration patterns, and proven techniques

Add Superpowers in Claude (opens in new tab)

Playwright

Browser automation and end-to-end testing MCP server by Microsoft. Enables Claude to interact with web pages, take screenshots, fill forms, click elements, and perform automated browser testing workflows.

Add Playwright in Claude (opens in new tab)

Lovable

Auto-connect

Build, iterate, inspect, and deploy Lovable apps

Add Lovable in Claude (opens in new tab)

Notion

Auto-connect

Connect your Notion workspace to search, update, and power workflows across tools

Add Notion in Claude (opens in new tab)