Monk

MCP Server for interacting with Monk Finance Platform

Add to Claude
(opens in new tab)

The Monk MCP server enables AI assistants to connect directly to your Monk instance to get work done with natural language – checking balances, verifying collections, and more. It provides tools for querying and interacting with your data, with configurability and permissions enforced by security roles.

The server maintains control through authenticate, authorization, and risk mitigation features.

Tools

  • get_customer
  • get_invoice
  • get_invoice_conversation
  • list_ar_conversations
  • list_customer_balances
  • list_customers
  • list_invoices
  • list_organizations
  • get_customer_by_stripe_id
  • get_customer_activity

Only use plugins from developers you trust. Anthropic does not control which tools developers make available and cannot verify that they will work as intended or that they won’t change.

View all plugins

Stripe

Payment processing and financial infrastructure tools

Add Stripe in Claude (opens in new tab)

Retiring January 2027. Send QuickBooks invoices, estimates, payment links; get reports, bills, customers, leads, payroll, benchmarks and loans. Move to Intuit QuickBooks to keep working in Claude.

Add [Retiring] Intuit QuickBooks in Claude (opens in new tab)

Small Business

Pre-built small business workflows to help you run and grow your business. Supports a majority of the tools you already use. You approve every step that touches money or customers. Install and then ask Claude to help you get onboarded.

Add Small Business in Claude (opens in new tab)

Xero

Access your Xero financials from any conversation

Add Xero in Claude (opens in new tab)

NetSuite

Connect Claude to NetSuite data for analysis & insights

Add NetSuite in Claude (opens in new tab)

freee

freeeの各種プロダクトへのデータ下書作成、自動登録、登録済みデータの分析 / Draft, register, and analyze data across freee products

Add freee in Claude (opens in new tab)