Monta

Operate EV charging infrastructure through the Monta API. Connects Claude to Monta's hosted MCP server so you can list sites and charge points, inspect charges and their cost breakdowns, pull charger and utilisation reports, investigate failed or stuck sessions, and manage teams, price groups, and webhooks. Requires Monta API credentials (Client ID and Client Secret) created in Monta Hub. Run /monta:setup after installing.

Add to Claude
(opens in new tab)

What’s included

  • Monta APIConnects to partner-api-mcp.monta.app

  • monta-apiCore knowledge for working with the Monta API through the Monta MCP tools. Use whenever the user asks about Monta, EV charge points, chargers, charging sessions, sites, teams, wallets, price groups, c…
  • monta-charger-troubleshootingFind out why a Monta charge point is failing by asking Monta AI about it. Use when the user asks why a charger, charge point or charging station fails, won't charge, keeps stopping, delivers no energy…
  • monta-charging-operationsStep-by-step workflows for EV charging operators using Monta. Use when the user wants to investigate a failed, stuck, or zero-kWh charge, check why a charger is offline or in error, pull site or charg…
  • setupConnect Claude to the Monta API and verify the connection. Use when the user installs the Monta plugin, runs /monta:setup, asks how to get Monta API credentials, or when Monta tools are missing, retur…

  • /charge-pointDeep dive on one Monta charge point: status, connectors, recent charges, statistics, and logs
  • /charge-pointsList Monta charge points with their current state, optionally filtered by site, team, or state
  • /charger-reportPull the Monta charger report (sessions and kWh per charge point) for a team and period and summarise it
  • /chargesShow recent Monta charging sessions for a period with a summary of energy, revenue, and failures
  • /diagnoseAsk Monta AI why a charge point is failing, from its recent failed and zero-energy charges
  • /helpShow what the Monta plugin can do, grouped by area, with example prompts
View all plugins

Small Business

Pre-built small business workflows to help you run and grow your business. Supports a majority of the tools you already use. You approve every step that touches money or customers. Install and then ask Claude to help you get onboarded.

Add Small Business in Claude (opens in new tab)

Supabase

Auto-connect

Manage databases, authentication, and storage

Add Supabase in Claude (opens in new tab)

Vercel

Auto-connect

Analyze, debug, and manage projects and deployments

Add Vercel in Claude (opens in new tab)

Datadog

Auto-connect

Debug and resolve issues using Datadog telemetry

Add Datadog in Claude (opens in new tab)

Atlassian

Auto-connect

Search, read and update Jira, Confluence, Bitbucket, Loom and other Atlassian apps with your existing Atlassian permissions.

Add Atlassian in Claude (opens in new tab)

HubSpot

Auto-connect

CRM context for every answer, insight, and action

Add HubSpot in Claude (opens in new tab)