Monte Carlo

Data & AI observability

Add to Claude
(opens in new tab)

The Monte Carlo MCP server gives Claude direct access to your data & AI observability platform. Query alerts, explore lineage, create monitors, and evaluate AI agent performance across your entire data stack.

Tools

  • getAlerts
  • updateAlert
  • setAlertOwner
  • createOrUpdateAlertComment
  • search
  • getTable
  • getQueriesForTable
  • getQueryData
  • getAssetLineage
  • getDownstreamBiReports
  • getMonitors
  • getAudiences
  • createValidationMonitorMac
  • createMetricMonitorMac
  • createComparisonMonitorMac
  • createCustomSqlMonitorMac
  • getUseCases
  • getUseCaseTableSummary
  • getUseCaseTables
  • createCustomDashboardWidget
  • testConnection
  • getDomains
  • getUser
  • getCurrentTime

Only use plugins from developers you trust. Anthropic does not control which tools developers make available and cannot verify that they will work as intended or that they won’t change.

View all plugins

Supabase

Auto-connect

Manage databases, authentication, and storage

By Supabase

Add Supabase in Claude (opens in new tab)

Google Cloud BigQuery

BigQuery: Advanced analytical insights for agents

By Google

Add Google Cloud BigQuery in Claude (opens in new tab)

Notion

Auto-connect

Connect your Notion workspace to search, update, and power workflows across tools

By Notion

Add Notion in Claude (opens in new tab)

ElevenLabs

Manage your ElevenAgents voice agents in your chat

By ElevenLabs

Add ElevenLabs in Claude (opens in new tab)

Vercel

Auto-connect

Analyze, debug, and manage projects and deployments

By Vercel

Add Vercel in Claude (opens in new tab)

monday.com

Auto-connect

monday.com project management & CRM for projects, tasks, portfolios, boards, workflows, milestones, dependencies, forms, dashboards, cross-project portfolio status, and critical paths.

By monday.com

Add monday.com in Claude (opens in new tab)