Month End Closer

Accruals, roll-forwards, variance commentary

Add to Claude
(opens in new tab)

What’s included

  • accrual-scheduleBuild the period-end accrual schedule — for each accrual, compute the entry, cite the support, and draft the JE. Use during month-end close; the JE is a draft for controller approval, not a posting.
  • audit-xlsAudit a spreadsheet for formula accuracy, errors, and common mistakes. Scopes to a selected range, a single sheet, or the entire model (including financial-model integrity checks like BS balance, cash…
  • roll-forwardBuild a roll-forward schedule for a balance-sheet account — beginning balance plus activity less reversals equals ending balance, with each component tied to GL. Use for month-end close packages and a…
  • variance-commentaryWrite flux commentary for every P&L and balance-sheet line over threshold — current vs prior period and vs budget, with the driver explained from underlying activity. Use for the month-end close packa…
  • xlsx-authorProduce a .xlsx file on disk (headless) instead of driving a live Excel workbook — for managed-agent sessions with no open Office app.

  • month-end-closerRuns the month-end close for an entity — accruals, roll-forwards, and variance commentary — and stages the close package for controller sign-off. Use for period-end close; not for daily reconciliation…
View all plugins

Small Business

Pre-built small business workflows to help you run and grow your business. Supports a majority of the tools you already use. You approve every step that touches money or customers. Install and then ask Claude to help you get onboarded.

Add Small Business in Claude (opens in new tab)

Stripe

Payment processing and financial infrastructure tools

Add Stripe in Claude (opens in new tab)

Google Drive

Search, read, and upload files instantly

Add Google Drive in Claude (opens in new tab)

Microsoft 365

Access SharePoint, OneDrive, Outlook, and Teams directly in Claude

Add Microsoft 365 in Claude (opens in new tab)

Slack

Auto-connect

Send messages, create canvases, and fetch Slack data

Add Slack in Claude (opens in new tab)

Notion

Auto-connect

Connect your Notion workspace to search, update, and power workflows across tools

Add Notion in Claude (opens in new tab)