Morning Consult

Global market intelligence: brands, economy & politics

Add to Claude
(opens in new tab)

Put Morning Consult intelligence to work in the AI tools your teams already use. Ask questions across syndicated brand, audience, industry, and economic data, alongside your custom research conducted with Morning Consult.

Get direct, on-demand answers without waiting for manual data pulls. Analyze trends, compare markets and consumer groups, and layer Morning Consult insights with internal data available in your AI environment.

Every answer is grounded in real survey data, with sample sizes and methodology included, helping your teams make faster decisions and get more value from the data and research that you already trust.

Tools

  • morningconsult_active_tenant
  • morningconsult_data
  • morningconsult_datasources
  • morningconsult_list_tenants
  • morningconsult_query
  • morningconsult_search_metrics
  • morningconsult_search_questions
  • morningconsult_set_active_tenant

Only use plugins from developers you trust. Anthropic does not control which tools developers make available and cannot verify that they will work as intended or that they won’t change.

View all plugins

Notion

Auto-connect

Connect your Notion workspace to search, update, and power workflows across tools

By Notion

Add Notion in Claude (opens in new tab)

HubSpot

Auto-connect

CRM context for every answer, insight, and action

By HubSpot

Add HubSpot in Claude (opens in new tab)

ClickUp

Auto-connect

Project management & collaboration for teams & agents

By ClickUp

Add ClickUp in Claude (opens in new tab)

Wispr Flow

Auto-connect

Your meetings, notes, and tasks from Wispr Flow — now native context for Claude.

By Wispr Flow

Add Wispr Flow in Claude (opens in new tab)

Google Cloud BigQuery

BigQuery: Advanced analytical insights for agents

By Google

Add Google Cloud BigQuery in Claude (opens in new tab)

Gmail

Draft replies, summarize threads, & search your inbox

By Google

Add Gmail in Claude (opens in new tab)