Morningstar

The Morningstar plugin enables financial analysis using Morningstar's proprietary data and research through the Morningstar MCP server.

Add to Claude
(opens in new tab)

What’s included

  • datapoint-finderFinds official Morningstar datapoint names using topic-organized buckets. Use when the user asks to find, browse, or name a datapoint — e.g. "what's the datapoint for expense ratio", "find the datapoi…
  • fund-comparisonCompares exactly 2 funds or ETFs using a structural-first Morningstar analysis. Starts with a Markdown structural snapshot, supports targeted follow-up analysis, and can generate a self-contained HTML…
  • fund-screenerUse when screening funds or ETFs by Morningstar category, ratings, fees, assets, returns, or risk.
  • fund-summarizerUse when summarizing a fund or ETF with Morningstar ratings, returns, risk, holdings, fees, and caveats.
  • medalist-rating-analyzerAnalyze a fund's Morningstar Medalist Rating using live Morningstar MCP data. Use when asked to rate, analyze, or look up a specific fund by ticker, name, or Morningstar ID, including pillar scores, r…
View all plugins

Small Business

Pre-built small business workflows to help you run and grow your business. Supports a majority of the tools you already use. You approve every step that touches money or customers. Install and then ask Claude to help you get onboarded.

Add Small Business in Claude (opens in new tab)

Stripe

Payment processing and financial infrastructure tools

Add Stripe in Claude (opens in new tab)

Interactive Brokers (IBKR)

Trade, invest, analyze, and manage global markets

Add Interactive Brokers (IBKR) in Claude (opens in new tab)

Era Context

Manage your personal finances using Claude

Add Era Context in Claude (opens in new tab)

PocketSmith Complete Access

Search and categorise transactions, track your budgets and analyse spending trends, forecast your net worth and monitor your cashflow! Work with your live PocketSmith data in plain language.

Add PocketSmith Complete Access in Claude (opens in new tab)

Intuit Credit Karma

Credit score factors & insights

Add Intuit Credit Karma in Claude (opens in new tab)