Morningstar

Up-to-date investment and market insights

Add to Claude
(opens in new tab)

The Morningstar connector makes it simple to power your AI apps and tools with Morningstar’s trusted content. It provides access to a growing library of AI-ready capabilities, including global analyst research, market analysis, and key investment data.

Tools

  • morningstar-id-lookup-tool
  • morningstar-data-tool
  • morningstar-analyst-research-tool
  • morningstar-articles-tool
  • morningstar-screener-tool
  • morningstar-fund-holdings-tool

Only use plugins from developers you trust. Anthropic does not control which tools developers make available and cannot verify that they will work as intended or that they won’t change.

View all plugins

PubMed

Search biomedical literature from PubMed

Add PubMed in Claude (opens in new tab)

Firecrawl

Search and extract web data

Add Firecrawl in Claude (opens in new tab)

Bigdata.com

Financial news, SEC filings, earnings call transcripts, fundamentals, sentiment, market data and stock research for AI, with every answer cited. The sources that move markets.

Add Bigdata.com in Claude (opens in new tab)

Moody's Credit MCP

Risk insights, analytics, and decision intelligence

Add Moody's Credit MCP in Claude (opens in new tab)

Fitch Solutions

Fitch credit intelligence, inside your AI workflow

Add Fitch Solutions in Claude (opens in new tab)

MT Newswires

Trusted real-time global financial news provider

Add MT Newswires in Claude (opens in new tab)