Morningstar Credit Analytics

Structured credit insights and analytics

Add to Claude
(opens in new tab)

Integrate Morningstar's comprehensive investment data and independent research directly into your AI workflows. Through our MCP-powered connector, clients can explore cross-asset coverage—including funds, equities, and beyond, enhanced by forward-looking insights from our global analyst teams. Access trusted, unbiased intelligence to support investment decisions, due diligence, and portfolio strategy in one seamless experience.

Tools

  • DealSearch
  • DealDetail
  • DealLoans
  • DealBonds
  • DealTopLoansSummary
  • DealLossForecast
  • DealCommentary
  • DealNoteworthyMetrics
  • DealBreakdowns
  • DealSurveillanceDashboardUi
  • LoanSearch
  • LoanDetails
  • LoanModeUi
  • get_newsflash_for_loan
  • newsflash_search
  • explorer_filters_get
  • explorer_filter_options_get
  • explorer_search
  • Portfolios
  • PortfolioIntelligenceData
  • PortfolioIntelligenceUi
  • Morningstar-portfolio-analysis-tool

Only use plugins from developers you trust. Anthropic does not control which tools developers make available and cannot verify that they will work as intended or that they won’t change.

View all plugins

Small Business

Pre-built small business workflows to help you run and grow your business. Supports a majority of the tools you already use. You approve every step that touches money or customers. Install and then ask Claude to help you get onboarded.

Add Small Business in Claude (opens in new tab)

Stripe

Payment processing and financial infrastructure tools

Add Stripe in Claude (opens in new tab)

Retiring January 2027. Send QuickBooks invoices, estimates, payment links; get reports, bills, customers, leads, payroll, benchmarks and loans. Move to Intuit QuickBooks to keep working in Claude.

Add [Retiring] Intuit QuickBooks in Claude (opens in new tab)

Bigdata.com

Financial news, SEC filings, earnings call transcripts, fundamentals, sentiment, market data and stock research for AI, with every answer cited. The sources that move markets.

Add Bigdata.com in Claude (opens in new tab)

Intuit QuickBooks

Do your QuickBooks Online bookkeeping in Claude. New to QuickBooks? Create your company right in Claude and connect your bank to get started. Categorize and match transactions, reconcile accounts, and run reports like P&L, balance sheet, cash flow and A/R and A/P aging. Create and send invoices, estimates and payment links, and record bills, expenses and payments, always with a preview and your confirmation first. Switch between companies in one conversation.

Add Intuit QuickBooks in Claude (opens in new tab)

PitchBook Premium

PitchBook data, embedded in the way you work.

Add PitchBook Premium in Claude (opens in new tab)