MoSPI

India's official statistics via natural language

Add to Claude
(opens in new tab)

Access India's official government statistics through natural language. MoSPI's MCP server connects AI assistants to national datasets covering GDP, inflation, employment, industrial production, higher education, health, energy, environment, trade, and more. All data comes directly from the Ministry of Statistics and Programme Implementation (MoSPI), Government of India, via the eSankhyiki portal.

Tools

  • step1_know_about_mospi_api
  • step2_get_indicators
  • step3_get_metadata
  • step4_get_data

Only use plugins from developers you trust. Anthropic does not control which tools developers make available and cannot verify that they will work as intended or that they won’t change.

View all plugins

Notion

Auto-connect

Connect your Notion workspace to search, update, and power workflows across tools

Add Notion in Claude (opens in new tab)

Supabase

Auto-connect

Manage databases, authentication, and storage

Add Supabase in Claude (opens in new tab)

Small Business

Pre-built small business workflows to help you run and grow your business. Supports a majority of the tools you already use. You approve every step that touches money or customers. Install and then ask Claude to help you get onboarded.

Add Small Business in Claude (opens in new tab)

Airtable

Bring your structured data to Claude

Add Airtable in Claude (opens in new tab)

Cloudflare

Build websites and applications, and manage your Cloudflare account

Add Cloudflare in Claude (opens in new tab)

Lovable

Auto-connect

Build, iterate, inspect, and deploy Lovable apps

Add Lovable in Claude (opens in new tab)