Motherboard

Read your company's service tickets, equipment records, SOPs and service manuals in Claude, with your existing Motherboard permissions.

Add to Claude
(opens in new tab)

Motherboard is the service knowledge platform for field service teams that maintain complex equipment and robotic fleets. This connector gives Claude read-only access to your company's Motherboard workspace, so you can ask questions about your own operation and get answers grounded in your records.

With it, Claude can look up and search service tickets, equipment, parts and assemblies; follow relationships such as which parts go into an assembly and how many; read your company's SOPs and the exact pages of service manuals and source documents, including their page images; and search service knowledge across all of them. Every answer can cite the exact record, SOP or document page it came from, with a link back to Motherboard.

The connector is strictly read-only: it cannot create, change or delete anything, take actions, or post messages. Claude sees only what you are allowed to see in Motherboard, because every request runs under your own account and role.

To connect, enter your company's Motherboard workspace name (the first part of your Motherboard web address) and sign in with your Motherboard account. You can disconnect at any time from Settings > Connected agents in Motherboard. Requires a Motherboard account provided by your company.

Tools

  • count_linked
  • describe
  • get_motherboard_guide
  • get_object
  • list_objects
  • query_ontology
  • read_cited_page
  • read_sop
  • read_source_page
  • search_objects
  • search_service_knowledge
  • traverse_link

Only use plugins from developers you trust. Anthropic does not control which tools developers make available and cannot verify that they will work as intended or that they won’t change.

View all plugins

Notion

Auto-connect

Connect your Notion workspace to search, update, and power workflows across tools

Add Notion in Claude (opens in new tab)

Small Business

Pre-built small business workflows to help you run and grow your business. Supports a majority of the tools you already use. You approve every step that touches money or customers. Install and then ask Claude to help you get onboarded.

Add Small Business in Claude (opens in new tab)

Wispr Flow

Auto-connect

Your meetings, notes, and tasks from Wispr Flow — now native context for Claude.

Add Wispr Flow in Claude (opens in new tab)

Atlassian

Auto-connect

Search, read and update Jira, Confluence, Bitbucket, Loom and other Atlassian apps with your existing Atlassian permissions.

Add Atlassian in Claude (opens in new tab)

Supabase

Auto-connect

Manage databases, authentication, and storage

Add Supabase in Claude (opens in new tab)

HubSpot

Auto-connect

CRM context for every answer, insight, and action

Add HubSpot in Claude (opens in new tab)