MotherDuck

Get answers from your data

Add to Claude
(opens in new tab)

Connect AI assistants to your MotherDuck data warehouse. Explore, visualize, and manage data using natural language–no SQL skills required. Create Dives: interactive visualizations that let you save and share answers with your team, staying up-to-date with your latest data. Works with real-world data without requiring semantic models or pre-configuration. Your AI assistant acts like a data analyst, exploring, validating, analyzing, and visualizing data iteratively to answer your questions.

Tools

  • list_databases
  • list_shares
  • list_tables
  • list_columns
  • search_catalog
  • query
  • ask_docs_question
  • query_rw
  • get_dive_guide
  • save_dive
  • read_dive
  • update_dive
  • delete_dive
  • list_dives
  • share_dive_data

Only use plugins from developers you trust. Anthropic does not control which tools developers make available and cannot verify that they will work as intended or that they won’t change.

View all plugins

Google Cloud BigQuery

BigQuery: Advanced analytical insights for agents

By Google

Add Google Cloud BigQuery in Claude (opens in new tab)

Notion

Auto-connect

Connect your Notion workspace to search, update, and power workflows across tools

By Notion

Add Notion in Claude (opens in new tab)

Supabase

Auto-connect

Manage databases, authentication, and storage

By Supabase

Add Supabase in Claude (opens in new tab)

Airtable

Bring your structured data to Claude

By Airtable

Add Airtable in Claude (opens in new tab)

Cloudflare

Build websites and applications, and manage your Cloudflare account

By Cloudflare

Add Cloudflare in Claude (opens in new tab)

Lovable

Auto-connect

Build, iterate, inspect, and deploy Lovable apps

By Lovable

Add Lovable in Claude (opens in new tab)