Motion Creative Analytics

Analyze your Meta ad creative & competitor ad libraries

Add to Claude
(opens in new tab)

Motion connects Claude to your meta ad data. Analyze creative performance across campaigns — surface top performers, spot declining creatives, and understand what's working and why. Research competitor ad libraries for trends and inspiration. Access demographic breakdowns, creative transcripts, and performance reports. Motion helps marketers make faster, data-driven decisions about what to create next.

Tools

  • get_auth_context
  • get_creative_insights
  • get_demographic_breakdown
  • get_workspace_brand
  • get_workspace_competitors
  • search_brands
  • get_brand_by_domain
  • get_inspo_brand_context
  • get_inspo_creatives
  • get_creative_summary
  • get_creative_transcript
  • get_glossary_values
  • get_reports
  • submit_feedback

Only use plugins from developers you trust. Anthropic does not control which tools developers make available and cannot verify that they will work as intended or that they won’t change.

View all plugins

Canva

Auto-connect

Search, create, autofill, and export Canva designs

By Canva

Add Canva in Claude (opens in new tab)

Figma

Auto-connect

Generate diagrams and better code from Figma context

By Figma

Add Figma in Claude (opens in new tab)

vidIQ

Research and create for YouTube, Instagram & TikTok

By vidIQ

Add vidIQ in Claude (opens in new tab)

Schedule posts, analyze, and manage social media with AI

By Metricool

Add Metricool Social Media Management in Claude (opens in new tab)

Adobe

Design, combine, and edit with Adobe pro tools

By Adobe Inc.

Add Adobe in Claude (opens in new tab)

Windsor.ai

Instagram, Meta Ads, Google Ads, Google Analytics, Google Search Console, Google Business Profile, YouTube, TikTok, LinkedIn & 350+ sources. Report on them and manage ads and posts.

By Windsor.ai

Add Windsor.ai in Claude (opens in new tab)