Motion

Browse existing Motion chats, messages, job status, and saved exports.

Add to Claude
(opens in new tab)

Browse existing Motion chats, read their messages, check existing job status, and retrieve saved video exports with fresh download links. Create and edit videos only in the Motion app at https://motion.so.

Tools

  • get_chat
  • get_chat_export
  • get_motion_features
  • get_session_status
  • job_status
  • list_chat_exports
  • list_chat_messages
  • list_chats

Only use plugins from developers you trust. Anthropic does not control which tools developers make available and cannot verify that they will work as intended or that they won’t change.

View all plugins

Canva

Auto-connect

Search, create, autofill, and export Canva designs

By Canva

Add Canva in Claude (opens in new tab)

Figma

Auto-connect

Generate diagrams and better code from Figma context

By Figma

Add Figma in Claude (opens in new tab)

vidIQ

Research and create for YouTube, Instagram & TikTok

By vidIQ

Add vidIQ in Claude (opens in new tab)

Adobe

Design, combine, and edit with Adobe pro tools

By Adobe Inc.

Add Adobe in Claude (opens in new tab)

Miro

Access and create new content on Miro boards

By Miro

Add Miro in Claude (opens in new tab)

HyperFrames by HeyGen

Edit videos, build motion effects, hooks and captions with Claude.

By HeyGen Technologies

Add HyperFrames by HeyGen in Claude (opens in new tab)