Motley
Anthropic verifiedQuery your business data through a semantic layer of shared metric definitions, and power reports, dashboards, and automations with live data.
- Made by Motley Stories AG
Other plugins
Frontend Design
Anthropic verifiedFrontend design skill for UI/UX implementation
Superpowers
Anthropic verifiedCore skills library for Claude Code: TDD, debugging, collaboration patterns, and proven techniques
Code Review
Anthropic verifiedAutomated code review for pull requests using multiple specialized agents with confidence-based scoring
Context7
Anthropic verifiedUpstash Context7 MCP server for up-to-date documentation lookup. Connects to Context7's hosted remote MCP server (https://mcp.context7.com/mcp) — no local Node.js or npx required — to pull version-specific documentation and code examples directly from source repositories into your LLM context. Authenticate with Context7 when prompted.
Code Simplifier
Anthropic verifiedAgent that simplifies and refines code for clarity, consistency, and maintainability while preserving functionality
Playwright
Anthropic verifiedBrowser automation and end-to-end testing MCP server by Microsoft. Enables Claude to interact with web pages, take screenshots, fill forms, click elements, and perform automated browser testing workflows.