Motley AI

Query your business data through a semantic layer of shared metric definitions, and build dashboards, reports, and automations from live data.

Add to Claude
(opens in new tab)

Motley gives Claude a governed semantic layer over your connected business database: shared metric definitions, dimensions, and table relationships. Claude answers questions with those definitions instead of writing one-off SQL, so numbers stay consistent and you can see how each one was calculated.

With Motley you can:

- Ask about KPIs, trends, comparisons, rankings, and breakdowns, computed from your governed definitions.

- Build documents with text, tables, and charts that run on live data and stay up to date.

- Set up and curate the semantic layer: describe tables, define metrics such as revenue or active customers, and verify them against real questions.

- Save business context once, so later analyses reuse the same definitions.

Motley reads only the data sources your organization connects. It does not change the data in your databases. Editing semantic definitions requires the editor role. A Motley account is required: connect your own database or try Motley with demo data.

Motley is built on SLayer, its open-source semantic engine.

Tools

  • create_model
  • delete
  • edit_model
  • get_identity
  • inspect
  • list_resources
  • query
  • report_feedback
  • resolve_feedback
  • save_memory
  • search
  • show_feedback
  • show_session

Only use plugins from developers you trust. Anthropic does not control which tools developers make available and cannot verify that they will work as intended or that they won’t change.

View all plugins

Notion

Auto-connect

Connect your Notion workspace to search, update, and power workflows across tools

By Notion

Add Notion in Claude (opens in new tab)

Wispr Flow

Auto-connect

Your meetings, notes, and tasks from Wispr Flow — now native context for Claude.

By Wispr Flow

Add Wispr Flow in Claude (opens in new tab)

Google Cloud BigQuery

BigQuery: Advanced analytical insights for agents

By Google

Add Google Cloud BigQuery in Claude (opens in new tab)

Atlassian

Auto-connect

Search, read and update Jira, Confluence, Bitbucket, Loom and other Atlassian apps with your existing Atlassian permissions.

By Atlassian

Add Atlassian in Claude (opens in new tab)

Supabase

Auto-connect

Manage databases, authentication, and storage

By Supabase

Add Supabase in Claude (opens in new tab)

HubSpot

Auto-connect

CRM context for every answer, insight, and action

By HubSpot

Add HubSpot in Claude (opens in new tab)