Movena

Connect Claude to Movena. Gym owners and staff ask about leads, member check-ins, bookings and their gym; members ask about their own training. Read-only, and only with your approval in Movena.

Other plugins

Frontend Design

Frontend design skill for UI/UX implementation

Superpowers

Core skills library for Claude Code: TDD, debugging, collaboration patterns, and proven techniques

Code Review

Automated code review for pull requests using multiple specialized agents with confidence-based scoring

Context7

Upstash Context7 MCP server for up-to-date documentation lookup. Connects to Context7's hosted remote MCP server (https://mcp.context7.com/mcp) — no local Node.js or npx required — to pull version-specific documentation and code examples directly from source repositories into your LLM context. Authenticate with Context7 when prompted.

Code Simplifier

Agent that simplifies and refines code for clarity, consistency, and maintainability while preserving functionality

Playwright

Browser automation and end-to-end testing MCP server by Microsoft. Enables Claude to interact with web pages, take screenshots, fill forms, click elements, and perform automated browser testing workflows.