MRPeasy

Read-only access to your MRPeasy manufacturing ERP account through MRPeasy's MCP server: customer orders, inventory and low stock, purchase orders, manufacturing orders, BOMs and routings, shipments, invoices and reports. Sign in with your MRPeasy account; you see only what your MRPeasy user rights allow.

Add to Claude
(opens in new tab)

What’s included

  • MrpeasyConnects to app.mrpeasy.com

  • mrpeasy-dataUse for any question, analysis or report that uses data from a connected MRPeasy account — customer, manufacturing and purchase orders, inventory, low stock, shortages, costs, shipments, traceability,…
View all plugins

Small Business

Pre-built small business workflows to help you run and grow your business. Supports a majority of the tools you already use. You approve every step that touches money or customers. Install and then ask Claude to help you get onboarded.

Add Small Business in Claude (opens in new tab)

Notion

Auto-connect

Connect your Notion workspace to search, update, and power workflows across tools

Add Notion in Claude (opens in new tab)

Atlassian

Auto-connect

Search, read and update Jira, Confluence, Bitbucket, Loom and other Atlassian apps with your existing Atlassian permissions.

Add Atlassian in Claude (opens in new tab)

Linear

Auto-connect

Manage issues, projects & team workflows in Linear

Add Linear in Claude (opens in new tab)

ClickUp

Auto-connect

Project management & collaboration for teams & agents

Add ClickUp in Claude (opens in new tab)

monday.com

Auto-connect

monday.com project management & CRM for projects, tasks, portfolios, boards, workflows, milestones, dependencies, forms, dashboards, cross-project portfolio status, and critical paths.

Add monday.com in Claude (opens in new tab)