MSApps Agents MD Optimizer

Audit bloated agent-instruction files (CLAUDE.md, AGENTS.md, and their variants) and rewrite them lean, or author a new one from scratch following the 200-line recipe-book principle. Detects anti-patterns like embedded API docs, negative rules, tutorials, and preemptive file preloads.

Add to Claude
(opens in new tab)

What’s included

agents-md-optimizerAudit bloated agent-instruction files (CLAUDE.md, AGENTS.md, and their local/user-level variants) and rewrite them lean, or author a new one from scratch following the 200-line "recipe book" principle…Skill
View all plugins

Atlassian

Auto-connect

Search, read and update Jira, Confluence, Bitbucket, Loom and other Atlassian apps with your existing Atlassian permissions.

Add Atlassian in Claude (opens in new tab)

Superpowers

Core skills library for Claude Code: TDD, debugging, collaboration patterns, and proven techniques

Add Superpowers in Claude (opens in new tab)

Linear

Auto-connect

Manage issues, projects & team workflows in Linear

Add Linear in Claude (opens in new tab)

monday.com

Auto-connect

monday.com project management & CRM for projects, tasks, portfolios, boards, workflows, milestones, dependencies, forms, dashboards, cross-project portfolio status, and critical paths.

Add monday.com in Claude (opens in new tab)

Google Drive

Search, read, and upload files instantly

Add Google Drive in Claude (opens in new tab)

Microsoft 365

Access SharePoint, OneDrive, Outlook, and Teams directly in Claude

Add Microsoft 365 in Claude (opens in new tab)