MSApps Java LSP

Real-time Java code intelligence for Claude — compile errors, go-to-definition, find references, and type info via Eclipse JDT Language Server (jdtls).

Add to Claude
(opens in new tab)
  • Developer tierVerified plugins come from developers whose identity Anthropic has verified. Learn more. Verified
  • Made by MSApps
  • Categories Engineering, Code

What’s included

  • java-lspUse this skill whenever Claude needs semantic intelligence on Java source — compile errors, type info, go-to-definition, find-references, or call-graph context. Trigger on: "Java LSP", "jdtls", "Eclip…

  • javaRuns on your computer
View all plugins

Superpowers

Core skills library for Claude Code: TDD, debugging, collaboration patterns, and proven techniques

Add Superpowers in Claude (opens in new tab)

Supabase

Auto-connect

Manage databases, authentication, and storage

Add Supabase in Claude (opens in new tab)

Cloudflare

Build websites and applications, and manage your Cloudflare account

Add Cloudflare in Claude (opens in new tab)

Playwright

Browser automation and end-to-end testing MCP server by Microsoft. Enables Claude to interact with web pages, take screenshots, fill forms, click elements, and perform automated browser testing workflows.

Add Playwright in Claude (opens in new tab)

Atlassian

Auto-connect

Search, read and update Jira, Confluence, Bitbucket, Loom and other Atlassian apps with your existing Atlassian permissions.

Add Atlassian in Claude (opens in new tab)

Figma

Auto-connect

Generate diagrams and better code from Figma context

Add Figma in Claude (opens in new tab)