MSApps Mac Agent Hygiene

Keeps a Mac that runs Claude Code agents from filling its disk: a daily LaunchAgent plus an MCP server that clears regenerable caches (Xcode DerivedData, leftover plugin clones, browser-profile caches) and reaps stale git worktrees that are clean and already pushed. Plan first, apply on confirm.

Add to Claude
(opens in new tab)

What’s included

  • Mac Agent HygieneRuns on your computer

  • mac-agent-hygieneThis skill should be used when the user asks to "clean up the Mac", "the disk is full", "free disk space", "why is my Mac full", "stale worktrees", "remove old worktrees", "install the hygiene agent",…

  • /hygiene-statusDisk hygiene snapshot for this Mac — free space, caches, stale worktrees, LaunchAgent state
View all plugins

Supabase

Auto-connect

Manage databases, authentication, and storage

Add Supabase in Claude (opens in new tab)

Vercel

Auto-connect

Analyze, debug, and manage projects and deployments

Add Vercel in Claude (opens in new tab)

Cloudflare

Build websites and applications, and manage your Cloudflare account

Add Cloudflare in Claude (opens in new tab)

Netlify

Create, deploy, manage, and secure websites on Netlify.

Add Netlify in Claude (opens in new tab)

Superpowers

Core skills library for Claude Code: TDD, debugging, collaboration patterns, and proven techniques

Add Superpowers in Claude (opens in new tab)

Playwright

Browser automation and end-to-end testing MCP server by Microsoft. Enables Claude to interact with web pages, take screenshots, fill forms, click elements, and perform automated browser testing workflows.

Add Playwright in Claude (opens in new tab)