MSApps Python LSP

Real-time Python code intelligence for Claude — type errors, go-to-definition, find references, and hover via Pyright language server.

Add to Claude
(opens in new tab)
  • Developer tierVerified plugins come from developers whose identity Anthropic has verified. Learn more. Verified
  • Made by MSApps
  • Categories Engineering, Code

What’s included

  • python-lspUse this skill whenever Claude needs semantic intelligence on Python source — type errors, import resolution, go-to-definition, find-references, or hover type information. Trigger on: "Python LSP", "p…

  • pythonRuns on your computer
View all plugins

Superpowers

Core skills library for Claude Code: TDD, debugging, collaboration patterns, and proven techniques

Add Superpowers in Claude (opens in new tab)

Supabase

Auto-connect

Manage databases, authentication, and storage

Add Supabase in Claude (opens in new tab)

Cloudflare

Build websites and applications, and manage your Cloudflare account

Add Cloudflare in Claude (opens in new tab)

Playwright

Browser automation and end-to-end testing MCP server by Microsoft. Enables Claude to interact with web pages, take screenshots, fill forms, click elements, and perform automated browser testing workflows.

Add Playwright in Claude (opens in new tab)

Atlassian

Auto-connect

Search, read and update Jira, Confluence, Bitbucket, Loom and other Atlassian apps with your existing Atlassian permissions.

Add Atlassian in Claude (opens in new tab)

Figma

Auto-connect

Generate diagrams and better code from Figma context

Add Figma in Claude (opens in new tab)