MSCI Connector

Data you can build on

Add to Claude
(opens in new tab)

Entitlement-based access to our proprietary data and analytics spanning index, portfolio risk, sustainability, climate and private assets research.

Tools

  • calculate_metrics
  • get_index_dashboard
  • list_index_methodologies
  • search_index_methodology
  • search_index_methodology_stack
  • search_index_indexes
  • search_index_datapoints
  • fetch_index_data
  • search_index_securities
  • fetch_index_timeseries
  • get_pa_help
  • get_pci_user_profiles
  • get_pci_analysis_context
  • get_pci_measure_detail
  • get_tpm_logins
  • get_tpm_context
  • get_tpm_transparency_analysis
  • get_rai_catalog
  • get_rai_metadata
  • get_rai_results
  • get_rai_reference_docs
  • read_at_instruction_guidance
  • get_at_server_info
  • get_at_server_auth

Only use plugins from developers you trust. Anthropic does not control which tools developers make available and cannot verify that they will work as intended or that they won’t change.

View all plugins

Intuit QuickBooks

Categorize bank transactions, reconcile accounts, send invoices, and run reports with QuickBooks in Claude.

By Intuit QuickBooks

Add Intuit QuickBooks in Claude (opens in new tab)

Intuit Accountant Suite

Beta

Categorize, reconcile, close and report on QuickBooks client books, built for accounting and bookkeeping firms.

By Intuit QuickBooks

Add Intuit Accountant Suite in Claude (opens in new tab)

Bigdata.com

Financial news, SEC filings, earnings call transcripts, fundamentals, sentiment, market data and stock research for AI, with every answer cited. The sources that move markets.

By RavenPack

Add Bigdata.com in Claude (opens in new tab)

PitchBook Premium

PitchBook data, embedded in the way you work.

By PitchBook

Add PitchBook Premium in Claude (opens in new tab)

Pennylane

Ask Claude about your Pennylane data: invoices, bank transactions, ledger, financial statements and VAT, read-only.

By Pennylane

Add Pennylane in Claude (opens in new tab)

AnythingMCP

Connect Claude to SAP, weclapp, DATEV, Odoo, Etsy, Shopware, Billbee, Sendcloud, Deutsche Bahn, Telegram, Bundesbank & 180+ business APIs — or turn any REST, SOAP, GraphQL or SQL API into MCP tools.

By helpcode.ai

Add AnythingMCP in Claude (opens in new tab)