MT Newswires

Trusted real-time global financial news provider

Add to Claude
(opens in new tab)

MT Newswires' MCP server delivers real-time, low-latency financial news across equities, fixed income, commodities, FX, and macroeconomics. Structured and machine-readable, it integrates seamlessly into AI, trading, and analytics systems, providing scalable, reliable, event-driven intelligence from MT Newswires' global newsroom trusted by leading banks, brokerages, and data providers.

Tools

  • fetch_news_by_security
  • fetch_news_batch
  • search_news
  • search_news_by_metacode
  • list_metacodes
  • format_news
  • onboarding

Only use plugins from developers you trust. Anthropic does not control which tools developers make available and cannot verify that they will work as intended or that they won’t change.

View all plugins

Intuit QuickBooks

Categorize bank transactions, reconcile accounts, send invoices, and run reports with QuickBooks in Claude.

By Intuit QuickBooks

Add Intuit QuickBooks in Claude (opens in new tab)

Intuit Accountant Suite

Beta

Categorize, reconcile, close and report on QuickBooks client books, built for accounting and bookkeeping firms.

By Intuit QuickBooks

Add Intuit Accountant Suite in Claude (opens in new tab)

Polywhaler

Whale trades, trade scores and Smart Money rankings for Polymarket and Kalshi, so Claude can research prediction market flow for you.

By Polywhaler

Add Polywhaler in Claude (opens in new tab)

Pennylane

Ask Claude about your Pennylane data: invoices, bank transactions, ledger, financial statements and VAT, read-only.

By Pennylane

Add Pennylane in Claude (opens in new tab)

AnythingMCP

Connect Claude to SAP, weclapp, DATEV, Odoo, Etsy, Shopware, Billbee, Sendcloud, Deutsche Bahn, Telegram, Bundesbank & 180+ business APIs — or turn any REST, SOAP, GraphQL or SQL API into MCP tools.

By helpcode.ai

Add AnythingMCP in Claude (opens in new tab)

Gemini

Connect AI assistants to live crypto markets, prediction markets, your trading accounts, all through our secure read-only plugin

By Gemini Space Station, LLC

Add Gemini in Claude (opens in new tab)