MuleSoft

Govern, manage, and observe your entire Agent ecosystem

Add to Claude
(opens in new tab)

The MuleSoft MCP server provides governed access to your entire IT landscape - APIs, Agents, MCPs & LLMs - to accelerate production ready AI, at scale.

Key features:

Scan - Automatically surface services across AWS Bedrock, Kong, Apigee, Google Vertex, and more, without manual cataloging.

Discover - Search and browse APIs, agents, MCP servers, and LLMs in one place.

Govern - Apply and enforce policies across your full landscape, including PII detection, semantic routing, and token controls, for the infrastructure you already run.

Monitor - Track traffic, cost, and performance across every service in a consolidated view.

The MuleSoft MCP server helps you scan, discover, govern, and manage your entire API, Agent, MCP, and LLM ecosystem.

Tools

  • apply_policy_to_instance
  • check_control_scope_targets
  • check_policy_conformance
  • create_automated_policy_strategy
  • create_control
  • create_omni_gateway
  • create_scanner
  • delete_automated_policy_strategy
  • delete_governance_strategy
  • fetch_automated_policy_template
  • fetch_control_ruleset
  • fetch_cost_instance_timeseries
  • fetch_cost_instances
  • fetch_cost_optimization_recommendations
  • fetch_cost_overview
  • fetch_governance_service_report
  • fetch_governance_services
  • fetch_monitoring_drill_down
  • fetch_monitoring_instance
  • fetch_monitoring_overview
  • fetch_service_facets
  • fetch_services
  • get_business_group
  • get_mcp_server_state

Only use plugins from developers you trust. Anthropic does not control which tools developers make available and cannot verify that they will work as intended or that they won’t change.

View all plugins

Supabase

Auto-connect

Manage databases, authentication, and storage

By Supabase

Add Supabase in Claude (opens in new tab)

Vercel

Auto-connect

Analyze, debug, and manage projects and deployments

By Vercel

Add Vercel in Claude (opens in new tab)

Datadog

Auto-connect

Debug and resolve issues using Datadog telemetry

By Datadog

Add Datadog in Claude (opens in new tab)

ElevenLabs

Manage your ElevenAgents voice agents in your chat

By ElevenLabs

Add ElevenLabs in Claude (opens in new tab)

monday.com

Auto-connect

monday.com project management & CRM for projects, tasks, portfolios, boards, workflows, milestones, dependencies, forms, dashboards, cross-project portfolio status, and critical paths.

By monday.com

Add monday.com in Claude (opens in new tab)

Cloudflare

Build websites and applications, and manage your Cloudflare account

By Cloudflare

Add Cloudflare in Claude (opens in new tab)