Music Generator

Chord arranger: turn explicit MIDI notes into an instrumental audio file with the chosen instrument, saved in your MegaScenes library. It arranges the notes you supply, without a text-to-music model.

Add to Claude
(opens in new tab)

What’s included

  • Music Generator MegascenesConnects to megascenes.com

  • midi-arrangement-megascenesUse when the person wants an instrumental arrangement of supplied MIDI notes: create the finished file with MegaScenes and give them its file link.
View all plugins

Spotify

Music and podcast recommendations, just for you.

Add Spotify in Claude (opens in new tab)

Canva

Auto-connect

Search, create, autofill, and export Canva designs

Add Canva in Claude (opens in new tab)

Figma

Auto-connect

Generate diagrams and better code from Figma context

Add Figma in Claude (opens in new tab)

Frontend Design

Frontend design skill for UI/UX implementation

Add Frontend Design in Claude (opens in new tab)

vidIQ

Research and create for YouTube, Instagram & TikTok

Add vidIQ in Claude (opens in new tab)

Adobe

Design, combine, and edit with Adobe pro tools

Add Adobe in Claude (opens in new tab)