MuuMuu Domain byGMO Pepabo

ムームードメインと接続し、ドメインの空き検索・価格確認から購入手続きまでを会話で進められます。決済はムームードメインのサイト上でご自身が完了させる方式です。保有ドメインの一覧・詳細確認、ネームサーバーの確認・変更、DNSレコードの一覧・作成・更新・削除、更新日や自動更新設定の確認・変更にも対応します。

Add to Claude
(opens in new tab)

Muumuu Domain is a domain registration service operated by GMO Pepabo, Inc. By connecting via a remote MCP server, users can securely integrate with external AI applications. Through conversation with AI, you can search for available domains and compare pricing, then start a purchase: the connector returns a secure checkout link that you complete yourself on muumuu-domain.com with 3-D Secure, so no card is charged from the conversation. You can also review the domains you already own with their expiration dates, check their details, view and update nameservers, turn auto-renewal on or off, and configure DNS records (create, update, delete), bringing your entire domain management workflow into your AI-powered workspace.

ムームードメインは、GMOペパボ株式会社が運営する独自ドメイン取得サービスです。リモートMCPサーバーを通じて外部AIアプリケーションと安全に接続することができます。AIとの会話を通じて、利用可能なドメインの検索と料金の比較を行い、そのまま購入手続きに進めます。購入はコネクタが決済リンクを返す方式で、3Dセキュアを含む決済はムームードメインのサイト上でお客様ご自身が完了させるため、会話の中でカードに請求が発生することはありません。保有ドメインの一覧と有効期限の確認、詳細の確認、ネームサーバーの確認と変更、自動更新設定のON/OFF、DNSレコードの設定(作成・更新・削除)など、従来は管理画面で行っていた操作をAIワークフローの中で完結させることができます。

Tools

  • create-me-dns-record
  • delete-me-dns-record
  • get-domain-purchase-status
  • get-me-domain
  • get-me-domain-nameservers
  • list-me-dns-records
  • list-me-dns-records-by-fqdn
  • list-me-domains
  • purchase-domain
  • quote-domain-purchase
  • search-domains
  • update-me-dns-record
  • update-me-domain
  • update-me-domain-nameservers

Only use plugins from developers you trust. Anthropic does not control which tools developers make available and cannot verify that they will work as intended or that they won’t change.

View all plugins

Atlassian

Auto-connect

Search, read and update Jira, Confluence, Bitbucket, Loom and other Atlassian apps with your existing Atlassian permissions.

By Atlassian

Add Atlassian in Claude (opens in new tab)

Linear

Auto-connect

Manage issues, projects & team workflows in Linear

By Linear (Linear Orbit, Inc.)

Add Linear in Claude (opens in new tab)

Wispr Flow

Auto-connect

Your meetings, notes, and tasks from Wispr Flow — now native context for Claude.

By Wispr Flow

Add Wispr Flow in Claude (opens in new tab)

Notion

Auto-connect

Connect your Notion workspace to search, update, and power workflows across tools

By Notion

Add Notion in Claude (opens in new tab)

Supabase

Auto-connect

Manage databases, authentication, and storage

By Supabase

Add Supabase in Claude (opens in new tab)

Vercel

Auto-connect

Analyze, debug, and manage projects and deployments

By Vercel

Add Vercel in Claude (opens in new tab)