Subtotal: For Shoppers

Link your retail accounts, ask about your own purchases at Walmart, Target, Amazon and more, and choose which brands receive them.

Add to Claude
(opens in new tab)

Subtotal: For Shoppers connects Claude to your own purchase history from the retail accounts you link through Subtotal, such as Walmart, Target and Amazon, and lets you control which brands receive your purchases.

What you can do:

- Link a retail account: Claude gives you a secure Subtotal Link and you sign in to the retailer yourself. Claude never sees your retailer password and can't place orders.

- Ask about your purchases in plain English: what you spent at a retailer last month, purchases in a category, or the items in an order.

- See your linked accounts and which brands receive purchases from each.

- Stop a brand from receiving an account's purchases, or disconnect an account. Claude asks you to confirm these first.

Accounts a brand linked under your email show only the purchases that brand received. Items marked sensitive are never included.

Sign in to Subtotal with your email. You can instead sign in with a retail account for read-only access to that one store.

Tools

  • disconnect_account
  • disconnect_brand_access
  • get_purchases
  • link_retailer_account
  • list_accounts
  • list_retailers

Only use plugins from developers you trust. Anthropic does not control which tools developers make available and cannot verify that they will work as intended or that they won’t change.

View all plugins

Shopify

Build, manage, and analyze your Shopify store

By Shopify

Add Shopify in Claude (opens in new tab)

Zillow

Search homes, rentals, neighborhoods, and affordability

By Zillow Inc.

Add Zillow in Claude (opens in new tab)

Squarespace

Find a domain name for your next idea, and run your Squarespace store's orders, products and customers, all from Claude.

By Squarespace

Add Squarespace in Claude (opens in new tab)

SlickTrip

Search flights, hotels and seats, then get alerted the moment a price drops.

By SlickTrip

Add SlickTrip in Claude (opens in new tab)

Kajabi

Build and grow your Kajabi business with Claude

By Kajabi

Add Kajabi in Claude (opens in new tab)

Bling MCP

Access and manage your Bling directly in Claude.

By Bling

Add Bling MCP in Claude (opens in new tab)