MyBiils AI

Check your electricity, water, gas, mobile postpaid and broadband bills in chat. See the amount and due date, then Go on recip.to.

Add to Claude
(opens in new tab)

MyBills AI checks your household bills in India, right in the chat: electricity, water, piped gas, mobile postpaid and broadband.

Type the bill type or the company (like Electricity, Water, Gas or Airtel Postpaid), or attach a photo or PDF of the bill. Pick your company from the numbered list and send the number on your bill.

MyBills AI fetches the bill from the company and shows the amount, the due date and the name on the bill. Search works across 300+ billers all over India.

Bills you check are saved for next time. Every bill you paid stays in your history with its amount, date and time.

Nothing is paid inside Claude. When a bill is due, the reply ends with a link that opens it on recip.to, where you pay. The amount always comes from the company and is never typed or changed. You sign in with your own mobile number and see only your own bills.

Tools

  • choose_option
  • clear_chat
  • open_agent
  • send_message

Only use plugins from developers you trust. Anthropic does not control which tools developers make available and cannot verify that they will work as intended or that they won’t change.

View all plugins

Wispr Flow

Auto-connect

Your meetings, notes, and tasks from Wispr Flow — now native context for Claude.

By Wispr Flow

Add Wispr Flow in Claude (opens in new tab)

Notion

Auto-connect

Connect your Notion workspace to search, update, and power workflows across tools

By Notion

Add Notion in Claude (opens in new tab)

Atlassian

Auto-connect

Search, read and update Jira, Confluence, Bitbucket, Loom and other Atlassian apps with your existing Atlassian permissions.

By Atlassian

Add Atlassian in Claude (opens in new tab)

HubSpot

Auto-connect

CRM context for every answer, insight, and action

By HubSpot

Add HubSpot in Claude (opens in new tab)

Linear

Auto-connect

Manage issues, projects & team workflows in Linear

By Linear (Linear Orbit, Inc.)

Add Linear in Claude (opens in new tab)

Granola

Auto-connect

The AI notepad for meetings, now in Claude. Ask about your notes, transcripts and meeting context.

By Granola

Add Granola in Claude (opens in new tab)