MyChatBot

Build and run an AI sales agent for your business

Add to Claude
(opens in new tab)

MyChatBot gives your business an AI sales agent that talks to customers on your website, Telegram, WhatsApp, and Instagram — answering questions, recommending products, capturing leads, and taking orders around the clock.

This connector lets you build and run that agent from your Claude chat, in plain English, without opening a dashboard.

Set it up. Point Claude at your website and it drafts the agent — name, greeting, and how it should sell — then shows you one card to approve. Nothing is created until you say so. Add a chat widget to your site, or connect Telegram, WhatsApp, and Instagram with one link each.

Teach it your business. Tell Claude your shipping rules and returns policy and it writes the FAQ your agent quotes from. Point it at a product feed and it imports the whole catalog — indexed, searchable, and filterable by the attributes your customers actually ask about.

Sell, don't just answer. Turn on order taking and the agent collects what it needs — name, phone, delivery address — and records the order in conversation, instead of handing the customer to a human.

Run it day to day. Ask how the shop did this week and get orders, revenue, and the channels they came from. Read any customer conversation, see your newest leads, and check what your agent has learned.

Reach out. Send one customer a message on their channel, or launch an outreach campaign to a whole audience — Claude previews exactly who it will reach and waits for your approval before anything sends.

Improve it safely. Rehearse changes in a private test chat, and approve every change to your agent's instructions on a before/after card before a customer ever sees it.

You need a MyChatBot account; connecting from Claude signs you in and can create one on the spot. No API keys.

Tools

  • build_assistant
  • create_faq_knowledge_base
  • create_product_feed_integration
  • create_products_integration
  • create_website_widget
  • disable_order_taking
  • enable_order_taking
  • get_channel_setup_link_instagram
  • get_channel_setup_link_telegram
  • get_channel_setup_link_whatsapp
  • get_chat
  • get_chat_messages
  • get_client
  • get_follow_up
  • get_integration
  • get_order_stats
  • get_usage_summary
  • immediate_outreach_create
  • immediate_outreach_preview_audience
  • immediate_outreach_update_status
  • list_assistants
  • list_channels
  • list_chats
  • list_clients

Only use plugins from developers you trust. Anthropic does not control which tools developers make available and cannot verify that they will work as intended or that they won’t change.

View all plugins

HubSpot

Auto-connect

CRM context for every answer, insight, and action

By HubSpot

Add HubSpot in Claude (opens in new tab)

monday.com

Auto-connect

monday.com project management & CRM for projects, tasks, portfolios, boards, workflows, milestones, dependencies, forms, dashboards, cross-project portfolio status, and critical paths.

By monday.com

Add monday.com in Claude (opens in new tab)

Apollo.io

Auto-connect

Find leads by hiring and funding signals, enrich contacts, and manage outreach sequences

By Apollo.io

Add Apollo.io in Claude (opens in new tab)

Gmail

Draft replies, summarize threads, & search your inbox

By Google

Add Gmail in Claude (opens in new tab)

Microsoft 365

Access SharePoint, OneDrive, Outlook, and Teams directly in Claude

By Anthropic

Add Microsoft 365 in Claude (opens in new tab)

Slack

Auto-connect

Send messages, create canvases, and fetch Slack data

By Slack

Add Slack in Claude (opens in new tab)