MyGeotab MCP

Bring your fleet into Claude — analyze, manage, and act

Add to Claude
(opens in new tab)

Monitor vehicles, analyze trips and driver behavior, and stay on top of safety exceptions, diagnostics, maintenance, EV charging, and compliance across your fleet in MyGeotab. Bring that live data into Claude — then act on it: set up zones and rules, acknowledge faults, and generate reports without leaving the conversation. Surface speeding and utilization trends, answer fleet questions in plain language, and turn insight into action as part of your AI workflow.

Tools

  • Add
  • AskDataAgent
  • DecodeVins
  • DismissFaults
  • DownloadMediaFile
  • EmissionEnrollDevices
  • Get
  • GetCountOf
  • GetDashBoard
  • GetDashboardJson
  • GetDevicesInformation
  • GetEmissionComplianceDeadline
  • GetEntity
  • GetExcel
  • GetHosRuleSets
  • GetMediaUrl
  • GetPostedRoadSpeedsForDevice
  • GetReportData
  • GetReportSchedules
  • GetReportStorageFile
  • GetReportStorageFileFromCloud
  • GetReportTemplateWithoutDetails
  • GetSkill
  • ListEntities

Only use plugins from developers you trust. Anthropic does not control which tools developers make available and cannot verify that they will work as intended or that they won’t change.

View all plugins

Small Business

Pre-built small business workflows to help you run and grow your business. Supports a majority of the tools you already use. You approve every step that touches money or customers. Install and then ask Claude to help you get onboarded.

Add Small Business in Claude (opens in new tab)

Terminal49

Track ocean shipments and containers

Add Terminal49 in Claude (opens in new tab)

CargoAi

Instant air cargo rates, quotes & tracking

Add CargoAi in Claude (opens in new tab)

Operations

Optimize business operations — vendor management, process documentation, change management, capacity planning, and compliance tracking. Keep your organization running efficiently.

Add Operations in Claude (opens in new tab)

Plugin Management

Create, customize, and manage plugins tailored to your organization's tools and workflows. Configure MCP servers, adjust plugin behavior, and adapt templates to match how your team works.

Add Plugin Management in Claude (opens in new tab)

Enterprise Search

Search across all of your company's tools in one place. Find anything across email, chat, documents, and wikis without switching between apps.

Add Enterprise Search in Claude (opens in new tab)