myiDecide Builder

Build and edit interactive myiDecide presentations directly in the myiDecide Builder — script, bespoke slide design, stock video, narration, menu wiring.

Add to Claude
(opens in new tab)
  • Developer tierVerified plugins come from developers whose identity Anthropic has verified. Learn more. Verified
  • Made by iDecide Interactive

What’s included

idecide-presentation-builderBuild or edit interactive myiDecide presentations directly in the myiDecide Builder (my.idecide.com). Runs the full intake — asks whether you are building new or editing, creates the new presentation…Skill
View all plugins

Canva

Auto-connect

Search, create, autofill, and export Canva designs

Add Canva in Claude (opens in new tab)

Figma

Auto-connect

Generate diagrams and better code from Figma context

Add Figma in Claude (opens in new tab)

Frontend Design

Frontend design skill for UI/UX implementation

Add Frontend Design in Claude (opens in new tab)

vidIQ

Research and create for YouTube, Instagram & TikTok

Add vidIQ in Claude (opens in new tab)

Adobe

Design, combine, and edit with Adobe pro tools

Add Adobe in Claude (opens in new tab)

Design

Accelerate design workflows — critique, design system management, UX writing, accessibility audits, research synthesis, and dev handoff. From exploration to pixel-perfect specs.

Add Design in Claude (opens in new tab)