MYOB

Understand your MYOB business finances with Claude.

Add to Claude
(opens in new tab)

See how your business is performing, directly from your conversation. MYOB MCP gives you a fast, read-only view of your MYOB Business numbers, from profit and loss to sales, receivables and payables, with plain-language summaries and clear tables. Make MYOB a native part of your AI workflow.

Note. This feature is currently in beta.

Tools

  • myob_get_business_info
  • myob_get_financial_year_dates
  • myob_get_outstanding_customer_balances
  • myob_get_outstanding_payables
  • myob_get_profit_loss
  • myob_get_sales_invoice_totals
  • myob_get_standard_payment_terms

Only use plugins from developers you trust. Anthropic does not control which tools developers make available and cannot verify that they will work as intended or that they won’t change.

View all plugins

Stripe

Payment processing and financial infrastructure tools

By Stripe

Add Stripe in Claude (opens in new tab)

Retiring January 2027. Send QuickBooks invoices, estimates, payment links; get reports, bills, customers, leads, payroll, benchmarks and loans. Move to Intuit QuickBooks to keep working in Claude.

By Intuit QuickBooks

Add [Retiring] Intuit QuickBooks in Claude (opens in new tab)

Xero

Access your Xero financials from any conversation

By Xero Limited

Add Xero in Claude (opens in new tab)

NetSuite

Connect Claude to NetSuite data for analysis & insights

By Oracle NetSuite

Add NetSuite in Claude (opens in new tab)

freee

freeeの各種プロダクトへのデータ下書作成、自動登録、登録済みデータの分析 / Draft, register, and analyze data across freee products

By freee K.K.

Add freee in Claude (opens in new tab)

Ramp

Auto-connect

Analyze spend and handle expenses, bills and approvals in Ramp

By Ramp

Add Ramp in Claude (opens in new tab)