n8n

Access and run your n8n workflows

Add to Claude
(opens in new tab)

Talk to your n8n instance directly from Claude - create and test automations, search and manage resources like workflows, data tables and projects

Tools

  • search_workflows
  • execute_workflow
  • get_execution
  • search_executions
  • get_workflow_details
  • publish_workflow
  • unpublish_workflow
  • prepare_test_pin_data
  • test_workflow
  • list_credentials
  • search_data_tables
  • create_data_table
  • rename_data_table
  • add_data_table_column
  • delete_data_table_column
  • rename_data_table_column
  • add_data_table_rows
  • search_nodes
  • get_node_types
  • get_suggested_nodes
  • validate_workflow
  • create_workflow_from_code
  • search_projects
  • search_folders

Only use plugins from developers you trust. Anthropic does not control which tools developers make available and cannot verify that they will work as intended or that they won’t change.

View all plugins

Supabase

Auto-connect

Manage databases, authentication, and storage

By Supabase

Add Supabase in Claude (opens in new tab)

Lovable

Auto-connect

Build, iterate, inspect, and deploy Lovable apps

By Lovable

Add Lovable in Claude (opens in new tab)

Notion

Auto-connect

Connect your Notion workspace to search, update, and power workflows across tools

By Notion

Add Notion in Claude (opens in new tab)

Vercel

Auto-connect

Analyze, debug, and manage projects and deployments

By Vercel

Add Vercel in Claude (opens in new tab)

Zapier

Automate workflows across 10k+ apps. Run one-off actions or build automations with triggers and actions for Facebook Lead Ads, Typeform, LinkedIn, Instagram, YouTube, Google Ads, Telegram, webhooks.

By Zapier

Add Zapier in Claude (opens in new tab)

Airtable

Bring your structured data to Claude

By Airtable

Add Airtable in Claude (opens in new tab)