Nansen

Crypto and blockchain analytics for tokens, wallets and Smart Money across Ethereum, Solana, Base, Hyperliquid and more.

Add to Claude
(opens in new tab)

Nansen brings crypto and blockchain intelligence into Claude. Ask about a token, a wallet, or what Smart Money is doing, and Claude answers with live Nansen onchain data across major chains, including Ethereum, Solana, Base, Arbitrum, BNB Chain, Hyperliquid, and Bitcoin.

What you can do:

- Look up any token: price, market cap, supply, holders, volume, liquidity, and Nansen's quantitative momentum and risk scores.

- Follow the flows: who bought or sold a token recently, and how Smart Money, whales, exchanges, and fresh wallets are moving it.

- Screen for opportunities: discover tokens by market, flow, sector, age, and trader filters, or Hyperliquid perps by open interest, funding, and netflow.

- Understand wallets: a full portfolio with DeFi and perp positions, realized and unrealized PnL, top counterparties, and related addresses such as first funders and deployers.

- Resolve names: find a token, entity, address label, or .eth/.sol domain before digging in.

Sign in with your Nansen account. The 13 data tools are read-only and use Nansen API credits. The three feedback tools are free and cannot trade or move funds.

Tools

  • address_counterparties
  • address_portfolio
  • address_related_addresses
  • general_search
  • smart_traders_and_funds_token_balances
  • token_current_top_holders
  • token_discovery_screener
  • token_info
  • token_ohlcv
  • token_quant_scores
  • token_recent_flows_summary
  • token_who_bought_sold
  • wallet_pnl_summary
  • get_feedback_preferences
  • get_feedback
  • submit_feedback

Only use plugins from developers you trust. Anthropic does not control which tools developers make available and cannot verify that they will work as intended or that they won’t change.

View all plugins

Google Cloud BigQuery

BigQuery: Advanced analytical insights for agents

By Google

Add Google Cloud BigQuery in Claude (opens in new tab)

Notion

Auto-connect

Connect your Notion workspace to search, update, and power workflows across tools

By Notion

Add Notion in Claude (opens in new tab)

Supabase

Auto-connect

Manage databases, authentication, and storage

By Supabase

Add Supabase in Claude (opens in new tab)

Airtable

Bring your structured data to Claude

By Airtable

Add Airtable in Claude (opens in new tab)

Cloudflare

Build websites and applications, and manage your Cloudflare account

By Cloudflare

Add Cloudflare in Claude (opens in new tab)

Lovable

Auto-connect

Build, iterate, inspect, and deploy Lovable apps

By Lovable

Add Lovable in Claude (opens in new tab)