Natoma

Access all your internal tools, enterprise apps & data.

Add to Claude
(opens in new tab)

Supercharge Claude by connecting it to all your internal tools, enterprise apps, and data to search knowledge and take real-world actions like updating CRMs, approving PRs, and resolving IT tickets from a single interface.

Tools

  • atlassianUserInfo
  • getJiraIssue
  • editJiraIssue
  • lookupJiraAccountId
  • addCommentToJiraIssue
  • list-collections
  • list-databases
  • collection-indexes
  • Collection-schema
  • find
  • insert-many
  • collection-storage-size
  • aggregate
  • Get_user
  • find_users_by_attribute
  • list_users
  • get_user_last_location
  • list_groups
  • get_group
  • list_group_users

Only use plugins from developers you trust. Anthropic does not control which tools developers make available and cannot verify that they will work as intended or that they won’t change.

View all plugins

Atlassian

Auto-connect

Search, read and update Jira, Confluence, Bitbucket, Loom and other Atlassian apps with your existing Atlassian permissions.

By Atlassian

Add Atlassian in Claude (opens in new tab)

HubSpot

Auto-connect

CRM context for every answer, insight, and action

By HubSpot

Add HubSpot in Claude (opens in new tab)

Linear

Auto-connect

Manage issues, projects & team workflows in Linear

By Linear (Linear Orbit, Inc.)

Add Linear in Claude (opens in new tab)

Asana

Auto-connect

Connect to Asana to coordinate tasks, projects, and goals

By Asana

Add Asana in Claude (opens in new tab)

ClickUp

Auto-connect

Project management & collaboration for teams & agents

By ClickUp

Add ClickUp in Claude (opens in new tab)

monday.com

Auto-connect

monday.com project management & CRM for projects, tasks, portfolios, boards, workflows, milestones, dependencies, forms, dashboards, cross-project portfolio status, and critical paths.

By monday.com

Add monday.com in Claude (opens in new tab)