Navan

Access and analyze your Navan financial and travel data

Add to Claude
(opens in new tab)

Book and manage travel, query and analyze transactions, reimbursements, cards, receipts, policies, bookings, and more. Take action on expenses (approving, rejecting, or requesting more info). All via Claude.

Tools

  • company___user_getHrAttributeValues
  • company___user_getHrAttributes
  • expense___admin_getTransactionActivity
  • expense___admin_getTransactionDetails
  • expense___admin_getTransactionReceiptDownloadUrl
  • expense___admin_getTransactionReceiptOcr
  • expense___admin_listCreditLineFundInformation
  • expense___admin_listSpendAnalysisOptions
  • expense___admin_readCard
  • expense___admin_readPurchaseCard
  • expense___admin_readPurchaseCardRequest
  • expense___admin_readUser
  • expense___admin_readUserPolicy
  • expense___admin_readUsers
  • expense___admin_searchCards
  • expense___admin_searchPurchaseCardRequests
  • expense___admin_searchPurchaseCards
  • expense___admin_searchTransactions
  • expense___admin_summarizeSpend
  • expense___admin_updateTransaction
  • expense___manager_getTransactionDetails
  • expense___manager_searchTransactions
  • expense___manager_updateTransaction
  • expense___user_attachReceiptToTransaction

Only use plugins from developers you trust. Anthropic does not control which tools developers make available and cannot verify that they will work as intended or that they won’t change.

View all plugins

AccuWeather®

Hyper-local forecasts & alerts

Add AccuWeather® in Claude (opens in new tab)

SlickTrip

Search flights, hotels and seats, then get alerted the moment a price drops.

Add SlickTrip in Claude (opens in new tab)

eDreams

Find flights and hotels

Add eDreams in Claude (opens in new tab)

Mapbox

Location infrastructure for AI. Build maps, dashboards, and apps with live location data.

Add Mapbox in Claude (opens in new tab)

Don't book before checking here: same hotels often 20% cheaper, every airline in the world, real trip costs. Then we book it for you.

Add LetsFG | Book the best flights or hotels in Claude (opens in new tab)

Tineo

Connect Tineo to Claude to review trips, flights, hotels and activities, and add or update itinerary details. Organize and share plans with friends in Tineo.

Add Tineo in Claude (opens in new tab)