nCino MCP

Manage and troubleshoot your nCino configuration with Claude.

Add to Claude
(opens in new tab)

The nCino MCP connects Claude to your nCino environment so administrators can work through conversation instead of clicking through the console. Ask which sandbox orgs you can access, search nCino help documentation and known issues, review release contents and package dependencies, inspect configuration such as Apex classes, flows, FlexiPages, validation rules, feature flags and system properties, and change feature flags or system properties in a registered sandbox.

The connector exposes two tools, search and execute, which discover and invoke the underlying nCino capabilities, so new capabilities become available without reinstalling. It authenticates with your nCino identity through OAuth 2.0 with dynamic client registration and PKCE.

Configuration changes are limited to registered sandbox orgs, and the tool that runs them is annotated as destructive so your AI client can require approval first. Built on the open Model Context Protocol, it connects with no custom integration code.

Tools

  • execute
  • search

Only use plugins from developers you trust. Anthropic does not control which tools developers make available and cannot verify that they will work as intended or that they won’t change.

View all plugins

Wispr Flow

Auto-connect

Your meetings, notes, and tasks from Wispr Flow — now native context for Claude.

By Wispr Flow

Add Wispr Flow in Claude (opens in new tab)

Notion

Auto-connect

Connect your Notion workspace to search, update, and power workflows across tools

By Notion

Add Notion in Claude (opens in new tab)

Atlassian

Auto-connect

Search, read and update Jira, Confluence, Bitbucket, Loom and other Atlassian apps with your existing Atlassian permissions.

By Atlassian

Add Atlassian in Claude (opens in new tab)

HubSpot

Auto-connect

CRM context for every answer, insight, and action

By HubSpot

Add HubSpot in Claude (opens in new tab)

Linear

Auto-connect

Manage issues, projects & team workflows in Linear

By Linear (Linear Orbit, Inc.)

Add Linear in Claude (opens in new tab)

Granola

Auto-connect

The AI notepad for meetings, now in Claude. Ask about your notes, transcripts and meeting context.

By Granola

Add Granola in Claude (opens in new tab)