nCino Mortgage Admin MCP

Manage nCino Mortgage users with Claude

Add to Claude
(opens in new tab)

Manage nCino mortgage users and org structure directly from Claude. Administrators can onboard loan officers and team members, add and update state licenses, assign people to branches and regions, and restructure the org through conversation, instead of clicking through the console. Every action runs against your existing permissions and is written to the audit trail. Destructive actions are flagged so Claude prompts for confirmation before they run. Built on the open Model Context Protocol, it connects with no custom integration code. Secured with OAuth 2.0 and PKCE, permission-aware, and fully audited.

Tools

  • ncino_mortgage_change_loan_officer_org
  • ncino_mortgage_change_team_member_org
  • ncino_mortgage_create_loan_officer
  • ncino_mortgage_create_loan_officer_state_license
  • ncino_mortgage_create_organization
  • ncino_mortgage_create_organization_state_license
  • ncino_mortgage_create_partner
  • ncino_mortgage_create_team_member
  • ncino_mortgage_demote_loan_officer
  • ncino_mortgage_disable_loan_officer
  • ncino_mortgage_disable_partner
  • ncino_mortgage_disable_team_member
  • ncino_mortgage_enable_loan_officer
  • ncino_mortgage_enable_partner
  • ncino_mortgage_enable_team_member
  • ncino_mortgage_get_job
  • ncino_mortgage_get_loan_officer
  • ncino_mortgage_get_loan_officer_state_license
  • ncino_mortgage_get_my_company
  • ncino_mortgage_get_organization
  • ncino_mortgage_get_organization_state_license
  • ncino_mortgage_get_partner
  • ncino_mortgage_get_team_member
  • ncino_mortgage_list_loan_officer_state_licenses

Only use plugins from developers you trust. Anthropic does not control which tools developers make available and cannot verify that they will work as intended or that they won’t change.

View all plugins

Wispr Flow

Auto-connect

Your meetings, notes, and tasks from Wispr Flow — now native context for Claude.

Add Wispr Flow in Claude (opens in new tab)

Notion

Auto-connect

Connect your Notion workspace to search, update, and power workflows across tools

Add Notion in Claude (opens in new tab)

Atlassian

Auto-connect

Search, read and update Jira, Confluence, Bitbucket, Loom and other Atlassian apps with your existing Atlassian permissions.

Add Atlassian in Claude (opens in new tab)

HubSpot

Auto-connect

CRM context for every answer, insight, and action

Add HubSpot in Claude (opens in new tab)

Linear

Auto-connect

Manage issues, projects & team workflows in Linear

Add Linear in Claude (opens in new tab)

Granola

Auto-connect

The AI notepad for meetings, now in Claude. Ask about your notes, transcripts and meeting context.

Add Granola in Claude (opens in new tab)