nCino Mortgage LO MCP

Manage nCino Mortgage pipeline with Claude

Add to Claude
(opens in new tab)

Manage your nCino mortgage pipeline directly from Claude. Loan officers can search and triage loans, check loan status and detail, reassign loans, update borrowers, and check verification status through conversation, instead of clicking through the pipeline. Every action runs against your existing permissions and is written to the audit trail. Destructive actions are flagged so Claude prompts for confirmation before they run, so your compliance controls stay intact. Built on the open Model Context Protocol, it connects with no custom integration code. Secured with OAuth 2.0 and PKCE, permission-aware, and fully audited.

Tools

  • ncino_mortgage_create_loan
  • ncino_mortgage_create_loan_application
  • ncino_mortgage_create_loan_borrower
  • ncino_mortgage_create_partner
  • ncino_mortgage_disable_partner
  • ncino_mortgage_enable_partner
  • ncino_mortgage_fetch_aus_history
  • ncino_mortgage_get_loan
  • ncino_mortgage_get_loan_application
  • ncino_mortgage_get_loan_borrower
  • ncino_mortgage_get_partner
  • ncino_mortgage_list_loan_applications
  • ncino_mortgage_list_loan_borrowers
  • ncino_mortgage_list_loans
  • ncino_mortgage_list_partners
  • ncino_mortgage_run_aus
  • ncino_mortgage_send_borrower_welcome_email
  • ncino_mortgage_send_partner_invite
  • ncino_mortgage_update_loan
  • ncino_mortgage_update_loan_application
  • ncino_mortgage_update_loan_borrower
  • ncino_mortgage_update_partner

Only use plugins from developers you trust. Anthropic does not control which tools developers make available and cannot verify that they will work as intended or that they won’t change.

View all plugins

Wispr Flow

Auto-connect

Your meetings, notes, and tasks from Wispr Flow — now native context for Claude.

Add Wispr Flow in Claude (opens in new tab)

Notion

Auto-connect

Connect your Notion workspace to search, update, and power workflows across tools

Add Notion in Claude (opens in new tab)

Atlassian

Auto-connect

Search, read and update Jira, Confluence, Bitbucket, Loom and other Atlassian apps with your existing Atlassian permissions.

Add Atlassian in Claude (opens in new tab)

HubSpot

Auto-connect

CRM context for every answer, insight, and action

Add HubSpot in Claude (opens in new tab)

Linear

Auto-connect

Manage issues, projects & team workflows in Linear

Add Linear in Claude (opens in new tab)

Granola

Auto-connect

The AI notepad for meetings, now in Claude. Ask about your notes, transcripts and meeting context.

Add Granola in Claude (opens in new tab)