neimo.

Answer any kids' privacy or age-assurance question for 200+ markets, with the law cited.

Add to Claude
(opens in new tab)

neimo. is k-ID's regulatory research assistant for children's digital safety. It answers questions about age thresholds, parental consent, data protection, advertising limits, and enforcement across 200+ markets, grounded in a structured knowledge base maintained by k-ID's legal team rather than generated from model memory.

Tools

  • compare_regulations
  • discover_sections
  • fetch_source_content
  • get_metric_glossary
  • lookup_legal_horizons
  • lookup_market_insights
  • lookup_online_safety_resources
  • lookup_recent_updates
  • lookup_regulation
  • lookup_regulation_events
  • lookup_state_laws
  • market_profile
  • search_kb_semantic
  • search_primary_sources
  • submit_feedback

Only use plugins from developers you trust. Anthropic does not control which tools developers make available and cannot verify that they will work as intended or that they won’t change.

View all plugins

Wispr Flow

Auto-connect

Your meetings, notes, and tasks from Wispr Flow — now native context for Claude.

By Wispr Flow

Add Wispr Flow in Claude (opens in new tab)

Notion

Auto-connect

Connect your Notion workspace to search, update, and power workflows across tools

By Notion

Add Notion in Claude (opens in new tab)

Atlassian

Auto-connect

Search, read and update Jira, Confluence, Bitbucket, Loom and other Atlassian apps with your existing Atlassian permissions.

By Atlassian

Add Atlassian in Claude (opens in new tab)

HubSpot

Auto-connect

CRM context for every answer, insight, and action

By HubSpot

Add HubSpot in Claude (opens in new tab)

Linear

Auto-connect

Manage issues, projects & team workflows in Linear

By Linear (Linear Orbit, Inc.)

Add Linear in Claude (opens in new tab)

Granola

Auto-connect

The AI notepad for meetings, now in Claude. Ask about your notes, transcripts and meeting context.

By Granola

Add Granola in Claude (opens in new tab)