Neon

Manage your Neon backend with the Neon agent skills and the Neon MCP Server: Lakebase Postgres, Managed Better Auth, Realtime, Object Storage, Functions, the Data API, and AI Gateway

  • Install in
  • Plugin source View source
  • Installs 4,049

Manage your Neon projects and databases with the neon-postgres agent skill and the Neon MCP Server.

Other plugins

Frontend Design

Frontend design skill for UI/UX implementation

Superpowers

Core skills library for Claude Code: TDD, debugging, collaboration patterns, and proven techniques

Code Review

Automated code review for pull requests using multiple specialized agents with confidence-based scoring

Context7

Upstash Context7 MCP server for up-to-date documentation lookup. Connects to Context7's hosted remote MCP server (https://mcp.context7.com/mcp) — no local Node.js or npx required — to pull version-specific documentation and code examples directly from source repositories into your LLM context. Authenticate with Context7 when prompted.

Code Simplifier

Agent that simplifies and refines code for clarity, consistency, and maintainability while preserving functionality

Playwright

Browser automation and end-to-end testing MCP server by Microsoft. Enables Claude to interact with web pages, take screenshots, fill forms, click elements, and perform automated browser testing workflows.