Neon

Postgres, Object Storage, Managed Better Auth, and more

Add to Claude
(opens in new tab)

Manage Neon projects directly through Claude. Run SQL and transactions on Lakebase Postgres, inspect and diff table schemas, apply migrations on a temporary branch before committing them, and provision Auth and the Data API. Create copy-on-write branches for isolated work, query logs from Serverless Functions and Object Storage for debugging, tune slow queries, and search Neon docs all through natural language commands. Connect with OAuth. During authorization, choose read-only or full access. Always review and authorize actions before execution.

Tools

  • compare_database_schema
  • complete_database_migration
  • complete_query_tuning
  • configure_neon_auth
  • create_branch
  • create_project
  • delete_branch
  • delete_project
  • describe_branch
  • describe_project
  • describe_table_schema
  • explain_sql_statement
  • fetch
  • get_connection_string
  • get_database_tables
  • get_doc_resource
  • get_neon_auth_config
  • inspect_database
  • list_branch_computes
  • list_docs_resources
  • list_log_field_values
  • list_log_fields
  • list_organizations
  • list_projects

Only use plugins from developers you trust. Anthropic does not control which tools developers make available and cannot verify that they will work as intended or that they won’t change.

View all plugins

Supabase

Auto-connect

Manage databases, authentication, and storage

By Supabase

Add Supabase in Claude (opens in new tab)

Vercel

Auto-connect

Analyze, debug, and manage projects and deployments

By Vercel

Add Vercel in Claude (opens in new tab)

Cloudflare

Build websites and applications, and manage your Cloudflare account

By Cloudflare

Add Cloudflare in Claude (opens in new tab)

Datadog

Auto-connect

Debug and resolve issues using Datadog telemetry

By Datadog

Add Datadog in Claude (opens in new tab)

Netlify

Create, deploy, manage, and secure websites on Netlify.

By Netlify

Add Netlify in Claude (opens in new tab)

Sentry

Search, query, and debug errors intelligently

By Sentry.io

Add Sentry in Claude (opens in new tab)