NetDocuments

Securely access your documents in NetDocuments

Add to Claude
(opens in new tab)

Search and retrieve documents from your NetDocuments repository directly from Claude. Ask questions, generate playbooks, and draft new documents based on your precedents — with full respect for your organization's permissions and governance policies.

Tools

  • search
  • fetch

Only use plugins from developers you trust. Anthropic does not control which tools developers make available and cannot verify that they will work as intended or that they won’t change.

View all plugins

Google Drive

Search, read, and upload files instantly

By Google

Add Google Drive in Claude (opens in new tab)

Microsoft 365

Access SharePoint, OneDrive, Outlook, and Teams directly in Claude

By Anthropic

Add Microsoft 365 in Claude (opens in new tab)

Slack

Auto-connect

Send messages, create canvases, and fetch Slack data

By Slack

Add Slack in Claude (opens in new tab)

Notion

Auto-connect

Connect your Notion workspace to search, update, and power workflows across tools

By Notion

Add Notion in Claude (opens in new tab)

Atlassian

Auto-connect

Search, read and update Jira, Confluence, Bitbucket, Loom and other Atlassian apps with your existing Atlassian permissions.

By Atlassian

Add Atlassian in Claude (opens in new tab)

Linear

Auto-connect

Manage issues, projects & team workflows in Linear

By Linear (Linear Orbit, Inc.)

Add Linear in Claude (opens in new tab)