Netlify

Create, deploy, manage, and secure websites on Netlify.

Add to Claude
(opens in new tab)

Create, deploy, and manage websites on Netlify. You'll be able to control all aspects of your site from creating secrets to enforcing access controls to aggregating your form submissions. The full power of the Netlify platform available from your AI agent.

Tools

  • netlify-coding-rules
  • netlify-user-services
  • netlify-deploy-services
  • netlify-team-services
  • netlify-project-services
  • netlify-extension-services

Only use plugins from developers you trust. Anthropic does not control which tools developers make available and cannot verify that they will work as intended or that they won’t change.

View all plugins

Supabase

Auto-connect

Manage databases, authentication, and storage

By Supabase

Add Supabase in Claude (opens in new tab)

Vercel

Auto-connect

Analyze, debug, and manage projects and deployments

By Vercel

Add Vercel in Claude (opens in new tab)

Cloudflare

Build websites and applications, and manage your Cloudflare account

By Cloudflare

Add Cloudflare in Claude (opens in new tab)

Datadog

Auto-connect

Debug and resolve issues using Datadog telemetry

By Datadog

Add Datadog in Claude (opens in new tab)

Lovable

Auto-connect

Build, iterate, inspect, and deploy Lovable apps

By Lovable

Add Lovable in Claude (opens in new tab)

Atlassian

Auto-connect

Search, read and update Jira, Confluence, Bitbucket, Loom and other Atlassian apps with your existing Atlassian permissions.

By Atlassian

Add Atlassian in Claude (opens in new tab)