Netlify Skills

Netlify platform skills for Claude Code — functions, edge functions, blobs, database, image CDN, forms, config, CLI, ...

Provides comprehensive Netlify platform knowledge directly in Claude Code. This plugin bundles 12 factual, up-to-date skill references covering the full Netlify ecosystem — serverless functions, edge functions, Blobs object storage, managed Postgres (Netlify DB), Image CDN, forms, caching, configuration, CLI and deployment, framework adapters, and AI Gateway. Each skill is loaded on demand when relevant, giving Claude precise guidance on modern Netlify patterns, APIs, and best practices.

Skills cover practical details like the modern function syntax (export default async (req, context)), Drizzle ORM setup for Netlify DB, edge function middleware with Deno runtime, CDN cache control, image transformation URLs, netlify.toml configuration, and deployment workflows. The plugin emphasizes current Netlify conventions — v2 functions, Netlify.env.get() for environment variables, and framework-aware adapters for Vite, Astro, Next.js, and TanStack.

How to use: Once installed, the skills activate automatically when you're working on Netlify projects. Ask Claude to help with any Netlify feature and it will draw on the relevant skill. Example prompts:

  • "Create a serverless function that handles POST requests at /api/submit"
  • "Set up Netlify DB with Drizzle ORM and create a users table"
  • "Add an edge function for geolocation-based redirects"
  • "Configure image CDN transforms for responsive thumbnails"
  • "Set up caching headers and CDN purging for my API routes"
  • "Deploy my site with the Netlify CLI and set up environment variables"
  • "Route AI requests through the Netlify AI Gateway"

Other plugins

Frontend Design

Frontend design skill for UI/UX implementation

Superpowers

Core skills library for Claude Code: TDD, debugging, collaboration patterns, and proven techniques

Code Review

Automated code review for pull requests using multiple specialized agents with confidence-based scoring

Context7

Upstash Context7 MCP server for up-to-date documentation lookup. Connects to Context7's hosted remote MCP server (https://mcp.context7.com/mcp) — no local Node.js or npx required — to pull version-specific documentation and code examples directly from source repositories into your LLM context. Authenticate with Context7 when prompted.

Code Simplifier

Agent that simplifies and refines code for clarity, consistency, and maintainability while preserving functionality

Playwright

Browser automation and end-to-end testing MCP server by Microsoft. Enables Claude to interact with web pages, take screenshots, fill forms, click elements, and perform automated browser testing workflows.