NetSuite AI Companion

Guide AI assistants using NetSuite AI Connector.

This plug-in, compatible with Claude, includes the netsuite-ai-connector-instructions skill and requires the NetSuite AI Connector Service to access NetSuite data. The NetSuite AI Companion plug-in guides AI assistants that use NetSuite AI Connector with the correct tool-selection order, output formatting, NetSuite domain knowledge, multi-subsidiary and currency handling, and SuiteQL safety guardrails.

Other plugins

Frontend Design

Frontend design skill for UI/UX implementation

Superpowers

Core skills library for Claude Code: TDD, debugging, collaboration patterns, and proven techniques

Code Review

Automated code review for pull requests using multiple specialized agents with confidence-based scoring

Context7

Upstash Context7 MCP server for up-to-date documentation lookup. Connects to Context7's hosted remote MCP server (https://mcp.context7.com/mcp) — no local Node.js or npx required — to pull version-specific documentation and code examples directly from source repositories into your LLM context. Authenticate with Context7 when prompted.

Code Simplifier

Agent that simplifies and refines code for clarity, consistency, and maintainability while preserving functionality

Playwright

Browser automation and end-to-end testing MCP server by Microsoft. Enables Claude to interact with web pages, take screenshots, fill forms, click elements, and perform automated browser testing workflows.