NetSuite Finance Analyst

Deliver Director-level finance analysis on live NetSuite data.

The NetSuite Finance Analyst plug-in provides Director-level finance analysis on live NetSuite data, including financial reporting, period-close activities, variance, aging, and reconciliation reviews, cash reporting, and board-ready financial narratives with clear next actions. Requires the NetSuite AI Connector Service.

Other plugins

Frontend Design

Frontend design skill for UI/UX implementation

Superpowers

Core skills library for Claude Code: TDD, debugging, collaboration patterns, and proven techniques

Code Review

Automated code review for pull requests using multiple specialized agents with confidence-based scoring

Context7

Upstash Context7 MCP server for up-to-date documentation lookup. Connects to Context7's hosted remote MCP server (https://mcp.context7.com/mcp) — no local Node.js or npx required — to pull version-specific documentation and code examples directly from source repositories into your LLM context. Authenticate with Context7 when prompted.

Code Simplifier

Agent that simplifies and refines code for clarity, consistency, and maintainability while preserving functionality

Playwright

Browser automation and end-to-end testing MCP server by Microsoft. Enables Claude to interact with web pages, take screenshots, fill forms, click elements, and perform automated browser testing workflows.