NetSuite SuiteCloud

Develop NetSuite SuiteCloud solutions with SuiteScript, SDF, and best practices.

  • Install in
  • Plugin source View source
  • Installs 1,102

This plug-in is compatible with Claude. It includes skills that support key areas of SuiteCloud development, such as SuiteScript, SDF, UIF SPAs, security, permissions, documentation, modernization, and SAFE Guide best practices. It helps SuiteCloud developers and SuiteApp teams create accurate, secure, and maintainable code and project artifacts.

Other plugins

Frontend Design

Frontend design skill for UI/UX implementation

Superpowers

Core skills library for Claude Code: TDD, debugging, collaboration patterns, and proven techniques

Code Review

Automated code review for pull requests using multiple specialized agents with confidence-based scoring

Context7

Upstash Context7 MCP server for up-to-date documentation lookup. Connects to Context7's hosted remote MCP server (https://mcp.context7.com/mcp) — no local Node.js or npx required — to pull version-specific documentation and code examples directly from source repositories into your LLM context. Authenticate with Context7 when prompted.

Code Simplifier

Agent that simplifies and refines code for clarity, consistency, and maintainability while preserving functionality

Playwright

Browser automation and end-to-end testing MCP server by Microsoft. Enables Claude to interact with web pages, take screenshots, fill forms, click elements, and perform automated browser testing workflows.