NetSuite SuiteSkills

NetSuite skills for insights and workflows across your business.

Add to Claude
(opens in new tab)

What’s included

  • netsuite-suiteskills-customers-salesUse for Customers & Sales: Advanced Pricing Price Rule Review, Customer Service Order Triage, Customer Support Assistant, Knowledge Base Quality Assistant, Lead Management Assistant, Marketing Campaig…
  • netsuite-suiteskills-financeUse for Finance and Accounting: Expense Close Assistant, Match Vendor Credits to Bills, Cash and Liquidity, Executive Financial Reporting, Finance Controls Review, Financial Statement Review, Invoice…
  • netsuite-suiteskills-onboardingUse for SuiteSkills or connected NetSuite orientation when the user asks to get started, what can I do, I just connected, which skills are available, or where to start; also explore available workflow…
  • netsuite-suiteskills-operationsUse for Inventory and Operations: Fulfillment performance insights, Inventory Exceptions Review, Transaction Inventory Impact, Inventory movement insights, NetSuite Inventory Availability Lookup, Retu…
  • netsuite-suiteskills-workforceUse for Workforce: Payroll Clarity Readiness, Absence Management Advisor, Benefits Portfolio Monitor, Time Approval Review, Time Entry Creation. Select the matching runbook; supported actions require…
View all plugins

Small Business

Pre-built small business workflows to help you run and grow your business. Supports a majority of the tools you already use. You approve every step that touches money or customers. Install and then ask Claude to help you get onboarded.

Add Small Business in Claude (opens in new tab)

HubSpot

Auto-connect

CRM context for every answer, insight, and action

Add HubSpot in Claude (opens in new tab)

monday.com

Auto-connect

monday.com project management & CRM for projects, tasks, portfolios, boards, workflows, milestones, dependencies, forms, dashboards, cross-project portfolio status, and critical paths.

Add monday.com in Claude (opens in new tab)

Atlassian

Auto-connect

Search, read and update Jira, Confluence, Bitbucket, Loom and other Atlassian apps with your existing Atlassian permissions.

Add Atlassian in Claude (opens in new tab)

Supabase

Auto-connect

Manage databases, authentication, and storage

Add Supabase in Claude (opens in new tab)

Shopify

Build, manage, and analyze your Shopify store

Add Shopify in Claude (opens in new tab)