Nevis

The AI platform for wealth management

Add to Claude
(opens in new tab)

The Nevis MCP connector lets you work with Nevis from Claude. Once connected, you can ask Claude to look up your clients, review and update your tasks, and capture notes, without leaving the conversation. You need an active Nevis account to use it.

Tools

  • nevis_create_client
  • nevis_create_note
  • nevis_create_note_comment
  • nevis_create_task
  • nevis_create_task_comment
  • nevis_delete_comment
  • nevis_delete_note
  • nevis_delete_task
  • nevis_get_client
  • nevis_get_current_user
  • nevis_get_note
  • nevis_get_task
  • nevis_list_client_summaries
  • nevis_list_clients
  • nevis_list_notes
  • nevis_list_tasks
  • nevis_list_users
  • nevis_update_client
  • nevis_update_comment
  • nevis_update_note
  • nevis_update_task

Only use plugins from developers you trust. Anthropic does not control which tools developers make available and cannot verify that they will work as intended or that they won’t change.

View all plugins

Notion

Auto-connect

Connect your Notion workspace to search, update, and power workflows across tools

By Notion

Add Notion in Claude (opens in new tab)

Wispr Flow

Auto-connect

Your meetings, notes, and tasks from Wispr Flow — now native context for Claude.

By Wispr Flow

Add Wispr Flow in Claude (opens in new tab)

Google Cloud BigQuery

BigQuery: Advanced analytical insights for agents

By Google

Add Google Cloud BigQuery in Claude (opens in new tab)

Atlassian

Auto-connect

Search, read and update Jira, Confluence, Bitbucket, Loom and other Atlassian apps with your existing Atlassian permissions.

By Atlassian

Add Atlassian in Claude (opens in new tab)

Supabase

Auto-connect

Manage databases, authentication, and storage

By Supabase

Add Supabase in Claude (opens in new tab)

HubSpot

Auto-connect

CRM context for every answer, insight, and action

By HubSpot

Add HubSpot in Claude (opens in new tab)