New Relic

New Relic observability intelligence for Claude Code. Investigate APM performance, analyze cloud costs, debug Kubernetes, write NRQL queries, and respond to alerts — all from your terminal using New Relic telemetry data.

  • Install in
  • Plugin sourceView source
  • Installs522

New Relic observability intelligence for Claude Code. Investigate APM performance, analyze cloud costs, debug Kubernetes, write NRQL queries, and respond to alerts — all from your terminal using New Relic telemetry data.

Other plugins

Frontend Design

Frontend design skill for UI/UX implementation

Superpowers

Core skills library for Claude Code: TDD, debugging, collaboration patterns, and proven techniques

Code Review

Automated code review for pull requests using multiple specialized agents with confidence-based scoring

Context7

Upstash Context7 MCP server for up-to-date documentation lookup. Connects to Context7's hosted remote MCP server (https://mcp.context7.com/mcp) — no local Node.js or npx required — to pull version-specific documentation and code examples directly from source repositories into your LLM context. Authenticate with Context7 when prompted.

Code Simplifier

Agent that simplifies and refines code for clarity, consistency, and maintainability while preserving functionality

Playwright

Browser automation and end-to-end testing MCP server by Microsoft. Enables Claude to interact with web pages, take screenshots, fill forms, click elements, and perform automated browser testing workflows.