New Relic

Query observability data, triage incidents, and analyze telemetry in Claude.

Add to Claude
(opens in new tab)

Connect Claude to New Relic and investigate your production systems in plain English, using your live observability data.

What you can do

• Run NRQL queries, or ask in plain language and let Claude turn it into NRQL

• Find entities, dashboards and related services

• Review alert policies, open issues and incidents

• Analyze errors, logs, transactions, golden metrics and deployment impact

• Generate alert insight and user impact reports

Before you connect

• A New Relic account (sign up)

• MCP access enabled in your organization's feature control manager (on by default), and a user role with MCP read permission

• The Advanced Compute add-on for the AI analysis tools

Note: This connector is read-only. Claude sees only the accounts and data your New Relic user can access.

Tools

  • analyze_deployment_impact
  • analyze_entity_logs
  • analyze_errors
  • analyze_github_newrelic_gaps
  • analyze_golden_metrics
  • analyze_kafka_metrics
  • analyze_service_dependencies
  • analyze_threads
  • analyze_trace_anomaly
  • analyze_transactions
  • convert_time_period_to_epoch_ms
  • execute_nrql_query
  • generate_alert_insights_report
  • generate_user_impact_report
  • get_dashboard
  • get_distributed_trace_details
  • get_entity
  • get_log_statistics
  • get_metric_statistics
  • get_synthetic_check_statistics
  • list_alert_conditions
  • list_alert_policies
  • list_available_new_relic_accounts
  • list_change_events

Only use plugins from developers you trust. Anthropic does not control which tools developers make available and cannot verify that they will work as intended or that they won’t change.

View all plugins

Supabase

Auto-connect

Manage databases, authentication, and storage

By Supabase

Add Supabase in Claude (opens in new tab)

Cloudflare

Build websites and applications, and manage your Cloudflare account

By Cloudflare

Add Cloudflare in Claude (opens in new tab)

Notion

Auto-connect

Connect your Notion workspace to search, update, and power workflows across tools

By Notion

Add Notion in Claude (opens in new tab)

Atlassian

Auto-connect

Search, read and update Jira, Confluence, Bitbucket, Loom and other Atlassian apps with your existing Atlassian permissions.

By Atlassian

Add Atlassian in Claude (opens in new tab)

Superpowers

Core skills library for Claude Code: TDD, debugging, collaboration patterns, and proven techniques

Skills and hooks · obra/superpowers

Add Superpowers in Claude (opens in new tab)

Vercel

Auto-connect

Analyze, debug, and manage projects and deployments

By Vercel

Add Vercel in Claude (opens in new tab)