Nextflow
Anthropic verifiedBuild, migrate, test, debug, and run Nextflow pipelines with Nextflow Platform, Wave, and nf-core.
- Made by Seqera
Other plugins
Frontend Design
Anthropic verifiedFrontend design skill for UI/UX implementation
Superpowers
Anthropic verifiedCore skills library for Claude Code: TDD, debugging, collaboration patterns, and proven techniques
Code Review
Anthropic verifiedAutomated code review for pull requests using multiple specialized agents with confidence-based scoring
Context7
Anthropic verifiedUpstash Context7 MCP server for up-to-date documentation lookup. Connects to Context7's hosted remote MCP server (https://mcp.context7.com/mcp) — no local Node.js or npx required — to pull version-specific documentation and code examples directly from source repositories into your LLM context. Authenticate with Context7 when prompted.
Code Simplifier
Anthropic verifiedAgent that simplifies and refines code for clarity, consistency, and maintainability while preserving functionality
Playwright
Anthropic verifiedBrowser automation and end-to-end testing MCP server by Microsoft. Enables Claude to interact with web pages, take screenshots, fill forms, click elements, and perform automated browser testing workflows.