Ngrok Agent Skills

Expose local services, route and secure traffic, receive webhooks, and more.

Add to Claude
(opens in new tab)

What’s included

  • expose-localhostExpose a local service to the public internet using ngrok. Starts a tunnel, optionally adds OAuth or WAF via Traffic Policy. Handles HTTP services and raw TCP (SSH, RDP, databases). Use when asked to…
  • ngrok-engineReference for ngrok's traffic model - what an endpoint is and what happens to traffic at the edge. Covers endpoint types (agent, cloud, internal), bindings and protocols (HTTP, TLS, TCP), and Traffic…
  • ngrok-setupGet authenticated and ready to use ngrok on whatever surface the task needs - agent CLI, an SDK, or infrastructure-as-code. Detects what is already installed, walks the one-time authtoken step, and ro…
  • ngrok-surfacesHow to apply an ngrok endpoint and Traffic Policy on whichever surface the user is actually working in - the agent CLI and ngrok.yml, the ngrok SDKs (Go, JavaScript, Python, Rust) and the framework li…
  • provision-sandbox-accessGive every sandbox, container, device, or tenant its own isolated ngrok endpoint, provisioned programmatically at runtime from a controlplane. Covers the per-workload resource set - service user, rese…
  • receive-webhooksReceive and verify inbound webhooks from providers like Stripe, GitHub, Twilio, Slack, or Shopify and deliver them to a local or private service without exposing that service to the public internet. V…
View all plugins

Supabase

Auto-connect

Manage databases, authentication, and storage

Add Supabase in Claude (opens in new tab)

Vercel

Auto-connect

Analyze, debug, and manage projects and deployments

Add Vercel in Claude (opens in new tab)

Cloudflare

Build websites and applications, and manage your Cloudflare account

Add Cloudflare in Claude (opens in new tab)

Netlify

Create, deploy, manage, and secure websites on Netlify.

Add Netlify in Claude (opens in new tab)

Datadog

Auto-connect

Debug and resolve issues using Datadog telemetry

Add Datadog in Claude (opens in new tab)

Atlassian

Auto-connect

Search, read and update Jira, Confluence, Bitbucket, Loom and other Atlassian apps with your existing Atlassian permissions.

Add Atlassian in Claude (opens in new tab)