ngrok

Put your apps, APIs, agents and devices online securely: add login, block bad traffic, debug every request.

Add to Claude
(opens in new tab)

ngrok is developer infrastructure that routes and secures traffic to your apps, APIs, and AI models. It manages connectivity between all of the tools and platforms you use to put your services online, no matter where they’re deployed or what network they’re on.

Ask Claude to:

-put Google/Microsoft login or an IP allowlist in front of any app

-give a webhook or n8n workflow a stable free public URL

-route two services on one domain

-see exactly which request failed and why

-connect to devices or apis in customer networks

-route AI prompts between local LLMs and frontier models

-failover prompts between frontier and open weight models

-It can also tell you what your plan includes and what you're using. Works with endpoints on your laptop, servers, Kubernetes and device fleets. In Claude Code it can also start tunnels from your machine.

Tools

  • delete_resource
  • docs_get_error
  • docs_get_page
  • docs_search
  • get_resource
  • gw_create_cloud_endpoint
  • gw_create_ip_policy
  • gw_create_ip_policy_rule
  • gw_create_secret
  • gw_create_vault
  • gw_get_connection
  • gw_get_traffic_inspector_request
  • gw_list_agents
  • gw_list_app_users
  • gw_list_certificate_authorities
  • gw_list_domains
  • gw_list_endpoints
  • gw_list_event_destinations
  • gw_list_event_subscriptions
  • gw_list_ip_policies
  • gw_list_ip_policy_rules
  • gw_list_kubernetes_operators
  • gw_list_secrets
  • gw_list_tcp_addresses

Only use plugins from developers you trust. Anthropic does not control which tools developers make available and cannot verify that they will work as intended or that they won’t change.

View all plugins

Notion

Auto-connect

Connect your Notion workspace to search, update, and power workflows across tools

By Notion

Add Notion in Claude (opens in new tab)

Atlassian

Auto-connect

Search, read and update Jira, Confluence, Bitbucket, Loom and other Atlassian apps with your existing Atlassian permissions.

By Atlassian

Add Atlassian in Claude (opens in new tab)

Supabase

Auto-connect

Manage databases, authentication, and storage

By Supabase

Add Supabase in Claude (opens in new tab)

HubSpot

Auto-connect

CRM context for every answer, insight, and action

By HubSpot

Add HubSpot in Claude (opens in new tab)

Linear

Auto-connect

Manage issues, projects & team workflows in Linear

By Linear (Linear Orbit, Inc.)

Add Linear in Claude (opens in new tab)

ClickUp

Auto-connect

Project management & collaboration for teams & agents

By ClickUp

Add ClickUp in Claude (opens in new tab)