NightVision

NightVision: DAST/API Discovery platform finding exploitable vulnerabilities in web applications and APIs

NightVision is a white-box-assisted DAST (Dynamic Application Security Testing) and API Discovery platform that finds exploitable vulnerabilities in web applications and REST APIs. This plugin brings NightVision's security scanning capabilities directly into your development workflow, letting you configure scans, triage findings, discover APIs, and set up CI/CD integrations through natural language.

The plugin provides four core skills. Scan Configuration helps you set up DAST scans by creating targets, configuring authentication (Playwright, headers, or cookies), managing projects, recording HTTP traffic for complex workflows, and defining scope exclusions. Scan Triage interprets scan results from ZAP and Nuclei engines in SARIF or CSV format, pinpoints vulnerable code using Code Traceback annotations, constructs curl commands for validation, and suggests remediations for issues like SQL injection, XSS, SSRF, and more. API Discovery extracts OpenAPI specifications from source code via static analysis across Python, Java, JavaScript, C#, Go, and Ruby frameworks — no running application required — and can diff specs to detect breaking API changes. CI/CD Integration generates pipeline configurations for GitHub Actions, GitLab CI, Azure DevOps, Jenkins, BitBucket, and JFrog.

How to use: Install the NightVision CLI and authenticate with your API token, then try prompts like: "Set up a NightVision scan for my web app at https://myapp.com", "Triage the results from my latest NightVision scan", "Extract an OpenAPI spec from this codebase", or "Add NightVision scanning to my GitHub Actions pipeline". You can also invoke skills directly with /scan-configuration, /scan-triage, /api-discovery, or /ci-cd-integration.

Other plugins

Frontend Design

Frontend design skill for UI/UX implementation

Superpowers

Core skills library for Claude Code: TDD, debugging, collaboration patterns, and proven techniques

Code Review

Automated code review for pull requests using multiple specialized agents with confidence-based scoring

Context7

Upstash Context7 MCP server for up-to-date documentation lookup. Connects to Context7's hosted remote MCP server (https://mcp.context7.com/mcp) — no local Node.js or npx required — to pull version-specific documentation and code examples directly from source repositories into your LLM context. Authenticate with Context7 when prompted.

Code Simplifier

Agent that simplifies and refines code for clarity, consistency, and maintainability while preserving functionality

Playwright

Browser automation and end-to-end testing MCP server by Microsoft. Enables Claude to interact with web pages, take screenshots, fill forms, click elements, and perform automated browser testing workflows.