Nimble

Nimble web data toolkit — search, extract, map, crawl the web and work with structured data agents

  • Install in
  • Plugin source View source
  • Installs 2,851

Nimble gives Claude the ability to fetch, search, scrape, and crawl the live web. It provides two complementary skills: a Web Expert for immediate data retrieval and a reusable Agent Builder for creating structured extraction workflows that run at scale. The toolkit connects to Nimble's cloud infrastructure via MCP and the Nimble CLI, with pre-built agents covering 50+ popular websites for structured data extraction out of the box.

The Web Expert skill handles one-off fetches, real-time lookups, and live research. It can extract content from any URL, run web searches across eight focus modes (general, coding, news, academic, shopping, social, geo, and location), discover URLs with site mapping, and bulk-crawl entire website sections. Results are returned as structured data tables with automatic render-tier escalation for difficult pages.

The Agent Builder skill lets you create, refine, and publish reusable extraction agents for recurring data needs. It searches existing agents first, supports interactive testing with schema previews, and can generate batch scripts for large-scale runs (50+ items). Built agents automatically become available to the Web Expert, forming a feedback loop between ad-hoc extraction and repeatable pipelines.

How to use: Ask Claude to fetch or scrape a webpage (e.g., "scrape the product listings from this URL"), search the web ("search for recent funding rounds in AI startups"), discover URLs on a site ("map all blog post URLs on example.com"), or build a reusable extractor ("build an agent to extract job listings from LinkedIn"). You can also use the /search command for quick web lookups (e.g., /search latest Python release notes).

Other plugins

Frontend Design

Frontend design skill for UI/UX implementation

Superpowers

Core skills library for Claude Code: TDD, debugging, collaboration patterns, and proven techniques

Code Review

Automated code review for pull requests using multiple specialized agents with confidence-based scoring

Context7

Upstash Context7 MCP server for up-to-date documentation lookup. Connects to Context7's hosted remote MCP server (https://mcp.context7.com/mcp) — no local Node.js or npx required — to pull version-specific documentation and code examples directly from source repositories into your LLM context. Authenticate with Context7 when prompted.

Code Simplifier

Agent that simplifies and refines code for clarity, consistency, and maintainability while preserving functionality

Playwright

Browser automation and end-to-end testing MCP server by Microsoft. Enables Claude to interact with web pages, take screenshots, fill forms, click elements, and perform automated browser testing workflows.