Nimble

Real-time web search & extraction for AI agents

Add to Claude
(opens in new tab)

Nimble connects AI agents to the live web with vertically-tuned search, extraction, mapping, and crawling. Each query is routed to the right sources and returned as structured JSON instead of noisy text. Headless browsers fully render JavaScript-heavy and anti-bot-protected sites that indexed search tools can't reach. Focus modes (shopping, social, news, geo, general) tune sourcing and extraction per domain, so agents get task-ready data without extra LLM parsing calls. SOC 2 compliant and built for production scale.

Tools

  • nimble_search
  • nimble_extract
  • nimble_extract_async
  • nimble_map
  • nimble_crawl_run
  • nimble_crawl_status
  • nimble_crawl_list
  • nimble_crawl_terminate
  • nimble_task_results
  • nimble_agents_list
  • nimble_agents_get
  • nimble_agents_run
  • nimble_agent_run_async
  • nimble_agents_status
  • nimble_agents_generate
  • nimble_agents_publish
  • nimble_agents_update_from_agent
  • nimble_agents_update_session

Only use plugins from developers you trust. Anthropic does not control which tools developers make available and cannot verify that they will work as intended or that they won’t change.

View all plugins

Shopify

Build, manage, and analyze your Shopify store

By Shopify

Add Shopify in Claude (opens in new tab)

HubSpot

Auto-connect

CRM context for every answer, insight, and action

By HubSpot

Add HubSpot in Claude (opens in new tab)

Firecrawl

Search and extract web data

By Firecrawl

Add Firecrawl in Claude (opens in new tab)

Playwright

Browser automation and end-to-end testing MCP server by Microsoft. Enables Claude to interact with web pages, take screenshots, fill forms, click elements, and perform automated browser testing workflows.

anthropics/claude-plugins-official

Add Playwright in Claude (opens in new tab)

Netlify

Create, deploy, manage, and secure websites on Netlify.

By Netlify

Add Netlify in Claude (opens in new tab)

Lovable

Auto-connect

Build, iterate, inspect, and deploy Lovable apps

By Lovable

Add Lovable in Claude (opens in new tab)