Nimbus Land

Say "Deploy this to Nimbus Land" and Claude puts your artifact, page or project online, then checks, debugs and configures it: the Nimbus Land connector, a skill that tells Claude how to use it, and in Claude Code a card that shows each deploy as it happens.

Other plugins

Frontend Design

Frontend design skill for UI/UX implementation

Superpowers

Core skills library for Claude Code: TDD, debugging, collaboration patterns, and proven techniques

Code Review

Automated code review for pull requests using multiple specialized agents with confidence-based scoring

Context7

Upstash Context7 MCP server for up-to-date documentation lookup. Connects to Context7's hosted remote MCP server (https://mcp.context7.com/mcp) — no local Node.js or npx required — to pull version-specific documentation and code examples directly from source repositories into your LLM context. Authenticate with Context7 when prompted.

Code Simplifier

Agent that simplifies and refines code for clarity, consistency, and maintainability while preserving functionality

Playwright

Browser automation and end-to-end testing MCP server by Microsoft. Enables Claude to interact with web pages, take screenshots, fill forms, click elements, and perform automated browser testing workflows.