Ninout

Design, publish, and analyze forms entirely in chat

Add to Claude
(opens in new tab)

The official connector for Ninout, the platform behind Ask One, CREATIVE SURVEY, and Fan Fan Fan. Design, build, publish, and analyze forms entirely through conversation with Claude — no admin screen required.

What you can do:

- Design a form's structure, questions, choices, and branching logic interactively

- Create and publish forms for a wide range of use cases, from surveys to inquiry forms

- Analyze the structure and branching of existing forms

- Aggregate and analyze collected responses

- Configure AI-assisted input support, external data lookups, webhook notifications, and external service integrations

From a simple contact form to complex questionnaires with conditional branching and validation, Claude can build it through conversation — and once responses come in, analyze them right in the chat.

An account for Ask One, CREATIVE SURVEY, or Fan Fan Fan and a contract for the Ninout MCP option are required.

Tools

  • add_answer_item
  • create_ai_lookup
  • create_collector
  • create_complete_action
  • create_logic
  • create_lookup
  • create_question
  • create_questionnaire_variable
  • create_service_integration
  • create_sub_item
  • create_survey
  • create_variable
  • delete_ai_lookup
  • delete_answer_item
  • delete_complete_action
  • delete_creative
  • delete_lookup
  • delete_question
  • delete_questionnaire_variable
  • delete_service_integration
  • delete_sub_item
  • delete_variable
  • get_ai_lookup_request
  • get_ai_lookup_response

Only use plugins from developers you trust. Anthropic does not control which tools developers make available and cannot verify that they will work as intended or that they won’t change.

View all plugins

Notion

Auto-connect

Connect your Notion workspace to search, update, and power workflows across tools

Add Notion in Claude (opens in new tab)

HubSpot

Auto-connect

CRM context for every answer, insight, and action

Add HubSpot in Claude (opens in new tab)

Small Business

Pre-built small business workflows to help you run and grow your business. Supports a majority of the tools you already use. You approve every step that touches money or customers. Install and then ask Claude to help you get onboarded.

Add Small Business in Claude (opens in new tab)

Wispr Flow

Auto-connect

Your meetings, notes, and tasks from Wispr Flow — now native context for Claude.

Add Wispr Flow in Claude (opens in new tab)

Atlassian

Auto-connect

Search, read and update Jira, Confluence, Bitbucket, Loom and other Atlassian apps with your existing Atlassian permissions.

Add Atlassian in Claude (opens in new tab)

Supabase

Auto-connect

Manage databases, authentication, and storage

Add Supabase in Claude (opens in new tab)