No Cows

The no-cows board in Claude: what is next, cards, goals, the Story, Jev's lessons, filing items, and board management (claim, move, comment, label, propose, open a PR), through the no-cows MCP connector. Your admin installs it once; everyone has it. Some of its tools post, publish, close, delete or change access on the no-cows board and in Forgejo, and none of them moves money; the README section "What this server's tools can do" lists each one.

Other plugins

Frontend Design

Frontend design skill for UI/UX implementation

Superpowers

Core skills library for Claude Code: TDD, debugging, collaboration patterns, and proven techniques

Code Review

Automated code review for pull requests using multiple specialized agents with confidence-based scoring

Context7

Upstash Context7 MCP server for up-to-date documentation lookup. Connects to Context7's hosted remote MCP server (https://mcp.context7.com/mcp) — no local Node.js or npx required — to pull version-specific documentation and code examples directly from source repositories into your LLM context. Authenticate with Context7 when prompted.

Code Simplifier

Agent that simplifies and refines code for clarity, consistency, and maintainability while preserving functionality

Playwright

Browser automation and end-to-end testing MCP server by Microsoft. Enables Claude to interact with web pages, take screenshots, fill forms, click elements, and perform automated browser testing workflows.