Noibu

Built for ecommerce, the Noibu plugin bridges the gap between customer experience and revenue by connecting Claude directly to your store's session, error, and conversion data through Noibu — and to the marketing, support, and commerce platforms that put insight into motion. Go beyond analysis: surface what's costing you revenue, take action across your stack, build workflows to automate work end-to-end.

Built for ecommerce, the Noibu plugin bridges the gap between customer experience and revenue by connecting Claude directly to your store's session, error, and conversion data through Noibu — and to the marketing, support, and commerce platforms that put insight into motion. Go beyond analysis: surface what's costing you revenue, take action across your stack, build workflows to automate work end-to-end.

Other plugins

Frontend Design

Frontend design skill for UI/UX implementation

Superpowers

Core skills library for Claude Code: TDD, debugging, collaboration patterns, and proven techniques

Code Review

Automated code review for pull requests using multiple specialized agents with confidence-based scoring

Context7

Upstash Context7 MCP server for up-to-date documentation lookup. Connects to Context7's hosted remote MCP server (https://mcp.context7.com/mcp) — no local Node.js or npx required — to pull version-specific documentation and code examples directly from source repositories into your LLM context. Authenticate with Context7 when prompted.

Code Simplifier

Agent that simplifies and refines code for clarity, consistency, and maintainability while preserving functionality

Playwright

Browser automation and end-to-end testing MCP server by Microsoft. Enables Claude to interact with web pages, take screenshots, fill forms, click elements, and perform automated browser testing workflows.