Nooks

Nooks is the Revenue Agent Platform where human sellers and AI agents work together to drive pipeline and win more deals.

Add to Claude
(opens in new tab)

Nooks is the Revenue Agent Platform where human sellers and AI agents work together to drive pipeline and win more deals. Ask about your deals, calls and pipeline in Claude, grounded in your Nooks data.

View all plugins

HubSpot

Auto-connect

CRM context for every answer, insight, and action

By HubSpot

Add HubSpot in Claude (opens in new tab)

monday.com

Auto-connect

monday.com project management & CRM for projects, tasks, portfolios, boards, workflows, milestones, dependencies, forms, dashboards, cross-project portfolio status, and critical paths.

By monday.com

Add monday.com in Claude (opens in new tab)

Apollo.io

Auto-connect

Find leads by hiring and funding signals, enrich contacts, and manage outreach sequences

By Apollo.io

Add Apollo.io in Claude (opens in new tab)

Atlassian

Auto-connect

Search, read and update Jira, Confluence, Bitbucket, Loom and other Atlassian apps with your existing Atlassian permissions.

By Atlassian

Add Atlassian in Claude (opens in new tab)

Shopify

Build, manage, and analyze your Shopify store

By Shopify

Add Shopify in Claude (opens in new tab)

Linear

Auto-connect

Manage issues, projects & team workflows in Linear

By Linear (Linear Orbit, Inc.)

Add Linear in Claude (opens in new tab)