Norton

Verify scams from web & email

Add to Claude
(opens in new tab)

Stay protected while you chat with Claude. Norton brings real-time, AI-powered scam detection directly into your conversations, backed by the Norton Genie AI assistant. Share suspicious emails, texts, messages, images, or links for instant analysis and clear cyber safety guidance to help you avoid phishing, scams, and malicious content before you click. You can also ask everyday questions about security, privacy, identity protection, and device performance, and get trusted answers right where you’re already chatting.

Tools

  • cybersafety_scam_check
  • cybersafety_threat_advisor
  • product_kb_support
  • message
  • email
  • troubleshooting
  • recommendations

Only use plugins from developers you trust. Anthropic does not control which tools developers make available and cannot verify that they will work as intended or that they won’t change.

View all plugins

Gmail

Draft replies, summarize threads, & search your inbox

By Google

Add Gmail in Claude (opens in new tab)

Microsoft 365

Access SharePoint, OneDrive, Outlook, and Teams directly in Claude

By Anthropic

Add Microsoft 365 in Claude (opens in new tab)

Slack

Auto-connect

Send messages, create canvases, and fetch Slack data

By Slack

Add Slack in Claude (opens in new tab)

Shopify

Build, manage, and analyze your Shopify store

By Shopify

Add Shopify in Claude (opens in new tab)

HubSpot

Auto-connect

CRM context for every answer, insight, and action

By HubSpot

Add HubSpot in Claude (opens in new tab)

Firecrawl

Search and extract web data

By Firecrawl

Add Firecrawl in Claude (opens in new tab)