NOS

View the latest news - Bekijk het laatste nieuws

Add to Claude
(opens in new tab)

Stay up to date with the NOS connector in Claude. Easily ask your news questions and get answers based on the best of nos.nl.

-

Blijf bij via de connector van NOS in Claude. Zo stel je gemakkelijk je nieuwsvragen en krijg je antwoord gebaseerd op het beste van nos.nl.

Tools

  • latest_articles
  • search_articles

Only use plugins from developers you trust. Anthropic does not control which tools developers make available and cannot verify that they will work as intended or that they won’t change.

View all plugins

vidIQ

Research and create for YouTube, Instagram & TikTok

Add vidIQ in Claude (opens in new tab)

Picsart Media Studio

Turn your clips and photos into finished videos

Add Picsart Media Studio in Claude (opens in new tab)

Zillow

Search homes, rentals, neighborhoods, and affordability

Add Zillow in Claude (opens in new tab)

Motion

Browse existing Motion chats, messages, job status, and saved exports.

Add Motion in Claude (opens in new tab)

Eddie AI

Turn hours of footage into a story you can share. Multicam? Synced. Separate audio? Handled. A-roll and B-roll? Logged. Everything else? Eddie's got your back.

Add Eddie AI in Claude (opens in new tab)

Taplio

Run your LinkedIn by talking to Claude. Schedule content, pull inspiration from 5M+ viral posts, and get your analytics as plain answers.

Add Taplio in Claude (opens in new tab)