Noteplan

MCP server for interacting with the NotePlan app on macOS

Add to Claude
(opens in new tab)

Read, create, and edit notes and tasks in NotePlan. Manage calendar events and reminders via native macOS integration. Search across all notes with full-text and property filters. Control plugins, themes, and templates. Organize folders, spaces, and tags. All operations run locally on your device.

Tools

  • noteplan_get_notes
  • noteplan_manage_note
  • noteplan_edit_content
  • noteplan_paragraphs
  • noteplan_search
  • noteplan_folders
  • noteplan_filters
  • noteplan_eventkit
  • noteplan_memory
  • noteplan_ui
  • noteplan_plugins
  • noteplan_themes

Only use plugins from developers you trust. Anthropic does not control which tools developers make available and cannot verify that they will work as intended or that they won’t change.

View all plugins

Google Drive

Search, read, and upload files instantly

By Google

Add Google Drive in Claude (opens in new tab)

Gmail

Draft replies, summarize threads, & search your inbox

By Google

Add Gmail in Claude (opens in new tab)

Google Calendar

Manage your schedule and coordinate meetings effortlessly

By Google

Add Google Calendar in Claude (opens in new tab)

Microsoft 365

Access SharePoint, OneDrive, Outlook, and Teams directly in Claude

By Anthropic

Add Microsoft 365 in Claude (opens in new tab)

Canva

Auto-connect

Search, create, autofill, and export Canva designs

By Canva

Add Canva in Claude (opens in new tab)

Slack

Auto-connect

Send messages, create canvases, and fetch Slack data

By Slack

Add Slack in Claude (opens in new tab)