Notion

Notion Skills + Notion MCP server packaged as a Claude Code plugin.

The Notion plugin brings your team's workspace directly into Claude Code. Search across your entire Notion workspace, retrieve pages and databases, create new documents, update existing content, and manage database rows—all without leaving your development environment.

The plugin includes four specialized skills from the Notion Cookbook: Knowledge Capture for organizing information, Meeting Intelligence for processing meeting notes, Research Documentation for structuring research findings, and Spec to Implementation for turning specifications into actionable tasks.

How to use: After installation, use slash commands like /notion-search to find content across your workspace, /notion-create-page to draft new documents, or /notion-query-database to pull data from your databases. You can also ask Claude directly to search your Notion, create documentation, set up task tracking, or document code changes in your team's knowledge base.

Other plugins

Frontend Design

Frontend design skill for UI/UX implementation

Superpowers

Core skills library for Claude Code: TDD, debugging, collaboration patterns, and proven techniques

Code Review

Automated code review for pull requests using multiple specialized agents with confidence-based scoring

Context7

Upstash Context7 MCP server for up-to-date documentation lookup. Connects to Context7's hosted remote MCP server (https://mcp.context7.com/mcp) — no local Node.js or npx required — to pull version-specific documentation and code examples directly from source repositories into your LLM context. Authenticate with Context7 when prompted.

Code Simplifier

Agent that simplifies and refines code for clarity, consistency, and maintainability while preserving functionality

Playwright

Browser automation and end-to-end testing MCP server by Microsoft. Enables Claude to interact with web pages, take screenshots, fill forms, click elements, and perform automated browser testing workflows.