Notion

Connect your Notion workspace to search, update, and power workflows across tools

Add to Claude
(opens in new tab)

Connect Notion to your agent so it works from the same context as your team and other agents. Search your workspace, create and update pages, and save your work back to Notion.

**Key features**

• **Find answers in your workspace:** Search your pages and databases for answers grounded in your team’s knowledge.

• **Turn chats into docs:** Save research, plans, specs, and notes as pages your team can review and edit.

• **Keep projects moving:** Create tasks, update statuses, and add notes to your databases directly from chat.

• **Share one brain across agents:** Store memories and skills in Notion so your agents follow your preferences and ways of working.

Tools

  • notion-search
  • notion-fetch
  • notion-create-pages
  • notion-update-page
  • notion-query-data-sources
  • notion-memory-search
  • notion-create-comment
  • notion-get-comments
  • notion-query-meeting-notes
  • notion-create-database
  • notion-update-data-source
  • notion-duplicate-page
  • notion-get-enabled-skills
  • notion-update-enabled-skills
  • notion-convert-page-to-skill
  • notion-upload-skill
  • notion-download-skill
  • notion-list-recent-pages
  • notion-list-favorite-pages
  • notion-list-shared-pages
  • notion-list-private-pages
  • notion-query-multiple-data-sources
  • notion-create-view
  • notion-update-view

Only use plugins from developers you trust. Anthropic does not control which tools developers make available and cannot verify that they will work as intended or that they won’t change.

View all plugins

Zoom for Claude

Auto-connect

Search, recap, and act on your Zoom meetings

By Zoom

Add Zoom for Claude in Claude (opens in new tab)

Google Drive

Search, read, and upload files instantly

By Google

Add Google Drive in Claude (opens in new tab)

Microsoft 365

Access SharePoint, OneDrive, Outlook, and Teams directly in Claude

By Anthropic

Add Microsoft 365 in Claude (opens in new tab)

Slack

Auto-connect

Send messages, create canvases, and fetch Slack data

By Slack

Add Slack in Claude (opens in new tab)

Atlassian

Auto-connect

Search, read and update Jira, Confluence, Bitbucket, Loom and other Atlassian apps with your existing Atlassian permissions.

By Atlassian

Add Atlassian in Claude (opens in new tab)

Supabase

Auto-connect

Manage databases, authentication, and storage

By Supabase

Add Supabase in Claude (opens in new tab)