Notion Memory

Long-term memory for Claude across sessions via Notion — plus the 4 official Anthropic Notion skills (knowledge-capture, meeting-intelligence, research-documentation, spec-to-implementation) bundled in

Add to Claude
(opens in new tab)

What’s included

  • notion-knowledge-captureTransforms conversations and discussions into structured documentation pages in Notion. Captures insights, decisions, and knowledge from chat context, formats appropriately, and saves to wikis or data…
  • notion-meeting-intelligencePrepares meeting materials by gathering context from Notion, enriching with Claude research, and creating both an internal pre-read and external agenda saved to Notion. Helps you arrive prepared with…
  • notion-memory
  • notion-research-documentationSearches across your Notion workspace, synthesizes findings from multiple pages, and creates comprehensive research documentation saved as new Notion pages. Turns scattered information into structured…
  • notion-spec-to-implementationTurns product or tech specs into concrete Notion tasks that Claude code can implement. Breaks down spec pages into detailed implementation plans with clear tasks, acceptance criteria, and progress tra…
View all plugins

Atlassian

Auto-connect

Search, read and update Jira, Confluence, Bitbucket, Loom and other Atlassian apps with your existing Atlassian permissions.

Add Atlassian in Claude (opens in new tab)

Vercel

Auto-connect

Analyze, debug, and manage projects and deployments

Add Vercel in Claude (opens in new tab)

Linear

Auto-connect

Manage issues, projects & team workflows in Linear

Add Linear in Claude (opens in new tab)

Context7

Up-to-date docs for LLMs and AI code editors

Add Context7 in Claude (opens in new tab)

Wispr Flow

Auto-connect

Your meetings, notes, and tasks from Wispr Flow — now native context for Claude.

Add Wispr Flow in Claude (opens in new tab)

Notion

Auto-connect

Connect your Notion workspace to search, update, and power workflows across tools

Add Notion in Claude (opens in new tab)