Notra

Track AI search visibility

Add to Claude
(opens in new tab)

Notra helps teams understand how their brand appears in AI search and lets them to make improvements. Create buyer personas, test the conversations they have with AI assistants, see who gets cited instead of you, and then produce content and suggest backlinks to change the outcome.

Tools

  • approve_geo_content_brief
  • create_chat
  • create_event_trigger
  • create_geo_prompt
  • create_geo_scan
  • create_geo_sequence
  • create_github_integration
  • create_post
  • create_project
  • create_schedule
  • create_skill
  • delete_brand_identity
  • delete_event_trigger
  • delete_geo_competitor
  • delete_geo_prompt
  • delete_geo_sequence
  • delete_integration
  • delete_post
  • delete_project
  • delete_schedule
  • delete_skill
  • generate_brand_identity
  • generate_post
  • get_brand_identity

Only use plugins from developers you trust. Anthropic does not control which tools developers make available and cannot verify that they will work as intended or that they won’t change.

View all plugins

HubSpot

Auto-connect

CRM context for every answer, insight, and action

By HubSpot

Add HubSpot in Claude (opens in new tab)

Schedule posts, analyze, and manage social media with AI

By Metricool

Add Metricool Social Media Management in Claude (opens in new tab)

Windsor.ai

Instagram, Meta Ads, Google Ads, Google Analytics, Google Search Console, Google Business Profile, YouTube, TikTok, LinkedIn & 350+ sources. Report on them and manage ads and posts.

By Windsor.ai

Add Windsor.ai in Claude (opens in new tab)

Windsor.ai for Social Media

Analyze and post organic social content across Instagram, Facebook, TikTok, YouTube, LinkedIn, Threads and Google Business Profile. Reply to comments and reviews, update videos and listings.

By Windsor.ai

Add Windsor.ai for Social Media in Claude (opens in new tab)

Apollo.io

Auto-connect

Find leads by hiring and funding signals, enrich contacts, and manage outreach sequences

By Apollo.io

Add Apollo.io in Claude (opens in new tab)

Jotform

Create forms, surveys, quizzes & analyze submissions

By Jotform

Add Jotform in Claude (opens in new tab)