Novasol

Search holiday homes across Europe

Add to Claude
(opens in new tab)

NOVASOL helps travelers discover holiday homes, holiday apartments, and vacation destinations across Europe.

Search thousands of bookable holiday properties across 18 European countries, all within a conversation.

Tell claude where you want to go, when, how many guests, your budget, and any must-have features, and it will surface a ranked carousel of matching homes with names, locations, prices, review scores, bedroom counts, and pet policies. Refine on the fly: change dates, shift your destination, tighten your budget, or add amenities and the results update instantly. Standout properties are highlighted so you can go straight to the card to see photos, full amenity lists, and booking options. This app covers self-catering holiday rental search only. It does not cover hotels, flights, car hire, package holidays, city apartments for short-term urban stays, aggregate price statistics, or any booking or payment action.

Tools

  • search-properties

Only use plugins from developers you trust. Anthropic does not control which tools developers make available and cannot verify that they will work as intended or that they won’t change.

View all plugins

Booking.com

Find hotels, homes and more

By Booking BV

Add Booking.com in Claude (opens in new tab)

Expedia

Plan travel: search flights and hotels with real-time prices and maps

By Expedia Group

Add Expedia in Claude (opens in new tab)

Kiwi.com

Search flights in Claude

By Kiwi.com

Add Kiwi.com in Claude (opens in new tab)

AccuWeather®

Hyper-local forecasts & alerts

By AccuWeather Inc.

Add AccuWeather® in Claude (opens in new tab)

lastminute.com

Search, compare and book flights, dynamic packages (flight + hotel) and hotels across global airlines and hotel suppliers.

By lastminute.com

Add lastminute.com in Claude (opens in new tab)

SlickTrip

Search flights, hotels and seats, then get alerted the moment a price drops.

By SlickTrip

Add SlickTrip in Claude (opens in new tab)