Novu

Skills for building multi-channel notifications with Novu: design workflows, author Dashboard step content, trigger notifications, manage subscribers and preferences, add the in-app Inbox, define workflows in code with @novu/framework, and connect a Novu managed agent to a channel.

Other plugins

Frontend Design

Frontend design skill for UI/UX implementation

Superpowers

Core skills library for Claude Code: TDD, debugging, collaboration patterns, and proven techniques

Code Review

Automated code review for pull requests using multiple specialized agents with confidence-based scoring

Context7

Upstash Context7 MCP server for up-to-date documentation lookup. Connects to Context7's hosted remote MCP server (https://mcp.context7.com/mcp) — no local Node.js or npx required — to pull version-specific documentation and code examples directly from source repositories into your LLM context. Authenticate with Context7 when prompted.

Code Simplifier

Agent that simplifies and refines code for clarity, consistency, and maintainability while preserving functionality

Playwright

Browser automation and end-to-end testing MCP server by Microsoft. Enables Claude to interact with web pages, take screenshots, fill forms, click elements, and perform automated browser testing workflows.