NPI Registry

Access US National Provider Identifier (NPI) Registry

Add to Claude
(opens in new tab)

The NPI Registry Connector gives Claude access to the US National Provider Identifier (NPI) Registry, containing information about all HIPAA-covered healthcare providers in the United States.

Tools

  • npi_lookup
  • npi_search
  • npi_validate
View all plugins

Vercel

Auto-connect

Analyze, debug, and manage projects and deployments

By Vercel

Add Vercel in Claude (opens in new tab)

PubMed

Search biomedical literature from PubMed

By Anthropic

Add PubMed in Claude (opens in new tab)

Context7

Up-to-date docs for LLMs and AI code editors

By Context7

Add Context7 in Claude (opens in new tab)

Stripe

Payment processing and financial infrastructure tools

By Stripe

Add Stripe in Claude (opens in new tab)

Microsoft Learn

Search trusted Microsoft docs to power your development

By Microsoft

Add Microsoft Learn in Claude (opens in new tab)

Clinical Trials

Access ClinicalTrials.gov data

By Anthropic

Add Clinical Trials in Claude (opens in new tab)