NSDAP Archiv - DER SPIEGEL

Search for NSDAP party members

Add to Claude
(opens in new tab)

DER SPIEGEL has made the Nazi Party membership records searchable: Was your grandfather a member of the Nazi Party, the SS, or the Waffen-SS? What does that tell you — and how can you dig deeper into your family’s history?

Tools

  • answer_background_question
  • get_feedback_contact
  • get_membership_record
  • search_membership_records

Only use plugins from developers you trust. Anthropic does not control which tools developers make available and cannot verify that they will work as intended or that they won’t change.

View all plugins

Notion

Auto-connect

Connect your Notion workspace to search, update, and power workflows across tools

Add Notion in Claude (opens in new tab)

Supabase

Auto-connect

Manage databases, authentication, and storage

Add Supabase in Claude (opens in new tab)

vidIQ

Research and create for YouTube, Instagram & TikTok

Add vidIQ in Claude (opens in new tab)

Small Business

Pre-built small business workflows to help you run and grow your business. Supports a majority of the tools you already use. You approve every step that touches money or customers. Install and then ask Claude to help you get onboarded.

Add Small Business in Claude (opens in new tab)

Airtable

Bring your structured data to Claude

Add Airtable in Claude (opens in new tab)

Cloudflare

Build websites and applications, and manage your Cloudflare account

Add Cloudflare in Claude (opens in new tab)