NumbersGame

QuickBooks Online and Xero bookkeeping inside Claude: month-end close, book reviews, bank feed coding, reconciliations and client reports, through the NumbersGame MCP servers and the NumbersGame Wizard skill.

Other plugins

Frontend Design

Frontend design skill for UI/UX implementation

Superpowers

Core skills library for Claude Code: TDD, debugging, collaboration patterns, and proven techniques

Code Review

Automated code review for pull requests using multiple specialized agents with confidence-based scoring

Context7

Upstash Context7 MCP server for up-to-date documentation lookup. Connects to Context7's hosted remote MCP server (https://mcp.context7.com/mcp) — no local Node.js or npx required — to pull version-specific documentation and code examples directly from source repositories into your LLM context. Authenticate with Context7 when prompted.

Code Simplifier

Agent that simplifies and refines code for clarity, consistency, and maintainability while preserving functionality

Playwright

Browser automation and end-to-end testing MCP server by Microsoft. Enables Claude to interact with web pages, take screenshots, fill forms, click elements, and perform automated browser testing workflows.