NumbersGame MCP

Query and update QuickBooks Online and Xero from Claude — invoices, bills, reports, and reconciliations.

Add to Claude
(opens in new tab)

Numbers Game connects your QuickBooks Online and Xero books to Claude, so you can ask questions about a client's ledger and act on the answers in the same conversation.

Pull the standard financials — P&L, balance sheet, cash flow, trial balance, general ledger, AR and AP aging, transaction lists — and drill from a total straight into the transactions behind it. Search invoices, bills, journal entries, purchases, deposits, customers, vendors, items, and accounts by any field the ledger will filter on.

Then write back: create and update invoices, bills, payments, journal entries, credit memos, estimates, purchase orders, and sales receipts; apply credits, convert a purchase order to a bill, void or delete what shouldn't be there; email invoices, estimates, and purchase orders to the customer; and attach supporting documents to any record.

Built for bookkeepers and accounting firms: connect several client companies under one login, invite your team with per-user access to only the companies they work on, and keep every tool call logged. Claude tells you plainly when a company's ledger or subscription tier can't answer a request, rather than guessing.

Tools

  • apply_credit_memo
  • apply_vendor_credit
  • approve_bank_transactions
  • book_bank_transaction
  • bulk_assign_classification
  • bulk_book_bank_transactions
  • bulk_create_transactions
  • complete_report_run
  • convert_purchase_order_to_bill
  • create_account
  • create_bill
  • create_bill_payment
  • create_class
  • create_credit_memo
  • create_customer
  • create_department
  • create_deposit
  • create_employee
  • create_estimate
  • create_invoice
  • create_item
  • create_journal_entry
  • create_payment
  • create_purchase

Only use plugins from developers you trust. Anthropic does not control which tools developers make available and cannot verify that they will work as intended or that they won’t change.

View all plugins

Wispr Flow

Auto-connect

Your meetings, notes, and tasks from Wispr Flow — now native context for Claude.

Add Wispr Flow in Claude (opens in new tab)

Notion

Auto-connect

Connect your Notion workspace to search, update, and power workflows across tools

Add Notion in Claude (opens in new tab)

Atlassian

Auto-connect

Search, read and update Jira, Confluence, Bitbucket, Loom and other Atlassian apps with your existing Atlassian permissions.

Add Atlassian in Claude (opens in new tab)

HubSpot

Auto-connect

CRM context for every answer, insight, and action

Add HubSpot in Claude (opens in new tab)

Linear

Auto-connect

Manage issues, projects & team workflows in Linear

Add Linear in Claude (opens in new tab)

Granola

Auto-connect

The AI notepad for meetings, now in Claude. Ask about your notes, transcripts and meeting context.

Add Granola in Claude (opens in new tab)