NumbersGame MCP Square

Book your clients' Square sales into their books

Add to Claude
(opens in new tab)

Numbers Game – Square lets accounting firms book each client's Square point-of-sale activity into that client's QuickBooks Online or Xero books from Claude, and manage the client's Square invoices and subscriptions.

Ask Claude things like:

- Get a new Square account ready to book: one read-only look at its locations, catalog categories with 30 days of sales, payout destinations, and the ledger accounts still to map.

- Book the month's sales: a summary journal per location, covering card and cash takings, gift cards, tips, sales tax, refunds and discounts. Each category goes to the income account the firm chose. Claude shows the journal first and posts only the journal you were shown.

- Book payouts and fees: match each Square payout to the bank and record its processing fees.

- Tie out: compare Square's totals with what was booked, and see what was held back and why.

- Chase what's owed: Square invoices by days past due, plus customers, invoices and subscriptions on request.

Changes inside Square (creating a customer or invoice, cancelling an invoice, starting, changing or cancelling a subscription) are always shown as a preview first and happen only after you confirm. A firm viewer, or a company set to read-only, cannot change anything.

Built for firms with many clients: one Numbers Game login covers every client the firm connects, with each Square location kept separate. Numbers Game does not store Square customers, orders or payments; they are read when you ask and passed to Claude. It keeps only the firm's setup and a record of what was booked, so nothing is booked twice.

Requires a Numbers Game account with the Square connector switched on, and a Square account connected to a company.

Tools

  • square_ar_aging
  • square_book_payout
  • square_book_period_summary
  • square_cancel_invoice
  • square_cancel_subscription
  • square_create_customer
  • square_create_invoice
  • square_get_payout_breakdown
  • square_get_revenue_mappings
  • square_list_catalog
  • square_list_locations
  • square_list_payouts
  • square_list_subscription_plans
  • square_list_subscriptions
  • square_onboarding_assess
  • square_propose_period_summary
  • square_remove_revenue_mapping
  • square_reverse_period_summary
  • square_search_customers
  • square_search_invoices
  • square_search_orders
  • square_setup_accounts
  • square_status
  • square_tie_out

Only use plugins from developers you trust. Anthropic does not control which tools developers make available and cannot verify that they will work as intended or that they won’t change.

View all plugins

Intuit QuickBooks

Categorize bank transactions, reconcile accounts, send invoices, and run reports with QuickBooks in Claude.

By Intuit QuickBooks

Add Intuit QuickBooks in Claude (opens in new tab)

Intuit Accountant Suite

Beta

Categorize, reconcile, close and report on QuickBooks client books, built for accounting and bookkeeping firms.

By Intuit QuickBooks

Add Intuit Accountant Suite in Claude (opens in new tab)

Pennylane

Ask Claude about your Pennylane data: invoices, bank transactions, ledger, financial statements and VAT, read-only.

By Pennylane

Add Pennylane in Claude (opens in new tab)

AnythingMCP

Connect Claude to SAP, weclapp, DATEV, Odoo, Etsy, Shopware, Billbee, Sendcloud, Deutsche Bahn, Telegram, Bundesbank & 180+ business APIs — or turn any REST, SOAP, GraphQL or SQL API into MCP tools.

By helpcode.ai

Add AnythingMCP in Claude (opens in new tab)

Gemini

Connect AI assistants to live crypto markets, prediction markets, your trading accounts, all through our secure read-only plugin

By Gemini Space Station, LLC

Add Gemini in Claude (opens in new tab)

etoro

etoro. Where Our Collective Intelligence Meets Your Claude

By etoro

Add etoro in Claude (opens in new tab)