Nutrient DWS

Process, sign, redact, and transform documents from Claude Desktop using Nutrient.

Add to Claude
(opens in new tab)

A local Claude Desktop extension for document processing with Nutrient. It runs as a stdio MCP server, reads files from a user-selected sandbox directory, opens a browser for OAuth on the first request that uses the Nutrient API, and writes processed results back to local output paths.

Tools

  • document_processor
  • document_signer
  • ai_redactor
  • check_credits
  • sandbox_file_tree

Only use plugins from developers you trust. Anthropic does not control which tools developers make available and cannot verify that they will work as intended or that they won’t change.

View all plugins

Google Drive

Search, read, and upload files instantly

By Google

Add Google Drive in Claude (opens in new tab)

Gmail

Draft replies, summarize threads, & search your inbox

By Google

Add Gmail in Claude (opens in new tab)

Google Calendar

Manage your schedule and coordinate meetings effortlessly

By Google

Add Google Calendar in Claude (opens in new tab)

Microsoft 365

Access SharePoint, OneDrive, Outlook, and Teams directly in Claude

By Anthropic

Add Microsoft 365 in Claude (opens in new tab)

Canva

Auto-connect

Search, create, autofill, and export Canva designs

By Canva

Add Canva in Claude (opens in new tab)

Slack

Auto-connect

Send messages, create canvases, and fetch Slack data

By Slack

Add Slack in Claude (opens in new tab)