Nutrient PDF Editor

View, annotate, fill forms, and redact PDFs directly from Claude.

Add to Claude
(opens in new tab)

Highlight, fill forms, redact, and review PDFs directly from Claude. The Nutrient Web Viewer renders inside your conversation so you and Claude share the same view — and every edit saves straight back to the file on your machine, without leaving the chat.

Tools

  • open_document
  • close_document
  • get_view_state
  • set_view_state
  • search_exact_text
  • read_document_information
  • read_page_info
  • get_page_image
  • read_text
  • create_annotation
  • read_annotations
  • update_annotation
  • delete_annotation
  • apply_annotations
  • read_form_fields
  • update_form_field_values

Only use plugins from developers you trust. Anthropic does not control which tools developers make available and cannot verify that they will work as intended or that they won’t change.

View all plugins

Google Drive

Search, read, and upload files instantly

By Google

Add Google Drive in Claude (opens in new tab)

Gmail

Draft replies, summarize threads, & search your inbox

By Google

Add Gmail in Claude (opens in new tab)

Google Calendar

Manage your schedule and coordinate meetings effortlessly

By Google

Add Google Calendar in Claude (opens in new tab)

Microsoft 365

Access SharePoint, OneDrive, Outlook, and Teams directly in Claude

By Anthropic

Add Microsoft 365 in Claude (opens in new tab)

Canva

Auto-connect

Search, create, autofill, and export Canva designs

By Canva

Add Canva in Claude (opens in new tab)

Slack

Auto-connect

Send messages, create canvases, and fetch Slack data

By Slack

Add Slack in Claude (opens in new tab)