Nutshell CRM

Connect Claude to Nutshell CRM to search leads, contacts, and companies, pull sales reports, and review deal timelines - all without leaving chat.

Add to Claude
(opens in new tab)

Nutshell brings your CRM into the conversation. Connect your Nutshell account to Claude and instantly ask questions about your pipeline, look up contacts, track leads, and surface sales insights - without leaving your AI tool.

Whether you're prepping for a call, checking deal status, or reviewing team performance, your CRM data is always on question away.

Tools

  • fetch
  • get_entity_custom_fields
  • get_individual_entities
  • get_user
  • nutshell_events
  • nutshell_leads_report
  • nutshell_list_entity
  • nutshell_list_entity_field_info
  • nutshell_list_entity_from_saved_filter
  • nutshell_saved_filter
  • search

Only use plugins from developers you trust. Anthropic does not control which tools developers make available and cannot verify that they will work as intended or that they won’t change.

View all plugins

HubSpot

Auto-connect

CRM context for every answer, insight, and action

By HubSpot

Add HubSpot in Claude (opens in new tab)

Apollo.io

Auto-connect

Find leads by hiring and funding signals, enrich contacts, and manage outreach sequences

By Apollo.io

Add Apollo.io in Claude (opens in new tab)

Shopify

Build, manage, and analyze your Shopify store

By Shopify

Add Shopify in Claude (opens in new tab)

monday.com

Auto-connect

monday.com project management & CRM for projects, tasks, portfolios, boards, workflows, milestones, dependencies, forms, dashboards, cross-project portfolio status, and critical paths.

By monday.com

Add monday.com in Claude (opens in new tab)

Retiring January 2027. Send QuickBooks invoices, estimates, payment links; get reports, bills, customers, leads, payroll, benchmarks and loans. Move to Intuit QuickBooks to keep working in Claude.

By Intuit QuickBooks

Add [Retiring] Intuit QuickBooks in Claude (opens in new tab)

Salesforce - Beta

Sell, serve, and operate at scale with Salesforce.

By Salesforce

Add Salesforce - Beta in Claude (opens in new tab)