Nuvemshop Sales & CRO Skills - Automations.app

10 English skills for Nuvemshop: product variants, mobile checkout, Pix, installments, Brazilian shipping by CEP, coupon profitability, popup opt-ins, cart recovery, Shopping feeds and GA4. Optional Poptin guidance.

Other plugins

Frontend Design

Frontend design skill for UI/UX implementation

Superpowers

Core skills library for Claude Code: TDD, debugging, collaboration patterns, and proven techniques

Code Review

Automated code review for pull requests using multiple specialized agents with confidence-based scoring

Context7

Upstash Context7 MCP server for up-to-date documentation lookup. Connects to Context7's hosted remote MCP server (https://mcp.context7.com/mcp) — no local Node.js or npx required — to pull version-specific documentation and code examples directly from source repositories into your LLM context. Authenticate with Context7 when prompted.

Code Simplifier

Agent that simplifies and refines code for clarity, consistency, and maintainability while preserving functionality

Playwright

Browser automation and end-to-end testing MCP server by Microsoft. Enables Claude to interact with web pages, take screenshots, fill forms, click elements, and perform automated browser testing workflows.