NVIDIA BioNeMo Agent Toolkit
Anthropic verified40 NVIDIA BioNeMo skills for biomolecular research: structure prediction, docking, genomics, model fine-tuning and inference, simulation, and workflow validation.
- Made by NVIDIA BioNeMo
Other plugins
Frontend Design
Anthropic verifiedFrontend design skill for UI/UX implementation
Superpowers
Anthropic verifiedCore skills library for Claude Code: TDD, debugging, collaboration patterns, and proven techniques
Code Review
Anthropic verifiedAutomated code review for pull requests using multiple specialized agents with confidence-based scoring
Context7
Anthropic verifiedUpstash Context7 MCP server for up-to-date documentation lookup. Connects to Context7's hosted remote MCP server (https://mcp.context7.com/mcp) — no local Node.js or npx required — to pull version-specific documentation and code examples directly from source repositories into your LLM context. Authenticate with Context7 when prompted.
Code Simplifier
Anthropic verifiedAgent that simplifies and refines code for clarity, consistency, and maintainability while preserving functionality
Playwright
Anthropic verifiedBrowser automation and end-to-end testing MCP server by Microsoft. Enables Claude to interact with web pages, take screenshots, fill forms, click elements, and perform automated browser testing workflows.