NVIDIA DOCA

NVIDIA DOCA skills for developing, deploying, operating, and debugging applications on BlueField DPUs and ConnectX networking devices.

Add to Claude
(opens in new tab)

What’s included

  • doca-aes-gcmUse this skill when the user is doing hands-on DOCA AES-GCM work on a BlueField DPU or ConnectX NIC — configuring `doca_aes_gcm_task_encrypt` / `_task_decrypt`, querying `doca_aes_gcm_cap_*` for per-k…
  • doca-argpUse this skill for hands-on DOCA Arg Parser CLI work on a shipped sample or new DOCA-using app — adding / removing / renaming flags; wiring `doca_argp_init` → register params → `doca_argp_start` → `do…
  • doca-argusUse this skill when the user is deploying or operating the DOCA Argus Service — the packaged BlueField-side runtime-security container that watches the BlueField and attached host for suspicious activ…
  • doca-bare-metal-deploymentRunning a DOCA-linked binary directly on the hardware, with no container or kubelet: on host x86 with a BlueField NIC over PCIe, or bare-metal on BlueField Arm. Use this skill for launching and superv…
  • doca-benchRun `doca_bench` (DOCA 2.7.0 or newer) to measure throughput, bulk latency, precision latency, or maximum bandwidth for RDMA, Compress, AES-GCM, SHA, DMA, EC, Ethernet, Comch, or GPUNetIO on a host or…
  • doca-bf3-deploymentUse this skill for BlueField-3 (BF3) day-1 platform bring-up via the classic RShim/BFB path: pushing a BlueField bundle (BFB) to the DPU over RShim with bfb-install from the host, the host-to-DPU TMFI…
View all plugins

Supabase

Auto-connect

Manage databases, authentication, and storage

Add Supabase in Claude (opens in new tab)

Vercel

Auto-connect

Analyze, debug, and manage projects and deployments

Add Vercel in Claude (opens in new tab)

Cloudflare

Build websites and applications, and manage your Cloudflare account

Add Cloudflare in Claude (opens in new tab)

Datadog

Auto-connect

Debug and resolve issues using Datadog telemetry

Add Datadog in Claude (opens in new tab)

Superpowers

Core skills library for Claude Code: TDD, debugging, collaboration patterns, and proven techniques

Add Superpowers in Claude (opens in new tab)

Playwright

Browser automation and end-to-end testing MCP server by Microsoft. Enables Claude to interact with web pages, take screenshots, fill forms, click elements, and perform automated browser testing workflows.

Add Playwright in Claude (opens in new tab)