NVIDIA FLARE

NVIDIA FLARE skills for federated learning conversion, job diagnosis, federated statistics, and Auto-FL optimization and reporting.

Add to Claude
(opens in new tab)

What’s included

  • nvflare-autoflUse for agent-assisted Auto-FL optimization of an existing NVFLARE job in simulation, POC, or production. Do not use for code conversion, diagnosis-only work, or deployment setup.
  • nvflare-autofl-reportGenerate a reproducible final report, literature-outcome synthesis, JSON summary, and refreshed progress plot for a stopped or interrupted NVFLARE Auto-FL campaign.
  • nvflare-convert-huggingfaceConvert existing Hugging Face Transformers Trainer or TRL SFTTrainer training code into an NVFLARE federated job using flare.patch(trainer), local validation, and job export; use when the user names H…
  • nvflare-convert-lightningConvert existing PyTorch Lightning training code into an NVFLARE federated job using the Lightning Client API patch, local validation, and job export; use only when the request names federated/NVFLARE…
  • nvflare-convert-pytorchConvert existing plain or manual PyTorch training code into an NVFLARE federated job using Client API model exchange, local validation, and job export; use when the user names plain PyTorch or prelimi…
  • nvflare-diagnose-jobUse when the user asks why a reported NVFLARE job failure signal occurred: the job failed, stalled, timed out, lost clients, ended with EXECUTION_EXCEPTION, or produced suspicious errors. Diagnose in…
View all plugins

Superpowers

Core skills library for Claude Code: TDD, debugging, collaboration patterns, and proven techniques

Add Superpowers in Claude (opens in new tab)

Supabase

Auto-connect

Manage databases, authentication, and storage

Add Supabase in Claude (opens in new tab)

Vercel

Auto-connect

Analyze, debug, and manage projects and deployments

Add Vercel in Claude (opens in new tab)

Playwright

Browser automation and end-to-end testing MCP server by Microsoft. Enables Claude to interact with web pages, take screenshots, fill forms, click elements, and perform automated browser testing workflows.

Add Playwright in Claude (opens in new tab)

Cloudflare

Build websites and applications, and manage your Cloudflare account

Add Cloudflare in Claude (opens in new tab)

Netlify

Create, deploy, manage, and secure websites on Netlify.

Add Netlify in Claude (opens in new tab)