NVIDIA Skills

NVIDIA agent skills for accelerated-computing workflows — starting with cuOpt vehicle-routing optimization (VRP, TSP,...

  • Install in
  • Made by NVIDIA
  • Installs 1,654

NVIDIA agent skills for accelerated-computing workflows — starting with cuOpt vehicle-routing optimization (VRP, TSP, PDP) via the cuOpt Python API.

View all plugins

Google Drive

Search, read, and upload files instantly

Add Google Drive in Claude (opens in new tab)

Gmail

Draft replies, summarize threads, & search your inbox

Add Gmail in Claude (opens in new tab)

Google Calendar

Manage your schedule and coordinate meetings effortlessly

Add Google Calendar in Claude (opens in new tab)

Microsoft 365

Access SharePoint, OneDrive, Outlook, and Teams directly in Claude

Add Microsoft 365 in Claude (opens in new tab)

Canva

Auto-connect

Search, create, autofill, and export Canva designs

Add Canva in Claude (opens in new tab)

Slack

Auto-connect

Send messages, create canvases, and fetch Slack data

Add Slack in Claude (opens in new tab)