Oak National Academy

Free, national curriculum-aligned Oak teaching resources.

Add to Claude
(opens in new tab)

What’s included

  • audit-sequenceCheck a draft plan against Oak's thread-graph of coherently sequenced units and the prior knowledge statements each unit records. Use when asked to audit, sanity-check, or sequence-check a long-term p…
  • find-misconceptionsSurface the pupil misconceptions Oak has documented for a topic, each paired with where it surfaces in the teaching sequence and a concrete teacher response. Use when asked what pupils get wrong, what…
  • oak-accessibilityMake ANY artefact meet WCAG 2.2 AA — the accessibility floor for everything, Oak-branded or not — and audit existing artefacts against it. Use when creating or reviewing documents, slide decks, web pa…
  • oak-curriculum-principlesApply Oak National Academy's six curriculum principles — knowledge and vocabulary rich, sequenced and coherent, evidence-informed, flexible, diverse, and accessible — when designing, writing, or revie…
  • oak-curriculum-principles-mcp-enabledGround Oak National Academy's six curriculum principles in Oak's *live* curriculum data using the Oak Curriculum MCP server. Use when creating or reviewing a curriculum, unit, lesson, or resource and…

  • misconception-minerSurfaces the known pupil misconceptions for a topic from Oak's misconception graph, each paired with how the error shows up and a concrete teacher response. Use when asked what pupils get wrong, what…
  • sequencing-auditorAudits a draft curriculum sequence against Oak's thread-graph of coherently sequenced units and the prior knowledge statements each unit records. Use when asked to audit, sanity-check, or sequence-che…
View all plugins

Google Drive

Search, read, and upload files instantly

Add Google Drive in Claude (opens in new tab)

Microsoft 365

Access SharePoint, OneDrive, Outlook, and Teams directly in Claude

Add Microsoft 365 in Claude (opens in new tab)

Slack

Auto-connect

Send messages, create canvases, and fetch Slack data

Add Slack in Claude (opens in new tab)

Notion

Auto-connect

Connect your Notion workspace to search, update, and power workflows across tools

Add Notion in Claude (opens in new tab)

Atlassian

Auto-connect

Search, read and update Jira, Confluence, Bitbucket, Loom and other Atlassian apps with your existing Atlassian permissions.

Add Atlassian in Claude (opens in new tab)

Vercel

Auto-connect

Analyze, debug, and manage projects and deployments

Add Vercel in Claude (opens in new tab)