Oak National Academy

Free, national curriculum-aligned Oak teaching resources

Add to Claude
(opens in new tab)

Bring Oak National Academy's free, fully sequenced resources for England’s national curriculum into your conversations with Claude.

When you connect Oak, Claude can draw on thousands of expertly sequenced curricula and teaching resources across 17 subjects and Key Stages 1 to 4. That includes keywords, common misconceptions, prior knowledge requirements, high-quality explanations, quiz questions, cross-phase topics and more.

Oak is a publicly funded, independent body sponsored by the UK Department for Education. Oak’s content is written and quality-assured by subject experts, so Claude can work from a solid curriculum base rather than generating material from scratch.

Expertly sequenced, curriculum-aligned resources

Use Claude to access Oak's extensive library of national curriculum-aligned lessons and resources, covering every national curriculum subject across Key Stages 1 to 4. It’s all planned for progression across these phases, with cross-curricular links between subjects.

Made by teachers, for teachers

Oak’s resources are all made and quality-assured by subject experts.

Oak is completely free to use

Every Oak resource is free to use and adapt for your pupils.

Safe and in your control

Oak does not store your personal data or your pupils' information through this connection.

Claude can draw on Oak's content, but will not always do this. Its outputs are AI-generated and not endorsed by Oak. You are the expert and know your pupils best. As with all resources, check carefully that what you create is right for your pupils and context.

Oak content is licensed under the Open Government Licence v3.0 and requires attribution to Oak. A small amount of Oak’s content is not available through this Claude connector due to copyright and licensing restrictions.

Explore the full library at thenational.academy.

Tools

  • browse-curriculum
  • download-asset
  • explore-topic
  • fetch
  • get-changelog
  • get-changelog-latest
  • get-curriculum-model
  • get-key-stages
  • get-key-stages-subject-assets
  • get-key-stages-subject-lessons
  • get-key-stages-subject-questions
  • get-key-stages-subject-units
  • get-keyword-graph
  • get-keywords
  • get-lessons-assets
  • get-lessons-quiz
  • get-lessons-summary
  • get-lessons-transcript
  • get-misconception-graph
  • get-prior-knowledge-graph
  • get-programmes
  • get-programmes-assets
  • get-programmes-questions
  • get-programmes-units

Only use plugins from developers you trust. Anthropic does not control which tools developers make available and cannot verify that they will work as intended or that they won’t change.

View all plugins

Jotform

Create forms, surveys, quizzes & analyze submissions

Add Jotform in Claude (opens in new tab)

OpenAlex

Search 250M+ research papers, citations and authors

Add OpenAlex in Claude (opens in new tab)

Claude Academy

Search, read, and work through Claude Academy courses and tutorials

Add Claude Academy in Claude (opens in new tab)

Kahoot!

Create kahoots instantly

Add Kahoot! in Claude (opens in new tab)

Quizlet

Flashcards, instantly

Add Quizlet in Claude (opens in new tab)

Menti

Make Mentimeter presentations

Add Menti in Claude (opens in new tab)