OG Ads Manager

Report on and manage Google Ads, Meta Ads, Microsoft Advertising, TikTok Ads, LinkedIn Ads, Apple Ads, Snapchat Ads, Reddit Ads and ChatGPT Ads, plus GA4, Search Console, Tag Manager and Merchant Center, from Claude. Every change to an ad account, a website or public content returns a preview first and applies only after you confirm. Connection links, support reports and data reads run without a preview.

Add to Claude
(opens in new tab)

What’s included

  • ai-serverWebsites hosted on Opus Growth AI Server: building, editing and publishing sites on the user's own hosting server, deploying a zip, rebuilding Next.js or Vite sites, redirects, blocked paths, headers,…
  • analytics-searchGoogle Analytics 4 and Google Search Console with Opus Growth - traffic and key events by channel, source and landing page, organic queries and pages, index status, sitemaps, and how paid and organic…
  • apple-adsApple Ads (formerly Apple Search Ads) with Opus Growth - ad accounts, App Store and Apple Maps campaigns, ad groups, keywords and negative keywords, ads and creatives, performance and search term repo…
  • business-profileGoogle Business Profile (Google Maps listing) with Opus Growth - locations, details, hours, categories, services, photos and videos, posts, reviews and replies, verification, performance insights and…
  • chatgpt-adsChatGPT Ads (OpenAI Ads) with Opus Growth - connecting an ad account, campaigns, ad groups, context hints, bids, chat card ads, spend limits, conversion pixels and events, insights and delivery diagno…
  • client-reportingMarketing reports with Opus Growth - a designed PDF across all connected platforms, a live Looker Studio (Data Studio) dashboard, a shareable white-label Google Ads page, agency roll-ups across many a…
View all plugins

Small Business

Pre-built small business workflows to help you run and grow your business. Supports a majority of the tools you already use. You approve every step that touches money or customers. Install and then ask Claude to help you get onboarded.

Add Small Business in Claude (opens in new tab)

Google Drive

Search, read, and upload files instantly

Add Google Drive in Claude (opens in new tab)

Microsoft 365

Access SharePoint, OneDrive, Outlook, and Teams directly in Claude

Add Microsoft 365 in Claude (opens in new tab)

Slack

Auto-connect

Send messages, create canvases, and fetch Slack data

Add Slack in Claude (opens in new tab)

Notion

Auto-connect

Connect your Notion workspace to search, update, and power workflows across tools

Add Notion in Claude (opens in new tab)

Atlassian

Auto-connect

Search, read and update Jira, Confluence, Bitbucket, Loom and other Atlassian apps with your existing Atlassian permissions.

Add Atlassian in Claude (opens in new tab)