OG for Google Ads: Manage, Audit & Report

Manage your live Google Ads account in plain words. Audit the account, see which search terms waste budget, add negative keywords, create campaigns and ads, change budgets and bids, research keywords and check conversion tracking. New campaigns start paused, and account changes show a preview first.

Add to Claude
(opens in new tab)

What’s included

  • google-adsGoogle Ads with Opus Growth - Search, Performance Max, Shopping, Demand Gen, Display and App campaigns, keywords, negatives, search terms, ads and extensions, bidding, audiences, conversion tracking,…
View all plugins

Schedule posts, analyze, and manage social media with AI

Add Metricool Social Media Management in Claude (opens in new tab)

Windsor.ai

Instagram, Meta Ads, Google Ads, Google Analytics, Google Search Console, Google Business Profile, YouTube, TikTok, LinkedIn & 350+ sources. Report on them and manage ads and posts.

Add Windsor.ai in Claude (opens in new tab)

Small Business

Pre-built small business workflows to help you run and grow your business. Supports a majority of the tools you already use. You approve every step that touches money or customers. Install and then ask Claude to help you get onboarded.

Add Small Business in Claude (opens in new tab)

Windsor.ai for Social Media

Analyze and post organic social content across Instagram, Facebook, TikTok, YouTube, LinkedIn, Threads and Google Business Profile. Reply to comments and reviews, update videos and listings.

Add Windsor.ai for Social Media in Claude (opens in new tab)
New

Ask about your Facebook and Instagram ads in plain words and get answers from your live Meta ad account through the bundled PaidSync connector: audit my Meta ads, are my ads tired, are my ad sets competing, is my Meta pixel and Conversions API working, where should my Facebook budget go, why are my Facebook leads bad, build a Meta campaign. Every change is shown first and made only after you approve it. No access to connect? Paste an export, a screenshot or a short brief and every skill still

Add Meta Ads Skills by PaidSync.ai in Claude (opens in new tab)

X Ads - Automations.app

New

12 read-only X Ads (Twitter Ads) skills for campaign planning, delivery, creative, audiences, conversion tracking, attribution, and optimization.

Add X Ads - Automations.app in Claude (opens in new tab)