OilPriceAPI — Oil, Gas & Commodity Prices

Real-time oil, gas & commodity prices. 26 tools: spot, history, futures, alerts, market briefs.

Add to Claude
(opens in new tab)

The energy commodity MCP server. Live spot prices for Brent, WTI, natural gas, diesel, gasoline and 70+ commodities, plus historical data, futures curves, refining spreads, rig counts, OPEC production, price alerts and multi-commodity market briefs. Works instantly in demo mode (no API key) with a limited commodity set; a free API key from oilpriceapi.com unlocks everything.

View all plugins

Google Drive

Search, read, and upload files instantly

Add Google Drive in Claude (opens in new tab)

Gmail

Draft replies, summarize threads, & search your inbox

Add Gmail in Claude (opens in new tab)

Google Calendar

Manage your schedule and coordinate meetings effortlessly

Add Google Calendar in Claude (opens in new tab)

Microsoft 365

Access SharePoint, OneDrive, Outlook, and Teams directly in Claude

Add Microsoft 365 in Claude (opens in new tab)

Canva

Auto-connect

Search, create, autofill, and export Canva designs

Add Canva in Claude (opens in new tab)

Slack

Auto-connect

Send messages, create canvases, and fetch Slack data

Add Slack in Claude (opens in new tab)