OKX-Global-ATK-Simple

Crypto markets, smart money, news and portfolio data

Add to Claude
(opens in new tab)

The OKX connector enables read-only access to one of the largest crypto exchanges. Query real-time prices, order books, candlesticks, funding rates, open interest, mark/index prices, and 70+ technical indicators across spot, perpetual swaps, futures, options, and tokenized stocks. Explore yields and terms for structured products (Dual Investment) and earn offerings (flexible savings, on-chain staking, lending). Screen the market for top movers and OI anomalies, track smart-money signals from top traders, scan news and X posts with sentiment scoring, view the macro economic calendar, and monitor your OKX portfolio (balances, positions, earn holdings, transaction history, fees) via OAuth.

Tools

  • account_get_asset_balance
  • account_get_balance
  • account_get_bills
  • account_get_bills_archive
  • account_get_config
  • account_get_max_avail_size
  • account_get_max_size
  • account_get_max_withdrawal
  • account_get_positions
  • account_get_positions_history
  • account_get_trade_fee
  • dca_get_order_details
  • dca_get_orders
  • dca_get_sub_orders
  • dcd_get_currency_pairs
  • dcd_get_order_state
  • dcd_get_orders
  • dcd_get_products
  • earn_get_fixed_order_list
  • earn_get_flash_earn_projects
  • earn_get_lending_history
  • earn_get_lending_rate_history
  • earn_get_savings_balance
  • event_browse

Only use plugins from developers you trust. Anthropic does not control which tools developers make available and cannot verify that they will work as intended or that they won’t change.

View all plugins

Intuit Accountant Suite

Beta

Categorize, reconcile, close and report on QuickBooks client books, built for accounting and bookkeeping firms.

Add Intuit Accountant Suite in Claude (opens in new tab)

Intuit QuickBooks

Categorize bank transactions, reconcile accounts, send invoices, and run reports with QuickBooks in Claude.

Add Intuit QuickBooks in Claude (opens in new tab)

Pennylane

Ask Claude about your Pennylane data: invoices, bank transactions, ledger, financial statements and VAT, read-only.

Add Pennylane in Claude (opens in new tab)

AnythingMCP

Connect Claude to SAP, weclapp, DATEV, Odoo, Etsy, Shopware, Billbee, Sendcloud, Deutsche Bahn, Telegram, Bundesbank & 180+ business APIs — or turn any REST, SOAP, GraphQL or SQL API into MCP tools.

Add AnythingMCP in Claude (opens in new tab)

Gemini

Connect AI assistants to live crypto markets, prediction markets, your trading accounts, all through our secure read-only plugin

Add Gemini in Claude (opens in new tab)

etoro

etoro. Where Our Collective Intelligence Meets Your Claude

Add etoro in Claude (opens in new tab)