Omitly

Free on-device PDF tools for Claude: find sensitive content in a PDF, check whether a redacted PDF still exposes sensitive text, and merge, split, extract and edit pages. Your PDFs never leave your machine.

Add to Claude
(opens in new tab)

What’s included

  • OmitlyRuns on your computer

  • omitly-pre-sendLast step before a PDF leaves the firm: when the user is about to send, serve, produce, file, share or send for signature one or more PDFs, local or attached (a data-subject access response, a subpoen…
  • omitly-redactionCheck a local PDF for sensitive content that is still exposed or recoverable BEFORE it leaves the machine, re-check an already-"redacted" PDF (black boxes, black bars, redacted in Preview or Acrobat),…

  • /checkCheck a local PDF for sensitive content that is still exposed or recoverable before it leaves the machine (on-device; the PDF never leaves your machine)
View all plugins

Google Drive

Search, read, and upload files instantly

Add Google Drive in Claude (opens in new tab)

Microsoft 365

Access SharePoint, OneDrive, Outlook, and Teams directly in Claude

Add Microsoft 365 in Claude (opens in new tab)

Slack

Auto-connect

Send messages, create canvases, and fetch Slack data

Add Slack in Claude (opens in new tab)

Notion

Auto-connect

Connect your Notion workspace to search, update, and power workflows across tools

Add Notion in Claude (opens in new tab)

Atlassian

Auto-connect

Search, read and update Jira, Confluence, Bitbucket, Loom and other Atlassian apps with your existing Atlassian permissions.

Add Atlassian in Claude (opens in new tab)

Linear

Auto-connect

Manage issues, projects & team workflows in Linear

Add Linear in Claude (opens in new tab)