Omni Analytics

Ask questions about your business through Omni's semantic model

Add to Claude
(opens in new tab)

Ask questions about your business, explore the content your team already built, build new dashboards and custom apps, and set up schedules and routines. Every workflow you build in Claude draws on the same governed data, so analytics stays consistent across your organization.

Tools

  • askOmni
  • getData
  • runQuery
  • runSavedQuery
  • searchContent
  • listDocuments
  • listDocumentQueries
  • getFolder
  • pickModel
  • pickTopic
  • listBranches
  • getApp
  • getAppDraft
  • patchApp
  • putApp
  • publishDraft
  • startDashboardDownload
  • checkDashboardDownload
  • fetchDashboardDownload
  • listContextFiles
  • getContextFile
  • listSkills
  • listLlms
  • queryUsageAnalytics

Only use plugins from developers you trust. Anthropic does not control which tools developers make available and cannot verify that they will work as intended or that they won’t change.

View all plugins

Notion

Auto-connect

Connect your Notion workspace to search, update, and power workflows across tools

Add Notion in Claude (opens in new tab)

Supabase

Auto-connect

Manage databases, authentication, and storage

Add Supabase in Claude (opens in new tab)

Small Business

Pre-built small business workflows to help you run and grow your business. Supports a majority of the tools you already use. You approve every step that touches money or customers. Install and then ask Claude to help you get onboarded.

Add Small Business in Claude (opens in new tab)

Cloudflare

Build websites and applications, and manage your Cloudflare account

Add Cloudflare in Claude (opens in new tab)

Airtable

Bring your structured data to Claude

Add Airtable in Claude (opens in new tab)

Lovable

Auto-connect

Build, iterate, inspect, and deploy Lovable apps

Add Lovable in Claude (opens in new tab)