Omnicasa

Work with your Omnicasa real estate data in Claude: agenda, properties, contacts, tasks and messages. Sign in with your Omnicasa account.

Add to Claude
(opens in new tab)

What’s included

  • OmnicasaConnects to mcp.omnicasa.com

  • daily-briefingOmnicasa daily briefing for a real estate agent, the agenda grouped by property visit plus due and overdue tasks. Use when the user asks what's on today or tomorrow, wants a morning overview, or asks…
  • listing-textsWrite, rewrite or translate Omnicasa property ad texts and descriptions in Dutch, French and English from the property's own data, and save them after approval. Use for listing texts, property descrip…
  • omnicasa-basicsHouse rules for working in Omnicasa (real estate CRM) with the omnicasa tools. Use whenever a task reads or changes Omnicasa properties, contacts, agenda, tasks, documents or messages.
View all plugins

Small Business

Pre-built small business workflows to help you run and grow your business. Supports a majority of the tools you already use. You approve every step that touches money or customers. Install and then ask Claude to help you get onboarded.

Add Small Business in Claude (opens in new tab)

Microsoft 365

Access SharePoint, OneDrive, Outlook, and Teams directly in Claude

Add Microsoft 365 in Claude (opens in new tab)

HubSpot

Auto-connect

CRM context for every answer, insight, and action

Add HubSpot in Claude (opens in new tab)

ClickUp

Auto-connect

Project management & collaboration for teams & agents

Add ClickUp in Claude (opens in new tab)

monday.com

Auto-connect

monday.com project management & CRM for projects, tasks, portfolios, boards, workflows, milestones, dependencies, forms, dashboards, cross-project portfolio status, and critical paths.

Add monday.com in Claude (opens in new tab)

Slack

Auto-connect

Send messages, create canvases, and fetch Slack data

Add Slack in Claude (opens in new tab)