Omnisend MCP

Build, analyze, and improve your Omnisend marketing

Add to Claude
(opens in new tab)

Create campaigns and automations, build segments, and explore your Omnisend data directly from Claude. Ask what’s working, where customers drop off, and what to improve next. Review and edit your drafts, then decide when to send campaigns or activate automations.

Tools

  • omnisend_create
  • omnisend_delete
  • omnisend_query
  • omnisend_reference
  • omnisend_search
  • omnisend_tool_schema
  • omnisend_update

Only use plugins from developers you trust. Anthropic does not control which tools developers make available and cannot verify that they will work as intended or that they won’t change.

View all plugins

Schedule posts, analyze, and manage social media with AI

By Metricool

Add Metricool Social Media Management in Claude (opens in new tab)

Windsor.ai

Instagram, Meta Ads, Google Ads, Google Analytics, Google Search Console, Google Business Profile, YouTube, TikTok, LinkedIn & 350+ sources. Report on them and manage ads and posts.

By Windsor.ai

Add Windsor.ai in Claude (opens in new tab)

Windsor.ai for Social Media

Analyze and post organic social content across Instagram, Facebook, TikTok, YouTube, LinkedIn, Threads and Google Business Profile. Reply to comments and reviews, update videos and listings.

By Windsor.ai

Add Windsor.ai for Social Media in Claude (opens in new tab)

Analyze & manage ad campaigns & social. PPC, SEO, ecommerce & social media analytics. Google Ads, Meta Ads, Facebook Ads, TikTok Ads, LinkedIn Ads, Instagram, Google Analytics, Search Console & more

By Supermetrics

Add Supermetrics Marketing Analytics in Claude (opens in new tab)

Buffer

Plan, schedule and analyze your social media posts

By Buffer

Add Buffer in Claude (opens in new tab)

Klaviyo

Report, strategize & create with real-time Klaviyo data

By Klaviyo

Add Klaviyo in Claude (opens in new tab)