OnChainDiligence

Inspect autonomous payments before execution and independently verify evidence afterward.

Add to Claude
(opens in new tab)

OnChainDiligence is independent evidence and reconciliation infrastructure for autonomous-agent payments. It does not custody funds, hold signing keys, or execute payments. It lets agents and developers inspect a proposed payment against caller-supplied policy, retrieve signed receipts, and independently verify receipt evidence.

Provider claims and independently observed evidence remain explicitly separated. OnChainDiligence helps answer what an agent was permitted to do, what an external provider claimed happened, and what verifiable evidence establishes afterward.

The public MCP connector exposes three read-only tools: inspect a payment proposal, retrieve a public signed OCD receipt, and verify a receipt proof. A VALID result proves receipt integrity and authenticity under the verifier contract only; it does not by itself prove safety, compliance, settlement, or service delivery.

Tools

  • get_receipt
  • inspect_payment
  • verify_receipt

Only use plugins from developers you trust. Anthropic does not control which tools developers make available and cannot verify that they will work as intended or that they won’t change.

View all plugins

Atlassian

Auto-connect

Search, read and update Jira, Confluence, Bitbucket, Loom and other Atlassian apps with your existing Atlassian permissions.

By Atlassian

Add Atlassian in Claude (opens in new tab)

Supabase

Auto-connect

Manage databases, authentication, and storage

By Supabase

Add Supabase in Claude (opens in new tab)

Vercel

Auto-connect

Analyze, debug, and manage projects and deployments

By Vercel

Add Vercel in Claude (opens in new tab)

Linear

Auto-connect

Manage issues, projects & team workflows in Linear

By Linear (Linear Orbit, Inc.)

Add Linear in Claude (opens in new tab)

Context7

Up-to-date docs for LLMs and AI code editors

By Context7

Add Context7 in Claude (opens in new tab)

Cloudflare

Build websites and applications, and manage your Cloudflare account

By Cloudflare

Add Cloudflare in Claude (opens in new tab)