OnePay

Get answers about your OnePay accounts from Claude

Add to Claude
(opens in new tab)

Connect Claude to OnePay to better understand your finances. View balances across Banking, Credit Card, Pay Later, Invest, and Crypto. Drill into transactions by date, merchant, or category to understand your spending. Monitor your investment portfolio and crypto holdings alongside your cash. Whether you're reviewing last month's budget, analyzing a category of spending, or saving up for your next milestone, OnePay gives Claude real-time access to your data so you can review your financial life in one place.

Tools

  • get_account_features
  • get_atwork_earnings
  • get_atwork_instapay_availability
  • get_banking_transactions
  • get_credit_card_summary
  • get_credit_card_transactions
  • get_credit_score
  • get_credit_score_factors
  • get_credit_score_history
  • get_crypto_summary
  • get_crypto_transactions
  • get_invest_summary
  • get_invest_transactions
  • get_pay_autosave_enrollment
  • get_pay_later_summary
  • get_pay_later_transactions
  • get_rewards_conversion_rates
  • get_rewards_summary
  • get_savings_goals
  • get_user_accounts

Only use plugins from developers you trust. Anthropic does not control which tools developers make available and cannot verify that they will work as intended or that they won’t change.

View all plugins

Intuit QuickBooks

Categorize bank transactions, reconcile accounts, send invoices, and run reports with QuickBooks in Claude.

By Intuit QuickBooks

Add Intuit QuickBooks in Claude (opens in new tab)

Intuit Accountant Suite

Beta

Categorize, reconcile, close and report on QuickBooks client books, built for accounting and bookkeeping firms.

By Intuit QuickBooks

Add Intuit Accountant Suite in Claude (opens in new tab)

Pennylane

Ask Claude about your Pennylane data: invoices, bank transactions, ledger, financial statements and VAT, read-only.

By Pennylane

Add Pennylane in Claude (opens in new tab)

AnythingMCP

Connect Claude to SAP, weclapp, DATEV, Odoo, Etsy, Shopware, Billbee, Sendcloud, Deutsche Bahn, Telegram, Bundesbank & 180+ business APIs — or turn any REST, SOAP, GraphQL or SQL API into MCP tools.

By helpcode.ai

Add AnythingMCP in Claude (opens in new tab)

Gemini

Connect AI assistants to live crypto markets, prediction markets, your trading accounts, all through our secure read-only plugin

By Gemini Space Station, LLC

Add Gemini in Claude (opens in new tab)

etoro

etoro. Where Our Collective Intelligence Meets Your Claude

By etoro

Add etoro in Claude (opens in new tab)