OneSignal

OneSignal onboarding for coding agents: install the OneSignal SDK, set up your push credentials, and verify that a real notification reaches your device.

Add to Claude
(opens in new tab)

The OneSignal plugin onboards your own app onto OneSignal from Claude Code. Point Claude at your project and it detects your platform, installs and initializes the OneSignal SDK, sets up your push credentials, and then proves the integration works by sending a real test notification to your device. It supports web, iOS, Android, React Native, Expo, Flutter, Cordova, Ionic, Capacitor and Unity projects.

Three skills run in order. Setup installs the SDK and adds a debug-only verification helper. Credentials walks you through the console steps for Apple APNs keys, Firebase Cloud Messaging, web push, email DNS records and SMS senders, then uploads the keys it can for you. Verify confirms on OneSignal’s side that a message was actually delivered. Every file change is shown as a diff for your approval first, secrets stay in environment variables, and the bundled OneSignal MCP server lets Claude look up users, check delivery stats and send test messages directly.

How to use:
Install the plugin, then describe what you want and Claude picks the right skill. Try “Set up OneSignal in this app”, “Add push notifications to my Expo app”, “Upload my APNs .p8 key to OneSignal”, “Why isn’t my Android push delivering?”, or “Send me a test notification and confirm it arrived”. You’ll need a free OneSignal account, your App ID, a REST API key set as an environment variable, and Python 3.7 or newer. The first time Claude uses the OneSignal MCP server, you sign in once through your browser.

What’s included

  • credentialsUpload your APNs .p8 key, Firebase FCM service-account JSON, or web Site URL to OneSignal, and get guided setup for Safari certs, email SPF/DKIM/DMARC DNS records, and SMS sender registration. Use whe…
  • setupSet up OneSignal in your codebase by asking "set up OneSignal". Detects the platform/framework from your project, guides you through uploading push credentials, installs and sets up the SDK, then hand…
  • verifyVerify that your OneSignal integration works end to end — builds/runs your app, waits for the first real device subscription to register, sends a real test push, and confirms server-side delivery. Use…
View all plugins

Supabase

Auto-connect

Manage databases, authentication, and storage

Add Supabase in Claude (opens in new tab)

Cloudflare

Build websites and applications, and manage your Cloudflare account

Add Cloudflare in Claude (opens in new tab)

Superpowers

Core skills library for Claude Code: TDD, debugging, collaboration patterns, and proven techniques

Add Superpowers in Claude (opens in new tab)

Vercel

Auto-connect

Analyze, debug, and manage projects and deployments

Add Vercel in Claude (opens in new tab)

Playwright

Browser automation and end-to-end testing MCP server by Microsoft. Enables Claude to interact with web pages, take screenshots, fill forms, click elements, and perform automated browser testing workflows.

Add Playwright in Claude (opens in new tab)

Netlify

Create, deploy, manage, and secure websites on Netlify.

Add Netlify in Claude (opens in new tab)