OneSignal

Agentic access to OneSignal’s customer engagement platform for messaging, users, and analytics.

Add to Claude
(opens in new tab)

The OneSignal MCP server gives AI agents direct access to OneSignal’s customer engagement platform. Agents can explore users, segments, messages, templates, and analytics; answer product and campaign questions; troubleshoot delivery and engagement issues; generate insights; and help create personalized omnichannel messaging across push, email, SMS, RCS, in-app messaging, and Live Activities.

Tools

  • check_send_volume
  • create_alias_by_subscription
  • create_custom_events
  • create_or_update_alias
  • create_segment
  • create_subscription
  • create_template
  • create_user
  • export_audience_activity_csv
  • export_subscriptions_csv
  • get_app_channel_availability
  • get_active_warm_up_schedules
  • get_custom_events
  • get_email_domains
  • get_email_reputation
  • get_provider_metrics
  • get_provider_metrics_timeseries
  • get_segment
  • get_template
  • get_user_identity
  • get_user_identity_by_subscription
  • list_apps
  • list_messages
  • list_segments

Only use plugins from developers you trust. Anthropic does not control which tools developers make available and cannot verify that they will work as intended or that they won’t change.

View all plugins

Small Business

Pre-built small business workflows to help you run and grow your business. Supports a majority of the tools you already use. You approve every step that touches money or customers. Install and then ask Claude to help you get onboarded.

Skills · anthropics/knowledge-work-plugins

Add Small Business in Claude (opens in new tab)

Gmail

Draft replies, summarize threads, & search your inbox

By Google

Add Gmail in Claude (opens in new tab)

Microsoft 365

Access SharePoint, OneDrive, Outlook, and Teams directly in Claude

By Anthropic

Add Microsoft 365 in Claude (opens in new tab)

Slack

Auto-connect

Send messages, create canvases, and fetch Slack data

By Slack

Add Slack in Claude (opens in new tab)

Shopify

Build, manage, and analyze your Shopify store

By Shopify

Add Shopify in Claude (opens in new tab)

HubSpot

Auto-connect

CRM context for every answer, insight, and action

By HubSpot

Add HubSpot in Claude (opens in new tab)