Oneteam

The modern Employee Experience platform to connect, train, and retain the people who represent your brand every day.

Add to Claude
(opens in new tab)

Oneteam's connector gives Claude native access to your Employee Experience Platform, so you can run and analyze your organisation through natural language. Every tool operates on one organisation you belong to.

Organisations & people: List your organisations and their structure (communities, teams, function groups). Create communities, teams, and function groups in bulk. Invite new members by email and assign them to communities and function groups.

Feed & messaging: Publish or schedule organisation messages to everyone or a targeted audience. Read the social feed and search it, and pull the comments and replies on any post to analyze how people responded.

Academy & onboarding: Create academy courses with content and quiz modules, update modules and screens, and translate a course into other languages. List and inspect courses, read learner feedback, and track completion — starting, progressing, finished, and overdue — organisation-wide or per course, down to individual users.

Documents: Browse every document folder as a flat, path-labelled list and create knowledge-base pages from Markdown or HTML.

Reports & analytics: Query engagement metrics and user counts over time, per-community statistics, performance reviews, and survey results. A built-in reporting guide walks Claude through multi-step report flows so summaries stay accurate.

Forms & surveys: List forms and surveys and read submissions, with answers resolved to human-readable values.

Perfect for onboarding new hires, keeping frontline teams informed, spinning up training, and turning platform data into clear reports — all from the conversation.

Tools

  • create_academy_course
  • create_document_page
  • create_organisation_message
  • create_organisation_structure
  • get_academy_course
  • get_academy_progress
  • get_analytics
  • get_course_feedback
  • get_feed_messages
  • get_form_submissions
  • get_message_comments
  • get_organisation_structure
  • get_performance_report
  • get_reporting_guide
  • get_survey_report
  • invite_user
  • list_academy_courses
  • list_document_folders
  • list_forms
  • list_my_organisations
  • list_surveys
  • submit_feedback
  • translate_course
  • update_course_module

Only use plugins from developers you trust. Anthropic does not control which tools developers make available and cannot verify that they will work as intended or that they won’t change.

View all plugins

Microsoft 365

Access SharePoint, OneDrive, Outlook, and Teams directly in Claude

By Anthropic

Add Microsoft 365 in Claude (opens in new tab)

Slack

Auto-connect

Send messages, create canvases, and fetch Slack data

By Slack

Add Slack in Claude (opens in new tab)

ClickUp

Auto-connect

Project management & collaboration for teams & agents

By ClickUp

Add ClickUp in Claude (opens in new tab)

Google Drive

Search, read, and upload files instantly

By Google

Add Google Drive in Claude (opens in new tab)

Gmail

Draft replies, summarize threads, & search your inbox

By Google

Add Gmail in Claude (opens in new tab)

Notion

Auto-connect

Connect your Notion workspace to search, update, and power workflows across tools

By Notion

Add Notion in Claude (opens in new tab)