Onfire

GTM intelligence, prospecting, and buying signals

Add to Claude
(opens in new tab)

Onfire is an AI revenue-intelligence platform for technical-buyer GTM. Its Account Intelligence Graph blends your first-party data (CRM, trial signups) with Onfire's proprietary external data: the public footprint of 50M+ engineers, community and event activity, granular technographics, and real-time buying signals (including users posting anonymously), refined by AI to surface ICP-fit accounts and high-intent buyers. This connector brings that into Claude: run AI prospecting to rank buyers and champions, enrich contacts with verified emails and phones, build account research briefs and source accounts in your territory, and analyze community sentiment and intent.

Tools

  • describe_onfire_schema
  • ai_prospecting
  • ai_prospecting_field_glossary
  • account_research
  • contact_data_enrichment
  • deanonymize_emails
  • match_person
  • match_company
  • query_intent_signals
  • get_company_headcount
  • search_offices
  • query_company_filings
  • community_messages_sentiment
  • list_datasets
  • describe_dataset
  • query_datasets
  • download_dataset
  • get_tenant_settings
  • get_current_tenant
  • ask_onfire
  • search_community_messages
  • detect_warm_intros
  • load_onfire_guide
  • resolve_insights

Only use plugins from developers you trust. Anthropic does not control which tools developers make available and cannot verify that they will work as intended or that they won’t change.

View all plugins

HubSpot

Auto-connect

CRM context for every answer, insight, and action

By HubSpot

Add HubSpot in Claude (opens in new tab)

Schedule posts, analyze, and manage social media with AI

By Metricool

Add Metricool Social Media Management in Claude (opens in new tab)

Windsor.ai

Instagram, Meta Ads, Google Ads, Google Analytics, Google Search Console, Google Business Profile, YouTube, TikTok, LinkedIn & 350+ sources. Report on them and manage ads and posts.

By Windsor.ai

Add Windsor.ai in Claude (opens in new tab)

Windsor.ai for Social Media

Analyze and post organic social content across Instagram, Facebook, TikTok, YouTube, LinkedIn, Threads and Google Business Profile. Reply to comments and reviews, update videos and listings.

By Windsor.ai

Add Windsor.ai for Social Media in Claude (opens in new tab)

Apollo.io

Auto-connect

Find leads by hiring and funding signals, enrich contacts, and manage outreach sequences

By Apollo.io

Add Apollo.io in Claude (opens in new tab)

Jotform

Create forms, surveys, quizzes & analyze submissions

By Jotform

Add Jotform in Claude (opens in new tab)