OnlyFonts
Anthropic verifiedFree, openly licensed fonts and the CSS to use them.
- Made by system operator
Other plugins
Frontend Design
Anthropic verifiedFrontend design skill for UI/UX implementation
Superpowers
Anthropic verifiedCore skills library for Claude Code: TDD, debugging, collaboration patterns, and proven techniques
Code Review
Anthropic verifiedAutomated code review for pull requests using multiple specialized agents with confidence-based scoring
Context7
Anthropic verifiedUpstash Context7 MCP server for up-to-date documentation lookup. Connects to Context7's hosted remote MCP server (https://mcp.context7.com/mcp) — no local Node.js or npx required — to pull version-specific documentation and code examples directly from source repositories into your LLM context. Authenticate with Context7 when prompted.
Code Simplifier
Anthropic verifiedAgent that simplifies and refines code for clarity, consistency, and maintainability while preserving functionality
Playwright
Anthropic verifiedBrowser automation and end-to-end testing MCP server by Microsoft. Enables Claude to interact with web pages, take screenshots, fill forms, click elements, and perform automated browser testing workflows.