ONLYOFFICE Developer Tools

Agent skills for building integrations with ONLYOFFICE developer SDKs and tools. The README lists the skills the plugin currently ships.

Add to Claude
(opens in new tab)

What’s included

  • apps-embed-sdkEmbed ONLYOFFICE Apps (formerly DocSpace) into web apps with the Embed SDK (@onlyoffice/docspace-sdk-js). Use when the user wants to embed an ONLYOFFICE Apps file manager, document editor or viewer, r…
  • apps-plugin-sdkBuild, audit and explain ONLYOFFICE Apps (formerly DocSpace) plugins made with the Plugins SDK. Use whenever someone wants to create, scaffold, extend or change one, or describes a feature inside the…
  • apps-ui-kitBuild React 19 screens with the ONLYOFFICE UI kit (@onlyoffice/apps-ui-kit) in your own web app — forms, dialogs, side panels, lists, empty states, toasts, theming and translations. Use when someone w…
  • doceditorGuidance for the ONLYOFFICE Document Editor's own API contract (v8.2.0+) - embedding it via DocsAPI.DocEditor, assembling the config/document/editorConfig/events payload, implementing the callbackUrl…
  • doceditor-integrationGuidance for generating a whole ONLYOFFICE Document Editor sample/demo integration from scratch (v8.2.0+) - project scaffolding, the reusable backend vs sample-UI decision, the official React/Angular/…
  • doceditor-pluginsGuidance for plugins that run inside the ONLYOFFICE Docs editors (v10.0.0) - the HTML/JS add-ons with a config.json, an index.html and window.Asc.plugin that add a toolbar button, a side panel, a moda…
  • web-builderGuidance for calling the ONLYOFFICE Docs Document Builder API (v8.2.0+) - generating documents, spreadsheets, presentations or PDFs server side by POSTing the URL of a .js builder script to the Docume…
  • web-converterGuidance for calling the ONLYOFFICE Docs Conversion API (v8.2.0+) - converting a document from one format to another (e.g. docx -> pdf, csv -> xlsx) via a synchronous or async POST to the Document Ser…
View all plugins

Atlassian

Auto-connect

Search, read and update Jira, Confluence, Bitbucket, Loom and other Atlassian apps with your existing Atlassian permissions.

Add Atlassian in Claude (opens in new tab)

Figma

Auto-connect

Generate diagrams and better code from Figma context

Add Figma in Claude (opens in new tab)

Superpowers

Core skills library for Claude Code: TDD, debugging, collaboration patterns, and proven techniques

Add Superpowers in Claude (opens in new tab)

Supabase

Auto-connect

Manage databases, authentication, and storage

Add Supabase in Claude (opens in new tab)

Linear

Auto-connect

Manage issues, projects & team workflows in Linear

Add Linear in Claude (opens in new tab)

Adobe

Design, combine, and edit with Adobe pro tools

Add Adobe in Claude (opens in new tab)