Ontora

Understand how your company works, uncover bottlenecks, and improve processes with knowledge from your team.

Add to Claude
(opens in new tab)

Ontora helps companies understand how work gets done, uncover bottlenecks, and improve processes by gathering knowledge from their employees through AI-led conversations.

With this connector, you can ask Claude questions about your organization and get answers grounded in your team's knowledge and source evidence. Find relevant people, teams, and processes, explore how they relate, and review supporting quotes, transcripts, and reports.

You can also use Claude to organize employee interviews: define what you want to learn, create and edit interview campaigns (groups of interviews around a shared topic), add participants, track progress, and start, pause, or resume them. Starting a campaign can send invitations to participants.

Sign in with your Ontora account and select the workspaces to connect. Access follows your workspace membership and permissions. Choose the EU or US connection for the region where your workspace is hosted.

Tools

  • add_contacts
  • aggregate_facts
  • create_campaign
  • export_report_markdown
  • export_transcript_markdown
  • find_participants
  • get_campaign
  • get_campaign_coverage
  • get_interview_guide
  • get_my_permissions
  • get_organization_entity
  • get_profile
  • get_progress
  • get_question_results
  • get_report_outline
  • get_report_section
  • get_transcript_page
  • list_campaign_conversations
  • list_campaigns
  • list_connected_workspaces
  • pause_campaign
  • query_campaign
  • resolve_organization_names
  • resume_campaign

Only use plugins from developers you trust. Anthropic does not control which tools developers make available and cannot verify that they will work as intended or that they won’t change.

View all plugins

Notion

Auto-connect

Connect your Notion workspace to search, update, and power workflows across tools

By Notion

Add Notion in Claude (opens in new tab)

Wispr Flow

Auto-connect

Your meetings, notes, and tasks from Wispr Flow — now native context for Claude.

By Wispr Flow

Add Wispr Flow in Claude (opens in new tab)

Google Cloud BigQuery

BigQuery: Advanced analytical insights for agents

By Google

Add Google Cloud BigQuery in Claude (opens in new tab)

Atlassian

Auto-connect

Search, read and update Jira, Confluence, Bitbucket, Loom and other Atlassian apps with your existing Atlassian permissions.

By Atlassian

Add Atlassian in Claude (opens in new tab)

Supabase

Auto-connect

Manage databases, authentication, and storage

By Supabase

Add Supabase in Claude (opens in new tab)

HubSpot

Auto-connect

CRM context for every answer, insight, and action

By HubSpot

Add HubSpot in Claude (opens in new tab)