Ontra

Query your Ontra data directly from any AI tool

Add to Claude
(opens in new tab)

The Ontra MCP Server lets you query your Ontra data directly from Claude and other AI tools — no need to switch between applications. Ask questions about legal entities, ownership structures, funds, people, agreements, tax classifications, jurisdictions, and more. Results respect your existing Ontra permissions, so users only see data they already have access to. Setup takes about a minute via a quick OAuth flow with your Ontra credentials.

Tools

  • atlas_list_accounts
  • atlas_search
  • atlas_get
  • atlas_discover
  • system_info

Only use plugins from developers you trust. Anthropic does not control which tools developers make available and cannot verify that they will work as intended or that they won’t change.

View all plugins

DocSend

Manage data rooms, track engagement, and move deals forward with Dropbox DocSend in Claude

By Dropbox DocSend

Add DocSend in Claude (opens in new tab)

Airwallex

Manage global finances

By Airwallex

Add Airwallex in Claude (opens in new tab)

Zoho Sign

Zoho Sign MCP Server lets AI assistants manage document signing workflows using natural language.

By Zoho Corporation

Add Zoho Sign in Claude (opens in new tab)

Papermark

Manage your data rooms and tracked documents from Claude

By Papermark

Add Papermark in Claude (opens in new tab)

Intralinks DealCentre AI

AI-powered access to DealCentre AI data rooms for M&A due diligence

By SS&C Intralinks

Add Intralinks DealCentre AI in Claude (opens in new tab)

PaperOffice

Built for companies. Ready for AI agents. The headless DMS for Claude: search, read, extract, approve, send for signing and archive documents in your own account, with your permissions.

By PaperOffice

Add PaperOffice in Claude (opens in new tab)