Open Targets

Drug target discovery and prioritisation platform. The Open Targets Platform is a comprehensive tool that supports systematic identification and prioritisation of potential therapeutic drug targets, integrating publicly available datasets to build and score target-disease associations.

Other plugins

Frontend Design

Frontend design skill for UI/UX implementation

Superpowers

Core skills library for Claude Code: TDD, debugging, collaboration patterns, and proven techniques

Code Review

Automated code review for pull requests using multiple specialized agents with confidence-based scoring

Context7

Upstash Context7 MCP server for up-to-date documentation lookup. Connects to Context7's hosted remote MCP server (https://mcp.context7.com/mcp) — no local Node.js or npx required — to pull version-specific documentation and code examples directly from source repositories into your LLM context. Authenticate with Context7 when prompted.

Code Simplifier

Agent that simplifies and refines code for clarity, consistency, and maintainability while preserving functionality

Playwright

Browser automation and end-to-end testing MCP server by Microsoft. Enables Claude to interact with web pages, take screenshots, fill forms, click elements, and perform automated browser testing workflows.