Open Targets

Drug target discovery and prioritisation platform

Add to Claude
(opens in new tab)

This MCP provides a purpose-built interface and instructions to access and interpret the data and analyses in the Open Targets Platform. The Open Targets Platform is a comprehensive tool that supports systematic identification and prioritisation of potential therapeutic drug targets, integrating publicly available datasets to build and score target-disease associations. It also integrates relevant annotation information about targets, diseases/phenotypes, drugs, variants, GWAS and molecular QTL studies, and credible sets, as well as their most relevant relationships.

Tools

  • get_open_targets_graphql_schema
  • search_entities
  • query_open_targets_graphql
  • batch_query_open_targets_graphql

Only use plugins from developers you trust. Anthropic does not control which tools developers make available and cannot verify that they will work as intended or that they won’t change.

View all plugins

Vercel

Auto-connect

Analyze, debug, and manage projects and deployments

Add Vercel in Claude (opens in new tab)

PubMed

Search biomedical literature from PubMed

Add PubMed in Claude (opens in new tab)

Context7

Up-to-date docs for LLMs and AI code editors

Add Context7 in Claude (opens in new tab)

Stripe

Payment processing and financial infrastructure tools

Add Stripe in Claude (opens in new tab)

Clinical Trials

Access ClinicalTrials.gov data

Add Clinical Trials in Claude (opens in new tab)

ChEMBL

Access the ChEMBL Database

Add ChEMBL in Claude (opens in new tab)