OpenAI Ads by Markifact

Create, manage and report on OpenAI Ads in Claude. Markifact's OpenAI Ads (ChatGPT ads) MCP builds campaigns, ad groups and ads, manages budgets, bids, audiences, pixels and product feeds, and pulls performance reports. Every change waits for your approval.

Add to Claude
(opens in new tab)

What’s included

  • MarkifactConnects to api.markifact.com

  • getting-startedLearn how to use the Markifact plugin to discover and run marketing operations, select connections and accounts, and work with files. Use for onboarding or guidance on the plugin's workflow.
  • openai-adsWork with OpenAI Ads (ads in ChatGPT) through Markifact. Use for OpenAI Ads reports, account audits, product feeds, pixels, audiences, and creating or changing campaigns, ad groups, ads, budgets and b…
View all plugins

Small Business

Pre-built small business workflows to help you run and grow your business. Supports a majority of the tools you already use. You approve every step that touches money or customers. Install and then ask Claude to help you get onboarded.

Add Small Business in Claude (opens in new tab)

Google Drive

Search, read, and upload files instantly

Add Google Drive in Claude (opens in new tab)

Microsoft 365

Access SharePoint, OneDrive, Outlook, and Teams directly in Claude

Add Microsoft 365 in Claude (opens in new tab)

Slack

Auto-connect

Send messages, create canvases, and fetch Slack data

Add Slack in Claude (opens in new tab)

Notion

Auto-connect

Connect your Notion workspace to search, update, and power workflows across tools

Add Notion in Claude (opens in new tab)

Atlassian

Auto-connect

Search, read and update Jira, Confluence, Bitbucket, Loom and other Atlassian apps with your existing Atlassian permissions.

Add Atlassian in Claude (opens in new tab)