OpenAlex

Search 250M+ research papers, citations and authors

Add to Claude
(opens in new tab)

OpenAlex is a free, open index of the world's scholarly research: more than 250 million works (journal articles, preprints, books, datasets), the citations that connect them, and 100 million+ author profiles linked to the institutions, journals, funders and topics behind them. The data is CC0 and maintained by OurResearch, a nonprofit.

With this connector Claude can search the literature the way a librarian would. Ask for the most-cited papers on a topic since a given year, recent open-access reviews, or everything a lab has published. Search by keyword with Boolean operators, or describe what you're looking for in a sentence and let semantic search find papers that match the meaning. Trace who cites a paper and what it builds on. Paste a bibliography and have every reference checked against the index, with DOIs filled in and fabricated citations flagged. For a systematic search, Claude writes the query in OQL, OpenAlex's query language, previews the count and a sample, tightens it, and hands you the exact query to reproduce or cite.

It also answers the questions research offices, libraries and funders ask. Profile an institution's, funder's or topic's output in one call: volume by year and type, open-access share, share in the top 10% most cited, strongest fields, top collaborating countries and institutions. Find the researchers at a university who work on a topic, the open-access journals in a field with no fees, or the companies in a country publishing on a technology.

Every result comes back with title, authors, venue, year, citation count, field-weighted citation impact, open-access link and abstract, ready to cite. Full records include every author with affiliations and ORCID, funding, topics and citations by year.

Sign in with a free OpenAlex account and the connector runs on your own API budget ($1 of usage per day free, more with prepaid usage or a plan).

Tools

  • analyze_works
  • claim_author_profile
  • find_candidate_works
  • get_entity
  • get_my_account
  • get_work
  • group_works
  • list_citations
  • list_my_curations
  • read_docs
  • resolve_references
  • search_entities
  • search_works
  • submit_curations

Only use plugins from developers you trust. Anthropic does not control which tools developers make available and cannot verify that they will work as intended or that they won’t change.

View all plugins

Notion

Auto-connect

Connect your Notion workspace to search, update, and power workflows across tools

By Notion

Add Notion in Claude (opens in new tab)

Wispr Flow

Auto-connect

Your meetings, notes, and tasks from Wispr Flow — now native context for Claude.

By Wispr Flow

Add Wispr Flow in Claude (opens in new tab)

Google Cloud BigQuery

BigQuery: Advanced analytical insights for agents

By Google

Add Google Cloud BigQuery in Claude (opens in new tab)

Atlassian

Auto-connect

Search, read and update Jira, Confluence, Bitbucket, Loom and other Atlassian apps with your existing Atlassian permissions.

By Atlassian

Add Atlassian in Claude (opens in new tab)

Supabase

Auto-connect

Manage databases, authentication, and storage

By Supabase

Add Supabase in Claude (opens in new tab)

HubSpot

Auto-connect

CRM context for every answer, insight, and action

By HubSpot

Add HubSpot in Claude (opens in new tab)