OpenAlex

Search OpenAlex, the free and open index of the world's scholarly research, with skills that teach Claude to find literature on a topic, check reference lists, and map who works on a field.

Add to Claude
(opens in new tab)

What’s included

  • check-referencesCheck a reference list or citations against OpenAlex and flag the ones that don't exist, don't match, or were retracted. Use when the user pastes a bibliography or citations, asks whether references a…
  • literature-searchFind scholarly papers on a topic with OpenAlex and report them with the exact query behind them. Use when the user asks for papers, studies, evidence or prior work on a topic, a reading list, the most…
  • research-landscapeMap who works on a research topic with OpenAlex: the leading authors, institutions, countries, journals and funders, and how output has grown. Use when the user asks who publishes most on something, w…
View all plugins

Vercel

Auto-connect

Analyze, debug, and manage projects and deployments

Add Vercel in Claude (opens in new tab)

PubMed

Search biomedical literature from PubMed

Add PubMed in Claude (opens in new tab)

Firecrawl

Search and extract web data

Add Firecrawl in Claude (opens in new tab)

Context7

Up-to-date docs for LLMs and AI code editors

Add Context7 in Claude (opens in new tab)

Stripe

Payment processing and financial infrastructure tools

Add Stripe in Claude (opens in new tab)

PubMed

PubMed MCP server for searching biomedical literature and research articles

Add PubMed in Claude (opens in new tab)