OpenLens

Track your brand's visibility across every major AI platform.

Add to Claude
(opens in new tab)

OpenLens measures how your brand appears in AI-generated answers. Connect it to Claude to check your visibility across ChatGPT, Perplexity, Google AI, Gemini, Grok, Claude, and DeepSeek. Compare against competitors, see which sources these engines cite, and track how your presence shifts over time. Built for marketing agencies and brands doing generative engine optimization (GEO).

Tools

  • add_competitors
  • add_prompt_attributes
  • add_prompts
  • add_topics
  • archive_prompt_attributes
  • cancel_run
  • delete_competitors
  • delete_project
  • delete_prompts
  • delete_topics
  • docs_search
  • get_ai_index_coverage_run
  • get_attribute_breakdown
  • get_citations
  • get_content_audit_results
  • get_content_audit_status
  • get_engine_patterns
  • get_mentions
  • get_prompt_performance
  • get_prompt_results
  • get_readiness_run
  • get_run_status
  • get_schedule
  • get_topic_visibility

Only use plugins from developers you trust. Anthropic does not control which tools developers make available and cannot verify that they will work as intended or that they won’t change.

View all plugins

Google Cloud BigQuery

BigQuery: Advanced analytical insights for agents

By Google

Add Google Cloud BigQuery in Claude (opens in new tab)

Notion

Auto-connect

Connect your Notion workspace to search, update, and power workflows across tools

By Notion

Add Notion in Claude (opens in new tab)

Supabase

Auto-connect

Manage databases, authentication, and storage

By Supabase

Add Supabase in Claude (opens in new tab)

HubSpot

Auto-connect

CRM context for every answer, insight, and action

By HubSpot

Add HubSpot in Claude (opens in new tab)

Schedule posts, analyze, and manage social media with AI

By Metricool

Add Metricool Social Media Management in Claude (opens in new tab)

Windsor.ai

Instagram, Meta Ads, Google Ads, Google Analytics, Google Search Console, Google Business Profile, YouTube, TikTok, LinkedIn & 350+ sources. Report on them and manage ads and posts.

By Windsor.ai

Add Windsor.ai in Claude (opens in new tab)