OpenReplay

Query and explore your replays and analytics.

Add to Claude
(opens in new tab)

Query your OpenReplay data using natural language. Search and replay user sessions, and build interactive cards to track trends, explore web analytics, map user journeys, catch drop-offs with funnels, and monitor web vitals, errors, and slow queries.

View all plugins

Google Drive

Search, read, and upload files instantly

By Google

Add Google Drive in Claude (opens in new tab)

Gmail

Draft replies, summarize threads, & search your inbox

By Google

Add Gmail in Claude (opens in new tab)

Google Calendar

Manage your schedule and coordinate meetings effortlessly

By Google

Add Google Calendar in Claude (opens in new tab)

Microsoft 365

Access SharePoint, OneDrive, Outlook, and Teams directly in Claude

By Anthropic

Add Microsoft 365 in Claude (opens in new tab)

Canva

Auto-connect

Search, create, autofill, and export Canva designs

By Canva

Add Canva in Claude (opens in new tab)

Slack

Auto-connect

Send messages, create canvases, and fetch Slack data

By Slack

Add Slack in Claude (opens in new tab)