OpenRush

SEO and competitor analysis with live search data: keyword research, rank tracking, gap analysis, and site audits

Add to Claude
(opens in new tab)

Connect OpenRush to Claude to research keywords, analyze competitors, check live Google search results, and track your own search traffic and ad spend. Claude can pull real ranking data from live Google SERPs and a full search index, find your competitors and keyword gaps, audit a site for issues, and read your Google Search Console, Google Analytics, and Google Ads for real clicks, sources, positions, spend, and conversions. Useful for finding keywords to target, seeing why a competitor outranks you, tracking your website traffic over time, or seeing which campaigns are paying off.

Tools

  • audit_site
  • compare_backlink_gap
  • compare_keyword_coverage
  • create_monitor
  • describe_capabilities
  • discover_ai_citations
  • discover_competitors
  • export_dataset
  • get_ad_performance
  • get_monitor_history
  • get_search_performance
  • get_website_analytics
  • inspect_ai_visibility
  • inspect_backlinks
  • inspect_domain
  • inspect_keyword
  • inspect_page
  • inspect_search_visibility
  • inspect_serp
  • list_connections
  • list_monitors
  • list_websites
  • log_change
  • research_keywords

Only use plugins from developers you trust. Anthropic does not control which tools developers make available and cannot verify that they will work as intended or that they won’t change.

View all plugins

Shopify

Build, manage, and analyze your Shopify store

By Shopify

Add Shopify in Claude (opens in new tab)

HubSpot

Auto-connect

CRM context for every answer, insight, and action

By HubSpot

Add HubSpot in Claude (opens in new tab)

Firecrawl

Search and extract web data

By Firecrawl

Add Firecrawl in Claude (opens in new tab)

Schedule posts, analyze, and manage social media with AI

By Metricool

Add Metricool Social Media Management in Claude (opens in new tab)

Windsor.ai

Instagram, Meta Ads, Google Ads, Google Analytics, Google Search Console, Google Business Profile, YouTube, TikTok, LinkedIn & 350+ sources. Report on them and manage ads and posts.

By Windsor.ai

Add Windsor.ai in Claude (opens in new tab)

Netlify

Create, deploy, manage, and secure websites on Netlify.

By Netlify

Add Netlify in Claude (opens in new tab)