OpenSTAAD MCP Server

MCP server for Bentley STAAD.Pro via the OpenSTAAD API

Add to Claude
(opens in new tab)
  • Developer tierVerified plugins come from developers whose identity Anthropic has verified. Learn more. Verified
  • Made by Bentley Systems Inc.

The OpenSTAAD MCP server enables Claude to interact with your STAAD.Pro models and perform various time-consuming tasks like load cases definition, data extraction, repetitive property setting and more.

## Key Features

- **Fast and flexible**: Enjoy minimal latency, interact with every STAAD.Pro features covered by the OpenSTAAD API.

- **AI-friendly**: Provides documentation, guidance and feedback via dedicated tools to help your AI agent ramp up quickly on the STAAD.Pro API.

- **Multi-instance support**: Connects to multiple running STAAD.Pro instances simultaneously to parallelize tasks across models.

- **Privacy-first**: All processing happens locally on your machine. No data is sent to the cloud. No telemetry.

This server requires having STAAD.Pro installed locally and running. If you don't already have it, download [STAAD.Pro (www.bentley.com)](https://www.bentley.com/software/staad) to get started.

Terms: Your use of this connector is subject to the [Bentley Systems Terms of Use (www.bentley.com)](https://www.bentley.com/legal/web-properties-terms-of-use).

Tools

  • discover_api
  • read_skills
  • list_instances
  • execute_code
  • get_status

Only use plugins from developers you trust. Anthropic does not control which tools developers make available and cannot verify that they will work as intended or that they won’t change.

View all plugins

Google Drive

Search, read, and upload files instantly

Add Google Drive in Claude (opens in new tab)

Gmail

Draft replies, summarize threads, & search your inbox

Add Gmail in Claude (opens in new tab)

Google Calendar

Manage your schedule and coordinate meetings effortlessly

Add Google Calendar in Claude (opens in new tab)

Microsoft 365

Access SharePoint, OneDrive, Outlook, and Teams directly in Claude

Add Microsoft 365 in Claude (opens in new tab)

Canva

Auto-connect

Search, create, autofill, and export Canva designs

Add Canva in Claude (opens in new tab)

Slack

Auto-connect

Send messages, create canvases, and fetch Slack data

Add Slack in Claude (opens in new tab)