OpenText SDP

Connect AI assistants to OpenText delivery products to securely search, create, and update work items and delivery data.

Add to Claude
(opens in new tab)

The official Model Context Protocol server for OpenText delivery products — embedded directly inside the product, with no local proxy or additional process required. Once enabled, your AI tools get real-time read and write access to your backlog, work items, and delivery data. Authentication uses OAuth 2.1 or API access keys, so every action respects the user's existing workspace permissions.

Tools

  • add_comment
  • create_entity
  • get_entities
  • get_entity
  • get_entity_field_metadata
  • get_entity_labels
  • get_entity_type_metadata
  • get_entity_types
  • update_entity

Only use plugins from developers you trust. Anthropic does not control which tools developers make available and cannot verify that they will work as intended or that they won’t change.

View all plugins

Supabase

Auto-connect

Manage databases, authentication, and storage

Add Supabase in Claude (opens in new tab)

Cloudflare

Build websites and applications, and manage your Cloudflare account

Add Cloudflare in Claude (opens in new tab)

Notion

Auto-connect

Connect your Notion workspace to search, update, and power workflows across tools

Add Notion in Claude (opens in new tab)

Atlassian

Auto-connect

Search, read and update Jira, Confluence, Bitbucket, Loom and other Atlassian apps with your existing Atlassian permissions.

Add Atlassian in Claude (opens in new tab)

Superpowers

Core skills library for Claude Code: TDD, debugging, collaboration patterns, and proven techniques

Add Superpowers in Claude (opens in new tab)

Vercel

Auto-connect

Analyze, debug, and manage projects and deployments

Add Vercel in Claude (opens in new tab)