Operations

Optimize business operations — vendor management, process documentation, change management, capacity planning, and compliance tracking. Keep your organization running efficiently.

Add to Claude
(opens in new tab)

Optimize business operations — vendor management, process documentation, change management, capacity planning, and compliance tracking.

You can use Operations to:

Process Documentation:
"Document our end-to-end order fulfillment process with decision points and SLAs"

Vendor Management:
"Compare proposals from three vendors and summarize trade-offs"

Change Management:
"Draft a change management plan for our CRM migration"

Capacity Planning:
"Analyze our current team utilization and forecast hiring needs for Q3"

What’s included

  • capacity-planPlan resource capacity — workload analysis and utilization forecasting. Use when heading into quarterly planning, the team feels overallocated and you need the numbers, deciding whether to hire or dep…
  • change-requestCreate a change management request with impact analysis and rollback plan. Use when proposing a system or process change that needs approval, preparing a change record for CAB review, documenting risk…
  • compliance-trackingTrack compliance requirements and audit readiness. Trigger with "compliance", "audit prep", "SOC 2", "ISO 27001", "GDPR", "regulatory requirement", or when the user needs help tracking, preparing for,…
  • process-docDocument a business process — flowcharts, RACI, and SOPs. Use when formalizing a process that lives in someone's head, building a RACI to clarify who owns what, writing an SOP for a handoff or audit,…
  • process-optimizationAnalyze and improve business processes. Trigger with "this process is slow", "how can we improve", "streamline this workflow", "too many steps", "bottleneck", or when the user describes an inefficient…
  • risk-assessmentIdentify, assess, and mitigate operational risks. Trigger with "what are the risks", "risk assessment", "risk register", "what could go wrong", or when the user is evaluating risks associated with a p…
View all plugins

Vercel

Auto-connect

Analyze, debug, and manage projects and deployments

Add Vercel in Claude (opens in new tab)

Small Business

Pre-built small business workflows to help you run and grow your business. Supports a majority of the tools you already use. You approve every step that touches money or customers. Install and then ask Claude to help you get onboarded.

Add Small Business in Claude (opens in new tab)

Atlassian

Auto-connect

Search, read and update Jira, Confluence, Bitbucket, Loom and other Atlassian apps with your existing Atlassian permissions.

Add Atlassian in Claude (opens in new tab)

Supabase

Auto-connect

Manage databases, authentication, and storage

Add Supabase in Claude (opens in new tab)

HubSpot

Auto-connect

CRM context for every answer, insight, and action

Add HubSpot in Claude (opens in new tab)

Linear

Auto-connect

Manage issues, projects & team workflows in Linear

Add Linear in Claude (opens in new tab)