Operations

Operational workflows: KYC document parsing and rules-grid evaluation

Add to Claude
(opens in new tab)

What’s included

  • kyc-doc-parseParse an investor or client onboarding packet into structured KYC fields — identity, ownership, control, source of funds, and document inventory. Use as the first step of KYC screening; output feeds t…
  • kyc-rulesApply the firm's KYC/AML rules grid to a parsed onboarding record — assign a risk rating, list every rule outcome with the rule cited, and flag what's missing or escalation-worthy. Use after kyc-doc-p…
View all plugins

Atlassian

Auto-connect

Search, read and update Jira, Confluence, Bitbucket, Loom and other Atlassian apps with your existing Atlassian permissions.

Add Atlassian in Claude (opens in new tab)

Linear

Auto-connect

Manage issues, projects & team workflows in Linear

Add Linear in Claude (opens in new tab)

ClickUp

Auto-connect

Project management & collaboration for teams & agents

Add ClickUp in Claude (opens in new tab)

monday.com

Auto-connect

monday.com project management & CRM for projects, tasks, portfolios, boards, workflows, milestones, dependencies, forms, dashboards, cross-project portfolio status, and critical paths.

Add monday.com in Claude (opens in new tab)

Small Business

Pre-built small business workflows to help you run and grow your business. Supports a majority of the tools you already use. You approve every step that touches money or customers. Install and then ask Claude to help you get onboarded.

Add Small Business in Claude (opens in new tab)

Google Drive

Search, read, and upload files instantly

Add Google Drive in Claude (opens in new tab)