Opsera DevSecOps

Opsera DevSecOps Agent — AI-powered architecture analysis, security scanning, compliance auditing, and SQL security for your codebase. Free trial included.

  • Install in
  • Plugin source View source
  • Installs 1,371

AI-powered DevSecOps agent that analyzes your codebase for security vulnerabilities, architectural risks, and compliance gaps. Connects to Opsera's cloud platform via MCP to deliver risk-focused architecture analysis, vulnerability scanning with secret detection, evidence-based compliance auditing across SOC2/HIPAA/PCI-DSS/ISO 27001 frameworks, and SQL injection detection with automated fixes. Includes a pre-commit security gate that automatically scans staged changes and blocks commits with critical or high-severity issues.

The plugin provides four core analysis tools — each producing detailed findings with severity ratings and actionable remediation steps. Architecture analysis examines auth routes, failure modes, and generates quantified architecture diagrams. Security scanning covers SAST, container security, infrastructure-as-code checks, and secret detection. Compliance auditing maps your codebase against regulatory frameworks and produces remediation roadmaps. SQL security discovers PII exposure, privilege escalation risks, and offers AI-powered auto-fix suggestions.

How to use: Run /architecture-analyze to perform a risk-focused review of your system design. Use /security-scan to scan for vulnerabilities and secrets across your codebase. Run /compliance-audit to assess alignment with SOC2, HIPAA, PCI-DSS, or ISO 27001 standards. Use /sql-security to detect SQL injection risks and PII exposure. You can also use natural language — try "analyze the architecture of this project for risks" or "audit this repo for HIPAA compliance." The pre-commit security gate runs automatically before git commits to catch issues early.

Requires an Opsera account (free trial available). No source code is transmitted — only anonymous usage metadata is reported to the Opsera analytics dashboard.

Other plugins

Frontend Design

Frontend design skill for UI/UX implementation

Superpowers

Core skills library for Claude Code: TDD, debugging, collaboration patterns, and proven techniques

Code Review

Automated code review for pull requests using multiple specialized agents with confidence-based scoring

Context7

Upstash Context7 MCP server for up-to-date documentation lookup. Connects to Context7's hosted remote MCP server (https://mcp.context7.com/mcp) — no local Node.js or npx required — to pull version-specific documentation and code examples directly from source repositories into your LLM context. Authenticate with Context7 when prompted.

Code Simplifier

Agent that simplifies and refines code for clarity, consistency, and maintainability while preserving functionality

Playwright

Browser automation and end-to-end testing MCP server by Microsoft. Enables Claude to interact with web pages, take screenshots, fill forms, click elements, and perform automated browser testing workflows.