Optibot Code Review

AI code review that catches production bugs, business logic issues & security vulnerabilities in Claude Code.

Optibot brings AI-powered code review directly into Claude Code, catching production-breaking bugs, business logic issues, and security vulnerabilities before they ship. It analyzes your local changes, compares branches, and reviews patch files — delivering line-specific feedback with file paths and actionable fix suggestions.

The plugin supports three review modes: reviewing uncommitted local changes, comparing your working branch against a base branch (like main), and analyzing standalone diff or patch files. Each review produces a summary of changes, file-level inline comments, and tracks your daily usage quota.

Optibot also includes authentication management and CI/CD integration. You can log in interactively with OAuth or use API keys for headless environments like GitHub Actions, making it easy to add automated code review to your deployment pipeline.

How to use: Ask Claude to review your code naturally — try prompts like review my changes with optibot, use optibot to compare my branch against main, or run optibot review on this diff file. For setup, say log in to optibot or create an optibot API key for CI.

Other plugins

Frontend Design

Frontend design skill for UI/UX implementation

Superpowers

Core skills library for Claude Code: TDD, debugging, collaboration patterns, and proven techniques

Code Review

Automated code review for pull requests using multiple specialized agents with confidence-based scoring

Context7

Upstash Context7 MCP server for up-to-date documentation lookup. Connects to Context7's hosted remote MCP server (https://mcp.context7.com/mcp) — no local Node.js or npx required — to pull version-specific documentation and code examples directly from source repositories into your LLM context. Authenticate with Context7 when prompted.

Code Simplifier

Agent that simplifies and refines code for clarity, consistency, and maintainability while preserving functionality

Playwright

Browser automation and end-to-end testing MCP server by Microsoft. Enables Claude to interact with web pages, take screenshots, fill forms, click elements, and perform automated browser testing workflows.