Optilogic

AI-driven supply chain design and decision intelligence

Add to Claude
(opens in new tab)

Make faster, better tactical decisions within the supply chain you have today and design the supply chain you need for tomorrow. Optilogic connects Claude to a platform that does both. Work with a live digital twin of your current supply chain powered by agentic AI that combines mathematical optimization, simulation, and demand modeling to support decisions across the full horizon, from day-to-day operational response to long-term network, transportation, inventory, and production strategies.

- Run what-if scenario analysis on network design and sourcing models

- Analyze demand at the SKU and location level, and trace how it's served across your network

- Answer strategic and tactical routing questions to drive cost savings and service level improvements

- Place safety stock across your full network and see what it costs to hit a given service level

- Score risk across your network: single-source dependencies, demand/facility/supplier concentration, geographic exposure, capacity, and transport-time risk, so you know where to focus before a disruption

- Model the impact of tariff scenarios

- Design and compare network strategy across sourcing, manufacturing, distribution, and nearshoring scenarios

- Stress-test a plan against real-world variability such as demand swings, delayed lead times, and capacity shocks

- Compare multiple scenarios, sensitivity analysis at-scale, with output and critical insights auto-generated

- Translate optimization model outputs into decision-ready formats for planners, finance, and executives

Best for: S&OP/IBP leaders, network design teams, transportation teams, supply chain modelers and analysts, operational planners as well as executives who want a straight answer to a "what if" question without needing modeling expertise.

Requires a free or paid Optilogic account. You will be redirected to Optilogic to sign in and authorize access. Your data and models stay secure and isolated in your own account.

Tools

  • copy_file
  • create_database
  • delete_file
  • delete_folder
  • end_agent_session
  • get_account
  • get_agent_response
  • list_agents
  • list_artifacts
  • list_database_templates
  • list_databases
  • list_files
  • list_team_members
  • list_teams
  • move_file
  • prompt_agent
  • read_artifact
  • read_file
  • rename_database
  • save_artifacts
  • share_file
  • share_folder
  • start_agent_session
  • switch_team

Only use plugins from developers you trust. Anthropic does not control which tools developers make available and cannot verify that they will work as intended or that they won’t change.

View all plugins

Notion

Auto-connect

Connect your Notion workspace to search, update, and power workflows across tools

By Notion

Add Notion in Claude (opens in new tab)

Supabase

Auto-connect

Manage databases, authentication, and storage

By Supabase

Add Supabase in Claude (opens in new tab)

Airtable

Bring your structured data to Claude

By Airtable

Add Airtable in Claude (opens in new tab)

Cloudflare

Build websites and applications, and manage your Cloudflare account

By Cloudflare

Add Cloudflare in Claude (opens in new tab)

Lovable

Auto-connect

Build, iterate, inspect, and deploy Lovable apps

By Lovable

Add Lovable in Claude (opens in new tab)

Google Cloud BigQuery

BigQuery: Advanced analytical insights for agents

By Google

Add Google Cloud BigQuery in Claude (opens in new tab)