Opus Growth

Manage Google Ads, Meta Ads, Microsoft Advertising, TikTok Ads, LinkedIn Ads, ChatGPT Ads, Apple Ads, Snapchat Ads and Reddit Ads by chatting with AI

Add to Claude
(opens in new tab)

Builds campaigns

Turns your brief into a Google Ads, Meta Ads, Microsoft Advertising, TikTok Ads or LinkedIn Ads campaign. Every change is shown as a preview and applied only after you confirm. New Google Ads, Meta Ads, Microsoft Advertising and ChatGPT Ads campaigns start paused, and LinkedIn Ads campaigns start as drafts.

Answers from your own data

Google Ads, Meta Ads (Facebook and Instagram), Microsoft Advertising (Bing Ads), TikTok Ads, LinkedIn Ads, ChatGPT Ads, Apple Ads, Snapchat Ads and Reddit Ads, plus Google Analytics 4 (GA4), Google Search Console, Google Tag Manager, Google Business Profile, Google Merchant Center, YouTube and WordPress.

Finds wasted spend

Names the Google Ads and Microsoft Advertising search terms and the campaigns that spend without sales, and prepares a pause preview.

Catches uncounted sales

Checks conversion tracking across Google Ads, Meta Ads, GA4 and Google Tag Manager together.

Shows where you stand on Google and in AI answers

Your Google rank, keyword search volume and whether ChatGPT cites you.

Puts every account side by side

Google Ads, Meta Ads, TikTok Ads, LinkedIn Ads, Microsoft Advertising and ChatGPT Ads over the same dates and the same metric.

Writes the report from one sentence

Ads, GA4 and Search Console data in one PDF; the reader needs no account.

Hosts and manages AI Server websites

AI Server is Opus Growth's own website hosting, not a third-party host: Opus Growth runs the servers and the DNS. The connector can create a site, deploy and edit its files, manage DNS verification and mail records, set 301 redirects, and back up or restore the site's database. Every change returns a preview first and applies only with confirm=true, after you approve it.

Tools

  • account_snapshot
  • ai_server_create
  • ai_server_edit
  • ai_server_read
  • apple_ads_create
  • apple_ads_edit
  • apple_ads_read
  • business_profile_create
  • business_profile_edit
  • business_profile_read
  • chatgpt_ads_create
  • chatgpt_ads_edit
  • chatgpt_ads_read
  • fetch
  • ga4_link_google_ads
  • get_connection_status
  • get_report
  • google_ads_create
  • google_ads_edit
  • google_ads_read
  • google_analytics_create
  • google_analytics_read
  • linkedin_ads_create
  • linkedin_ads_edit

Only use plugins from developers you trust. Anthropic does not control which tools developers make available and cannot verify that they will work as intended or that they won’t change.

View all plugins

Notion

Auto-connect

Connect your Notion workspace to search, update, and power workflows across tools

Add Notion in Claude (opens in new tab)

HubSpot

Auto-connect

CRM context for every answer, insight, and action

Add HubSpot in Claude (opens in new tab)

Small Business

Pre-built small business workflows to help you run and grow your business. Supports a majority of the tools you already use. You approve every step that touches money or customers. Install and then ask Claude to help you get onboarded.

Add Small Business in Claude (opens in new tab)

Wispr Flow

Auto-connect

Your meetings, notes, and tasks from Wispr Flow — now native context for Claude.

Add Wispr Flow in Claude (opens in new tab)

Atlassian

Auto-connect

Search, read and update Jira, Confluence, Bitbucket, Loom and other Atlassian apps with your existing Atlassian permissions.

Add Atlassian in Claude (opens in new tab)

Supabase

Auto-connect

Manage databases, authentication, and storage

Add Supabase in Claude (opens in new tab)