OpusClip

Turn long videos into viral short clips

Add to Claude
(opens in new tab)

OpusClip turns long videos into ready-to-post short clips, right inside Claude. Submit a video file or YouTube URL for AI clipping, then read the resulting clips and transcripts, refine edits (reframe, auto-captions, censor sensitive moments), and organize clips into collections. Generate platform-ready social copy and schedule or publish clips to your connected social accounts - all from chat. It works on the footage you provide and supports complete workflows, from raw upload to a published short.

Tools

  • opusclip_whoami
  • opusclip_get_usage
  • opusclip_list_brand_templates
  • opusclip_list_projects
  • opusclip_list_clips
  • opusclip_describe_clip
  • opusclip_list_collections
  • opusclip_list_clips_in_collection
  • opusclip_get_transcript
  • opusclip_submit_project
  • opusclip_share_project
  • opusclip_create_collection
  • opusclip_export_collection
  • opusclip_add_clip_to_collection
  • opusclip_get_editing_script
  • opusclip_apply_editing_script
  • opusclip_create_censor_job
  • opusclip_create_upload_link
  • opusclip_list_social_accounts
  • opusclip_create_social_copy_job
  • opusclip_get_social_copy_job
  • opusclip_create_post_task
  • opusclip_schedule_publish
  • opusclip_unschedule_publish

Only use plugins from developers you trust. Anthropic does not control which tools developers make available and cannot verify that they will work as intended or that they won’t change.

View all plugins

Canva

Auto-connect

Search, create, autofill, and export Canva designs

By Canva

Add Canva in Claude (opens in new tab)

Figma

Auto-connect

Generate diagrams and better code from Figma context

By Figma

Add Figma in Claude (opens in new tab)

vidIQ

Research and create for YouTube, Instagram & TikTok

By vidIQ

Add vidIQ in Claude (opens in new tab)

Adobe

Design, combine, and edit with Adobe pro tools

By Adobe Inc.

Add Adobe in Claude (opens in new tab)

Miro

Access and create new content on Miro boards

By Miro

Add Miro in Claude (opens in new tab)

HyperFrames by HeyGen

Edit videos, build motion effects, hooks and captions with Claude.

By HeyGen Technologies

Add HyperFrames by HeyGen in Claude (opens in new tab)