Oracle AI Data Platform Workbench Databricks Migrator

Databricks→AIDP migration: Automate notebooks, jobs, schedules, DDL via two-pass rewrite + execute/verify with Claude.

  • Install in
  • Made by Oracle
  • Installs 131

Drive the Oracle AI Data Platform (AIDP) Databricks Migration Toolkit in natural language. Plans and executes automated Databricks → AIDP migrations of notebooks, jobs, schedules, and catalog DDL — Pass-1 dependency rewrite + Pass-2 cell-by-cell execute/verify/fix on a live AIDP cluster with Claude.

View all plugins

Google Drive

Search, read, and upload files instantly

Add Google Drive in Claude (opens in new tab)

Gmail

Draft replies, summarize threads, & search your inbox

Add Gmail in Claude (opens in new tab)

Google Calendar

Manage your schedule and coordinate meetings effortlessly

Add Google Calendar in Claude (opens in new tab)

Microsoft 365

Access SharePoint, OneDrive, Outlook, and Teams directly in Claude

Add Microsoft 365 in Claude (opens in new tab)

Canva

Auto-connect

Search, create, autofill, and export Canva designs

Add Canva in Claude (opens in new tab)

Slack

Auto-connect

Send messages, create canvases, and fetch Slack data

Add Slack in Claude (opens in new tab)