Oracle AI Data Platform Workbench Engineer Agent

37-skill Oracle AIDP agent for Claude Code: Spark/Delta lakehouse in natural language.

  • Install in
  • Made by Oracle
  • Plugin source View source
  • Installs 207

Oracle AI Data Platform (AIDP) Workbench engineer agent for Claude Code — a 37-skill agent that operates the full Spark/Delta lakehouse in natural language. Discovers your catalog into a grounding cache, turns plain English into accurate Spark SQL, and runs the lifecycle (CREATE/INSERT/UPDATE/DELETE/MERGE, OPTIMIZE/VACUUM, time-travel). Ingests files, profiles data and sets quality rules, authors and repairs pipelines, provisions clusters, and debugs via the Spark UI. Governs the platform (roles, credential store, Delta Sharing, audit logs), plus native Git, bundles, and MLOps/MLflow. Runs via the official Oracle aidp CLI.

Other plugins

Frontend Design

Frontend design skill for UI/UX implementation

Superpowers

Core skills library for Claude Code: TDD, debugging, collaboration patterns, and proven techniques

Code Review

Automated code review for pull requests using multiple specialized agents with confidence-based scoring

Context7

Upstash Context7 MCP server for up-to-date documentation lookup. Connects to Context7's hosted remote MCP server (https://mcp.context7.com/mcp) — no local Node.js or npx required — to pull version-specific documentation and code examples directly from source repositories into your LLM context. Authenticate with Context7 when prompted.

Code Simplifier

Agent that simplifies and refines code for clarity, consistency, and maintainability while preserving functionality

Playwright

Browser automation and end-to-end testing MCP server by Microsoft. Enables Claude to interact with web pages, take screenshots, fill forms, click elements, and perform automated browser testing workflows.