Oracle AI Data Platform Workbench Spark Connectors

Oracle AI Data Platform Workbench Spark connectors for Claude Code. 26 connector skills covering Oracle, OCI, SaaS, JDBC, object storage, streaming, REST, Excel, and multi-cloud data sources, including dedicated DB2 and Azure SQL guidance.

  • Install in
  • Plugin source View source
  • Installs 907

Oracle AI Data Platform Workbench Spark connectors for Claude Code. 18 connector skills covering every data source workbench customers commonly need: Oracle Autonomous DB family (ALH/ADW/ATP) via wallet/IAM-DB-Token/API-key, ExaCS, Fusion ERP REST, Fusion BICC, EPM Cloud Planning, Essbase 21c, OCI Streaming (Kafka), OCI Object Storage, Apache Iceberg, plus external systems (PostgreSQL, MySQL/HeatWave, SQL Server, Snowflake, Azure ADLS Gen2, AWS S3, generic REST, custom JDBC, Excel). Live-validated on the workbench `tpcds` cluster (Spark 3.5.0): 17 PASS / 4 ship-as-is out of 21 test rows.

Other plugins

Frontend Design

Frontend design skill for UI/UX implementation

Superpowers

Core skills library for Claude Code: TDD, debugging, collaboration patterns, and proven techniques

Code Review

Automated code review for pull requests using multiple specialized agents with confidence-based scoring

Context7

Upstash Context7 MCP server for up-to-date documentation lookup. Connects to Context7's hosted remote MCP server (https://mcp.context7.com/mcp) — no local Node.js or npx required — to pull version-specific documentation and code examples directly from source repositories into your LLM context. Authenticate with Context7 when prompted.

Code Simplifier

Agent that simplifies and refines code for clarity, consistency, and maintainability while preserving functionality

Playwright

Browser automation and end-to-end testing MCP server by Microsoft. Enables Claude to interact with web pages, take screenshots, fill forms, click elements, and perform automated browser testing workflows.