NetSuite

Connect Claude to NetSuite data for analysis & insights

Add to Claude
(opens in new tab)

A flexible and scalable way to connect Claude to NetSuite and use AI to query and analyze NetSuite data.

Tools

  • ns_createRecord
  • ns_getRecord
  • ns_getRecordTypeMetadata
  • ns_updateRecord
  • ns_getSubsidiaries
  • ns_listAllReports
  • ns_runReport
  • ns_listSavedSearches
  • ns_runSavedSearch
  • ns_runCustomSuiteQL
  • ns_getAccountingBooks
  • ns_getAccountingContexts
  • ns_getNexusIds
  • ns_getSuiteQLMetadata
  • ns_selector_app
  • ns_report_filters_app
  • ns_prompt_library_app

Only use plugins from developers you trust. Anthropic does not control which tools developers make available and cannot verify that they will work as intended or that they won’t change.

View all plugins

Stripe

Payment processing and financial infrastructure tools

By Stripe

Add Stripe in Claude (opens in new tab)

Retiring January 2027. Send QuickBooks invoices, estimates, payment links; get reports, bills, customers, leads, payroll, benchmarks and loans. Move to Intuit QuickBooks to keep working in Claude.

By Intuit QuickBooks

Add [Retiring] Intuit QuickBooks in Claude (opens in new tab)

Xero

Access your Xero financials from any conversation

By Xero Limited

Add Xero in Claude (opens in new tab)

freee

freeeの各種プロダクトへのデータ下書作成、自動登録、登録済みデータの分析 / Draft, register, and analyze data across freee products

By freee K.K.

Add freee in Claude (opens in new tab)

Ramp

Auto-connect

Analyze spend and handle expenses, bills and approvals in Ramp

By Ramp

Add Ramp in Claude (opens in new tab)

Zoho Books

Zoho Books MCP for Smart Finance Ops

By Zoho

Add Zoho Books in Claude (opens in new tab)