OracleDB
Anthropic verifiedConnect, query, and interact with Oracle Databases and their data.
- Install in
- Installs 460
Connect, query, and interact with Oracle Databases and their data.
Other plugins
Frontend Design
Anthropic verifiedFrontend design skill for UI/UX implementation
Superpowers
Anthropic verifiedCore skills library for Claude Code: TDD, debugging, collaboration patterns, and proven techniques
Code Review
Anthropic verifiedAutomated code review for pull requests using multiple specialized agents with confidence-based scoring
Context7
Anthropic verifiedUpstash Context7 MCP server for up-to-date documentation lookup. Connects to Context7's hosted remote MCP server (https://mcp.context7.com/mcp) — no local Node.js or npx required — to pull version-specific documentation and code examples directly from source repositories into your LLM context. Authenticate with Context7 when prompted.
Code Simplifier
Anthropic verifiedAgent that simplifies and refines code for clarity, consistency, and maintainability while preserving functionality
Playwright
Anthropic verifiedBrowser automation and end-to-end testing MCP server by Microsoft. Enables Claude to interact with web pages, take screenshots, fill forms, click elements, and perform automated browser testing workflows.