Orbit by Postman API and MCP Server

Discover APIs using Postman Orbit, an agent-friendly search API designed for AI-powered app design.

Add to Claude
(opens in new tab)
  • Developer tierVerified plugins come from developers whose identity Anthropic has verified. Learn more. Verified
  • Categories Engineering, APIs

What’s included

  • OrbitConnects to mcp.buildwithorbit.ai

  • discoverDiscover APIs using Orbit's agent-friendly search. Returns endpoints with evaluateGuide fields showing what each API can and can't do, and can generate an integration task brief for the ones you pick.…
View all plugins

Atlassian

Auto-connect

Search, read and update Jira, Confluence, Bitbucket, Loom and other Atlassian apps with your existing Atlassian permissions.

Add Atlassian in Claude (opens in new tab)

Superpowers

Core skills library for Claude Code: TDD, debugging, collaboration patterns, and proven techniques

Add Superpowers in Claude (opens in new tab)

Supabase

Auto-connect

Manage databases, authentication, and storage

Add Supabase in Claude (opens in new tab)

Vercel

Auto-connect

Analyze, debug, and manage projects and deployments

Add Vercel in Claude (opens in new tab)

Linear

Auto-connect

Manage issues, projects & team workflows in Linear

Add Linear in Claude (opens in new tab)

Context7

Up-to-date docs for LLMs and AI code editors

Add Context7 in Claude (opens in new tab)