Order Management for Etsy

Manage Etsy orders in chat: see what to ship first, make a packing list, check personalization before you make the item, add tracking numbers, and answer "where is my order". You approve every tracking number before it is sent.

Add to Claude
(opens in new tab)

What’s included

  • MakeboxConnects to mcp.makebox.ai

  • add-trackingAdd tracking numbers to Etsy orders or mark them as shipped, after the seller checks each match. Use when a seller pastes tracking numbers, has a carrier export, or asks to complete or close orders.
  • check-personalizationCheck the personalization text in open Etsy orders before making the items, and find what is missing, unclear or too long. Use when a seller engraves, prints or embroiders names, or asks which buyers…
  • month-summarySum up Etsy orders for a month: number of orders, items, order value, top products, options and countries. Use when a seller wants an order report, asks what sold best, or compares two months.
  • orders-to-shipShow open Etsy orders that still need to be shipped, the most urgent first, with ship-by dates and personalization. Use when a seller asks what to ship today, which orders are late, open, pending or u…
  • packing-listMake a packing list or a production list from Etsy orders, grouped by order or by product, with options, quantities and exact personalization. Use when a seller wants a pick list, packing slip text, b…
  • where-is-my-orderAnswer an Etsy buyer who asks where the order is, when it ships or whether it is lost, using the real order status. Use when a seller gets a delivery question or wants a reply about a late parcel.
View all plugins

Small Business

Pre-built small business workflows to help you run and grow your business. Supports a majority of the tools you already use. You approve every step that touches money or customers. Install and then ask Claude to help you get onboarded.

Add Small Business in Claude (opens in new tab)

Atlassian

Auto-connect

Search, read and update Jira, Confluence, Bitbucket, Loom and other Atlassian apps with your existing Atlassian permissions.

Add Atlassian in Claude (opens in new tab)

Shopify

Build, manage, and analyze your Shopify store

Add Shopify in Claude (opens in new tab)

HubSpot

Auto-connect

CRM context for every answer, insight, and action

Add HubSpot in Claude (opens in new tab)

Linear

Auto-connect

Manage issues, projects & team workflows in Linear

Add Linear in Claude (opens in new tab)

Asana

Auto-connect

Connect to Asana to coordinate tasks, projects, and goals

Add Asana in Claude (opens in new tab)