Ordinal

Create, schedule, and measure LinkedIn content for B2B teams

Add to Claude
(opens in new tab)

Ordinal is the LinkedIn-first social media platform for B2B teams. This connector lets Claude work inside your Ordinal workspace, so you can go from idea to published post, and from published post to results, without leaving the conversation.

What you can do:

- Draft and schedule LinkedIn posts, as well as X, Instagram, TikTok, and YouTube Shorts posts, with images and video uploaded from a URL or your computer

- Capture ideas, search your content calendar, organize posts with labels, and review a post's version history

- Request and track approvals, and leave comments for your team

- Set up team engagement: schedule likes, comments, and reposts from teammates' profiles when a post goes live

- Boost posts to Slack and track Amplify links to see who engaged

- Pull analytics: post performance, follower growth, and LinkedIn account trends

- Triage LinkedIn comments and @mentions, and reply or react from connected accounts

Claude only acts on workspaces you already have access to in Ordinal, and it signs in through your Ordinal account. LinkedIn comment and mention monitoring is available only on workspaces where it's enabled.

Tools

  • ordinal_create_idea
  • ordinal_create_post
  • ordinal_create_upload
  • ordinal_get_analytics
  • ordinal_get_linkedin_mention
  • ordinal_get_linkedin_profile
  • ordinal_get_post_version_content
  • ordinal_get_upload
  • ordinal_get_workspace_context
  • ordinal_list_amplify_engagers
  • ordinal_list_amplify_links
  • ordinal_list_approvals
  • ordinal_list_engagements
  • ordinal_list_linkedin_monitoring_comments
  • ordinal_list_linkedin_monitoring_mentions
  • ordinal_list_linkedin_monitoring_posts
  • ordinal_list_post_versions
  • ordinal_list_slack_boosts
  • ordinal_list_subscribers
  • ordinal_manage_approvals
  • ordinal_manage_comments
  • ordinal_manage_engagements
  • ordinal_manage_idea
  • ordinal_manage_labels

Only use plugins from developers you trust. Anthropic does not control which tools developers make available and cannot verify that they will work as intended or that they won’t change.

View all plugins

HubSpot

Auto-connect

CRM context for every answer, insight, and action

Add HubSpot in Claude (opens in new tab)

Wispr Flow

Auto-connect

Your meetings, notes, and tasks from Wispr Flow — now native context for Claude.

Add Wispr Flow in Claude (opens in new tab)

Notion

Auto-connect

Connect your Notion workspace to search, update, and power workflows across tools

Add Notion in Claude (opens in new tab)

Atlassian

Auto-connect

Search, read and update Jira, Confluence, Bitbucket, Loom and other Atlassian apps with your existing Atlassian permissions.

Add Atlassian in Claude (opens in new tab)

Linear

Auto-connect

Manage issues, projects & team workflows in Linear

Add Linear in Claude (opens in new tab)

Granola

Auto-connect

The AI notepad for meetings, now in Claude. Ask about your notes, transcripts and meeting context.

Add Granola in Claude (opens in new tab)