O’Reilly

Discover O'Reilly's expert learning content

Add to Claude
(opens in new tab)

Connect Claude to O’Reilly’s extensive catalog of high-quality technical and professional skills development resources. Just tell Claude what you’re looking for and you’ll get top recommendations for O’Reilly books, video courses, upcoming live events, curated learning plans, and more.

Tools

  • search_oreilly_content

Only use plugins from developers you trust. Anthropic does not control which tools developers make available and cannot verify that they will work as intended or that they won’t change.

View all plugins

Google Calendar

Manage your schedule and coordinate meetings effortlessly

By Google

Add Google Calendar in Claude (opens in new tab)

Microsoft 365

Access SharePoint, OneDrive, Outlook, and Teams directly in Claude

By Anthropic

Add Microsoft 365 in Claude (opens in new tab)

Spotify

Music and podcast recommendations, just for you.

By Spotify

Add Spotify in Claude (opens in new tab)

Wispr Flow

Auto-connect

Your meetings, notes, and tasks from Wispr Flow — now native context for Claude.

By Wispr Flow

Add Wispr Flow in Claude (opens in new tab)

PGA – Play Golf

Find a golf coach

By PGA of America

Add PGA – Play Golf in Claude (opens in new tab)

Calendly

Manage scheduling and access meeting recaps

By Calendly

Add Calendly in Claude (opens in new tab)