Origin

See what AI agents are doing across your endpoint fleet

Add to Claude
(opens in new tab)

See what AI agents are doing across your fleet — without leaving Claude. Origin Analytics connects Claude to your live endpoint telemetry through a typed analytics graph spanning endpoints, identities, sessions, prompts, and files. Ask in plain English which agents are running, who's using them, which prompts are being issued, and what files they're touching. Investigate suspicious sessions, audit AI usage for compliance, hunt shadow AI, or build adoption reports. Every answer comes from your real data — never inferred, never stale.

Tools

  • analytics_describe_schema
  • analytics_query

Only use plugins from developers you trust. Anthropic does not control which tools developers make available and cannot verify that they will work as intended or that they won’t change.

View all plugins

Supabase

Auto-connect

Manage databases, authentication, and storage

By Supabase

Add Supabase in Claude (opens in new tab)

ElevenLabs

Manage your ElevenAgents voice agents in your chat

By ElevenLabs

Add ElevenLabs in Claude (opens in new tab)

Vercel

Auto-connect

Analyze, debug, and manage projects and deployments

By Vercel

Add Vercel in Claude (opens in new tab)

monday.com

Auto-connect

monday.com project management & CRM for projects, tasks, portfolios, boards, workflows, milestones, dependencies, forms, dashboards, cross-project portfolio status, and critical paths.

By monday.com

Add monday.com in Claude (opens in new tab)

Datadog

Auto-connect

Debug and resolve issues using Datadog telemetry

By Datadog

Add Datadog in Claude (opens in new tab)

Sentry

Search, query, and debug errors intelligently

By Sentry.io

Add Sentry in Claude (opens in new tab)