Orion by Gravity

Get insights from your autonomous AI analyst

Add to Claude
(opens in new tab)

Orion works 24/7, analyzing trends, uncovering opportunities, and teeing up your next move before you even log in. Your data is only telling half the story. Orion connects your business metrics with external data sources.

Tools

  • list_projects
  • list_conversations
  • get_conversation_history
  • list_artifacts
  • get_artifact
  • search_wiki
  • list_users
  • list_metrics
  • get_metric
  • get_metric_results
  • get_metric_insights
  • list_workflows
  • get_workflow
  • get_workflow_results
  • list_recommendations
  • get_company
  • ask_orion
  • create_conversation
  • execute_metric
  • run_workflow
  • delete_artifact

Only use plugins from developers you trust. Anthropic does not control which tools developers make available and cannot verify that they will work as intended or that they won’t change.

View all plugins

Google Cloud BigQuery

BigQuery: Advanced analytical insights for agents

By Google

Add Google Cloud BigQuery in Claude (opens in new tab)

Notion

Auto-connect

Connect your Notion workspace to search, update, and power workflows across tools

By Notion

Add Notion in Claude (opens in new tab)

Supabase

Auto-connect

Manage databases, authentication, and storage

By Supabase

Add Supabase in Claude (opens in new tab)

Airtable

Bring your structured data to Claude

By Airtable

Add Airtable in Claude (opens in new tab)

Cloudflare

Build websites and applications, and manage your Cloudflare account

By Cloudflare

Add Cloudflare in Claude (opens in new tab)

Lovable

Auto-connect

Build, iterate, inspect, and deploy Lovable apps

By Lovable

Add Lovable in Claude (opens in new tab)