Orion

Bring Orion Connect portfolio data and Redtail CRM together in Claude — prep for client meetings, capture follow-ups, prioritize your pipeline, and turn reports into talking points.

Add to Claude
(opens in new tab)

The Orion plugin connects Claude to Orion Connect, our portfolio accounting solution, and Redtail, our CRM, so that advisors can move from question to answer without leaving the conversation.

Instead of pulling reports, cross-referencing systems, and reconstructing context before every client touchpoint, advisors and their teams can simply ask.

Prepare for meetings and client interactions. Ask for a client update and get performance, holdings, recent activity, and relationship history pulled together into a meeting agenda with proposed talking points, grounded in the same data your firm already trusts.

Capture follow-ups. Turn meeting notes into a clean summary with clearly identified action items, owners, and next steps, so nothing is lost between the conversation and the CRM.

Understand business opportunities. Get a read on your opportunity pipeline where opportunities stand, what's stalled, what's close, and a prioritized list of prospects and clients worth reaching out to next.

Review a report. Point Claude at a report and get the notable activity called out, with talking points ready for your next client or team conversation.

Built for advisors, advisory teams, and operations staff who want less time assembling information and more time advising. The plugin respects your existing Orion and Redtail permissions.

Tools

  • orion_connect_generate_report_rb3
  • orion_connect_get_current_value
  • orion_connect_get_household_address
  • orion_connect_get_report_parameters
  • orion_connect_list_household_accounts
  • orion_connect_list_reports
  • orion_connect_lookup_account_owner
  • orion_connect_search_accounts
  • orion_connect_search_households
  • redtail_add_activity
  • redtail_add_opportunity
  • redtail_create_note
  • redtail_get_activity
  • redtail_get_contact
  • redtail_list_activity_reference_data
  • redtail_list_opportunity_reference_data
  • redtail_search_activities
  • redtail_search_contacts
  • redtail_search_opportunities

Only use plugins from developers you trust. Anthropic does not control which tools developers make available and cannot verify that they will work as intended or that they won’t change.

View all plugins

Retiring January 2027. Send QuickBooks invoices, estimates, payment links; get reports, bills, customers, leads, payroll, benchmarks and loans. Move to Intuit QuickBooks to keep working in Claude.

By Intuit QuickBooks

Add [Retiring] Intuit QuickBooks in Claude (opens in new tab)

Notion

Auto-connect

Connect your Notion workspace to search, update, and power workflows across tools

By Notion

Add Notion in Claude (opens in new tab)

Shopify

Build, manage, and analyze your Shopify store

By Shopify

Add Shopify in Claude (opens in new tab)

HubSpot

Auto-connect

CRM context for every answer, insight, and action

By HubSpot

Add HubSpot in Claude (opens in new tab)

Granola

Auto-connect

The AI notepad for meetings, now in Claude. Ask about your notes, transcripts and meeting context.

By Granola

Add Granola in Claude (opens in new tab)

Zoom for Claude

Auto-connect

Search, recap, and act on your Zoom meetings

By Zoom

Add Zoom for Claude in Claude (opens in new tab)