Orla

Your books, open to Claude: accounts and balances, transactions, budgets, net worth, who owes whom. It records and sorts. It cannot move money.

Add to Claude
(opens in new tab)

Orla keeps the books for people and small businesses whose money lives in more than one place: banks, cards, cash, crypto wallets and exchanges, invoices out and bills in.

This connector opens those books for reading and light bookkeeping, and nothing else.

It reads what you can read. Accounts and balances across every rail, transactions with dates and payees, your categories, budgets with what has been spent against them, what the space is worth right now, shared expenses and who owes whom, the queue of payments waiting for a human signature, and, for business spaces with counterparty monitoring, open fraud findings on the people you pay.

It writes four things. It records a transaction, corrects the category, payee or note on one, sets a budget's limit, and records a shared expense. Every write takes an idempotency key, so a retried call cannot become a second transaction. An amount, a date and an account are never editable, by anyone: an amount is what actually moved.

It cannot move money. Payments, transfers, card details and fraud verdicts are not offered on this address at all, so there is nothing for it to be refused. Orla has those tools, behind a separate door, with a human signature in front of them.

Requisites are masked by default. Card numbers, IBANs and wallet addresses come back as a short tail like 4417, in the field and inside free text, because everything an agent reads is passed to a model somebody else runs. The owner can turn full detail on for one grant, and is told on that screen exactly what it means.

You choose the reach. On the consent screen you tick which spaces the connection may see, and the screen shows the two hosts that were actually verified: where the request came from and where your browser will be sent. A connection takes no agent seat in your plan and can be revoked at any moment from the Agents screen in Orla.

Orla is at orla.finance. A free account is enough to connect.

Tools

  • orla_add_shared_expense
  • orla_amend_transaction
  • orla_book_transaction
  • orla_list_accounts
  • orla_list_budgets
  • orla_list_categories
  • orla_list_payments
  • orla_list_shared_expenses
  • orla_list_transactions
  • orla_net_worth
  • orla_risk_alerts
  • orla_risk_case
  • orla_risk_check
  • orla_risk_counterparties
  • orla_risk_trace
  • orla_set_budget
  • orla_split_balances
  • orla_whoami

Only use plugins from developers you trust. Anthropic does not control which tools developers make available and cannot verify that they will work as intended or that they won’t change.

View all plugins

Notion

Auto-connect

Connect your Notion workspace to search, update, and power workflows across tools

Add Notion in Claude (opens in new tab)

Small Business

Pre-built small business workflows to help you run and grow your business. Supports a majority of the tools you already use. You approve every step that touches money or customers. Install and then ask Claude to help you get onboarded.

Add Small Business in Claude (opens in new tab)

Wispr Flow

Auto-connect

Your meetings, notes, and tasks from Wispr Flow — now native context for Claude.

Add Wispr Flow in Claude (opens in new tab)

Atlassian

Auto-connect

Search, read and update Jira, Confluence, Bitbucket, Loom and other Atlassian apps with your existing Atlassian permissions.

Add Atlassian in Claude (opens in new tab)

Supabase

Auto-connect

Manage databases, authentication, and storage

Add Supabase in Claude (opens in new tab)

HubSpot

Auto-connect

CRM context for every answer, insight, and action

Add HubSpot in Claude (opens in new tab)