Orla Finance Ai Recipes

Finance recipes as skills. Each works on a file you attach; with the Orla plugin connected, on live books. No skill moves money or sends anything without your yes.

Add to Claude
(opens in new tab)

What’s included

  • orla-recipe-account-opening-packCheck a company's document pack for opening a business bank account or for a bank's periodic review: goes through the bank's own list item by item, checks issue and expiry dates against the bank's lim…
  • orla-recipe-approval-matrixChecks who in a company can start, send and approve payments, change payees' bank details, book transactions and manage the team, walks the payment approval rules band by band for each proposer, and c…
  • orla-recipe-bank-eyes-checkRead a business's own bank statement the way the bank's reviewers might, before they ask: lists the payments a bank may ask about and, for each one, the document that explains it or 'not found'. Works…
  • orla-recipe-bank-request-replyAnswer a bank's or payment provider's request for information about business account activity (source of funds, purpose of a payment, a new beneficiary, supporting documents): lists the bank's questio…
  • orla-recipe-bill-vs-contractChecks supplier bills against what was agreed in the contract before they are paid: unit prices against the contract prices and any price review clause, extra charges, the arithmetic of lines, tax and…
  • orla-recipe-bills-dueBills due this week and what can wait: which supplier bills to pay now against the cash on hand and a minimum balance the person sets, which can wait and what waiting costs according to the data, plus…
View all plugins

Small Business

Pre-built small business workflows to help you run and grow your business. Supports a majority of the tools you already use. You approve every step that touches money or customers. Install and then ask Claude to help you get onboarded.

Add Small Business in Claude (opens in new tab)

Notion

Auto-connect

Connect your Notion workspace to search, update, and power workflows across tools

Add Notion in Claude (opens in new tab)

Stripe

Payment processing and financial infrastructure tools

Add Stripe in Claude (opens in new tab)

Retiring January 2027. Send QuickBooks invoices, estimates, payment links; get reports, bills, customers, leads, payroll, benchmarks and loans. Move to Intuit QuickBooks to keep working in Claude.

Add [Retiring] Intuit QuickBooks in Claude (opens in new tab)

Google Drive

Search, read, and upload files instantly

Add Google Drive in Claude (opens in new tab)

Microsoft 365

Access SharePoint, OneDrive, Outlook, and Teams directly in Claude

Add Microsoft 365 in Claude (opens in new tab)