Orshot

Make videos, social posts, carousels, ads and PDFs from Orshot templates, then post and schedule them. Works with the Orshot connector (https://mcp.orshot.com/mcp): add it and sign in so the skills can design, render and post.

Other plugins

Frontend Design

Frontend design skill for UI/UX implementation

Superpowers

Core skills library for Claude Code: TDD, debugging, collaboration patterns, and proven techniques

Code Review

Automated code review for pull requests using multiple specialized agents with confidence-based scoring

Context7

Upstash Context7 MCP server for up-to-date documentation lookup. Connects to Context7's hosted remote MCP server (https://mcp.context7.com/mcp) — no local Node.js or npx required — to pull version-specific documentation and code examples directly from source repositories into your LLM context. Authenticate with Context7 when prompted.

Code Simplifier

Agent that simplifies and refines code for clarity, consistency, and maintainability while preserving functionality

Playwright

Browser automation and end-to-end testing MCP server by Microsoft. Enables Claude to interact with web pages, take screenshots, fill forms, click elements, and perform automated browser testing workflows.