Orshot

Automate Videos, PDFs and Images from templates for marketing, post to social platforms, and track and grow engagement

Add to Claude
(opens in new tab)

Orshot is an API for automated image, PDF and video generation from templates. Design a template once in the Orshot studio (or via Claude), then render on-brand images, PDFs and videos from it with new data.

With the Orshot connector, Claude works across your whole template workflow:

- Create and refine studio templates from a brief, with interactive inline previews

- Render any template with your data: OG images, ad creatives, certificates, invoices, carousels, reels

- Render true video: per-element animations and transitions, soundtracks from your brand kit, and free motion previews before you spend a render

- Start instantly with ready-made utility templates: tweet screenshots, website captures, bar and comparison charts, app store screenshots, phone mockups, background removal and more, no design needed

- Resize one design to every social format in a single call with Smart Resize

- Batch render personalized variations, like certificates for a list of names

- Pull free stock photos and video straight into your designs

- Keep everything on brand with your brand kit: colors, fonts, images, videos and audio

- Organize templates in folders, share them with your team, and switch between client workspaces

- Mint signed dynamic URLs for OG images and embeds

- Draft, schedule and publish social posts, learn your best time to post from your own engagement data, and read back reach and engagement analytics

- Build and run automation workflows that keep producing content on a schedule

Rendering is deterministic template rendering: your template plus your data produces the same output every time. Every action happens in your own Orshot workspace, isolated to your account via OAuth.

Getting started takes a minute: connect, authorize with your Orshot account (100 free credits every month, no credit card needed) and ask Claude to list your templates or render your first image.

Tools

  • orshot_add_brand_color
  • orshot_auth_status
  • orshot_batch_render
  • orshot_batch_render_template
  • orshot_configure_embed
  • orshot_confirm_image_upload
  • orshot_confirm_upload
  • orshot_create_dynamic_url
  • orshot_create_image_upload_url
  • orshot_create_template_design
  • orshot_create_template_folder
  • orshot_create_upload_url
  • orshot_create_workflow
  • orshot_delete_brand_audio
  • orshot_delete_brand_color
  • orshot_delete_brand_font
  • orshot_delete_brand_image
  • orshot_delete_brand_video
  • orshot_delete_dynamic_url
  • orshot_delete_template
  • orshot_delete_template_folder
  • orshot_delete_workflow
  • orshot_discard_social_post
  • orshot_duplicate_template

Only use plugins from developers you trust. Anthropic does not control which tools developers make available and cannot verify that they will work as intended or that they won’t change.

View all plugins

Canva

Auto-connect

Search, create, autofill, and export Canva designs

Add Canva in Claude (opens in new tab)

Figma

Auto-connect

Generate diagrams and better code from Figma context

Add Figma in Claude (opens in new tab)

Frontend Design

Frontend design skill for UI/UX implementation

Add Frontend Design in Claude (opens in new tab)

HubSpot

Auto-connect

CRM context for every answer, insight, and action

Add HubSpot in Claude (opens in new tab)

Adobe

Design, combine, and edit with Adobe pro tools

Add Adobe in Claude (opens in new tab)

Design

Accelerate design workflows — critique, design system management, UX writing, accessibility audits, research synthesis, and dev handoff. From exploration to pixel-perfect specs.

Add Design in Claude (opens in new tab)