ORTEX

Better data. Better decisions. ORTEX's proprietary stock and financial data inside Claude, led by short interest: how heavily a stock is shorted, what it costs to borrow, days to cover and shares left to borrow, plus the ORTEX short score. Also options data, stock scores and peers, fundamentals, prices, earnings and macro calendars, US Congress trades and ETF data. A bundled analyst skill shows Claude how to read short-selling signals together. Read-only: ORTEX never places trades or moves

Add to Claude
(opens in new tab)
  • Developer tierVerified plugins come from developers whose identity Anthropic has verified. Learn more. Verified
  • Made by ORTEX
  • Categories Finance, APIs, Finances

What’s included

  • OrtexConnects to mcp.ortex.com

  • get-startedIntroduce the ORTEX plugin. Use when the user has just added ORTEX, asks what ORTEX can do here, what data is available, or how to start using it.
  • ortex-short-analysisMethodology for reading short interest, short-squeeze risk, cost-to-borrow and securities-lending signals using ORTEX data. Use whenever the user asks how heavily a stock is shorted, about short-squee…
View all plugins

Small Business

Pre-built small business workflows to help you run and grow your business. Supports a majority of the tools you already use. You approve every step that touches money or customers. Install and then ask Claude to help you get onboarded.

Add Small Business in Claude (opens in new tab)

Stripe

Payment processing and financial infrastructure tools

Add Stripe in Claude (opens in new tab)

LSEG

Price bonds, analyze yield curves, evaluate FX carry trades, value options, and build macro dashboards using LSEG financial data and analytics.

Add LSEG in Claude (opens in new tab)

FXMacroData

Official economic data, release calendars and actual release times, with source-linked charts, release replays and FX backtests.

Add FXMacroData in Claude (opens in new tab)

Windsor.ai for Finance

New

Report on payments, subscriptions and accounting from Claude through Windsor.ai: QuickBooks, Xero, Stripe, PayPal, Chargebee and Braintree. Ask about revenue, refunds, fees, payouts, MRR and churn, unpaid and overdue invoices, and expenses by category. Create, import, update, recategorize, void and delete QuickBooks transactions, and create Stripe customers and subscriptions.

Add Windsor.ai for Finance in Claude (opens in new tab)

Retiring January 2027. Send QuickBooks invoices, estimates, payment links; get reports, bills, customers, leads, payroll, benchmarks and loans. Move to Intuit QuickBooks to keep working in Claude.

Add [Retiring] Intuit QuickBooks in Claude (opens in new tab)