Ory Agent Plugin

Ory plugin for Claude Code: scaffolding skills, a local Ory instance, and authentication, authorization, and audit for every tool call

Add to Claude
(opens in new tab)

What’s included

  • Ory Claude MCPRuns on your computer

  • ory-auth-setupSet up a complete authentication system using Ory Network with Ory Elements as the UI layer. Use whenever the user wants to add login, registration, account recovery, email verification, account setti…
  • ory-build-agentBuild your own AI agent that authenticates the user, authorizes every tool call against Ory Permissions, and records structured activity — by dropping `@ory/argus` directly into the Claude Agent SDK,…
  • ory-build-integrationWire an Ory Network integration into your own application using the ory/integrates template patterns. Use when the user wants to add an Ory integration to their app — an Action webhook handler that fi…
  • ory-contribute-integrationAuthor a new Ory Network integration as a contribution to the public ory/integrates repository. Use when the user wants to contribute an integration back to Ory, add an entry to the Ory integrations r…
  • ory-e2b-sandboxScaffold an E2B (e2b.dev) sandbox template that boots with @ory/claude-code preinstalled, so every Claude/Codex/Gemini/OpenClaw/OpenCode session running inside the sandbox is gated by Ory auth and per…
  • ory-local-devRun a local Ory stack (Kratos identity, Keto permissions, Hydra OAuth2, gateway on :4000) for building and testing an authentication application without an Ory Network project. Use whenever the user w…

  • /local-down
  • /local-up
  • /temporal-up

  • PermissionRequestRuns when Claude asks for permission
  • PostToolUseRuns after a tool call
  • PostToolUseFailureRuns after a tool call fails
  • PreToolUseRuns before a tool call
  • SessionEndRuns when a session ends
  • SessionStartRuns when a session starts
View all plugins

Supabase

Auto-connect

Manage databases, authentication, and storage

Add Supabase in Claude (opens in new tab)

Cloudflare

Build websites and applications, and manage your Cloudflare account

Add Cloudflare in Claude (opens in new tab)

Superpowers

Core skills library for Claude Code: TDD, debugging, collaboration patterns, and proven techniques

Add Superpowers in Claude (opens in new tab)

Vercel

Auto-connect

Analyze, debug, and manage projects and deployments

Add Vercel in Claude (opens in new tab)

Playwright

Browser automation and end-to-end testing MCP server by Microsoft. Enables Claude to interact with web pages, take screenshots, fill forms, click elements, and perform automated browser testing workflows.

Add Playwright in Claude (opens in new tab)

Netlify

Create, deploy, manage, and secure websites on Netlify.

Add Netlify in Claude (opens in new tab)