Otter.ai

Unlock your meeting intelligence

Add to Claude
(opens in new tab)

Otter's MCP Server integrates with Otter.ai's meeting intelligence platform, enabling users to search meeting transcripts, retrieve conversation records, and extract insights. It provides tools to find meetings by date, participants, or topics, and access full transcripts, summaries, and action items. This helps teams review past discussions and prepare for meetings without leaving Claude.

Tools

  • get_user_info
  • search
  • fetch

Only use plugins from developers you trust. Anthropic does not control which tools developers make available and cannot verify that they will work as intended or that they won’t change.

View all plugins

Notion

Auto-connect

Connect your Notion workspace to search, update, and power workflows across tools

By Notion

Add Notion in Claude (opens in new tab)

Granola

Auto-connect

The AI notepad for meetings, now in Claude. Ask about your notes, transcripts and meeting context.

By Granola

Add Granola in Claude (opens in new tab)

Zoom for Claude

Auto-connect

Search, recap, and act on your Zoom meetings

By Zoom

Add Zoom for Claude in Claude (opens in new tab)

Wispr Flow

Auto-connect

Your meetings, notes, and tasks from Wispr Flow — now native context for Claude.

By Wispr Flow

Add Wispr Flow in Claude (opens in new tab)

Your meeting notes, transcripts, and context – now part of every Claude conversation

By Fathom

Add Fathom – Your Meeting Intelligence Layer in Claude (opens in new tab)

Plaud

Search and extract insights from your Plaud recordings.

By Plaud

Add Plaud in Claude (opens in new tab)