Otto Travel

Plan, book, and manage business travel

Add to Claude
(opens in new tab)

Book business flights and hotels right inside Claude. Otto searches, compares, and completes the booking in the conversation, then handles the changes when plans shift.

- **Plans changed?** Reschedule or rebook a flight, extend a hotel stay by a night, or cancel, all by asking.

- **Loyalty numbers added automatically** to every reservation.

- **Remembers how you travel:** tell Otto your seat, cabin, airline, or hotel brand once, and it saves them for future searches.

- **Trip details on demand:** flight times, hotel addresses, confirmation numbers.

**Try asking:**

- "Ask Otto to book me SFO to JFK Tuesday morning, aisle seat, under $600"

- "Otto, extend my Chicago hotel one more night"

- "Have Otto move my Thursday flight to Friday"

- "Otto, get me a midsize rental car at O'Hare Tuesday through Thursday"

Tools

  • read_skill
  • search_flights
  • query_flights
  • book_flight
  • search_hotels
  • get_hotel_rooms
  • book_hotel
  • get_bookings
  • cancel_booking
  • task_status
  • read_preferences
  • write_preference
  • read_loyalty_programs
  • write_loyalty_program
  • search_cars
  • book_car
  • get_booking_detail

Only use plugins from developers you trust. Anthropic does not control which tools developers make available and cannot verify that they will work as intended or that they won’t change.

View all plugins

Booking.com

Find hotels, homes and more

By Booking BV

Add Booking.com in Claude (opens in new tab)

Expedia

Plan travel: search flights and hotels with real-time prices and maps

By Expedia Group

Add Expedia in Claude (opens in new tab)

Kiwi.com

Search flights in Claude

By Kiwi.com

Add Kiwi.com in Claude (opens in new tab)

AccuWeather®

Hyper-local forecasts & alerts

By AccuWeather Inc.

Add AccuWeather® in Claude (opens in new tab)

lastminute.com

Search, compare and book flights, dynamic packages (flight + hotel) and hotels across global airlines and hotel suppliers.

By lastminute.com

Add lastminute.com in Claude (opens in new tab)

SlickTrip

Search flights, hotels and seats, then get alerted the moment a price drops.

By SlickTrip

Add SlickTrip in Claude (opens in new tab)