Our World in Data

Agent skills for working with Our World in Data: search published charts, explorers and articles, fetch the data and metadata behind them, embed charts, and cite the original sources. No API key.

Add to Claude
(opens in new tab)

What’s included

owidAgent skills for working with Our World in Data: search published charts, explorers and articles, fetch the data and metadata behind them, embed charts, and cite the original sources. Use whenever a t…Skill
View all plugins

Vercel

Auto-connect

Analyze, debug, and manage projects and deployments

Add Vercel in Claude (opens in new tab)

PubMed

Search biomedical literature from PubMed

Add PubMed in Claude (opens in new tab)

Firecrawl

Search and extract web data

Add Firecrawl in Claude (opens in new tab)

Context7

Up-to-date docs for LLMs and AI code editors

Add Context7 in Claude (opens in new tab)

Stripe

Payment processing and financial infrastructure tools

Add Stripe in Claude (opens in new tab)

Consensus

Explore scientific research

Add Consensus in Claude (opens in new tab)