Outliner

Your Apple Notes, Reminders, Calendar, Contacts, Messages and Mail in Claude, through Outliner Pro on your Mac: the outliner command in Claude Code, the Outliner connector everywhere else

Other plugins

Frontend Design

Frontend design skill for UI/UX implementation

Superpowers

Core skills library for Claude Code: TDD, debugging, collaboration patterns, and proven techniques

Code Review

Automated code review for pull requests using multiple specialized agents with confidence-based scoring

Context7

Upstash Context7 MCP server for up-to-date documentation lookup. Connects to Context7's hosted remote MCP server (https://mcp.context7.com/mcp) — no local Node.js or npx required — to pull version-specific documentation and code examples directly from source repositories into your LLM context. Authenticate with Context7 when prompted.

Code Simplifier

Agent that simplifies and refines code for clarity, consistency, and maintainability while preserving functionality

Playwright

Browser automation and end-to-end testing MCP server by Microsoft. Enables Claude to interact with web pages, take screenshots, fill forms, click elements, and perform automated browser testing workflows.