Output.ai

Workflow development tools

  • Install in
  • Plugin source View source
  • Installs 792

Output.ai workflow development toolkit for Claude Code. Adds 5 specialist agents (planner, builder, debugger, prompt writer, quality reviewer), 40+ slash-command skills covering scaffolding, debugging, evaluation, and credential management, plus a SessionStart hook that auto-loads Output SDK conventions so Claude understands the framework before the first prompt.

Other plugins

Frontend Design

Frontend design skill for UI/UX implementation

Superpowers

Core skills library for Claude Code: TDD, debugging, collaboration patterns, and proven techniques

Code Review

Automated code review for pull requests using multiple specialized agents with confidence-based scoring

Context7

Upstash Context7 MCP server for up-to-date documentation lookup. Connects to Context7's hosted remote MCP server (https://mcp.context7.com/mcp) — no local Node.js or npx required — to pull version-specific documentation and code examples directly from source repositories into your LLM context. Authenticate with Context7 when prompted.

Code Simplifier

Agent that simplifies and refines code for clarity, consistency, and maintainability while preserving functionality

Playwright

Browser automation and end-to-end testing MCP server by Microsoft. Enables Claude to interact with web pages, take screenshots, fill forms, click elements, and perform automated browser testing workflows.