Outreach

Unleash your team's best performance with Outreach AI

Add to Claude
(opens in new tab)

Bring Outreach knowledge and actions into Claude so your teams can move faster, combine insights across systems, and complete advanced revenue tasks without switching tools. Outreach is an end-to-end AI Revenue Platform for all go-to-market teams. By embedding agentic AI across every revenue workflow, Outreach increases sales productivity, boosts pipeline, and gives leaders the visibility and predictability they need to grow revenue at scale.

Tools

  • fetch_kaia_meetings
  • emails_search
  • sequence_search_by_name
  • prospect_get_by_id
  • prospect_search_by_name
  • prospect_search_by_ext_id
  • account_get_by_id
  • account_search_by_name
  • account_search_by_ext_id
  • opportunity_get_by_id
  • opportunity_search_by_name
  • opportunity_search_by_ext_id
  • user_get_by_id
  • user_search_by_nam
  • user_search_by_ext_id

Only use plugins from developers you trust. Anthropic does not control which tools developers make available and cannot verify that they will work as intended or that they won’t change.

View all plugins

HubSpot

Auto-connect

CRM context for every answer, insight, and action

By HubSpot

Add HubSpot in Claude (opens in new tab)

Apollo.io

Auto-connect

Find leads by hiring and funding signals, enrich contacts, and manage outreach sequences

By Apollo.io

Add Apollo.io in Claude (opens in new tab)

Gmail

Draft replies, summarize threads, & search your inbox

By Google

Add Gmail in Claude (opens in new tab)

Microsoft 365

Access SharePoint, OneDrive, Outlook, and Teams directly in Claude

By Anthropic

Add Microsoft 365 in Claude (opens in new tab)

Slack

Auto-connect

Send messages, create canvases, and fetch Slack data

By Slack

Add Slack in Claude (opens in new tab)

Shopify

Build, manage, and analyze your Shopify store

By Shopify

Add Shopify in Claude (opens in new tab)