Overstappen.nl

Vergelijk en bespaar op je vaste lasten

Add to Claude
(opens in new tab)

Overstappen.nl helpt je Nederlandse energiecontracten rechtstreeks in je chat te vergelijken. Vraag naar de voordeligste energieleverancier voor jouw verbruik of ontvang een persoonlijk overstapadvies, allemaal zonder de chat te verlaten.\n\nBelangrijkste functies:\n- Vergelijk energietarieven (elektriciteit & gas) van grote Nederlandse leveranciers\n- Ontvang aanbevelingen op maat op basis van je verbruik of behoeften\n- Bekijk interactieve vergelijkingswidgets direct in de chat.

Tools

  • compare-energy

Only use plugins from developers you trust. Anthropic does not control which tools developers make available and cannot verify that they will work as intended or that they won’t change.

View all plugins

Intuit QuickBooks

Categorize bank transactions, reconcile accounts, send invoices, and run reports with QuickBooks in Claude.

By Intuit QuickBooks

Add Intuit QuickBooks in Claude (opens in new tab)

Intuit Accountant Suite

Beta

Categorize, reconcile, close and report on QuickBooks client books, built for accounting and bookkeeping firms.

By Intuit QuickBooks

Add Intuit Accountant Suite in Claude (opens in new tab)

Polywhaler

Whale trades, trade scores and Smart Money rankings for Polymarket and Kalshi, so Claude can research prediction market flow for you.

By Polywhaler

Add Polywhaler in Claude (opens in new tab)

Pennylane

Ask Claude about your Pennylane data: invoices, bank transactions, ledger, financial statements and VAT, read-only.

By Pennylane

Add Pennylane in Claude (opens in new tab)

AnythingMCP

Connect Claude to SAP, weclapp, DATEV, Odoo, Etsy, Shopware, Billbee, Sendcloud, Deutsche Bahn, Telegram, Bundesbank & 180+ business APIs — or turn any REST, SOAP, GraphQL or SQL API into MCP tools.

By helpcode.ai

Add AnythingMCP in Claude (opens in new tab)

Gemini

Connect AI assistants to live crypto markets, prediction markets, your trading accounts, all through our secure read-only plugin

By Gemini Space Station, LLC

Add Gemini in Claude (opens in new tab)