Owkin

Interact with AI agents built for biology. Owkin build AI agents for biology to accelerate drug discovery and de-risk clinical trials. The Owkin connector currently powers HistoPLUS, an agent that transforms H&E slides from the TCGA database into granular, queryable insights. Researchers can use it to quantify distinct cell types, analyze complex spatial tumor microenvironments, and validate hypotheses through cohort-level survival analysis.

Other plugins

Frontend Design

Frontend design skill for UI/UX implementation

Superpowers

Core skills library for Claude Code: TDD, debugging, collaboration patterns, and proven techniques

Code Review

Automated code review for pull requests using multiple specialized agents with confidence-based scoring

Context7

Upstash Context7 MCP server for up-to-date documentation lookup. Connects to Context7's hosted remote MCP server (https://mcp.context7.com/mcp) — no local Node.js or npx required — to pull version-specific documentation and code examples directly from source repositories into your LLM context. Authenticate with Context7 when prompted.

Code Simplifier

Agent that simplifies and refines code for clarity, consistency, and maintainability while preserving functionality

Playwright

Browser automation and end-to-end testing MCP server by Microsoft. Enables Claude to interact with web pages, take screenshots, fill forms, click elements, and perform automated browser testing workflows.