Owkin

Interact with AI agents built for biology

Add to Claude
(opens in new tab)

Owkin build AI agents for biology to accelerate drug discovery and de-risk clinical trials. The Owkin connector currently powers HistoPLUS, an agent that transforms H&E slides from the TCGA database into granular, queryable insights. Researchers can use it to quantify distinct cell types, analyze complex spatial tumor microenvironments, and validate hypotheses through cohort-level survival analysis. Use this connector to bridge the gap between raw biological data and actionable patient stratification, starting with histopathology.

Tools

  • list_cell_types
  • list_cohorts
  • features_description
  • filter_slides
  • get_histomics
  • display_slide_thumbnail
  • survival_analysis
  • histoplus_help

Only use plugins from developers you trust. Anthropic does not control which tools developers make available and cannot verify that they will work as intended or that they won’t change.

View all plugins

PubMed

Search biomedical literature from PubMed

Add PubMed in Claude (opens in new tab)

athletedata

Connect Garmin, WHOOP, Oura, Apple Health and 40+ apps so Claude can analyse your training, sleep and HRV and send workouts straight to your watch.

Add athletedata in Claude (opens in new tab)

Clinical Trials

Access ClinicalTrials.gov data

Add Clinical Trials in Claude (opens in new tab)

OpenAlex

Search 250M+ research papers, citations and authors

Add OpenAlex in Claude (opens in new tab)

Hevy

Hevy is a mobile app for tracking gym workouts. Analyse your workouts, build programs and save them to Hevy.

Add Hevy in Claude (opens in new tab)

Bio Research

Connect to preclinical research tools and databases (literature search, genomics analysis, target prioritization) to accelerate early-stage life sciences R&D

Add Bio Research in Claude (opens in new tab)