Oxford Economics
Access Oxford Economics’ trusted economic analysis and data directly in Claude.
Add to Claude (opens in new tab)The Oxford Economics MCP connector gives Claude access to Oxford Economics’ research, reports, and economic data and forecasts, helping users answer questions about economies, markets, sectors, and regions with trusted insight.
The connector includes two tools: EconomicAnalysis, which provides narrative answers grounded in Oxford Economics reports and research, and EconomicData, which returns numerical economic data and forecasts for single indicators or cross-region comparisons. Use it to generate concise explanations, summaries, report-backed analysis, assumptions, risks, conclusions, and data tables from Oxford Economics sources.
Contact Oxford Economics about upgrading your organisation's account for MCP access: https://www.oxfordeconomics.com/ai-data-solutions/
Tools
- EconomicAnalysis
- EconomicData
Only use plugins from developers you trust. Anthropic does not control which tools developers make available and cannot verify that they will work as intended or that they won’t change.

