Oxylabs Web API

Live web search, page reading and company lookup through the Oxylabs Web API: search results for any country, full pages returned as clean Markdown (JavaScript-rendered ones included), and company profiles.

Add to Claude
(opens in new tab)
  • Developer tierVerified plugins come from developers whose identity Anthropic has verified. Learn more. Verified
  • Made by Oxylabs

What’s included

  • Oxylabs Web APIConnects to mcp.oxylabs.io

  • oxylabs-web-apiSearch the live web and read any web page through the Oxylabs Web API, via its MCP tools. Results ranked for the target country, and full pages returned as clean Markdown, JavaScript-rendered ones inc…
  • oxylabs-web-researchAnswer a question from live web sources with citations, using the Oxylabs Web API to search and then read the pages — results ranked for the target country, and full pages read as clean Markdown. Use…
View all plugins

Shopify

Build, manage, and analyze your Shopify store

Add Shopify in Claude (opens in new tab)

Vercel

Auto-connect

Analyze, debug, and manage projects and deployments

Add Vercel in Claude (opens in new tab)

HubSpot

Auto-connect

CRM context for every answer, insight, and action

Add HubSpot in Claude (opens in new tab)

Firecrawl

Search and extract web data

Add Firecrawl in Claude (opens in new tab)

Context7

Up-to-date docs for LLMs and AI code editors

Add Context7 in Claude (opens in new tab)

Playwright

Browser automation and end-to-end testing MCP server by Microsoft. Enables Claude to interact with web pages, take screenshots, fill forms, click elements, and perform automated browser testing workflows.

Add Playwright in Claude (opens in new tab)