Paddle

Read your Paddle account data and take actions across pricing, billing, and integration workflows.

Add to Claude
(opens in new tab)

The Paddle MCP server is a remote, hosted MCP server. Your agent connects to it over HTTPS, then it can:

* Build and evolve your pricing model, including regional pricing and migrations.

* Investigate failed payments and resolve billing issues.

* Generate reports and analyze revenue, refunds, and transaction patterns.

* Process subscription upgrades, downgrades, pauses, and cancellations.

* Onboard enterprise customers with custom pricing and manual invoicing.

* Generate integration code, configure webhooks, and simulate events for testing.

Tools

  • execute
  • report_missing_tool
  • search
  • show_metrics_chart

Only use plugins from developers you trust. Anthropic does not control which tools developers make available and cannot verify that they will work as intended or that they won’t change.

View all plugins

Supabase

Auto-connect

Manage databases, authentication, and storage

Add Supabase in Claude (opens in new tab)

Cloudflare

Build websites and applications, and manage your Cloudflare account

Add Cloudflare in Claude (opens in new tab)

Notion

Auto-connect

Connect your Notion workspace to search, update, and power workflows across tools

Add Notion in Claude (opens in new tab)

Atlassian

Auto-connect

Search, read and update Jira, Confluence, Bitbucket, Loom and other Atlassian apps with your existing Atlassian permissions.

Add Atlassian in Claude (opens in new tab)

Superpowers

Core skills library for Claude Code: TDD, debugging, collaboration patterns, and proven techniques

Add Superpowers in Claude (opens in new tab)

Shopify

Build, manage, and analyze your Shopify store

Add Shopify in Claude (opens in new tab)