Padlet

Create and manage padlets

Add to Claude
(opens in new tab)

Padlet is a visual board platform used by teachers, students, and teams to collect, organize, and share content on collaborative boards called padlets. The Padlet connector links the user's own Padlet account via OAuth so they can work with their padlets directly in conversation.

With this connector, users can:

- Create padlets and organize them with sections, layouts, wallpapers, and appearance settings.

- Add, edit, arrange, pin, and sort posts, and draw connections between posts on Freeform boards.

- Read, search, and summarize board content, including AI analysis of images, videos, audio, and document attachments.

- Comment on posts and moderate discussion.

- Manage sharing settings by modifying permissions, passwords, collaborators, and email invitations.

- Schedule automations such as timed freezes, and freeze or unfreeze boards on demand.

- Grade student submissions and sync grades to a connected LMS (e.g. Canvas or Schoology) via LTI.

- For school and team library admins: manage membership and invitations, per-role permissions, SSO configuration (OAuth providers and SAML), approved email domains, content safety, and allowed attachment types.

The connector does not yet fully support Padlet's Sandbox (whiteboard) format; it works with Padlet's other board formats.

All actions run against the authenticated user's Padlet account and respect Padlet's permission model — the connector can only see and change what the signed-in user could see and change in Padlet itself. Deletions of posts and sections are soft-deletes that can be restored with a dedicated restore tool, and the small number of irreversible operations (deleting comments, automations, or custom fields, removing collaborators, invitations, or approved domains) are annotated as destructive so the assistant confirms with the user before proceeding.

Tools

  • add_comment_to_post
  • add_library_approved_domain
  • analyze_post_attachments
  • bulk_invite_library_members
  • complete_library_onboarding_step
  • create_automation
  • create_library_saml_connection
  • create_padlet
  • create_padlet_arcade_activity
  • create_post_connection
  • create_posts
  • delete_automations
  • delete_comment
  • delete_custom_fields
  • delete_post_connection
  • freeze_padlet
  • get_comment_url
  • get_current_user_info
  • get_library_approved_domains
  • get_library_attachment_type_settings
  • get_library_content_safety
  • get_library_info
  • get_library_invite_links
  • get_library_oauth_settings

Only use plugins from developers you trust. Anthropic does not control which tools developers make available and cannot verify that they will work as intended or that they won’t change.

View all plugins

Jotform

Create forms, surveys, quizzes & analyze submissions

By Jotform

Add Jotform in Claude (opens in new tab)

OpenAlex

Search 250M+ research papers, citations and authors

By OurResearch

Add OpenAlex in Claude (opens in new tab)

Claude Academy

Search, read, and work through Claude Academy courses and tutorials

By Anthropic

Add Claude Academy in Claude (opens in new tab)

Kahoot!

Create kahoots instantly

By Kahoot! ASA

Add Kahoot! in Claude (opens in new tab)

Learning Commons

K-12 standards, skills, and learning progressions

By Learning Commons

Add Learning Commons in Claude (opens in new tab)

Quizlet

Flashcards, instantly

By Quizlet

Add Quizlet in Claude (opens in new tab)