Page2AI

Convert a public web page URL to clean Markdown for LLM context: headings, code blocks with language hints, tables and tab panels kept, navigation dropped. Pass a query to get only the sections that match. Pages are fetched by the hosted Page2AI server at page2ai.igorsaevets.com, so nothing is installed on your computer.

Other plugins

Frontend Design

Frontend design skill for UI/UX implementation

Superpowers

Core skills library for Claude Code: TDD, debugging, collaboration patterns, and proven techniques

Code Review

Automated code review for pull requests using multiple specialized agents with confidence-based scoring

Context7

Upstash Context7 MCP server for up-to-date documentation lookup. Connects to Context7's hosted remote MCP server (https://mcp.context7.com/mcp) — no local Node.js or npx required — to pull version-specific documentation and code examples directly from source repositories into your LLM context. Authenticate with Context7 when prompted.

Code Simplifier

Agent that simplifies and refines code for clarity, consistency, and maintainability while preserving functionality

Playwright

Browser automation and end-to-end testing MCP server by Microsoft. Enables Claude to interact with web pages, take screenshots, fill forms, click elements, and perform automated browser testing workflows.