PagerDuty Pre-Commit Risk Score

Score pre-commit diffs against PagerDuty incident history and surface deployment risk before you ship.

  • Install in
  • Made by PagerDuty
  • Installs 4,985

Assess pre-commit risk by correlating PagerDuty incident history with your current code changes. The /risk-score command maps your repo to a PagerDuty service, checks for active incidents, analyzes 90 days of incident history, and identifies correlations between areas you're changing and areas that have caused past incidents.

Outputs a structured risk assessment with a 0-5 score, incident context, structural risk signals, and actionable recommendations. Requires a PagerDuty API key.

How to use:

Run /risk-score before committing changes to a production service. The plugin checks if there are active P1/P2 incidents on your service and warns you if your changes touch code related to the ongoing incident, helping you avoid making things worse during an outage.

Run /risk-score after modifying database migration files or authentication code. The plugin identifies structural risk signals in your diff and cross-references them with past incident patterns, surfacing whether similar changes have preceded incidents in the last 90 days.

Run /risk-score on a new repo. The plugin auto-detects your PagerDuty service by matching the repo name, or lets you pick from a list. It caches the mapping so subsequent checks are instant.

View all plugins

Google Drive

Search, read, and upload files instantly

Add Google Drive in Claude (opens in new tab)

Gmail

Draft replies, summarize threads, & search your inbox

Add Gmail in Claude (opens in new tab)

Google Calendar

Manage your schedule and coordinate meetings effortlessly

Add Google Calendar in Claude (opens in new tab)

Microsoft 365

Access SharePoint, OneDrive, Outlook, and Teams directly in Claude

Add Microsoft 365 in Claude (opens in new tab)

Canva

Auto-connect

Search, create, autofill, and export Canva designs

Add Canva in Claude (opens in new tab)

Slack

Auto-connect

Send messages, create canvases, and fetch Slack data

Add Slack in Claude (opens in new tab)