PagerDuty

Official PagerDuty-hosted MCP: Manage incidents, services and on-call schedules

Add to Claude
(opens in new tab)

Manage incidents, create services, schedule overrides, and track on-call rotations with your PagerDuty account

Tools

  • browse_incidents
  • manage_incidents
  • browse_services
  • manage_services
  • browse_schedules
  • manage_schedules
  • browse_teams
  • manage_teams
  • browse_event_orchestrations
  • manage_event_orchestrations
  • browse_alert_grouping
  • manage_alert_grouping
  • browse_status_pages
  • manage_status_pages
  • browse_escalation_policies
  • browse_users
  • browse_change_events
  • browse_activity

Only use plugins from developers you trust. Anthropic does not control which tools developers make available and cannot verify that they will work as intended or that they won’t change.

View all plugins

Supabase

Auto-connect

Manage databases, authentication, and storage

Add Supabase in Claude (opens in new tab)

Vercel

Auto-connect

Analyze, debug, and manage projects and deployments

Add Vercel in Claude (opens in new tab)

Datadog

Auto-connect

Debug and resolve issues using Datadog telemetry

Add Datadog in Claude (opens in new tab)

Sentry

Search, query, and debug errors intelligently

Add Sentry in Claude (opens in new tab)

Atlassian

Auto-connect

Search, read and update Jira, Confluence, Bitbucket, Loom and other Atlassian apps with your existing Atlassian permissions.

Add Atlassian in Claude (opens in new tab)

Superpowers

Core skills library for Claude Code: TDD, debugging, collaboration patterns, and proven techniques

Add Superpowers in Claude (opens in new tab)