pagesjaunes

Find the right local professional in France

Add to Claude
(opens in new tab)

Finding the right professional in France has never been easier. With pagesjaunes in Claude, describe what you need and discover a selection of the most relevant French businesses to help you: tradespeople, restaurants, hotels, shops and services near you. Easily check opening hours, reviews, photos, contact details and practical information to make the right choice quickly. From search to getting in touch, everything happens naturally, without leaving the conversation.

Tools

  • get_business_details_and_phone
  • search_businesses
  • search_businessesId_by_name

Only use plugins from developers you trust. Anthropic does not control which tools developers make available and cannot verify that they will work as intended or that they won’t change.

View all plugins

Wispr Flow

Auto-connect

Your meetings, notes, and tasks from Wispr Flow — now native context for Claude.

Add Wispr Flow in Claude (opens in new tab)

Notion

Auto-connect

Connect your Notion workspace to search, update, and power workflows across tools

Add Notion in Claude (opens in new tab)

Atlassian

Auto-connect

Search, read and update Jira, Confluence, Bitbucket, Loom and other Atlassian apps with your existing Atlassian permissions.

Add Atlassian in Claude (opens in new tab)

Shopify

Build, manage, and analyze your Shopify store

Add Shopify in Claude (opens in new tab)

HubSpot

Auto-connect

CRM context for every answer, insight, and action

Add HubSpot in Claude (opens in new tab)

Linear

Auto-connect

Manage issues, projects & team workflows in Linear

Add Linear in Claude (opens in new tab)