PaidSync

Connects Claude to your own Google Ads, Meta, LinkedIn, TikTok, Microsoft Advertising and other ad accounts, plus GA4, Tag Manager, Search Console and Merchant Center, through the PaidSync connector it brings. Eleven skills: a start-here guide, search terms cleanup, Meta audit, creative fatigue, campaign check, tracking health, waste across channels, what needs attention, results recap, budget pacing and competitor ads. Claude is instructed to change an account only after your yes.

Add to Claude
(opens in new tab)
  • Developer tierVerified plugins come from developers whose identity Anthropic has verified. Learn more. Verified
  • Made by PaidSync
  • Categories Marketing, APIs, Finances

What’s included

  • PaidsyncConnects to mcp.paidsync.ai

  • budget-pacingUse when someone asks if they will overspend the monthly budget, about pacing, where to add or move budget, which channel is worth it, whether to scale, a spend cap or alert, or a promo budget. Reads…
  • campaign-checkUse when a campaign is not spending or has 0 impressions, an ad was disapproved, an account is suspended or a payment failed, or to check a campaign before launch, on any platform. Checks the account…
  • competitor-ads-scanUse when someone asks what competitors are running, for competitor ads, Ad Library research or new ad angles. Reads named competitors' ads in Meta's Ad Library, groups their themes, checks each agains…
  • creative-fatigue-scanUse when someone asks which Meta ads are tired, about creative fatigue, why Meta results slide as frequency climbs, or what creative to brief next. Reads Meta's own fatigue flag and rankings first, co…
  • meta-ads-auditUse for a Meta or Facebook Ads audit, a health check, or taking over a Meta account. Checks account status, the pixel against reported results, attribution windows, structure, delivery, placements, au…
  • paidsyncStart here for any question about the user's own paid ads or ad accounts on Google Ads, Meta (Facebook and Instagram), LinkedIn, TikTok, Microsoft Advertising, Snapchat, Reddit, Pinterest, X or ChatGP…
View all plugins

Small Business

Pre-built small business workflows to help you run and grow your business. Supports a majority of the tools you already use. You approve every step that touches money or customers. Install and then ask Claude to help you get onboarded.

Add Small Business in Claude (opens in new tab)

Schedule posts, analyze, and manage social media with AI

Add Metricool Social Media Management in Claude (opens in new tab)

Windsor.ai

Instagram, Meta Ads, Google Ads, Google Analytics, Google Search Console, Google Business Profile, YouTube, TikTok, LinkedIn & 350+ sources. Report on them and manage ads and posts.

Add Windsor.ai in Claude (opens in new tab)

Stripe

Payment processing and financial infrastructure tools

Add Stripe in Claude (opens in new tab)

Windsor.ai for Social Media

Analyze and post organic social content across Instagram, Facebook, TikTok, YouTube, LinkedIn, Threads and Google Business Profile. Reply to comments and reviews, update videos and listings.

Add Windsor.ai for Social Media in Claude (opens in new tab)

Retiring January 2027. Send QuickBooks invoices, estimates, payment links; get reports, bills, customers, leads, payroll, benchmarks and loans. Move to Intuit QuickBooks to keep working in Claude.

Add [Retiring] Intuit QuickBooks in Claude (opens in new tab)