Palmate

Use Palmate from Claude: read your chatbot projects, conversations and statistics, run your WhatsApp templates and campaigns, and ask Palmate for changes as change requests.

Add to Claude
(opens in new tab)

What’s included

  • PalmateConnects to api.palmate.ai

  • palmateUse whenever the user mentions Palmate or their chatbot, live support or WhatsApp business messaging - reading or analysing bot conversations, statistics and reports; WhatsApp templates, contact lists…

  • /change-requestAsk Palmate for a change to your bot or project (a change request)
  • /request-statusCheck the status of your Palmate change requests
View all plugins

ClickUp

Auto-connect

Project management & collaboration for teams & agents

Add ClickUp in Claude (opens in new tab)

Small Business

Pre-built small business workflows to help you run and grow your business. Supports a majority of the tools you already use. You approve every step that touches money or customers. Install and then ask Claude to help you get onboarded.

Add Small Business in Claude (opens in new tab)

Gmail

Draft replies, summarize threads, & search your inbox

Add Gmail in Claude (opens in new tab)

Microsoft 365

Access SharePoint, OneDrive, Outlook, and Teams directly in Claude

Add Microsoft 365 in Claude (opens in new tab)

Slack

Auto-connect

Send messages, create canvases, and fetch Slack data

Add Slack in Claude (opens in new tab)

Atlassian

Auto-connect

Search, read and update Jira, Confluence, Bitbucket, Loom and other Atlassian apps with your existing Atlassian permissions.

Add Atlassian in Claude (opens in new tab)