Secure AI Agents

Secure AI agent access with identity-first controls.

Add to Claude
(opens in new tab)

Idira Secure AI Agents by Palo Alto Networks connects Claude to any MCP server and database through one governed path, the Idira Identity Broker. Your security team registers each MCP server or database in Idira once, from Idira's curated catalog or from your own environment, and Claude reaches it through the broker. Every request is tied to the signed-in user and the agent, checked against a deny-by-default policy down to the individual tool, and recorded in the audit log. Idira handles sign-in and holds the credentials(PAT, OAuth, API-key), so nothing sensitive sits in Claude's configuration or on a user's laptop.

Tools

  • list_database_targets
  • run_query

Only use plugins from developers you trust. Anthropic does not control which tools developers make available and cannot verify that they will work as intended or that they won’t change.

View all plugins

Wispr Flow

Auto-connect

Your meetings, notes, and tasks from Wispr Flow — now native context for Claude.

By Wispr Flow

Add Wispr Flow in Claude (opens in new tab)

Notion

Auto-connect

Connect your Notion workspace to search, update, and power workflows across tools

By Notion

Add Notion in Claude (opens in new tab)

Atlassian

Auto-connect

Search, read and update Jira, Confluence, Bitbucket, Loom and other Atlassian apps with your existing Atlassian permissions.

By Atlassian

Add Atlassian in Claude (opens in new tab)

HubSpot

Auto-connect

CRM context for every answer, insight, and action

By HubSpot

Add HubSpot in Claude (opens in new tab)

Linear

Auto-connect

Manage issues, projects & team workflows in Linear

By Linear (Linear Orbit, Inc.)

Add Linear in Claude (opens in new tab)

Granola

Auto-connect

The AI notepad for meetings, now in Claude. Ask about your notes, transcripts and meeting context.

By Granola

Add Granola in Claude (opens in new tab)