PandaDoc

Create proposals, quotes, contracts and NDAs, send them for e-signature (eSign) and track who has signed, right from your AI assistant. Official PandaDoc MCP server plus ready-made skills for NDAs, quotes, approvals, follow-ups, renewals and contract registers.

Add to Claude
(opens in new tab)

What’s included

  • pandadoc-contract-registerBuild a register of signed contracts with their key terms — counterparty, dates, value and negotiated provisions — from PandaDoc's extracted metadata, labelled with how confident each value is. Use wh…
  • pandadoc-documentationAnswer PandaDoc product and developer questions from the current Help Center and developer documentation. Use when someone asks how a PandaDoc feature works, how to configure it, or how the API, SDK,…
  • pandadoc-engagement-trackerTrack per-recipient signing progress across documents that are out — who has signed, who has not, in what order, and which documents have stalled — and, on request, remind or fix signers. Use when som…
  • pandadoc-followup-listSweep documents that are still out for signature, rank them by how long they have been waiting and what they are worth, and draft a follow-up message for each, then send them as PandaDoc reminders onc…
  • pandadoc-html-designDesign a PandaDoc document or template as HTML and check that it converts into editable content. Fix every error and warning that the check returns, then create the document or template from the clean…
  • pandadoc-renewal-radarDigest of signed contracts approaching renewal or expiry, with counterparty, value and days remaining. Reads the extracted renewal fields (renewal action deadline, term lengths, renewal type, opt-out…
  • pandadoc-signing-velocityBuild a signing pipeline report — status counts, average time to sign, value in flight, and documents that are stuck. Computed client-side with the sample size and method stated. Use when someone want…

  • SessionStartRuns when a session starts
View all plugins

Atlassian

Auto-connect

Search, read and update Jira, Confluence, Bitbucket, Loom and other Atlassian apps with your existing Atlassian permissions.

Add Atlassian in Claude (opens in new tab)

HubSpot

Auto-connect

CRM context for every answer, insight, and action

Add HubSpot in Claude (opens in new tab)

Linear

Auto-connect

Manage issues, projects & team workflows in Linear

Add Linear in Claude (opens in new tab)

ClickUp

Auto-connect

Project management & collaboration for teams & agents

Add ClickUp in Claude (opens in new tab)

monday.com

Auto-connect

monday.com project management & CRM for projects, tasks, portfolios, boards, workflows, milestones, dependencies, forms, dashboards, cross-project portfolio status, and critical paths.

Add monday.com in Claude (opens in new tab)

Small Business

Pre-built small business workflows to help you run and grow your business. Supports a majority of the tools you already use. You approve every step that touches money or customers. Install and then ask Claude to help you get onboarded.

Add Small Business in Claude (opens in new tab)