PandaDoc

Create, send, sign and track documents

Add to Claude
(opens in new tab)

PandaDoc lets you create, send, and track documents for signature directly from your Claude conversation. Ask Claude to prepare an NDA from your existing templates, send a proposal to a client, check which contracts are still waiting to be signed, or pull the complete audit trail for any document. Connect your PandaDoc account to manage your entire document workflow without leaving the conversation.

Tools

  • pandadoc_documents_create
  • pandadoc_documents_create_from_markdown
  • pandadoc_documents_update
  • pandadoc_documents_send
  • pandadoc_documents_status_get
  • pandadoc_documents_status_change
  • pandadoc_documents_details_get
  • pandadoc_documents_summary_get
  • pandadoc_documents_content_get
  • pandadoc_documents_list
  • pandadoc_documents_search

Only use plugins from developers you trust. Anthropic does not control which tools developers make available and cannot verify that they will work as intended or that they won’t change.

View all plugins

Google Drive

Search, read, and upload files instantly

By Google

Add Google Drive in Claude (opens in new tab)

Microsoft 365

Access SharePoint, OneDrive, Outlook, and Teams directly in Claude

By Anthropic

Add Microsoft 365 in Claude (opens in new tab)

Slack

Auto-connect

Send messages, create canvases, and fetch Slack data

By Slack

Add Slack in Claude (opens in new tab)

Notion

Auto-connect

Connect your Notion workspace to search, update, and power workflows across tools

By Notion

Add Notion in Claude (opens in new tab)

Atlassian

Auto-connect

Search, read and update Jira, Confluence, Bitbucket, Loom and other Atlassian apps with your existing Atlassian permissions.

By Atlassian

Add Atlassian in Claude (opens in new tab)

Linear

Auto-connect

Manage issues, projects & team workflows in Linear

By Linear (Linear Orbit, Inc.)

Add Linear in Claude (opens in new tab)