PanOS MCP

Control Palo Alto Networks PA-Series firewalls and Panorama with AI. 117 tools across 16 modules: security policies, NAT, objects, VPN, logs, WildFire, GlobalProtect, decryption, and more. Supports staged commits and read-only inspection. For multi-firewall setups use the CLI mode — see github.com/apius-tech/Palo-MCP.

Add to Claude
(opens in new tab)

Control Palo Alto Networks PA-Series firewalls and Panorama with AI. 117 tools across 16 modules: security policies, NAT, objects, VPN, logs, WildFire, GlobalProtect, decryption, and more. Supports staged commits and read-only inspection. For multi-firewall setups use the CLI mode — see github.com/apius-tech/Palo-MCP.

Tools

  • get_firewall_info
  • get_ha_status
  • get_active_sessions
  • get_system_resources
  • get_interfaces
  • get_zones
  • get_routing_table
  • get_arp_table
  • get_vlans
  • get_dhcp_leases
  • get_dns_proxy
  • get_static_routes
  • add_static_route
  • delete_static_route
  • get_security_rules
  • get_security_profiles
  • get_security_profile_groups
  • get_pbf_rules
  • get_dos_profiles
  • get_qos_rules
  • get_address_objects
  • get_address_groups
  • get_service_objects
  • get_service_groups

Only use plugins from developers you trust. Anthropic does not control which tools developers make available and cannot verify that they will work as intended or that they won’t change.

View all plugins

Google Drive

Search, read, and upload files instantly

By Google

Add Google Drive in Claude (opens in new tab)

Gmail

Draft replies, summarize threads, & search your inbox

By Google

Add Gmail in Claude (opens in new tab)

Google Calendar

Manage your schedule and coordinate meetings effortlessly

By Google

Add Google Calendar in Claude (opens in new tab)

Microsoft 365

Access SharePoint, OneDrive, Outlook, and Teams directly in Claude

By Anthropic

Add Microsoft 365 in Claude (opens in new tab)

Canva

Auto-connect

Search, create, autofill, and export Canva designs

By Canva

Add Canva in Claude (opens in new tab)

Slack

Auto-connect

Send messages, create canvases, and fetch Slack data

By Slack

Add Slack in Claude (opens in new tab)