Paperform

Create beautiful forms that do more. Take payments and bookings, get documents signed, automate what happens next and analyse the responses.

Add to Claude
(opens in new tab)

What’s included

  • PaperformConnects to api.paperform.app

  • build-a-formBuild a new Paperform form from a description, refine it, publish it after confirmation and share the live link. Use when the user says "make me a form", "build a survey", "create a signup/contact/fee…
  • build-a-workflowBuild a Stepper workflow that acts on a trigger (a new form submission, a schedule, a webhook or an app event), test its steps, and publish it after confirmation. Use when the user says "when someone…
  • client-onboardingSet up a client onboarding flow across Paperform, Stepper and Papersign - an intake form, a workflow that records each new client in another app, and an agreement sent for signature. Use when the user…
  • document-to-formTurn an uploaded PDF, document or pasted text into an online Paperform form. Use when the user says "turn this PDF into a form", "make this paper form online", "convert this document/questionnaire int…
  • event-registration-with-paymentBuild an event or workshop registration form that collects attendee details and takes payment, then publish it after confirmation. Use when the user says "registration form with payment", "sell ticket…
  • send-for-signaturePrepare a Papersign document from a template and send it for e-signature only after explicit confirmation. Use when the user says "send this for signature", "get this contract signed", "send an agreem…
  • summarise-responsesFind a form's submissions, filter them (for example by date) and summarise what respondents said, with counts taken only from the data. Use when the user says "summarise responses", "what did people s…
View all plugins

Small Business

Pre-built small business workflows to help you run and grow your business. Supports a majority of the tools you already use. You approve every step that touches money or customers. Install and then ask Claude to help you get onboarded.

Add Small Business in Claude (opens in new tab)

Atlassian

Auto-connect

Search, read and update Jira, Confluence, Bitbucket, Loom and other Atlassian apps with your existing Atlassian permissions.

Add Atlassian in Claude (opens in new tab)

Linear

Auto-connect

Manage issues, projects & team workflows in Linear

Add Linear in Claude (opens in new tab)

ClickUp

Auto-connect

Project management & collaboration for teams & agents

Add ClickUp in Claude (opens in new tab)

monday.com

Auto-connect

monday.com project management & CRM for projects, tasks, portfolios, boards, workflows, milestones, dependencies, forms, dashboards, cross-project portfolio status, and critical paths.

Add monday.com in Claude (opens in new tab)

Google Drive

Search, read, and upload files instantly

Add Google Drive in Claude (opens in new tab)