Papermark

Manage your data rooms and tracked documents from Claude

Add to Claude
(opens in new tab)

Connect Claude to your Papermark data room, the secure workspace where modern deal teams manage the documents that matter most.

Use natural language to create data room structures, upload documents and new versions, generate secure share links with expiration dates, NDAs, and dynamic watermarks, search across files, and review page-level analytics to see exactly what buyers and investors are reading.

No context switching. No security compromises.

Built for private equity, finance teams, venture capital, and founders, Papermark is SOC 2 Type II and ISO 27001 certified.

Tools

  • add_document_version
  • attach_dataroom_document
  • create_dataroom
  • create_dataroom_folder
  • create_folder
  • create_link
  • delete_dataroom
  • delete_dataroom_folder
  • delete_document
  • delete_folder
  • delete_link
  • detach_dataroom_document
  • get_dataroom
  • get_dataroom_analytics
  • get_dataroom_folder
  • get_document
  • get_document_analytics
  • get_document_version
  • get_folder
  • get_link
  • get_link_analytics
  • get_view_analytics
  • get_visitor
  • list_dataroom_documents

Only use plugins from developers you trust. Anthropic does not control which tools developers make available and cannot verify that they will work as intended or that they won’t change.

View all plugins

Wispr Flow

Auto-connect

Your meetings, notes, and tasks from Wispr Flow — now native context for Claude.

By Wispr Flow

Add Wispr Flow in Claude (opens in new tab)

Notion

Auto-connect

Connect your Notion workspace to search, update, and power workflows across tools

By Notion

Add Notion in Claude (opens in new tab)

Atlassian

Auto-connect

Search, read and update Jira, Confluence, Bitbucket, Loom and other Atlassian apps with your existing Atlassian permissions.

By Atlassian

Add Atlassian in Claude (opens in new tab)

HubSpot

Auto-connect

CRM context for every answer, insight, and action

By HubSpot

Add HubSpot in Claude (opens in new tab)

Linear

Auto-connect

Manage issues, projects & team workflows in Linear

By Linear (Linear Orbit, Inc.)

Add Linear in Claude (opens in new tab)

Granola

Auto-connect

The AI notepad for meetings, now in Claude. Ask about your notes, transcripts and meeting context.

By Granola

Add Granola in Claude (opens in new tab)