PaperOffice

Built for companies. Ready for AI agents. The headless DMS for Claude: search, read, extract, approve, send for signing and archive documents in your own account, with your permissions.

Add to Claude
(opens in new tab)

Built for companies. Ready for AI agents.

PaperOffice is the headless DMS for Claude. Connect your company account, and Claude works with your business documents: invoices, contracts, delivery notes, HR files, scans and phone photos. No uploads into the chat. Your documents stay in PaperOffice, and Claude works on them in place, with more than 300 tools as a complete documents operations layer.

Try asking Claude:

• "Which supplier invoices are due this month?"

• "Find our lease agreement and tell me the last day for notice."

• "Check this delivery note against the order."

• "Start our approval workflow for the new invoices."

• "Redact the personal data in these HR files before I share them."

What Claude can do for you:

• Find documents by what they say, scans included: full text, OCR, meaning and entities.

• Read text and extracted fields, each value with its place in the original document.

• Import and classify documents, run AI-OCR on print, tables and handwriting, manage versions.

• Start workflows, send documents to human review, request e-signatures, place legal holds.

• Redact personal data, translate, convert, merge and compress PDFs.

• Get overviews of document volumes, due dates, finances and audit findings.

• Validate VAT IDs, addresses, email addresses and phone numbers.

Safe by design: Claude signs in with OAuth and acts only as you, with your existing permissions and workspace rules. Every tool is labelled as read-only, writing, or deleting and sending, so changes can require your confirmation. Signatures stay with people: Claude sends the signing request, and the signer signs on the signing page with an SMS code.

Your documents are stored in PaperOffice's own EU data center or on your own NAS or server (BYOS). PaperOffice holds ISO 27001 and SOC 2 Type II.

Claude provides the intelligence. PaperOffice provides the document infrastructure behind it.

Tools

  • po_aiocr_analyze
  • po_analytics_audit_center_get
  • po_analytics_contacts_financial_get
  • po_analytics_contacts_stats_get
  • po_analytics_distribution_get
  • po_analytics_document_activity_get
  • po_analytics_due_dates_get
  • po_analytics_financial_flow_get
  • po_analytics_financial_overdue_get
  • po_analytics_financial_summary_get
  • po_analytics_heatmap_get
  • po_analytics_meta_fields_get
  • po_analytics_overview_get
  • po_analytics_trends_get
  • po_analytics_user_activity_get
  • po_anonymization_anonymize
  • po_anonymization_pii_detect
  • po_anonymization_redaction_apply
  • po_bi_dashboard_get
  • po_bi_document_stats_get
  • po_bi_field_analysis_get
  • po_bi_trends_get
  • po_bi_workspace_metrics_get
  • po_compliance_activate_worm

Only use plugins from developers you trust. Anthropic does not control which tools developers make available and cannot verify that they will work as intended or that they won’t change.

View all plugins

Notion

Auto-connect

Connect your Notion workspace to search, update, and power workflows across tools

By Notion

Add Notion in Claude (opens in new tab)

Wispr Flow

Auto-connect

Your meetings, notes, and tasks from Wispr Flow — now native context for Claude.

By Wispr Flow

Add Wispr Flow in Claude (opens in new tab)

Google Cloud BigQuery

BigQuery: Advanced analytical insights for agents

By Google

Add Google Cloud BigQuery in Claude (opens in new tab)

Atlassian

Auto-connect

Search, read and update Jira, Confluence, Bitbucket, Loom and other Atlassian apps with your existing Atlassian permissions.

By Atlassian

Add Atlassian in Claude (opens in new tab)

Supabase

Auto-connect

Manage databases, authentication, and storage

By Supabase

Add Supabase in Claude (opens in new tab)

HubSpot

Auto-connect

CRM context for every answer, insight, and action

By HubSpot

Add HubSpot in Claude (opens in new tab)