Papers with Code

Search and read AI/ML papers, find related work and paper lineage, browse tasks, methods, conferences, and organizations, and inspect benchmark leaderboards through the public Papers with Code catalog.

Add to Claude
(opens in new tab)

What’s included

  • PaperswithcodeConnects to paperswithcode.co

  • pwc-mcpPapers With Code MCP tools for searching and reading AI/ML papers, discovering recent and trending research, finding related work and paper lineage, browsing tasks, methods, conferences, organizations…
View all plugins

Superpowers

Core skills library for Claude Code: TDD, debugging, collaboration patterns, and proven techniques

Add Superpowers in Claude (opens in new tab)

ElevenLabs

Manage your ElevenAgents voice agents in your chat

Add ElevenLabs in Claude (opens in new tab)

PubMed

Search biomedical literature from PubMed

Add PubMed in Claude (opens in new tab)

Firecrawl

Search and extract web data

Add Firecrawl in Claude (opens in new tab)

monday.com

Auto-connect

monday.com project management & CRM for projects, tasks, portfolios, boards, workflows, milestones, dependencies, forms, dashboards, cross-project portfolio status, and critical paths.

Add monday.com in Claude (opens in new tab)

Consensus

Explore scientific research

Add Consensus in Claude (opens in new tab)