Parallel

Web search, web research, and web scraping for public pages. Search the web and read pages without an account. Find sources for a fact check or competitor analysis. Use Parallel as a web scraper for data extraction from pricing pages. Fact-check code examples against API docs. Sign in for deep research with citations. CLI skills add data enrichment, FindAll, and web monitoring for company research and market research. Eligible users can search flights and use Shopping for price comparison.

Add to Claude
(opens in new tab)

What’s included

  • migrate-to-parallelMigrate Exa, Tavily, Perplexity, or Firecrawl web-data integrations completely to the appropriate Parallel products while preserving application behavior. Use when replacing these providers' SDKs or R…
  • parallel-apiBuild apps and agents on the Parallel API: Search, Extract, Responses, Task, Decisions and Monitor, through the parallel-web Python and TypeScript SDKs or REST. Use when writing, reviewing or debuggin…
  • parallel-cli-setupInstall or upgrade the Parallel CLI, authenticate, and check the account balance.
  • parallel-data-enrichmentBulk data enrichment. Adds web-sourced fields (CEO names, funding, contact info) to lists of companies, people, or products. Use for enriching CSV files or inline data. Supports multi-turn: pass --pre…
  • parallel-decideCLI-backed decisions grounded in current web evidence. Use when the user asks for a yes/no probability, a choice among named options, or a score on an ordered scale, such as whether it will rain tomor…
  • parallel-deep-researchONLY use when user explicitly says 'deep research', 'exhaustive', 'comprehensive report', or 'thorough investigation'. Slower and more expensive than parallel-web-search. For normal research/lookup re…

  • parallel-subagentRuns parallel-cli commands and returns output. Cannot read files.
View all plugins

Small Business

Pre-built small business workflows to help you run and grow your business. Supports a majority of the tools you already use. You approve every step that touches money or customers. Install and then ask Claude to help you get onboarded.

Add Small Business in Claude (opens in new tab)

Google Drive

Search, read, and upload files instantly

Add Google Drive in Claude (opens in new tab)

Microsoft 365

Access SharePoint, OneDrive, Outlook, and Teams directly in Claude

Add Microsoft 365 in Claude (opens in new tab)

Slack

Auto-connect

Send messages, create canvases, and fetch Slack data

Add Slack in Claude (opens in new tab)

Notion

Auto-connect

Connect your Notion workspace to search, update, and power workflows across tools

Add Notion in Claude (opens in new tab)

Atlassian

Auto-connect

Search, read and update Jira, Confluence, Bitbucket, Loom and other Atlassian apps with your existing Atlassian permissions.

Add Atlassian in Claude (opens in new tab)