Parallel Search

Web search, web research, and web scraping for public pages. Fact-check claims, find sources, and extract quotes from API docs. Get deep research reports with citations to original sources.

Add to Claude
(opens in new tab)

Search the web, read specific pages, and compare sources side by side. Use Parallel for company research, image search, or a web research report with citations. You can also search specialized sources and set up web monitoring to track changes over time.

Try asking Parallel

• Find the original study behind the claim that it takes 66 days to form a habit. What did the researchers actually measure?

• Compare the free plans for Notion and Asana. How many guests does each allow? Cite both pricing pages.

• Find the latest stable Python release. Quote the release date and link to the official announcement.

Search, Fetch, Decisions, and fast image search work without a Parallel account, subject to usage limits. Research, advanced image search, and monitoring require sign-in. Tool availability varies by account and client. Signed-in calls are billed at Parallel’s API rates after any included usage. Each scheduled monitor run is billed.

Tools

  • web_search
  • web_fetch
  • web_research
  • web_decisions
  • find_verticals
  • search_vertical
  • image_search
  • send_feedback
  • web_monitor_create
  • web_monitor_list
  • web_monitor_events
  • web_monitor_cancel

Only use plugins from developers you trust. Anthropic does not control which tools developers make available and cannot verify that they will work as intended or that they won’t change.

View all plugins

Shopify

Build, manage, and analyze your Shopify store

By Shopify

Add Shopify in Claude (opens in new tab)

HubSpot

Auto-connect

CRM context for every answer, insight, and action

By HubSpot

Add HubSpot in Claude (opens in new tab)

Firecrawl

Search and extract web data

By Firecrawl

Add Firecrawl in Claude (opens in new tab)

Netlify

Create, deploy, manage, and secure websites on Netlify.

By Netlify

Add Netlify in Claude (opens in new tab)

Lovable

Auto-connect

Build, iterate, inspect, and deploy Lovable apps

By Lovable

Add Lovable in Claude (opens in new tab)

Gamma

Create presentations, docs, socials, and sites with AI

By Gamma

Add Gamma in Claude (opens in new tab)