Parcel
Anthropic verifiedOrganize your job search. Compare job roles, tailor resumes and cover letters, and prepare for interviews using your saved career profile and job details.
- Made by Simon Ho
Other plugins
Frontend Design
Anthropic verifiedFrontend design skill for UI/UX implementation
Superpowers
Anthropic verifiedCore skills library for Claude Code: TDD, debugging, collaboration patterns, and proven techniques
Code Review
Anthropic verifiedAutomated code review for pull requests using multiple specialized agents with confidence-based scoring
Context7
Anthropic verifiedUpstash Context7 MCP server for up-to-date documentation lookup. Connects to Context7's hosted remote MCP server (https://mcp.context7.com/mcp) — no local Node.js or npx required — to pull version-specific documentation and code examples directly from source repositories into your LLM context. Authenticate with Context7 when prompted.
Code Simplifier
Anthropic verifiedAgent that simplifies and refines code for clarity, consistency, and maintainability while preserving functionality
Playwright
Anthropic verifiedBrowser automation and end-to-end testing MCP server by Microsoft. Enables Claude to interact with web pages, take screenshots, fill forms, click elements, and perform automated browser testing workflows.