Passport & ID Photo

Passport & ID Photo: makes a passport or ID photo from a photo in your MegaScenes library, with a plain white or light grey background, cropped and sized to the US, EU/UK/Italy, Canada, India, China, Japan or Australia format at 300 dpi, plus an optional 4x6 in or 10x15 cm print sheet. The face is not retouched.

Other plugins

Frontend Design

Frontend design skill for UI/UX implementation

Superpowers

Core skills library for Claude Code: TDD, debugging, collaboration patterns, and proven techniques

Code Review

Automated code review for pull requests using multiple specialized agents with confidence-based scoring

Context7

Upstash Context7 MCP server for up-to-date documentation lookup. Connects to Context7's hosted remote MCP server (https://mcp.context7.com/mcp) — no local Node.js or npx required — to pull version-specific documentation and code examples directly from source repositories into your LLM context. Authenticate with Context7 when prompted.

Code Simplifier

Agent that simplifies and refines code for clarity, consistency, and maintainability while preserving functionality

Playwright

Browser automation and end-to-end testing MCP server by Microsoft. Enables Claude to interact with web pages, take screenshots, fill forms, click elements, and perform automated browser testing workflows.