Pasteapp

Local MCP server bridge for Paste — give Claude Desktop, Claude Code, Cursor, Codex, and other AI tools access to your Mac clipboard history and pinboards.

Add to Claude
(opens in new tab)
  • Developer tierVerified plugins come from developers whose identity Anthropic has verified. Learn more. Verified
  • Made by Paste Team ApS (https://pasteapp.io)

Local MCP server bridge for Paste — give Claude Desktop, Claude Code, Cursor, Codex, and other AI tools access to your Mac clipboard history and pinboards.

Tools

  • paste_status

Only use plugins from developers you trust. Anthropic does not control which tools developers make available and cannot verify that they will work as intended or that they won’t change.

View all plugins

Gmail

Draft replies, summarize threads, & search your inbox

By Google

Add Gmail in Claude (opens in new tab)

Google Calendar

Manage your schedule and coordinate meetings effortlessly

By Google

Add Google Calendar in Claude (opens in new tab)

Google Drive

Search, read, and upload files instantly

By Google

Add Google Drive in Claude (opens in new tab)

Shopping by Supraise

Shop Amazon, Walmart, Target, Best Buy and more in one place: compare prices, find gifts, and pay on Supraise.

By Supraise

Add Shopping by Supraise in Claude (opens in new tab)

Microsoft 365

Access SharePoint, OneDrive, Outlook, and Teams directly in Claude

By Anthropic

Add Microsoft 365 in Claude (opens in new tab)

Rampify

SEO and AI search visibility: site audits, keyword research, Search Console insights, and fix-ready specs for your codebase

By Rampify

Add Rampify in Claude (opens in new tab)