Patchstack

Connect a JS/Node project to Patchstack: check its packages for known vulnerabilities, add runtime protection, and get one link to connect your Patchstack account.

Add to Claude
(opens in new tab)

What’s included

  • nextSay where the project's Patchstack setup stands and the one thing to do now. Use after Patchstack setup when the person says "done", "next", "what now?", asks whether their Patchstack account is conne…
  • setupSet up Patchstack in the current JS/Node project — check its packages for known vulnerabilities, add runtime protection, and give the person one link to connect their Patchstack account. Use when the…
View all plugins

Superpowers

Core skills library for Claude Code: TDD, debugging, collaboration patterns, and proven techniques

Add Superpowers in Claude (opens in new tab)

Supabase

Auto-connect

Manage databases, authentication, and storage

Add Supabase in Claude (opens in new tab)

Cloudflare

Build websites and applications, and manage your Cloudflare account

Add Cloudflare in Claude (opens in new tab)

Playwright

Browser automation and end-to-end testing MCP server by Microsoft. Enables Claude to interact with web pages, take screenshots, fill forms, click elements, and perform automated browser testing workflows.

Add Playwright in Claude (opens in new tab)

Atlassian

Auto-connect

Search, read and update Jira, Confluence, Bitbucket, Loom and other Atlassian apps with your existing Atlassian permissions.

Add Atlassian in Claude (opens in new tab)

Figma

Auto-connect

Generate diagrams and better code from Figma context

Add Figma in Claude (opens in new tab)