Pathmode

Connect AI agents to your Intent Layer. Get strategic context, dependency graphs, and implementation prompts.

Add to Claude
(opens in new tab)

Pathmode MCP Server connects Claude Code, Cursor, and other AI agents to your product team's Intent Layer. AI agents get structured specifications (objectives, outcomes, constraints, edge cases), dependency graph analysis (critical path, bottlenecks, cycles), and workspace strategy context — so they build the right thing, not just any thing.

Tools

  • get_current_intent
  • list_intents
  • get_intent
  • get_intent_relations
  • search_intents
  • analyze_intent_graph
  • export_context
  • sync_context
  • get_agent_prompt
  • get_workspace
  • get_constitution
  • update_intent_status
  • log_implementation_note
  • record_implementation_finding
  • create_intent
  • update_intent
  • query_evidence
  • create_evidence
  • link_evidence
  • verify_implementation
  • intent_save
  • intent_export

Only use plugins from developers you trust. Anthropic does not control which tools developers make available and cannot verify that they will work as intended or that they won’t change.

View all plugins

Gmail

Draft replies, summarize threads, & search your inbox

By Google

Add Gmail in Claude (opens in new tab)

Google Calendar

Manage your schedule and coordinate meetings effortlessly

By Google

Add Google Calendar in Claude (opens in new tab)

Google Drive

Search, read, and upload files instantly

By Google

Add Google Drive in Claude (opens in new tab)

Shopping by Supraise

Shop Amazon, Walmart, Target, Best Buy and more in one place: compare prices, find gifts, and pay on Supraise.

By Supraise

Add Shopping by Supraise in Claude (opens in new tab)

Microsoft 365

Access SharePoint, OneDrive, Outlook, and Teams directly in Claude

By Anthropic

Add Microsoft 365 in Claude (opens in new tab)

Rampify

SEO and AI search visibility: site audits, keyword research, Search Console insights, and fix-ready specs for your codebase

By Rampify

Add Rampify in Claude (opens in new tab)