Patlytics

Prior art, claims, and portfolio search

Add to Claude
(opens in new tab)

Patlytics brings concept-level, AI-native patent search into your assistant: semantic, not keyword-based. Describe an invention in plain prose and get the most relevant patents, look up any patent's claims, search the scientific literature, and pull your own organization's saved patents, all through structured, predictable tools (not a black box).

The connector's five tools are read-only: semantic patent search (optionally anchored to a reference patent), patent lookup (bibliographic data and full claims), non-patent literature search (via OpenAlex), and listings of your organization's Workspace patents as well as your Patent Vault. Search is semantic, so a richer description (how an invention works, the problem it solves, its components) returns better results.

Access is for existing Patlytics users: each member signs in with their own account (OAuth), and results are scoped to their organization. Deeper work like freedom-to-operate opinions, infringement and invalidity claim charts, and patent drafting runs in the Patlytics web app, linked from every result.

Tools

  • find_similar_patents
  • get_patent
  • list_portfolios
  • list_vault_patents
  • search_npl

Only use plugins from developers you trust. Anthropic does not control which tools developers make available and cannot verify that they will work as intended or that they won’t change.