Patsnap IP Plugin

Patent search, analytics and IP intelligence in your AI assistant, for prior art, FTO, landscapes and more. Every finding traceable to its source.

Add to Claude
(opens in new tab)
  • Developer tierVerified plugins come from developers whose identity Anthropic has verified. Learn more. Verified
  • Made by Patsnap
  • Categories Legal, Law, Reference docs

What’s included

  • Patsnap IPConnects to connect.patsnap.com

  • competitive-patent-analysisUse when analyzing one company's strongest technology directions and representative patents. Confirm the company and its subsidiaries, verify patent families where data permits, explain each selected…
  • ip-eou-investigationUse when looking for third-party products that may use your own patents. Find relevant patents, explain their key claim features, research competing products, and map the evidence into a comparison ma…
  • ip-fto-searchUse for freedom-to-operate research on a confirmed product and its target countries. Screen candidate patents, let the user choose which ones go into claim analysis, build claim charts, and produce a…
  • ip-innovation-harvestingUse when turning real R&D problems, proposals or invention disclosures into patentable ideas. Keep the supplied facts, compare them with prior art, and list differences, experiments still needed and n…
  • ip-novelty-searchUse when checking whether an invention or technical proposal is new. Compare its features with the closest patents, verify the decisive evidence, and report novelty and inventive step separately in a…
  • ip-portfolio-analysisUse when planning patent protection for a project or company. Combine your own coverage with competitor activity across set dates and countries to recommend technical directions, patent groups, filing…
  • patent-search-report-reviewerReview and quality-check existing patent search, novelty and inventive-step, FTO, EoU or invalidity search reports. Check search terms and queries, selected references, original evidence and support f…
View all plugins

Vercel

Auto-connect

Analyze, debug, and manage projects and deployments

Add Vercel in Claude (opens in new tab)

Context7

Up-to-date docs for LLMs and AI code editors

Add Context7 in Claude (opens in new tab)

Stripe

Payment processing and financial infrastructure tools

Add Stripe in Claude (opens in new tab)

Legal

Speed up contract review, NDA triage, and compliance workflows for in-house legal teams. Draft legal briefs, organize precedent research, and manage institutional knowledge.

Add Legal in Claude (opens in new tab)

Legal Data Hunter

Search 23M+ legal docs in 160+ jurisdictions.

Add Legal Data Hunter in Claude (opens in new tab)

CourtListener

Legal research across millions of court records

Add CourtListener in Claude (opens in new tab)