Paxton Legal Research

Research U.S. law in Claude—with citations you can open and verify.

Add to Claude
(opens in new tab)

Turn a legal research question into authorities you can inspect. Use Paxton in Claude to search U.S. statutes, regulations, rules, case law, and indexed EEOC and NLRB decisions. Open source links, retrieve full source text, and inspect case citation relationships and available status information.

Start with a jurisdiction and a specific question. Ask Claude to find relevant authorities, read the supporting passages, and distinguish holdings from arguments or quoted material. Follow the citations to review the source yourself.

Already a Paxton customer? Connect and sign in with your Paxton account. MCP is included without a separate MCP fee and uses your existing account and organization access. New to Paxton? Get started at https://app.paxton.ai/sign-up, then connect after your account has legal research access. Claude workspace administrators may need to enable the connector.

This connector is read-only: it searches legal sources, not your private matter files, and cannot edit or upload documents. Legal research requires professional review. Search results and citation relationships do not establish that an authority is controlling, current, or sufficient for a legal proposition.

Tools

  • get_citator_info
  • get_source_text
  • search_administrative_decisions
  • search_case_law
  • search_legal_research

Only use plugins from developers you trust. Anthropic does not control which tools developers make available and cannot verify that they will work as intended or that they won’t change.

View all plugins

Vercel

Auto-connect

Analyze, debug, and manage projects and deployments

Add Vercel in Claude (opens in new tab)

Context7

Up-to-date docs for LLMs and AI code editors

Add Context7 in Claude (opens in new tab)

Stripe

Payment processing and financial infrastructure tools

Add Stripe in Claude (opens in new tab)

CoCounsel Legal

Thomson Reuters CoCounsel Legal, in Claude

Add CoCounsel Legal in Claude (opens in new tab)

Litigation Legal

Manages the litigation portfolio — matters, deadlines, holds, demands, outside counsel — and does the work: claim charts (patent and civil), chronologies, depo prep, privilege logs, brief drafting. Adapts to how you work litigation: in-house, firm, or solo.

Add Litigation Legal in Claude (opens in new tab)

Midpage Legal Research

Research US case law, statutes, and regulations, plus live dockets from federal and state courts.

Add Midpage Legal Research in Claude (opens in new tab)