Paycor WISE Assistant

Bring the intelligence of Paycor WISE Assistant into Claude. Paycor's AI-powered assistant helps users complete common Paycor workflow tasks, find workforce insights, and answer HR and payroll questions.

Add to Claude
(opens in new tab)

What’s included

  • ask-wiseThis skill should be used whenever the user asks an HR, payroll, benefits, time, or employee-data question that should be answered from their Paycor data — for example "ask WISE", "check my PTO balanc…
  • send-excel-data-to-wiseONLY for Claude for Excel (the Claude add-in running inside Microsoft Excel, with the workbook open and no file access). Use there when the user wants data from the open workbook stored in or processe…
  • upload-to-wiseThis skill should be used whenever the user wants to put a document INTO their Paycor records — for example "attach this certificate to employee Z", "upload this signed form to Paycor", "file this W-4…
View all plugins

monday.com

Auto-connect

monday.com project management & CRM for projects, tasks, portfolios, boards, workflows, milestones, dependencies, forms, dashboards, cross-project portfolio status, and critical paths.

Add monday.com in Claude (opens in new tab)

Small Business

Pre-built small business workflows to help you run and grow your business. Supports a majority of the tools you already use. You approve every step that touches money or customers. Install and then ask Claude to help you get onboarded.

Add Small Business in Claude (opens in new tab)

Atlassian

Auto-connect

Search, read and update Jira, Confluence, Bitbucket, Loom and other Atlassian apps with your existing Atlassian permissions.

Add Atlassian in Claude (opens in new tab)

HubSpot

Auto-connect

CRM context for every answer, insight, and action

Add HubSpot in Claude (opens in new tab)

Linear

Auto-connect

Manage issues, projects & team workflows in Linear

Add Linear in Claude (opens in new tab)

ClickUp

Auto-connect

Project management & collaboration for teams & agents

Add ClickUp in Claude (opens in new tab)