Payhawk

Ask and act on company spend: cards, invoices, travel

Add to Claude
(opens in new tab)

Payhawk brings spend management into Claude. Ask about expenses, corporate cards, balances, budgets, suppliers and subscriptions in plain language and get a clear answer.

Employees can submit expenses and reimbursements, snap in receipts and let them auto-match, log mileage, check card balances and limits, request new cards, and track where a payment or approval stands — all conversationally.

Managers and approvers can see everything waiting on them, review an expense with its documents and policy context, and approve or return it without leaving Claude.

Finance teams can close the month without hopping between screens: find close blockers, uncoded or unexported items, failed exports and missing documents; review and recode expenses; manage suppliers and purchase orders; monitor budgets, balances and upcoming payments; and ask analytical questions — spend by team, trends, anomalies — answered server-side by Payhawk's insights engine.

Every action respects your organization's approval workflows, spend policies and roles. Writes are limited to what you could already do in the Payhawk app, and sensitive actions ask for confirmation before they run.

Requires an active Payhawk account. Connect with your Payhawk login via OAuth — no API keys to manage.

About Payhawk

Payhawk is an AI-native spend management platform that orchestrates global money across Cards, Expenses, Travel, Accounts Payable and Procurement for maximum control, automation and savings. It provides a global money account on top of your ERP combined with agents enforcing rules, policies, and budgets on every payment while giving employees an effortless spending experience. Headquartered in London with offices across Europe and the US, Payhawk serves mid-market and enterprise companies in 33 countries.

Tools

  • add_comment
  • approve_or_return
  • budgets
  • complete_expense_review
  • confirm_expense_subscription
  • create_card_request
  • create_expense
  • dispatch_widget_action
  • draft_playbook
  • execute_payql_query_async
  • get_agent_job_status
  • get_card
  • get_card_request
  • get_expense
  • get_expense_approval_status
  • get_expense_category
  • get_expense_report
  • get_fund_account
  • get_fx_rate
  • get_invoice_inbox
  • get_job_status
  • get_merchant
  • get_payql_catalog
  • get_playbook

Only use plugins from developers you trust. Anthropic does not control which tools developers make available and cannot verify that they will work as intended or that they won’t change.

View all plugins

Intuit Accountant Suite

Beta

Categorize, reconcile, close and report on QuickBooks client books, built for accounting and bookkeeping firms.

Add Intuit Accountant Suite in Claude (opens in new tab)

Intuit QuickBooks

Categorize bank transactions, reconcile accounts, send invoices, and run reports with QuickBooks in Claude.

Add Intuit QuickBooks in Claude (opens in new tab)

Pennylane

Ask Claude about your Pennylane data: invoices, bank transactions, ledger, financial statements and VAT, read-only.

Add Pennylane in Claude (opens in new tab)

AnythingMCP

Connect Claude to SAP, weclapp, DATEV, Odoo, Etsy, Shopware, Billbee, Sendcloud, Deutsche Bahn, Telegram, Bundesbank & 180+ business APIs — or turn any REST, SOAP, GraphQL or SQL API into MCP tools.

Add AnythingMCP in Claude (opens in new tab)

Gemini

Connect AI assistants to live crypto markets, prediction markets, your trading accounts, all through our secure read-only plugin

Add Gemini in Claude (opens in new tab)

etoro

etoro. Where Our Collective Intelligence Meets Your Claude

Add etoro in Claude (opens in new tab)