PayPal
PayPal development plugin for Claude — integrate payments, subscriptions, invoices, disputes, and more using PayPal's APIs and MCP server
Add to Claude (opens in new tab)PayPal development plugin for Claude — integrate payments, subscriptions, invoices, disputes, and more using PayPal's APIs and MCP server
What’s included
- PayPal SandboxConnects to mcp.sandbox.paypal.com
- paypal-best-practicesPayPal integration guidance, code examples, and best practices. Use for checkout, card fields, BNPL, Pay Later, Venmo, subscriptions, invoicing, disputes, payouts, webhooks, APMs, JS SDK v5, JS SDK v6…
- paypal-routingPayPal payments, subscriptions, checkout, invoices, disputes, webhooks, BNPL, Venmo, SDK, v5, v6, Fastlane, Braintree Fastlane, braintree-web, accelerated guest checkout. Routes PayPal developer quest…
- /doctorDiagnose PayPal integration issues by scanning your codebase, environment, and API usage patterns — then offer targeted fixes
- /explain-errorExplain a PayPal API error code or message and provide actionable solutions
- /sandboxShow PayPal sandbox setup, credentials, and developer dashboard resources
- /setupConfigure PayPal plugin — verify credentials, test MCP server connection, and show active environment
- /test-accountsShow PayPal sandbox test accounts and scenario-specific testing tips
- PreToolUseRuns before a tool call

