PayPal

Access PayPal payments platform

Add to Claude
(opens in new tab)

The PayPal MCP server enables AI agents to interact with the PayPal platform. PayPal is a global online payments system that supports online money transfers and serves as an electronic alternative to traditional paper methods like checks and money orders. This MCP server allows AI assistants to programmatically access and manage PayPal account information, transaction details, payment processing, and potentially other financial services offered by PayPal.

Tools

  • create_product
  • list_product
  • show_product_details
  • list_disputes
  • get_dispute
  • accept_dispute_claim
  • create_invoice
  • list_invoices
  • get_invoice
  • send_invoice
  • send_invoice_reminder
  • cancel_sent_invoice
  • generate_invoice_qr_code
  • create_order
  • create_refund
  • get_order
  • get_refund
  • pay_order
  • list_transaction
  • create_shipment_tracking
  • get_shipment_tracking
  • cancel_subscription
  • create_subscription
  • create_subscription_plan

Only use plugins from developers you trust. Anthropic does not control which tools developers make available and cannot verify that they will work as intended or that they won’t change.

View all plugins

Stripe

Payment processing and financial infrastructure tools

By Stripe

Add Stripe in Claude (opens in new tab)

Retiring January 2027. Send QuickBooks invoices, estimates, payment links; get reports, bills, customers, leads, payroll, benchmarks and loans. Move to Intuit QuickBooks to keep working in Claude.

By Intuit QuickBooks

Add [Retiring] Intuit QuickBooks in Claude (opens in new tab)

Small Business

Pre-built small business workflows to help you run and grow your business. Supports a majority of the tools you already use. You approve every step that touches money or customers. Install and then ask Claude to help you get onboarded.

Skills · anthropics/knowledge-work-plugins

Add Small Business in Claude (opens in new tab)

Xero

Access your Xero financials from any conversation

By Xero Limited

Add Xero in Claude (opens in new tab)

NetSuite

Connect Claude to NetSuite data for analysis & insights

By Oracle NetSuite

Add NetSuite in Claude (opens in new tab)

freee

freeeの各種プロダクトへのデータ下書作成、自動登録、登録済みデータの分析 / Draft, register, and analyze data across freee products

By freee K.K.

Add freee in Claude (opens in new tab)