Paytm Payment Gateway

Make Claude your Paytm Payments assistant

Add to Claude
(opens in new tab)

Connect your Paytm merchant account to Claude for intelligent access to your payment operations. Look up transactions, search payment links, track refunds, review settlement status, and reconcile payments - all through conversation. No dashboard switching, no API calls.

Claude becomes your payments co-pilot - it works directly with your Paytm merchant account. Built for merchants, developers, and operations teams.

Tools

  • fetch_all_orders
  • fetch_payment_options
  • fetch_card_bin_details
  • fetch_order_status
  • fetch_payment_links
  • fetch_transactions_by_link_id
  • fetch_refund_status
  • fetch_refunds
  • fetch_subscription_status
  • fetch_order_by_transaction_id
  • fetch_settlement_orders
  • fetch_settlements_by_date

Only use plugins from developers you trust. Anthropic does not control which tools developers make available and cannot verify that they will work as intended or that they won’t change.

View all plugins

Stripe

Payment processing and financial infrastructure tools

Add Stripe in Claude (opens in new tab)

Retiring January 2027. Send QuickBooks invoices, estimates, payment links; get reports, bills, customers, leads, payroll, benchmarks and loans. Move to Intuit QuickBooks to keep working in Claude.

Add [Retiring] Intuit QuickBooks in Claude (opens in new tab)

Small Business

Pre-built small business workflows to help you run and grow your business. Supports a majority of the tools you already use. You approve every step that touches money or customers. Install and then ask Claude to help you get onboarded.

Add Small Business in Claude (opens in new tab)

Xero

Access your Xero financials from any conversation

Add Xero in Claude (opens in new tab)

NetSuite

Connect Claude to NetSuite data for analysis & insights

Add NetSuite in Claude (opens in new tab)

freee

freeeの各種プロダクトへのデータ下書作成、自動登録、登録済みデータの分析 / Draft, register, and analyze data across freee products

Add freee in Claude (opens in new tab)