PCB Checker for KiCad

Check a KiCad PCB or schematic before you order the circuit board. Claude runs KiCad's own rule checks, tells you what to fix and where, and exports Gerber and drill files, a schematic PDF, a picture of the board or a parts list.

Add to Claude
(opens in new tab)

What’s included

  • Pagespool for KiCadConnects to api.pagespool.com

  • kicad-checksUse before checking a KiCad board or schematic, before someone orders a PCB, or when someone asks about DRC or ERC findings, Gerber files, drill files or a parts list from a KiCad design. Knows which…
View all plugins

Atlassian

Auto-connect

Search, read and update Jira, Confluence, Bitbucket, Loom and other Atlassian apps with your existing Atlassian permissions.

Add Atlassian in Claude (opens in new tab)

Figma

Auto-connect

Generate diagrams and better code from Figma context

Add Figma in Claude (opens in new tab)

Superpowers

Core skills library for Claude Code: TDD, debugging, collaboration patterns, and proven techniques

Add Superpowers in Claude (opens in new tab)

Supabase

Auto-connect

Manage databases, authentication, and storage

Add Supabase in Claude (opens in new tab)

Linear

Auto-connect

Manage issues, projects & team workflows in Linear

Add Linear in Claude (opens in new tab)

Adobe

Design, combine, and edit with Adobe pro tools

Add Adobe in Claude (opens in new tab)