PDF.net

Generate and edit pdfs

Add to Claude
(opens in new tab)

Connect pdf.net to edit, generate, and organize PDFs in Claude. Your pdf.net library connects directly — no re-uploading every time.

Edit PDFs in place: change text, fix dates, fill forms. Generate new PDFs from a prompt — invoices, contracts, proposals. Merge up to 20 PDFs, split by page range, compress, and convert to Word, Excel, or PowerPoint. Translate full documents while keeping the layout. Organize your library into folders.

---

Working with PDFs can be slow. You convert to Word to edit, switch tools to merge, pay extra to translate, and dig through folders to find the file. pdf.net puts all of it in one chat.

Edit PDFs in place — no Word roundtrip. Generate invoices, contracts, and proposals from a prompt. Merge up to 20 files, split by page, compress, and convert to Word, Excel, or PowerPoint. Translate full documents while keeping the layout. Your pdf.net library stays connected, so files are one message away.

Tools

  • apply_editor_command
  • compress_pdf_document
  • convert_pdf_document
  • copy_pdf_document
  • create_folder
  • delete_resource
  • describe_editor_pages
  • download_pdf_document
  • find_in_documents
  • generate_pdf_document
  • get_profile
  • import_file_from_url
  • list_document_tree
  • merge_pdf_documents
  • move_resource
  • open_in_web_editor
  • open_pdf_document_editor
  • open_pdf_document_manager
  • rename_resource
  • split_pdf_document

Only use plugins from developers you trust. Anthropic does not control which tools developers make available and cannot verify that they will work as intended or that they won’t change.

View all plugins

Google Drive

Search, read, and upload files instantly

By Google

Add Google Drive in Claude (opens in new tab)

Microsoft 365

Access SharePoint, OneDrive, Outlook, and Teams directly in Claude

By Anthropic

Add Microsoft 365 in Claude (opens in new tab)

Slack

Auto-connect

Send messages, create canvases, and fetch Slack data

By Slack

Add Slack in Claude (opens in new tab)

Notion

Auto-connect

Connect your Notion workspace to search, update, and power workflows across tools

By Notion

Add Notion in Claude (opens in new tab)

Atlassian

Auto-connect

Search, read and update Jira, Confluence, Bitbucket, Loom and other Atlassian apps with your existing Atlassian permissions.

By Atlassian

Add Atlassian in Claude (opens in new tab)

Linear

Auto-connect

Manage issues, projects & team workflows in Linear

By Linear (Linear Orbit, Inc.)

Add Linear in Claude (opens in new tab)