PDF Token Saver

Paste the link to a PDF and ask your question. Claude reads the text, which takes about half the tokens of an attached PDF on average. For papers, long reports with page numbers, several PDFs at once, and attached scans.

Add to Claude
(opens in new tab)

What’s included

  • Pagespool for MarkItDownConnects to api.pagespool.com

  • pdf-token-saverSummarize a PDF link, read a paper or report, answer a question about a PDF, or save tokens when PDFs use up the usage limit. Use for every link to a PDF, one or several, and to read an attached scan.…
View all plugins

Google Drive

Search, read, and upload files instantly

Add Google Drive in Claude (opens in new tab)

Microsoft 365

Access SharePoint, OneDrive, Outlook, and Teams directly in Claude

Add Microsoft 365 in Claude (opens in new tab)

Slack

Auto-connect

Send messages, create canvases, and fetch Slack data

Add Slack in Claude (opens in new tab)

Notion

Auto-connect

Connect your Notion workspace to search, update, and power workflows across tools

Add Notion in Claude (opens in new tab)

Atlassian

Auto-connect

Search, read and update Jira, Confluence, Bitbucket, Loom and other Atlassian apps with your existing Atlassian permissions.

Add Atlassian in Claude (opens in new tab)

Linear

Auto-connect

Manage issues, projects & team workflows in Linear

Add Linear in Claude (opens in new tab)