PDF Tools

Open any PDF already on your computer and work with it: read and search it in an interactive viewer, fill and sign forms, extract text and data, merge, split, and compare documents. Your files never leave your machine.

Add to Claude
(opens in new tab)

PDF Tools turns Claude Desktop into a complete PDF workstation with local file operations. Claude can fetch PDFs from URLs, inspect them visually, fill forms, manage pages, add signature/date zones, apply local signatures or text, extract structured data, and return document content to the selected MCP host for analysis.

This package targets Claude Desktop and other local MCP hosts today. It does not yet include a remote Claude/Cowork connector.

**Interactive PDF Viewer:**

• View PDFs with page navigation, zoom, search, text selection, and fullscreen

• See form fields in a sidebar with fill status

• Use visual page management to reorder, rotate, and remove pages before saving

• Switch into Sign mode to work with signature/date zones on the PDF

**Sign Mode & Local Signatures:**

• Detect signature, initials, printed-name, and date zones with visible coordinates Claude can reason from

• Draw or reuse saved local signatures

• Place signatures, dates, or other text on detected or custom zones

• Inspect a region, preview it, and turn it into a typed signing zone when the automatic detector is not enough

• Keep edits local, with active-document tracking and automatic backup behavior for same-file mutations

**URL-to-PDF Workflows:**

• Fetch PDFs from HTTP(S) URLs to the user's local machine, including cases where Claude's WebFetch is blocked

• Open downloaded PDFs immediately in the viewer for fill, sign, page management, extraction, or analysis

• Use page-bounded reads, text search, page renders, and region renders instead of one brittle all-document operation

**Forms & Reusable Profiles:**

• Fill W-9s, 1099s, rental applications, waivers, and any fillable PDF

• Save personal or business details as reusable profiles

• List, load, and apply saved profiles so repeated forms take seconds instead of minutes

• Bulk fill many PDFs from CSV data and validate required fields before submission

**Page Organization Tools:**

• Merge multiple PDFs into one document

• Split PDFs by exact page ranges or regular intervals

• Rotate and reorder pages, or apply a full page plan in one pass

• Keep the original intact by saving organized output as a new file

**Extraction, Rendering & Analysis:**

• Read existing PDF text layers for summarization, question answering, and research workflows

• Read specific page ranges and search PDF text with page-numbered snippets

• Convert supported born-digital page ranges to deterministic Markdown with explicit coverage gaps

• Render full pages or bounded regions to PNG for host/model vision on scanned or image-heavy documents

• If a selected `read_pdf_content` extraction has no text, return a rendered image of page 1 when available

• Keep rendering and text recognition distinct: page and region renders are raster images, not OCR text

• Treat mixed text/raster documents and raster pages after page 1 as potentially unrecognized by broad text reads

• Extract structured data to CSV

• Inspect page-level details like orientation, text presence, images, and likely blank pages

• Review metadata such as page count, dimensions, form fields, and file size

**Local file operations and host-aware privacy:** PDF Tools reads, renders, edits, and saves files on the user's machine and does not upload them to a separate PDF service. Text, images, or metadata returned through MCP may be processed under the selected host or model provider's data terms. Claude Desktop users choose which folders PDF Tools may read from or write to.

**Works with many PDF types:** Forms, contracts, research papers, technical manuals, invoices, financial statements, scanned documents, municipal packets, and encrypted PDFs. The local runtime does not currently bundle OCR; optional local OCR remains planned rather than shipped.

**Best for:** People who need more than a viewer: operators processing forms, lawyers organizing contracts, accountants handling tax documents, researchers reviewing papers, and anyone who wants local PDF file operations with their chosen MCP host.

Tools

  • display_pdf
  • list_pdfs
  • read_pdf_fields
  • fill_pdf
  • bulk_fill_from_csv
  • save_profile
  • load_profile
  • list_profiles
  • fill_with_profile
  • extract_to_csv
  • validate_pdf
  • read_pdf_content
  • read_pdf_pages
  • read_pdf_layout
  • convert_pdf_to_markdown
  • verify_table_proposal
  • render_pdf_page
  • render_pdf_region
  • search_pdf_text
  • get_pdf_resource_uri
  • get_pdf_identity
  • merge_pdfs
  • split_pdf
  • rotate_pdf_pages

Only use plugins from developers you trust. Anthropic does not control which tools developers make available and cannot verify that they will work as intended or that they won’t change.

View all plugins

Google Drive

Search, read, and upload files instantly

By Google

Add Google Drive in Claude (opens in new tab)

Gmail

Draft replies, summarize threads, & search your inbox

By Google

Add Gmail in Claude (opens in new tab)

Google Calendar

Manage your schedule and coordinate meetings effortlessly

By Google

Add Google Calendar in Claude (opens in new tab)

Microsoft 365

Access SharePoint, OneDrive, Outlook, and Teams directly in Claude

By Anthropic

Add Microsoft 365 in Claude (opens in new tab)

Canva

Auto-connect

Search, create, autofill, and export Canva designs

By Canva

Add Canva in Claude (opens in new tab)

Slack

Auto-connect

Send messages, create canvases, and fetch Slack data

By Slack

Add Slack in Claude (opens in new tab)