PDF Viewer

View, annotate, and sign PDFs in a live interactive viewer. Mark up contracts, fill forms with visual feedback, stamp approvals, and place signatures — then download the annotated copy.

Add to Claude
(opens in new tab)

What’s included

  • PDFRuns on your computer

  • view-pdfInteractive PDF viewer. Use when the user wants to open, show, or view a PDF and collaborate on it visually — annotate, highlight, stamp, fill form fields, place signature/initials, or review markup t…

  • /annotateCollaboratively annotate a PDF — propose markup, review together, iterate
  • /fill-formFill PDF form fields interactively with live visual feedback
  • /openOpen a PDF in the interactive viewer
  • /signPlace a signature or initials image on a PDF
View all plugins

Google Drive

Search, read, and upload files instantly

Add Google Drive in Claude (opens in new tab)

Microsoft 365

Access SharePoint, OneDrive, Outlook, and Teams directly in Claude

Add Microsoft 365 in Claude (opens in new tab)

Slack

Auto-connect

Send messages, create canvases, and fetch Slack data

Add Slack in Claude (opens in new tab)

Notion

Auto-connect

Connect your Notion workspace to search, update, and power workflows across tools

Add Notion in Claude (opens in new tab)

Atlassian

Auto-connect

Search, read and update Jira, Confluence, Bitbucket, Loom and other Atlassian apps with your existing Atlassian permissions.

Add Atlassian in Claude (opens in new tab)

Linear

Auto-connect

Manage issues, projects & team workflows in Linear

Add Linear in Claude (opens in new tab)