pdf-viewer

Read, annotate, and interact with PDF files — interactive viewer with search, navigation, annotations, form filling, and text extraction

Add to Claude
(opens in new tab)

Read, annotate, and interact with PDF files — interactive viewer with search, navigation, annotations, form filling, and text extraction

Tools

  • list_pdfs
  • display_pdf
  • interact
  • read_pdf_bytes
  • save_pdf
  • poll_pdf_commands
  • submit_page_data
  • submit_save_data
  • submit_viewer_state

Only use plugins from developers you trust. Anthropic does not control which tools developers make available and cannot verify that they will work as intended or that they won’t change.

View all plugins

Google Drive

Search, read, and upload files instantly

By Google

Add Google Drive in Claude (opens in new tab)

Gmail

Draft replies, summarize threads, & search your inbox

By Google

Add Gmail in Claude (opens in new tab)

Google Calendar

Manage your schedule and coordinate meetings effortlessly

By Google

Add Google Calendar in Claude (opens in new tab)

Microsoft 365

Access SharePoint, OneDrive, Outlook, and Teams directly in Claude

By Anthropic

Add Microsoft 365 in Claude (opens in new tab)

Canva

Auto-connect

Search, create, autofill, and export Canva designs

By Canva

Add Canva in Claude (opens in new tab)

Slack

Auto-connect

Send messages, create canvases, and fetch Slack data

By Slack

Add Slack in Claude (opens in new tab)