PDF Viewer

Demo PDF viewer that renders PDFs from allowed URLs like arxiv.org

Add to Claude
(opens in new tab)

Demo interactive PDF viewer that renders PDFs from a limited set of allowed URLs (e.g., arxiv.org) for security reasons.

Tools

  • display_pdf

Only use plugins from developers you trust. Anthropic does not control which tools developers make available and cannot verify that they will work as intended or that they won’t change.

View all plugins

Google Drive

Search, read, and upload files instantly

By Google

Add Google Drive in Claude (opens in new tab)

Microsoft 365

Access SharePoint, OneDrive, Outlook, and Teams directly in Claude

By Anthropic

Add Microsoft 365 in Claude (opens in new tab)

Slack

Auto-connect

Send messages, create canvases, and fetch Slack data

By Slack

Add Slack in Claude (opens in new tab)

Notion

Auto-connect

Connect your Notion workspace to search, update, and power workflows across tools

By Notion

Add Notion in Claude (opens in new tab)

Atlassian

Auto-connect

Search, read and update Jira, Confluence, Bitbucket, Loom and other Atlassian apps with your existing Atlassian permissions.

By Atlassian

Add Atlassian in Claude (opens in new tab)

Linear

Auto-connect

Manage issues, projects & team workflows in Linear

By Linear (Linear Orbit, Inc.)

Add Linear in Claude (opens in new tab)