Peec AI

Analyze your brand's visibility across LLMs

Add to Claude
(opens in new tab)

Monitor and analyze your brand's visibility across AI search engines. Track your visibility, sentiment, and share of voice and compare to competitors.

Tools

  • list_projects
  • list_brands
  • list_prompts
  • list_topics
  • list_tags
  • get_brand_report
  • get_domain_report
  • get_url_report

Only use plugins from developers you trust. Anthropic does not control which tools developers make available and cannot verify that they will work as intended or that they won’t change.

View all plugins

Schedule posts, analyze, and manage social media with AI

By Metricool

Add Metricool Social Media Management in Claude (opens in new tab)

Windsor.ai

Instagram, Meta Ads, Google Ads, Google Analytics, Google Search Console, Google Business Profile, YouTube, TikTok, LinkedIn & 350+ sources. Report on them and manage ads and posts.

By Windsor.ai

Add Windsor.ai in Claude (opens in new tab)

Windsor.ai for Social Media

Analyze and post organic social content across Instagram, Facebook, TikTok, YouTube, LinkedIn, Threads and Google Business Profile. Reply to comments and reviews, update videos and listings.

By Windsor.ai

Add Windsor.ai for Social Media in Claude (opens in new tab)

Analyze & manage ad campaigns & social. PPC, SEO, ecommerce & social media analytics. Google Ads, Meta Ads, Facebook Ads, TikTok Ads, LinkedIn Ads, Instagram, Google Analytics, Search Console & more

By Supermetrics

Add Supermetrics Marketing Analytics in Claude (opens in new tab)

Buffer

Plan, schedule and analyze your social media posts

By Buffer

Add Buffer in Claude (opens in new tab)

Klaviyo

Report, strategize & create with real-time Klaviyo data

By Klaviyo

Add Klaviyo in Claude (opens in new tab)