Pega Blueprint

AI-speed application design, built on enterprise-grade best practices

Add to Claude
(opens in new tab)

Pega Blueprint is an AI-powered application design tool that accelerates delivery from early discovery to production go-live, keeping governance and best practices front and center. This connector exposes Blueprint's generation engine to Claude via MCP, letting users turn a plain-language idea into a complete, build-ready application design without leaving the conversation. A user describes what they want, and Claude calls the Blueprint tool to produce a full design in one step: case lifecycle stages, the steps within each stage, supporting data objects, channels, and personas. The result can be reviewed conversationally and carried into the Pega Platform for build. Because generation happens through a single tool call, Claude can iterate in dialogue — refining stages, expanding data models, or reframing the workflow — and regenerate as the conversation evolves. Designs follow established architectural patterns rather than ad-hoc structure, with security and governance built into the foundation and data kept under the customer's control. Teams use Blueprint to move from initial concept to a working application far faster than traditional design approaches allow.

Tools

  • Create_Blueprint

Only use plugins from developers you trust. Anthropic does not control which tools developers make available and cannot verify that they will work as intended or that they won’t change.

View all plugins

Atlassian

Auto-connect

Search, read and update Jira, Confluence, Bitbucket, Loom and other Atlassian apps with your existing Atlassian permissions.

Add Atlassian in Claude (opens in new tab)

Linear

Auto-connect

Manage issues, projects & team workflows in Linear

Add Linear in Claude (opens in new tab)

Wispr Flow

Auto-connect

Your meetings, notes, and tasks from Wispr Flow — now native context for Claude.

Add Wispr Flow in Claude (opens in new tab)

Notion

Auto-connect

Connect your Notion workspace to search, update, and power workflows across tools

Add Notion in Claude (opens in new tab)

Superpowers

Core skills library for Claude Code: TDD, debugging, collaboration patterns, and proven techniques

Add Superpowers in Claude (opens in new tab)

Supabase

Auto-connect

Manage databases, authentication, and storage

Add Supabase in Claude (opens in new tab)