Check

Run payroll, manage workers, and file taxes via Check

Add to Claude
(opens in new tab)

Check is a US payroll infrastructure platform. This server connects Claude to the Check Payroll API to manage companies, employees, contractors, payrolls, tax parameters, filings, payments, and embedded UI components — over 270 tools across 18+ toolsets. Use it to onboard businesses and workers, run and approve payrolls, generate audit and census reports, configure benefits and deductions, and create embeddable component links. A separate sandbox endpoint is available for safe testing, and the server supports a read-only mode plus per-toolset filtering for scoped access.

Tools

  • search_tools
  • list_toolsets
  • run_tool
  • approve_external_payroll
  • approve_payroll
  • authorize_employee_partner
  • authorize_integration_partner
  • bulk_delete_payroll_items
  • bulk_get_employee_tax_param_settings
  • bulk_update_employee_tax_param_settings
  • bulk_update_exemptible_taxes
  • bulk_update_payroll_items
  • cancel_implementation
  • cancel_payment
  • create_bank_account
  • create_benefit
  • create_communication
  • create_company
  • create_company_benefit
  • create_company_group
  • create_company_provided_document
  • create_company_tax_elections
  • create_component
  • create_contractor

Only use plugins from developers you trust. Anthropic does not control which tools developers make available and cannot verify that they will work as intended or that they won’t change.

View all plugins

Intuit Accountant Suite

Beta

Categorize, reconcile, close and report on QuickBooks client books, built for accounting and bookkeeping firms.

Add Intuit Accountant Suite in Claude (opens in new tab)

Intuit QuickBooks

Categorize bank transactions, reconcile accounts, send invoices, and run reports with QuickBooks in Claude.

Add Intuit QuickBooks in Claude (opens in new tab)

Pennylane

Ask Claude about your Pennylane data: invoices, bank transactions, ledger, financial statements and VAT, read-only.

Add Pennylane in Claude (opens in new tab)

AnythingMCP

Connect Claude to SAP, weclapp, DATEV, Odoo, Etsy, Shopware, Billbee, Sendcloud, Deutsche Bahn, Telegram, Bundesbank & 180+ business APIs — or turn any REST, SOAP, GraphQL or SQL API into MCP tools.

Add AnythingMCP in Claude (opens in new tab)

Gemini

Connect AI assistants to live crypto markets, prediction markets, your trading accounts, all through our secure read-only plugin

Add Gemini in Claude (opens in new tab)

etoro

etoro. Where Our Collective Intelligence Meets Your Claude

Add etoro in Claude (opens in new tab)