komoot

Discover outdoor routes and highlights

Add to Claude
(opens in new tab)

komoot helps people discover outdoor routes and points of interest near any location. The connector lets Claude find hiking, cycling, running, and mountain biking routes from komoot’s community-verified route library, plus highlights such as viewpoints, summits, waterfalls, cafés, and mountain huts. Results can be shown as an interactive map or carousel widget with route details, photos, distance, elevation, duration, difficulty, and links to komoot.

Tools

  • find_routes_by_location
  • find_highlights_by_location

Only use plugins from developers you trust. Anthropic does not control which tools developers make available and cannot verify that they will work as intended or that they won’t change.

View all plugins

Booking.com

Find hotels, homes and more

By Booking BV

Add Booking.com in Claude (opens in new tab)

Expedia

Plan travel: search flights and hotels with real-time prices and maps

By Expedia Group

Add Expedia in Claude (opens in new tab)

Kiwi.com

Search flights in Claude

By Kiwi.com

Add Kiwi.com in Claude (opens in new tab)

PlaceCall

Make phone calls to US businesses with an AI caller: book a table, an appointment or a restaurant reservation, or ask a question. You confirm each call and get back what they said.

By VOYGR

Add PlaceCall in Claude (opens in new tab)

AccuWeather®

Hyper-local forecasts & alerts

By AccuWeather Inc.

Add AccuWeather® in Claude (opens in new tab)

lastminute.com

Search, compare and book flights, dynamic packages (flight + hotel) and hotels across global airlines and hotel suppliers.

By lastminute.com

Add lastminute.com in Claude (opens in new tab)