Pendo

Connect to Pendo for product and user insights

Add to Claude
(opens in new tab)

The Pendo connector for product analytics and behavioral data to AI environments. Access visitor and account metadata, query user behavior, and analyze pages, features, and events. Supports real-time product data integration for tasks like customer call preparation, adoption analysis, churn investigation, and support ticket enrichment.

Tools

  • accountMetadataSchema
  • accountQuery
  • activityQuery
  • guideMetrics
  • list_all_applications
  • pes
  • searchEntities
  • segmentList
  • sessionReplayList
  • visitorMetadataSchema
  • visitorQuery

Only use plugins from developers you trust. Anthropic does not control which tools developers make available and cannot verify that they will work as intended or that they won’t change.

View all plugins

PostHog

Auto-connect

Query, analyze, and manage your PostHog insights

By PostHog

Add PostHog in Claude (opens in new tab)

Amplitude

Auto-connect

Search, access, and get insights on your Amplitude data

By Amplitude

Add Amplitude in Claude (opens in new tab)

Mixpanel

Auto-connect

Analyze, query, and manage your Mixpanel data

By Mixpanel

Add Mixpanel in Claude (opens in new tab)

Fullstory

Product analytics with receipts. Build segments, compute metrics, and analyze conversions from your Fullstory behavioral data. Then pull the real sessions to back it up.

By Fullstory

Add Fullstory in Claude (opens in new tab)

Enterpret

Get answers from unified feedback of your customers.

By Enterpret Inc

Add Enterpret in Claude (opens in new tab)

Craft.io

Manage your end-to-end product lifecycle - backlog, PRDs, customer feedback, roadmaps, and strategic OKRs - with Claude connected directly to your Craft.io data.

By Craft.io

Add Craft.io in Claude (opens in new tab)