Pennylane

Ask Claude about your Pennylane data: invoices, bank transactions, ledger, financial statements and VAT, read-only.

Add to Claude
(opens in new tab)

Pennylane is the accounting and financial management platform used by SMEs and their accounting firms. The Pennylane connector gives Claude read-only access to the data the signed-in user can already see in Pennylane: company context and fiscal years, customers and suppliers, customer and supplier invoices and payments, bank transactions, chart of accounts, journals and ledger entries, trial balance, income statement and balance sheet, VAT and corporate tax returns, and a 4-week change log. Accounting-firm users can work across every client company in their portfolio.

Figures come straight from Pennylane's ledger, computed server-side, so Claude doesn't recalculate amounts itself. The connector can't create, modify or delete data, and it can't move money. Access is limited to paid plans (Essentiel and above) and to each user's existing permissions.

Tools

  • get_changelog
  • get_company
  • get_context
  • get_customer
  • get_customer_invoice
  • get_entry
  • get_financial_report
  • get_journal
  • get_ledger_account
  • get_product
  • get_supplier
  • get_supplier_invoice
  • get_supplier_payment
  • get_tax_returns
  • get_transaction
  • get_vat_returns
  • list_accounts
  • list_customer_invoices
  • list_customer_payments
  • list_customers
  • list_ledger_entry_lines
  • list_products
  • list_supplier_invoices
  • list_supplier_payments

Only use plugins from developers you trust. Anthropic does not control which tools developers make available and cannot verify that they will work as intended or that they won’t change.

View all plugins

Intuit QuickBooks

Categorize bank transactions, reconcile accounts, send invoices, and run reports with QuickBooks in Claude.

By Intuit QuickBooks

Add Intuit QuickBooks in Claude (opens in new tab)

Intuit Accountant Suite

Beta

Categorize, reconcile, close and report on QuickBooks client books, built for accounting and bookkeeping firms.

By Intuit QuickBooks

Add Intuit Accountant Suite in Claude (opens in new tab)

Polywhaler

Whale trades, trade scores and Smart Money rankings for Polymarket and Kalshi, so Claude can research prediction market flow for you.

By Polywhaler

Add Polywhaler in Claude (opens in new tab)

AnythingMCP

Connect Claude to SAP, weclapp, DATEV, Odoo, Etsy, Shopware, Billbee, Sendcloud, Deutsche Bahn, Telegram, Bundesbank & 180+ business APIs — or turn any REST, SOAP, GraphQL or SQL API into MCP tools.

By helpcode.ai

Add AnythingMCP in Claude (opens in new tab)

Gemini

Connect AI assistants to live crypto markets, prediction markets, your trading accounts, all through our secure read-only plugin

By Gemini Space Station, LLC

Add Gemini in Claude (opens in new tab)

etoro

etoro. Where Our Collective Intelligence Meets Your Claude

By etoro

Add etoro in Claude (opens in new tab)