Perplexity Computer

Hand off Claude dashboards to Perplexity Computer and keep building on them

Add to Claude
(opens in new tab)

Send a dashboard from Claude's Share > Export > Send to menu to Perplexity Computer, which rebuilds it in a new thread you can keep working on in Perplexity. From Claude, you can read the thread's status and messages, see the files Computer produced, and get download links for those files. Usage is billed against your Perplexity account credits.

Tools

  • create_asset_download
  • import-claude-dashboard-from-url
  • list_thread_assets
  • read_thread

Only use plugins from developers you trust. Anthropic does not control which tools developers make available and cannot verify that they will work as intended or that they won’t change.

View all plugins

Notion

Auto-connect

Connect your Notion workspace to search, update, and power workflows across tools

By Notion

Add Notion in Claude (opens in new tab)

Wispr Flow

Auto-connect

Your meetings, notes, and tasks from Wispr Flow — now native context for Claude.

By Wispr Flow

Add Wispr Flow in Claude (opens in new tab)

Google Cloud BigQuery

BigQuery: Advanced analytical insights for agents

By Google

Add Google Cloud BigQuery in Claude (opens in new tab)

Atlassian

Auto-connect

Search, read and update Jira, Confluence, Bitbucket, Loom and other Atlassian apps with your existing Atlassian permissions.

By Atlassian

Add Atlassian in Claude (opens in new tab)

Supabase

Auto-connect

Manage databases, authentication, and storage

By Supabase

Add Supabase in Claude (opens in new tab)

HubSpot

Auto-connect

CRM context for every answer, insight, and action

By HubSpot

Add HubSpot in Claude (opens in new tab)