Perseus Vault — Persistent Memory for Claude

Persistent, deterministic memory for AI agents. They guess, we remember. 122 canonical MCP tools: remember, recall, search, link entities, bi-temporal journal + audit trail, state management, AES-256-GCM encryption enabled by default. Local-first, single Rust binary, zero cloud dependencies.

Add to Claude
(opens in new tab)

Perseus Vault gives Claude durable memory across sessions. It is a single Rust binary with an embedded SQLite database — no Docker, no Postgres, no cloud. Features include:

- **122 canonical MCP tools** for entity storage, hybrid search (FTS5 + dense vector), knowledge-graph traversal, journal audit trail, and state management

- **AES-256-GCM encryption at rest enabled by default** for fresh installations

- **Fully local** — never phones home, no telemetry, air-gapped by default

- **Agent-first design** — entity lifecycle with Ebbinghaus decay, auto-promotion, archiving

- **Works with any MCP host** — Claude Desktop, Claude Code, Cursor, Hermes Agent, Perseus, and more

Install in one line: `curl -sSf https://raw.githubusercontent.com/Perseus-Computing-LLC/perseus-vault/main/scripts/install.sh | sh`

View all plugins

Google Drive

Search, read, and upload files instantly

Add Google Drive in Claude (opens in new tab)

Gmail

Draft replies, summarize threads, & search your inbox

Add Gmail in Claude (opens in new tab)

Google Calendar

Manage your schedule and coordinate meetings effortlessly

Add Google Calendar in Claude (opens in new tab)

Microsoft 365

Access SharePoint, OneDrive, Outlook, and Teams directly in Claude

Add Microsoft 365 in Claude (opens in new tab)

Canva

Auto-connect

Search, create, autofill, and export Canva designs

Add Canva in Claude (opens in new tab)

Slack

Auto-connect

Send messages, create canvases, and fetch Slack data

Add Slack in Claude (opens in new tab)