Perspective AI

Find out why customers subscribe, stay or cancel. Design and field AI-moderated interviews with your customers, then read the themes and the transcripts behind them.

Add to Claude
(opens in new tab)

Perspective AI runs customer research as AI-moderated conversations. Instead of a survey that collects whatever the question happened to ask, an AI interviewer holds a real conversation with each person, follows up when an answer is vague, and returns both the quotes and the structured data behind them.

This connector gives Claude the controls. Describe the question you need answered and Claude can design the study, write the interview guide, set the structured fields to capture, and launch it — by shareable link, embedded in your product, or shared with invited participants. While it runs, Claude can check completion and trust scores, pull individual transcripts, search across every conversation, and run aggregate analysis without exporting anything.

Typical uses:

• Exit interviews with customers who cancelled, and the fixes ranked by revenue at risk

• Win/loss interviews with recent buyers and lost deals

• Onboarding and activation research with new users

• NPS detractor and passive follow-up that explains the score

• Concept and pricing tests before launch

• Conversational intake that qualifies leads instead of collecting form fields

Built for teams at tech and subscription companies — customer success, product, sales and marketing — who need to know why customers subscribe, stay or cancel, and want the answer in days rather than a quarter.

Requires a Perspective AI account. Sign in with OAuth; Claude works inside the workspaces you already have access to.

What Claude can change: it can create invite links for participants, send results to Slack, HubSpot, Gmail or a webhook through automations you set up, overwrite a study's settings, and permanently delete automations. Tests with AI participants use workspace credits.

Tools

  • agent_template_get
  • agent_template_search
  • automation_create
  • automation_delete
  • automation_list
  • automation_test
  • automation_update
  • campaign_get
  • conversations_data_analysis
  • conversations_explorer
  • conversations_search
  • integration_manage
  • onboarding_start
  • participant_invite
  • participant_search
  • perspective_await_job
  • perspective_create
  • perspective_get
  • perspective_get_conversation
  • perspective_get_conversations
  • perspective_get_embed_options
  • perspective_get_preview_link
  • perspective_get_stats
  • perspective_import_conversation

Only use plugins from developers you trust. Anthropic does not control which tools developers make available and cannot verify that they will work as intended or that they won’t change.

View all plugins

Superpowers

Core skills library for Claude Code: TDD, debugging, collaboration patterns, and proven techniques

Add Superpowers in Claude (opens in new tab)

ElevenLabs

Manage your ElevenAgents voice agents in your chat

Add ElevenLabs in Claude (opens in new tab)

monday.com

Auto-connect

monday.com project management & CRM for projects, tasks, portfolios, boards, workflows, milestones, dependencies, forms, dashboards, cross-project portfolio status, and critical paths.

Add monday.com in Claude (opens in new tab)

Vercel

Build and deploy web apps and agents

Add Vercel in Claude (opens in new tab)

Hugging Face

Access the Hugging Face Hub and thousands of Gradio Apps

Add Hugging Face in Claude (opens in new tab)

Speko

Make phone calls, transcribe audio, and narrate text.

Add Speko in Claude (opens in new tab)