pg-aiguide

Search pg and Tiger docs, learn database skills

Add to Claude
(opens in new tab)

Give your agent Postgres skills and documentation. Helps AI coding tools generate better PostgreSQL code.

Tools

  • search_docs
  • view_skill

Only use plugins from developers you trust. Anthropic does not control which tools developers make available and cannot verify that they will work as intended or that they won’t change.

View all plugins

Vercel

Auto-connect

Analyze, debug, and manage projects and deployments

Add Vercel in Claude (opens in new tab)

Context7

Up-to-date docs for LLMs and AI code editors

Add Context7 in Claude (opens in new tab)

Atlassian

Auto-connect

Search, read and update Jira, Confluence, Bitbucket, Loom and other Atlassian apps with your existing Atlassian permissions.

Add Atlassian in Claude (opens in new tab)

Superpowers

Core skills library for Claude Code: TDD, debugging, collaboration patterns, and proven techniques

Add Superpowers in Claude (opens in new tab)

Supabase

Auto-connect

Manage databases, authentication, and storage

Add Supabase in Claude (opens in new tab)

Linear

Auto-connect

Manage issues, projects & team workflows in Linear

Add Linear in Claude (opens in new tab)