PGA – Play Golf

Find a golf coach

Add to Claude
(opens in new tab)

Get personalized coaching from a PGA of America Golf Professional, whose expertise and on-course insight helps you understand your game more clearly and improve where it matters most. Find a golf coach matched to your goals, skill level, location, and schedule.

Use this app to compare coach offerings, view their availability, and book a lesson that fits your schedule. Online tips and videos can help, but taking a lesson with the right coach is the most effective way to make lasting improvements and play better golf with confidence.

Tools

  • book_golf_lesson
  • get_golf_coach_availability
  • search_golf_coaches
  • search_golf_programs

Only use plugins from developers you trust. Anthropic does not control which tools developers make available and cannot verify that they will work as intended or that they won’t change.

View all plugins

Google Calendar

Manage your schedule and coordinate meetings effortlessly

Add Google Calendar in Claude (opens in new tab)

Microsoft 365

Access SharePoint, OneDrive, Outlook, and Teams directly in Claude

Add Microsoft 365 in Claude (opens in new tab)

Wispr Flow

Auto-connect

Your meetings, notes, and tasks from Wispr Flow — now native context for Claude.

Add Wispr Flow in Claude (opens in new tab)

O’Reilly

Discover O'Reilly's expert learning content

Add O’Reilly in Claude (opens in new tab)

Calendly

Manage scheduling and access meeting recaps

Add Calendly in Claude (opens in new tab)

Superhuman Mail

Auto-connect

The best email & calendar assistant for Gmail & Outlook

Add Superhuman Mail in Claude (opens in new tab)