Phished
Anthropic verifiedPhished MCP plus reporting, simulation and risk-detection scripts for Claude Code
Other plugins
Frontend Design
Anthropic verifiedFrontend design skill for UI/UX implementation
Superpowers
Anthropic verifiedCore skills library for Claude Code: TDD, debugging, collaboration patterns, and proven techniques
Code Review
Anthropic verifiedAutomated code review for pull requests using multiple specialized agents with confidence-based scoring
Context7
Anthropic verifiedUpstash Context7 MCP server for up-to-date documentation lookup. Connects to Context7's hosted remote MCP server (https://mcp.context7.com/mcp) — no local Node.js or npx required — to pull version-specific documentation and code examples directly from source repositories into your LLM context. Authenticate with Context7 when prompted.
Code Simplifier
Anthropic verifiedAgent that simplifies and refines code for clarity, consistency, and maintainability while preserving functionality
Playwright
Anthropic verifiedBrowser automation and end-to-end testing MCP server by Microsoft. Enables Claude to interact with web pages, take screenshots, fill forms, click elements, and perform automated browser testing workflows.