Phished

Phished's entire ZIR app at your fingertips directly in Claude

Add to Claude
(opens in new tab)

Phished MCP's server allows you to connect directly to your Phished tenant and control it. You have access to all endpoints in our API, which allow you to basically control Phished directly from your local Claude instance.

Tools

  • create-administrator
  • create-allow-block-list-entry
  • create-button-response
  • create-department
  • create-domain
  • create-email-branding-template
  • create-landing-page
  • create-location
  • create-recipient
  • create-simulation-template
  • create-smtp-profile
  • create-sso-configuration
  • create-target-list
  • delete-activation-report
  • delete-administrator
  • delete-allow-block-list-entry
  • delete-button-response
  • delete-department
  • delete-email-branding-template
  • delete-landing-page
  • delete-location
  • delete-recipient
  • delete-recipient-by-email
  • delete-smtp-profile

Only use plugins from developers you trust. Anthropic does not control which tools developers make available and cannot verify that they will work as intended or that they won’t change.

View all plugins

Gmail

Draft replies, summarize threads, & search your inbox

By Google

Add Gmail in Claude (opens in new tab)

Microsoft 365

Access SharePoint, OneDrive, Outlook, and Teams directly in Claude

By Anthropic

Add Microsoft 365 in Claude (opens in new tab)

Slack

Auto-connect

Send messages, create canvases, and fetch Slack data

By Slack

Add Slack in Claude (opens in new tab)

ClickUp

Auto-connect

Project management & collaboration for teams & agents

By ClickUp

Add ClickUp in Claude (opens in new tab)

ClickFunnels

Connect Claude to ClickFunnels to view, create, and update your funnels, contacts, courses, and store data.

By ClickFunnels

Add ClickFunnels in Claude (opens in new tab)

Oneteam

The modern Employee Experience platform to connect, train, and retain the people who represent your brand every day.

By Oneteam

Add Oneteam in Claude (opens in new tab)