Phoenix by HG Insights

AI-powered B2B data intelligence & analytics

Add to Claude
(opens in new tab)

Phoenix by HG Insights gives Claude access to rich B2B technographic and firmographic data, enabling intelligent analysis of technology adoption, competitive intelligence, and market insights. Query detailed data on what technologies companies use, their spending patterns, and firmographic profiles. Phoenix uses agent-based automation to answer complex business questions, helping sales, marketing, and strategy teams make data-driven decisions about target accounts, market sizing, and competitive positioning.

Tools

  • company_technographic
  • company_firmographic
  • company_search
  • company_intent
  • company_spend
  • company_cloud_spend
  • company_contracts
  • company_fai
  • company_operating_signals
  • company_install_time_series
  • company_gov_opportunities
  • company_gov_relationships
  • contact_search
  • contact_enrich
  • web_search

Only use plugins from developers you trust. Anthropic does not control which tools developers make available and cannot verify that they will work as intended or that they won’t change.

View all plugins

Shopify

Build, manage, and analyze your Shopify store

By Shopify

Add Shopify in Claude (opens in new tab)

HubSpot

Auto-connect

CRM context for every answer, insight, and action

By HubSpot

Add HubSpot in Claude (opens in new tab)

monday.com

Auto-connect

monday.com project management & CRM for projects, tasks, portfolios, boards, workflows, milestones, dependencies, forms, dashboards, cross-project portfolio status, and critical paths.

By monday.com

Add monday.com in Claude (opens in new tab)

Retiring January 2027. Send QuickBooks invoices, estimates, payment links; get reports, bills, customers, leads, payroll, benchmarks and loans. Move to Intuit QuickBooks to keep working in Claude.

By Intuit QuickBooks

Add [Retiring] Intuit QuickBooks in Claude (opens in new tab)

Apollo.io

Auto-connect

Find leads by hiring and funding signals, enrich contacts, and manage outreach sequences

By Apollo.io

Add Apollo.io in Claude (opens in new tab)

Hostinger Connector

Manage your Hostinger services via Claude — deploy websites, launch eCommerce stores, configure domains and DNS, control VPS servers, run email marketing campaigns, and manage your subscriptions.

By Hostinger

Add Hostinger Connector in Claude (opens in new tab)