Photo Album Builder
Anthropic verifiedPhoto Album Builder: helps you pick 2 to 14 photos from your library and exports them as one finished album sheet — grid or strip — saved in your MegaScenes account.
- Made by MegaScenes
Other plugins
Frontend Design
Anthropic verifiedFrontend design skill for UI/UX implementation
Superpowers
Anthropic verifiedCore skills library for Claude Code: TDD, debugging, collaboration patterns, and proven techniques
Code Review
Anthropic verifiedAutomated code review for pull requests using multiple specialized agents with confidence-based scoring
Context7
Anthropic verifiedUpstash Context7 MCP server for up-to-date documentation lookup. Connects to Context7's hosted remote MCP server (https://mcp.context7.com/mcp) — no local Node.js or npx required — to pull version-specific documentation and code examples directly from source repositories into your LLM context. Authenticate with Context7 when prompted.
Code Simplifier
Anthropic verifiedAgent that simplifies and refines code for clarity, consistency, and maintainability while preserving functionality
Playwright
Anthropic verifiedBrowser automation and end-to-end testing MCP server by Microsoft. Enables Claude to interact with web pages, take screenshots, fill forms, click elements, and perform automated browser testing workflows.