Photo Restoration

Old or damaged photos from your MegaScenes library, restored: scratches, tears, creases, stains and faded colors repaired, the same photo with the same people.

Add to Claude
(opens in new tab)

What’s included

  • Megascenes Photo RestorationConnects to megascenes.com

  • photo-restorationUse whenever the person asks for a restored photo, or for things like photo restoration, restore old photos or repair damaged photo. Delivers it as a finished file with Photo Restoration by MegaScenes…
View all plugins

Canva

Auto-connect

Search, create, autofill, and export Canva designs

Add Canva in Claude (opens in new tab)

Figma

Auto-connect

Generate diagrams and better code from Figma context

Add Figma in Claude (opens in new tab)

Frontend Design

Frontend design skill for UI/UX implementation

Add Frontend Design in Claude (opens in new tab)

vidIQ

Research and create for YouTube, Instagram & TikTok

Add vidIQ in Claude (opens in new tab)

Adobe

Design, combine, and edit with Adobe pro tools

Add Adobe in Claude (opens in new tab)

Design

Accelerate design workflows — critique, design system management, UX writing, accessibility audits, research synthesis, and dev handoff. From exploration to pixel-perfect specs.

Add Design in Claude (opens in new tab)