PHP LSP

PHP language server (Intelephense) for code intelligence

  • Install in
  • Plugin source View source
  • Installs 32,856

PHP LSP integrates Intelephense, a high-performance PHP language server, into Claude Code. This plugin enables intelligent PHP development with features like code completion, signature help, go to definition, find all references, symbol search, and real-time diagnostics for .php files.

The plugin provides hover information, code formatting, syntax highlighting, and advanced type support out of the box. It helps Claude better understand your PHP codebase structure and navigate between files, classes, and methods with precision.

How to use: After installing the plugin, Claude automatically gains enhanced PHP intelligence. Simply work with your PHP files as normal - Claude will leverage the language server for better code understanding, accurate suggestions, and reliable refactoring assistance. The plugin requires Intelephense to be installed globally via npm install -g intelephense.

Other plugins

Frontend Design

Frontend design skill for UI/UX implementation

Superpowers

Core skills library for Claude Code: TDD, debugging, collaboration patterns, and proven techniques

Code Review

Automated code review for pull requests using multiple specialized agents with confidence-based scoring

Context7

Upstash Context7 MCP server for up-to-date documentation lookup. Connects to Context7's hosted remote MCP server (https://mcp.context7.com/mcp) — no local Node.js or npx required — to pull version-specific documentation and code examples directly from source repositories into your LLM context. Authenticate with Context7 when prompted.

Code Simplifier

Agent that simplifies and refines code for clarity, consistency, and maintainability while preserving functionality

Playwright

Browser automation and end-to-end testing MCP server by Microsoft. Enables Claude to interact with web pages, take screenshots, fill forms, click elements, and perform automated browser testing workflows.