Pi Security

Agentic product security platform

Add to Claude
(opens in new tab)

Integrate Pi Security with Claude to give your workflows superpowers and unlock new ones using our industry-leading context engine.

Tools

  • pi_design_review_get
  • pi_design_review_markdown_create
  • pi_design_review_url_create
  • pi_design_reviews_list
  • pi_finding_get
  • pi_findings_list
  • pi_gatekeeper_issue_get
  • pi_gatekeeper_issues_list
  • pi_gatekeeper_pr_get
  • pi_gatekeeper_prs_list
  • pi_knowledgebase_query
  • pi_package_remediation_plan_fetch
  • pi_package_remediation_plan_prepare
  • pi_playbook_comment_create
  • pi_playbook_task_query
  • pi_remediation_plan_fetch
  • pi_report_markdown_upload
  • pi_threat_model_app_get
  • pi_threat_model_app_section_get
  • pi_threat_model_apps_list
  • whoami

Only use plugins from developers you trust. Anthropic does not control which tools developers make available and cannot verify that they will work as intended or that they won’t change.

View all plugins

Freshservice

Manage tickets, assets, changes, and IT requests

By Freshworks

Add Freshservice in Claude (opens in new tab)

Drata

Agentic Trust Management on demand.

By Drata Inc.

Add Drata in Claude (opens in new tab)

Tines

Securely deploy servers in a matter of seconds in Tines

By Tines

Add Tines in Claude (opens in new tab)

Sprinto MCP

Manage trust workflows

By Sprinto

Add Sprinto MCP in Claude (opens in new tab)

Phished

Phished's entire ZIR app at your fingertips directly in Claude

By Phished BV

Add Phished in Claude (opens in new tab)

Fingerprint

Fraud prevention through device intelligence. Query identification events and manage your Fingerprint workspace to detect bots, account takeovers, and suspicious activity.

By Fingerprint

Add Fingerprint in Claude (opens in new tab)