PicPay

PicPay. Seu próximo banco.

Add to Claude
(opens in new tab)

Integre a inteligência artificial diretamente ao core banking do PicPay.

Permita que seus agentes realizem operações, gerenciem cofrinhos e consultem saldos em tempo real, mantendo você sempre no controle com aprovação via celular.

Tools

  • balance_account_get
  • bills_slips_list
  • cards_invoice_get
  • cards_invoice_summary_get
  • cards_invoice_transactions_list
  • cards_invoices_list
  • cards_list
  • investments_list
  • piggy_list
  • pix_contacts_list
  • pix_keys_list
  • pix_limits_get
  • statements_list
  • open_finance_connected_accounts_list
  • open_finance_prepaid_transactions_list
  • open_finance_credit_card_transactions_list
  • open_finance_prepaid_balance_get

Only use plugins from developers you trust. Anthropic does not control which tools developers make available and cannot verify that they will work as intended or that they won’t change.

View all plugins

Stripe

Payment processing and financial infrastructure tools

By Stripe

Add Stripe in Claude (opens in new tab)

Retiring January 2027. Send QuickBooks invoices, estimates, payment links; get reports, bills, customers, leads, payroll, benchmarks and loans. Move to Intuit QuickBooks to keep working in Claude.

By Intuit QuickBooks

Add [Retiring] Intuit QuickBooks in Claude (opens in new tab)

Interactive Brokers (IBKR)

Trade, invest, analyze, and manage global markets

By Interactive Brokers

Add Interactive Brokers (IBKR) in Claude (opens in new tab)

Era Context

Manage your personal finances using Claude

By Tinwell Labs Inc, DBA Era

Add Era Context in Claude (opens in new tab)

PocketSmith Complete Access

Search and categorise transactions, track your budgets and analyse spending trends, forecast your net worth and monitor your cashflow! Work with your live PocketSmith data in plain language.

By PocketSmith Ltd

Add PocketSmith Complete Access in Claude (opens in new tab)

Intuit Credit Karma

Credit score factors & insights

By Intuit Credit Karma

Add Intuit Credit Karma in Claude (opens in new tab)