Picsart Media Studio

Turn your clips and photos into finished videos

Add to Claude
(opens in new tab)

Create, edit, and render videos and images in Claude. Picsart Media Studio turns plain-language requests into editable scenes using your clips and photos, Picsart Drive files, text, and built-in templates, looks, and transitions. Results can be saved to your Picsart Drive.

Use Picsart Media Studio to:

Start from a Template:

"Use the end-card template to make a spring sale outro with a 'Shop now' button."

Use Your Own Media:

"Upload a photo or pick one from my Picsart Drive and put it in a heart-shaped frame."

Edit and Assemble Videos:

"Join these three clips into a 9:16 video with a transition on every cut."

Add Captions:

"Transcribe this interview and add captions that highlight each word as it's spoken."

Reframe Videos:

"Reframe this video to 9:16, following the speaker instead of center-cropping."

Preview and Export:

"Show me a few frames, then render it as an MP4 and a GIF."

Every result is an editable scene you can refine and render again.

Tools

  • picsart_media_analyze_audio
  • picsart_media_apply_effect
  • picsart_media_apply_gradient
  • picsart_media_apply_look
  • picsart_media_apply_motion_preset
  • picsart_media_apply_scene_template
  • picsart_media_apply_text_animation
  • picsart_media_contact_sheet
  • picsart_media_describe_scene_template
  • picsart_media_describe_video
  • picsart_media_diff_layouts
  • picsart_media_discover_fonts
  • picsart_media_drive_list
  • picsart_media_drive_save
  • picsart_media_expand_scene_ref
  • picsart_media_export
  • picsart_media_get_capabilities
  • picsart_media_get_recipe
  • picsart_media_get_scene_schema
  • picsart_media_import_figma_paint
  • picsart_media_import_svg_path
  • picsart_media_job_status
  • picsart_media_layout_lint
  • picsart_media_list_fonts

Only use plugins from developers you trust. Anthropic does not control which tools developers make available and cannot verify that they will work as intended or that they won’t change.

View all plugins

Canva

Auto-connect

Search, create, autofill, and export Canva designs

By Canva

Add Canva in Claude (opens in new tab)

Figma

Auto-connect

Generate diagrams and better code from Figma context

By Figma

Add Figma in Claude (opens in new tab)

Frontend Design

Frontend design skill for UI/UX implementation

Skills · anthropics/claude-plugins-official

Add Frontend Design in Claude (opens in new tab)

vidIQ

Research and create for YouTube, Instagram & TikTok

By vidIQ

Add vidIQ in Claude (opens in new tab)

Adobe

Design, combine, and edit with Adobe pro tools

By Adobe Inc.

Add Adobe in Claude (opens in new tab)

Design

Accelerate design workflows — critique, design system management, UX writing, accessibility audits, research synthesis, and dev handoff. From exploration to pixel-perfect specs.

Skills · anthropics/knowledge-work-plugins

Add Design in Claude (opens in new tab)