Pigment

Analyze business data and build planning models in your Pigment workspace

Add to Claude
(opens in new tab)
  • Developer tierVerified plugins come from developers whose identity Anthropic has verified. Learn more. Verified
  • Install in
  • Categories Data, Databases
  • Installs 652

Analyze business data and build custom Pigment models, metrics, and boards through natural language.

What’s included

  • aggregating-view-dataExecution skill. Use when a View needs totals or subtotals, when a value must roll up with something other than Sum (average, min, max, count, last), when a snapshot metric adds up across time instead…
  • analyzing-pigment-dataAlways use this skill when querying, exploring, or analyzing existing data in a Pigment workspace. Covers the analysis workflow, query formulation, data concepts, analysis patterns, ambiguity handling…
  • architecting-multi-application-solutionsPlanning skill. Use when deciding how to split work across Pigment applications, designing Hub-and-spoke data flows, or planning Test & Deploy across environments.
  • auditing-a-pigment-applicationExecution skill. Use when auditing, reviewing, or health-checking a Pigment application. Covers the structured audit checklist, severity classification, and output format. Also triggers on requests to…
  • building-a-full-applicationPlanning skill. Use when building a complete Pigment application from scratch or when the request spans multiple modeling phases. This skill, together with any other planning skill the request calls f…
  • building-pigment-framesUse this skill whenever you're building, updating, or troubleshooting a Pigment Frame — a full-page, custom-coded visualisation (JavaScript, canvas, or inline SVG) that reads Pigment data through the…
View all plugins

Notion

Auto-connect

Connect your Notion workspace to search, update, and power workflows across tools

Add Notion in Claude (opens in new tab)

Supabase

Auto-connect

Manage databases, authentication, and storage

Add Supabase in Claude (opens in new tab)

Small Business

Pre-built small business workflows to help you run and grow your business. Supports a majority of the tools you already use. You approve every step that touches money or customers. Install and then ask Claude to help you get onboarded.

Add Small Business in Claude (opens in new tab)

Cloudflare

Build websites and applications, and manage your Cloudflare account

Add Cloudflare in Claude (opens in new tab)

Airtable

Bring your structured data to Claude

Add Airtable in Claude (opens in new tab)

Lovable

Auto-connect

Build, iterate, inspect, and deploy Lovable apps

Add Lovable in Claude (opens in new tab)