Pigment

Analyze business data

Add to Claude
(opens in new tab)

Analyze data from your Pigment workspace without leaving Claude. Query metrics, surface insights, generate forecasts, and create reports. All requests respect your existing permissions and access controls. Ideal for finance teams, analysts, and planners who need quick insights from their planning data to make informed decisions.

Tools

  • GetApplications
  • FindAiMetrics
  • QueryData

Only use plugins from developers you trust. Anthropic does not control which tools developers make available and cannot verify that they will work as intended or that they won’t change.

View all plugins

Stripe

Payment processing and financial infrastructure tools

Add Stripe in Claude (opens in new tab)

Retiring January 2027. Send QuickBooks invoices, estimates, payment links; get reports, bills, customers, leads, payroll, benchmarks and loans. Move to Intuit QuickBooks to keep working in Claude.

Add [Retiring] Intuit QuickBooks in Claude (opens in new tab)

Small Business

Pre-built small business workflows to help you run and grow your business. Supports a majority of the tools you already use. You approve every step that touches money or customers. Install and then ask Claude to help you get onboarded.

Add Small Business in Claude (opens in new tab)

Xero

Access your Xero financials from any conversation

Add Xero in Claude (opens in new tab)

NetSuite

Connect Claude to NetSuite data for analysis & insights

Add NetSuite in Claude (opens in new tab)

freee

freeeの各種プロダクトへのデータ下書作成、自動登録、登録済みデータの分析 / Draft, register, and analyze data across freee products

Add freee in Claude (opens in new tab)