Pinata
Anthropic verifiedUpload, share and manage files on Pinata from Claude: the Pinata MCP server plus the pinata skill
- Made by Pinata
Other plugins
Frontend Design
Anthropic verifiedFrontend design skill for UI/UX implementation
Superpowers
Anthropic verifiedCore skills library for Claude Code: TDD, debugging, collaboration patterns, and proven techniques
Code Review
Anthropic verifiedAutomated code review for pull requests using multiple specialized agents with confidence-based scoring
Context7
Anthropic verifiedUpstash Context7 MCP server for up-to-date documentation lookup. Connects to Context7's hosted remote MCP server (https://mcp.context7.com/mcp) — no local Node.js or npx required — to pull version-specific documentation and code examples directly from source repositories into your LLM context. Authenticate with Context7 when prompted.
Code Simplifier
Anthropic verifiedAgent that simplifies and refines code for clarity, consistency, and maintainability while preserving functionality
Playwright
Anthropic verifiedBrowser automation and end-to-end testing MCP server by Microsoft. Enables Claude to interact with web pages, take screenshots, fill forms, click elements, and perform automated browser testing workflows.