Pine Labs Payments Assistant

Query your Pine Labs payments data in plain language — orders, transactions, settlements, subscriptions and success rates, plus integration help for developers.

Add to Claude
(opens in new tab)

Pine Labs Payments Assistant connects Claude to your Pine Labs merchant account so you can ask questions about your payments data in plain language and get straight answers — without hopping between dashboards.

Once connected, you can:

Look up orders and transactions — find an order by Pine Labs order ID or your own merchant reference, pull orders and refunds over a date range, or search a transaction by ID, and see full status and payment-method breakdown.

Track settlements — check settlement status, amounts, and which transactions make up a given payout, by UTR or across a date range.

Monitor payment links — retrieve payment link details and current status, individually or as a date-range report.

Manage recurring payments — review subscription plans, subscriptions, and subscription presentations, with filters for status, frequency, amount, and date.

Monitor performance — check your transaction success rate over a recent window.

Ship integrations faster — generate Pine Labs checkout integration code for your stack (Django, Flask, FastAPI, Express, Next.js, or Gin) and pull the right API reference from the live OpenAPI specs.

Built for merchants, finance and operations teams, and developers integrating Pine Labs.

Access uses OAuth — you sign in with your Pine Labs credentials, and Claude can only see data for accounts you authorise. The payments, settlement, subscription, and reporting tools are read-only: they retrieve and explain your data. The integration tools read your project's dependency files to detect your stack and generate code for you to review before applying. No tool in this connector can move funds, issue refunds, or modify your account.

Tools

  • detect_stack
  • get_api_documentation
  • get_bin_details
  • get_merchant_success_rate
  • get_order_details
  • get_payment_link
  • get_plans
  • get_presentation
  • get_settlement
  • get_subscriptions
  • integrate_pinelabs_checkout
  • list_plural_apis
  • search_transaction

Only use plugins from developers you trust. Anthropic does not control which tools developers make available and cannot verify that they will work as intended or that they won’t change.

View all plugins

Stripe

Payment processing and financial infrastructure tools

Add Stripe in Claude (opens in new tab)

Retiring January 2027. Send QuickBooks invoices, estimates, payment links; get reports, bills, customers, leads, payroll, benchmarks and loans. Move to Intuit QuickBooks to keep working in Claude.

Add [Retiring] Intuit QuickBooks in Claude (opens in new tab)

Figma

Auto-connect

Generate diagrams and better code from Figma context

Add Figma in Claude (opens in new tab)

Superpowers

Core skills library for Claude Code: TDD, debugging, collaboration patterns, and proven techniques

Add Superpowers in Claude (opens in new tab)

Supabase

Auto-connect

Manage databases, authentication, and storage

Add Supabase in Claude (opens in new tab)

Vercel

Auto-connect

Analyze, debug, and manage projects and deployments

Add Vercel in Claude (opens in new tab)