Pinecone

Pinecone vector database integration. Streamline your Pinecone development with powerful tools for managing vector indexes, querying data, and rapid prototyping. Use slash commands like /quickstart to generate AGENTS.md files and initialize Python projects and /query to quickly explore indexes. Access the Pinecone MCP server for creating, describing, upserting and querying indexes with Claude. Perfect for developers building semantic search, RAG applications, recommendation systems, and other ve

  • Install in
  • Plugin source View source
  • Installs 10,334

Integrate Pinecone vector database directly into your Claude Code workflow. This plugin provides a complete toolkit for managing vector indexes, querying data with natural language, and rapidly prototyping semantic search applications—all without leaving your editor.

The MCP server gives you access to seven powerful tools: list-indexes, describe-index, describe-index-stats, search-records, create-index-for-model, upsert-records, and rerank-documents. Build RAG applications, recommendation systems, and semantic search features with full control over your vector data.

How to use: Run /pinecone:quickstart to generate AGENTS.md files and walk through a Python tutorial. Use /pinecone:query to search your indexes interactively—specify an index name, namespace, and optional reranker. Run /pinecone:help for setup guidance and troubleshooting. You can also ask Claude directly to "list my Pinecone indexes" or "create a new index for my embeddings model."

Requires a Pinecone API key set as PINECONE_API_KEY environment variable before starting Claude Code. Sign up for a free account at pinecone.io to get started.

Other plugins

Frontend Design

Frontend design skill for UI/UX implementation

Superpowers

Core skills library for Claude Code: TDD, debugging, collaboration patterns, and proven techniques

Code Review

Automated code review for pull requests using multiple specialized agents with confidence-based scoring

Context7

Upstash Context7 MCP server for up-to-date documentation lookup. Connects to Context7's hosted remote MCP server (https://mcp.context7.com/mcp) — no local Node.js or npx required — to pull version-specific documentation and code examples directly from source repositories into your LLM context. Authenticate with Context7 when prompted.

Code Simplifier

Agent that simplifies and refines code for clarity, consistency, and maintainability while preserving functionality

Playwright

Browser automation and end-to-end testing MCP server by Microsoft. Enables Claude to interact with web pages, take screenshots, fill forms, click elements, and perform automated browser testing workflows.