Pinegap

AI-powered Equity Research Platform

Add to Claude
(opens in new tab)

Pinegap helps power the day-to-day fundamental research workflows of buy-side equity analysts and portfolio managers across hedge funds, mutual funds, and RIAs - from idea generation and ramping up on new companies to ongoing maintenance research.

Tools

  • company-profile
  • competitive-landscape
  • earnings-price-reactions
  • executive-bios
  • health
  • latest-period
  • management-compensation-drivers
  • market-quote
  • podcast
  • primer
  • proxy-review
  • proxy-voting
  • red-flag-governance
  • stock-lookup
  • value-chain
  • watchlist-create
  • watchlist-list
  • watchlist-update

Only use plugins from developers you trust. Anthropic does not control which tools developers make available and cannot verify that they will work as intended or that they won’t change.

View all plugins

Gemini

Connect AI assistants to live crypto markets, prediction markets, your trading accounts, all through our secure read-only plugin

By Gemini Space Station, LLC

Add Gemini in Claude (opens in new tab)

NetSuite

Connect Claude to NetSuite data for analysis & insights

By Oracle NetSuite

Add NetSuite in Claude (opens in new tab)

Polywhaler

Whale trades, trade scores and Smart Money rankings for Polymarket and Kalshi, so Claude can research prediction market flow for you.

By Polywhaler

Add Polywhaler in Claude (opens in new tab)

Retiring January 2027. Send QuickBooks invoices, estimates, payment links; get reports, bills, customers, leads, payroll, benchmarks and loans. Move to Intuit QuickBooks to keep working in Claude.

By Intuit QuickBooks

Add [Retiring] Intuit QuickBooks in Claude (opens in new tab)

Xero

Access your Xero financials from any conversation

By Xero Limited

Add Xero in Claude (opens in new tab)

Interactive Brokers (IBKR)

Trade, invest, analyze, and manage global markets

By Interactive Brokers

Add Interactive Brokers (IBKR) in Claude (opens in new tab)