Pinelabs one

View transactions, settlements, stores, POS support, and PineAI workflows from your Pine Labs One merchant account.

Add to Claude
(opens in new tab)

Pine Labs One connects Claude to a merchant’s authenticated Pine Labs account. Merchants can view their profile, stores, POS terminals, recent transactions, transaction summaries, settlements, payouts, and service-ticket status. They can raise support tickets and manage PineAI agents, chat sessions, and scheduled business reports.

Access is secured through OAuth, and results are scoped to the signed-in merchant account. The connector does not initiate payments, refunds, payouts, or transfers of funds.

Tools

  • createAutonomousAgent
  • createChatSession
  • createSchedule
  • deleteSchedule
  • enableAgent
  • getActivationStatus
  • getAgents
  • getAppOverview
  • getAvailableTools
  • getIssueCategories
  • getLastTransactions
  • getMerchantOverview
  • getPayoutSummary
  • getPosTerminals
  • getRunHistory
  • getScheduleCount
  • getScheduleRuns
  • getSessionMessages
  • getSettlementByUtr
  • getSettlementList
  • getStoreDetails
  • getStoreList
  • getStorePerformance
  • getTicketStatus

Only use plugins from developers you trust. Anthropic does not control which tools developers make available and cannot verify that they will work as intended or that they won’t change.

View all plugins

Notion

Auto-connect

Connect your Notion workspace to search, update, and power workflows across tools

By Notion

Add Notion in Claude (opens in new tab)

ClickUp

Auto-connect

Project management & collaboration for teams & agents

By ClickUp

Add ClickUp in Claude (opens in new tab)

Wispr Flow

Auto-connect

Your meetings, notes, and tasks from Wispr Flow — now native context for Claude.

By Wispr Flow

Add Wispr Flow in Claude (opens in new tab)

Google Cloud BigQuery

BigQuery: Advanced analytical insights for agents

By Google

Add Google Cloud BigQuery in Claude (opens in new tab)

Gmail

Draft replies, summarize threads, & search your inbox

By Google

Add Gmail in Claude (opens in new tab)

Microsoft 365

Access SharePoint, OneDrive, Outlook, and Teams directly in Claude

By Anthropic

Add Microsoft 365 in Claude (opens in new tab)