Pinterest Ads by Markifact

Create, manage and report on Pinterest Ads in Claude. Markifact's Pinterest Ads MCP builds campaigns, ad groups and image, video and carousel ads, manages budgets, keywords, audiences and promotions, and pulls reports. Every change waits for your approval.

Other plugins

Frontend Design

Frontend design skill for UI/UX implementation

Superpowers

Core skills library for Claude Code: TDD, debugging, collaboration patterns, and proven techniques

Code Review

Automated code review for pull requests using multiple specialized agents with confidence-based scoring

Context7

Upstash Context7 MCP server for up-to-date documentation lookup. Connects to Context7's hosted remote MCP server (https://mcp.context7.com/mcp) — no local Node.js or npx required — to pull version-specific documentation and code examples directly from source repositories into your LLM context. Authenticate with Context7 when prompted.

Code Simplifier

Agent that simplifies and refines code for clarity, consistency, and maintainability while preserving functionality

Playwright

Browser automation and end-to-end testing MCP server by Microsoft. Enables Claude to interact with web pages, take screenshots, fill forms, click elements, and perform automated browser testing workflows.