Pinterest Ads Optimizer - Automations.app

12 read-only Pinterest Ads skills for campaign audits, creative, keywords, Shopping, Performance+, attribution, budget pacing, and testing.

Add to Claude
(opens in new tab)

What’s included

  • pinterest-ads-ab-testDesign or interpret a Pinterest Ads split test for creative, targeting or optimization.
  • pinterest-ads-attributionReconcile Pinterest Ads conversion and revenue reporting with GA4 or aggregate order data.
  • pinterest-ads-audience-placementDiagnose Pinterest audience and placement performance from comparable ad group reporting.
  • pinterest-ads-budget-pacingReview Pinterest Ads budget pacing and propose capped budget scenarios without changing spend.
  • pinterest-ads-campaign-auditAudit Pinterest Ads campaign and ad group performance against the business objective.
  • pinterest-ads-catalog-shoppingReview Pinterest Catalogs, product groups and Shopping ads for practical feed or merchandising fixes.
View all plugins

Shopify

Build, manage, and analyze your Shopify store

Add Shopify in Claude (opens in new tab)

Schedule posts, analyze, and manage social media with AI

Add Metricool Social Media Management in Claude (opens in new tab)

Windsor.ai

Instagram, Meta Ads, Google Ads, Google Analytics, Google Search Console, Google Business Profile, YouTube, TikTok, LinkedIn & 350+ sources. Report on them and manage ads and posts.

Add Windsor.ai in Claude (opens in new tab)

Small Business

Pre-built small business workflows to help you run and grow your business. Supports a majority of the tools you already use. You approve every step that touches money or customers. Install and then ask Claude to help you get onboarded.

Add Small Business in Claude (opens in new tab)

Windsor.ai for Social Media

Analyze and post organic social content across Instagram, Facebook, TikTok, YouTube, LinkedIn, Threads and Google Business Profile. Reply to comments and reviews, update videos and listings.

Add Windsor.ai for Social Media in Claude (opens in new tab)

Realize Plugin

Query Realize campaigns, pull performance reports, and create/update campaigns, ad items, and conversion rules through natural language — powered by the Realize remote MCP.

Add Realize Plugin in Claude (opens in new tab)