Pipe17

Search, analyze and act on orders, inventory and fulfillments in Pipe17

Add to Claude
(opens in new tab)

This connector gives Claude access to Pipe17, the connected OMS for brands and 3PLs. Claude reads the orders, shipments, fulfillments, inventory, products, customers, locations, integrations, routing rules, automations and exceptions in your account. That data comes from the sales channels, ERPs, warehouses and 3PLs you connect to Pipe17.

Ask Claude why an order is stuck and which exceptions it has, what inventory does a SKU have at every location, how your routing rules are set up, or how a field maps between Pipe17 and a connected system.

Claude can also create sales orders, update or cancel orders, and record fulfillments. A cancellation starts with a summary of what will change, and Claude asks you to confirm before going ahead.

You sign in with your Pipe17 account, which reaches every organization you belong to. Claude acts as your Pipe17 user and sees only what you can see. Admins can turn off MCP access for an organization in Pipe17.

Tools

  • cancel-order
  • create-sales-order
  • fulfill-order
  • get-automation
  • get-customer
  • get-customers
  • get-exception
  • get-fulfillment
  • get-fulfillments
  • get-fulfillments-by-order
  • get-integration
  • get-inventory
  • get-location
  • get-order
  • get-order-by-external-id
  • get-order-routing
  • get-orders
  • get-product
  • get-product-variants
  • get-products
  • get-schema-mapping-context
  • get-schema-mappings
  • get-shipments-by-order
  • get-shipping-request

Only use plugins from developers you trust. Anthropic does not control which tools developers make available and cannot verify that they will work as intended or that they won’t change.

View all plugins

Shopify

Build, manage, and analyze your Shopify store

By Shopify

Add Shopify in Claude (opens in new tab)

Zillow

Search homes, rentals, neighborhoods, and affordability

By Zillow Inc.

Add Zillow in Claude (opens in new tab)

Squarespace

Find a domain name for your next idea, and run your Squarespace store's orders, products and customers, all from Claude.

By Squarespace

Add Squarespace in Claude (opens in new tab)

SlickTrip

Search flights, hotels and seats, then get alerted the moment a price drops.

By SlickTrip

Add SlickTrip in Claude (opens in new tab)

Kajabi

Build and grow your Kajabi business with Claude

By Kajabi

Add Kajabi in Claude (opens in new tab)

Bling MCP

Access and manage your Bling directly in Claude.

By Bling

Add Bling MCP in Claude (opens in new tab)