Pipedrive

Find deals, update records, manage activities and work with your live CRM data using natural language.

Add to Claude
(opens in new tab)

Connect Claude directly to your CRM to securely search customer information, update records and complete everyday sales tasks without switching between applications. The official Pipedrive connector gives Claude access to your live CRM data while respecting your existing user permissions.

Key features:

- Find deals, contacts, organisations, activities and customer information instantly

- Create and update CRM records using natural language

- Keep deals, contacts and organisations up to date

- Review pipeline progress, recent activities and customer interactions

- Add notes and schedule follow up activities

Example prompts:

- Show me all open deals over €10,000 that haven't been updated in the last two weeks

- Create a follow up activity for next Monday and add today's meeting notes to the deal

- Find all contacts at Acme and show me our recent interactions

- Move the Acme deal to the Proposal Sent stage and schedule a follow up for Friday

- Create a new contact for Sarah Lee at TechCorp and link it to the existing organisation

Why use the official connector?

- Built and maintained by Pipedrive

- Secure OAuth authentication

- Works with live CRM data

- Respects your existing permissions

- No coding or custom integrations required

- Available on all paid Pipedrive plans

Tools

  • addActivity
  • addDeal
  • addNote
  • addOrganization
  • addPerson
  • convertLeadToDeal
  • getActivities
  • getActivity
  • getDeal
  • getDeals
  • getLeadConversionStatus
  • getNote
  • getNotes
  • getOrganization
  • getOrganizations
  • getPerson
  • getPersons
  • getStage
  • getStages
  • searchDeals
  • searchLeads
  • searchOrganization
  • searchPersons
  • updateActivity

Only use plugins from developers you trust. Anthropic does not control which tools developers make available and cannot verify that they will work as intended or that they won’t change.

View all plugins

HubSpot

Auto-connect

CRM context for every answer, insight, and action

By HubSpot

Add HubSpot in Claude (opens in new tab)

monday.com

Auto-connect

monday.com project management & CRM for projects, tasks, portfolios, boards, workflows, milestones, dependencies, forms, dashboards, cross-project portfolio status, and critical paths.

By monday.com

Add monday.com in Claude (opens in new tab)

Wispr Flow

Auto-connect

Your meetings, notes, and tasks from Wispr Flow — now native context for Claude.

By Wispr Flow

Add Wispr Flow in Claude (opens in new tab)

Apollo.io

Auto-connect

Find leads by hiring and funding signals, enrich contacts, and manage outreach sequences

By Apollo.io

Add Apollo.io in Claude (opens in new tab)

Notion

Auto-connect

Connect your Notion workspace to search, update, and power workflows across tools

By Notion

Add Notion in Claude (opens in new tab)

Atlassian

Auto-connect

Search, read and update Jira, Confluence, Bitbucket, Loom and other Atlassian apps with your existing Atlassian permissions.

By Atlassian

Add Atlassian in Claude (opens in new tab)