Pitch

Create, edit, and share presentations, then see who engaged with them

Add to Claude
(opens in new tab)

Build on-brand decks directly from Claude, pulling from the context you’ve already connected. Pitch creates whatever you describe in your template’s style, or fills in variables from your data for precise results. Search your decks and reuse their content, organize your workspace, set up share links, and track engagement.

Tools

  • add-slide-from-template
  • compose-slide
  • create-presentation
  • create-presentation-link
  • create-presentation-with-variables
  • create-theme
  • delete-slide
  • get-job
  • get-media
  • get-presentation
  • get-presentation-link-analytics
  • get-presentation-link-visit
  • get-presentation-slides
  • get-teamspace
  • get-template
  • get-template-slides-html
  • get-workspace-info
  • list-folders
  • list-pitch-skills
  • list-presentation-link-visits
  • list-presentation-links
  • list-teamspaces
  • list-templates
  • list-workspace-members

Only use plugins from developers you trust. Anthropic does not control which tools developers make available and cannot verify that they will work as intended or that they won’t change.

View all plugins

Canva

Auto-connect

Search, create, autofill, and export Canva designs

Add Canva in Claude (opens in new tab)

Figma

Auto-connect

Generate diagrams and better code from Figma context

Add Figma in Claude (opens in new tab)

Frontend Design

Frontend design skill for UI/UX implementation

Add Frontend Design in Claude (opens in new tab)

HubSpot

Auto-connect

CRM context for every answer, insight, and action

Add HubSpot in Claude (opens in new tab)

Adobe

Design, combine, and edit with Adobe pro tools

Add Adobe in Claude (opens in new tab)

Design

Accelerate design workflows — critique, design system management, UX writing, accessibility audits, research synthesis, and dev handoff. From exploration to pixel-perfect specs.

Add Design in Claude (opens in new tab)