Pitch Agent

Comps, precedents, LBO to a branded pitch deck, end to end

Add to Claude
(opens in new tab)

What’s included

  • 3-statement-modelComplete, populate and fill out 3-statement financial model templates (Income Statement, Balance Sheet, Cash Flow Statement) . Use when asked to fill out model templates, complete existing model frame…
  • audit-xlsAudit a spreadsheet for formula accuracy, errors, and common mistakes. Scopes to a selected range, a single sheet, or the entire model (including financial-model integrity checks like BS balance, cash…
  • comps-analysisBuild institutional-grade comparable company analyses with operating metrics, valuation multiples, and statistical benchmarking in Excel/spreadsheet format. **Perfect for:** - Public company valuation…
  • dcf-modelReal DCF (Discounted Cash Flow) model creation for equity valuation. Retrieves financial data from SEC filings and analyst reports, builds comprehensive cash flow projections with proper WACC calculat…
  • deck-refreshUpdates a presentation with new numbers — quarterly refreshes, earnings updates, comp rolls, rebased market data. Use whenever the user asks to "update the deck with Q4 numbers", "refresh the comps",…
  • ib-check-deckInvestment banking presentation quality checker. Reviews a pitch deck or client-ready presentation for (1) number consistency across slides, (2) data-narrative alignment, (3) language polish against I…

  • pitch-agentEnd-to-end investment banking pitch agent. Given a target company and a strategic situation (e.g., "exploring strategic alternatives"), autonomously pulls comps and precedents from market data, builds…
View all plugins

Small Business

Pre-built small business workflows to help you run and grow your business. Supports a majority of the tools you already use. You approve every step that touches money or customers. Install and then ask Claude to help you get onboarded.

Add Small Business in Claude (opens in new tab)

Google Drive

Search, read, and upload files instantly

Add Google Drive in Claude (opens in new tab)

Microsoft 365

Access SharePoint, OneDrive, Outlook, and Teams directly in Claude

Add Microsoft 365 in Claude (opens in new tab)

Slack

Auto-connect

Send messages, create canvases, and fetch Slack data

Add Slack in Claude (opens in new tab)

Notion

Auto-connect

Connect your Notion workspace to search, update, and power workflows across tools

Add Notion in Claude (opens in new tab)

Atlassian

Auto-connect

Search, read and update Jira, Confluence, Bitbucket, Loom and other Atlassian apps with your existing Atlassian permissions.

Add Atlassian in Claude (opens in new tab)