PitchBook Premium

PitchBook data, embedded in the way you work.

Add to Claude
(opens in new tab)

Bring the depth of PitchBook's industry-leading private capital market intelligence into Claude. Powered by our MCP server, PitchBook clients can seamlessly search and analyze firms, deals, funds, and key players—unlocking trusted insights for confident decisions, actionable intelligence, and market benchmarking, all within their AI workflows.

Tools

  • pitchbook_search
  • pitchbook_get_profile
  • pitchbook_get_company_deals
  • pitchbook_get_company_investors
  • pitchbook_get_company_financials
  • pitchbook_get_deal_participants
  • pitchbook_get_deal_cap_table
  • pitchbook_get_investor_funds
  • pitchbook_get_investor_investments
  • pitchbook_get_fund_lp_commitments
  • pitchbook_get_team_members
  • pitchbook_get_news_analysis
  • pitchbook_get_call_transcripts_analysis
  • pitchbook_get_private_market_reports_analysis
  • pitchbook_get_public_market_reports_analysis
  • pitchbook_get_help_center_analysis
  • pitchbook_get_vc_exit_predictor
  • pitchbook_get_valuation_estimates
  • pitchbook_get_fund_portfolio_holdings
  • pitchbook_get_employee_counts
  • pitchbook_get_similar_companies
  • pitchbook_get_public_equity_data
  • pitchbook_search_document_titles

Only use plugins from developers you trust. Anthropic does not control which tools developers make available and cannot verify that they will work as intended or that they won’t change.

View all plugins

Stripe

Payment processing and financial infrastructure tools

By Stripe

Add Stripe in Claude (opens in new tab)

Retiring January 2027. Send QuickBooks invoices, estimates, payment links; get reports, bills, customers, leads, payroll, benchmarks and loans. Move to Intuit QuickBooks to keep working in Claude.

By Intuit QuickBooks

Add [Retiring] Intuit QuickBooks in Claude (opens in new tab)

Bigdata.com

Financial news, SEC filings, earnings call transcripts, fundamentals, sentiment, market data and stock research for AI, with every answer cited. The sources that move markets.

By RavenPack

Add Bigdata.com in Claude (opens in new tab)

Financial Datasets

Access stock market data

By Financial Datasets, Inc.

Add Financial Datasets in Claude (opens in new tab)

Quartr

Financial data and AI infrastructure for company research.

By Quartr

Add Quartr in Claude (opens in new tab)

Pinegap

AI-powered Equity Research Platform

By PineGap

Add Pinegap in Claude (opens in new tab)