Pixeltable

Build multimodal AI applications with Pixeltable -- tables, computed columns, embedding search, UDFs, tool-calling agents, and 25+ AI provider integrations.

  • Install in
  • Plugin source View source
  • Installs 119

Pixeltable is a plugin that helps you build multimodal AI applications using Pixeltable's declarative table framework. It provides expert guidance on tables, computed columns, embedding indexes, user-defined functions (UDFs), tool-calling agents, and integrations with 25+ AI providers including OpenAI, Anthropic, Gemini, Groq, Bedrock, Together, Fireworks, and Ollama. Instead of stitching together LangChain, pandas, and vector databases, you work with a single unified system where inserting a row automatically triggers the entire computed-column pipeline.

The plugin includes two specialist agents: a Pipeline Architect that designs Pixeltable schemas for multimodal ML pipelines — mapping out tables, views, computed columns, indexes, and UDFs — and a Debugger that diagnoses failing or stale pipelines using CLI inspection and SDK validation. Both agents encode Pixeltable-specific best practices and anti-patterns so you avoid common pitfalls.

Two slash commands round out the plugin: /scaffold generates new Pixeltable projects from templates (knowledge bases, chat agents, audio transcription, video search, and more) and /add-provider walks you through wiring up any supported AI provider as a computed column in your tables.

How to use: Type /scaffold to create a new Pixeltable project from a template. Use /add-provider to integrate an AI provider like OpenAI or Anthropic into your pipeline. Ask questions like "design a RAG pipeline for PDF documents", "debug why my computed column returns empty results", or "set up a video search table with embedding indexes" to get expert Pixeltable guidance from the built-in agents.

Other plugins

Frontend Design

Frontend design skill for UI/UX implementation

Superpowers

Core skills library for Claude Code: TDD, debugging, collaboration patterns, and proven techniques

Code Review

Automated code review for pull requests using multiple specialized agents with confidence-based scoring

Context7

Upstash Context7 MCP server for up-to-date documentation lookup. Connects to Context7's hosted remote MCP server (https://mcp.context7.com/mcp) — no local Node.js or npx required — to pull version-specific documentation and code examples directly from source repositories into your LLM context. Authenticate with Context7 when prompted.

Code Simplifier

Agent that simplifies and refines code for clarity, consistency, and maintainability while preserving functionality

Playwright

Browser automation and end-to-end testing MCP server by Microsoft. Enables Claude to interact with web pages, take screenshots, fill forms, click elements, and perform automated browser testing workflows.