PlaceCall

Make phone calls to US businesses with an AI caller: book a table, an appointment or a restaurant reservation, or ask a question. You confirm each call and get back what they said.

Add to Claude
(opens in new tab)

PlaceCall places real outbound phone calls to US businesses on your behalf and returns a structured result: whether the task was completed, what the business said, and a transcript. Use it to check whether a place is open, confirm hours or availability, ask a specific question, or book a table. It can also suggest businesses to call for a request, with a phone number and a ready-to-use brief for each.

No call is placed without you confirming that specific number and brief. Each call opens by saying that the caller is an AI assistant and that the line is recorded. If the business asks something your request didn't cover, PlaceCall asks you in the chat and relays your answer to the call.

To connect, sign in with Google or email; a PlaceCall account is created automatically with free credits. Calls and place suggestions use prepaid credits from that account. PlaceCall calls US phone numbers only, except numbers in Indiana, Louisiana, Minnesota, Montana and Nebraska.

Tools

  • answer_question
  • get_call_result
  • place_call
  • prepare_call
  • suggest_places

Only use plugins from developers you trust. Anthropic does not control which tools developers make available and cannot verify that they will work as intended or that they won’t change.

View all plugins

ClickUp

Auto-connect

Project management & collaboration for teams & agents

By ClickUp

Add ClickUp in Claude (opens in new tab)

Wispr Flow

Auto-connect

Your meetings, notes, and tasks from Wispr Flow — now native context for Claude.

By Wispr Flow

Add Wispr Flow in Claude (opens in new tab)

Gmail

Draft replies, summarize threads, & search your inbox

By Google

Add Gmail in Claude (opens in new tab)

Microsoft 365

Access SharePoint, OneDrive, Outlook, and Teams directly in Claude

By Anthropic

Add Microsoft 365 in Claude (opens in new tab)

Slack

Auto-connect

Send messages, create canvases, and fetch Slack data

By Slack

Add Slack in Claude (opens in new tab)

Notion

Auto-connect

Connect your Notion workspace to search, update, and power workflows across tools

By Notion

Add Notion in Claude (opens in new tab)