Plaid Developer Tools

Monitor, debug, and optimize your Plaid integration

Add to Claude
(opens in new tab)

Enables developers to build agents that fetch Plaid Link conversion insights, usage metrics, and Item diagnostics using the Anthropic API.

Tools

  • plaid_debug_item
  • plaid_get_link_analytics
  • plaid_get_usages
  • plaid_list_teams

Only use plugins from developers you trust. Anthropic does not control which tools developers make available and cannot verify that they will work as intended or that they won’t change.

View all plugins

Supabase

Auto-connect

Manage databases, authentication, and storage

By Supabase

Add Supabase in Claude (opens in new tab)

Vercel

Auto-connect

Analyze, debug, and manage projects and deployments

By Vercel

Add Vercel in Claude (opens in new tab)

Datadog

Auto-connect

Debug and resolve issues using Datadog telemetry

By Datadog

Add Datadog in Claude (opens in new tab)

Sentry

Search, query, and debug errors intelligently

By Sentry.io

Add Sentry in Claude (opens in new tab)

Atlassian

Auto-connect

Search, read and update Jira, Confluence, Bitbucket, Loom and other Atlassian apps with your existing Atlassian permissions.

By Atlassian

Add Atlassian in Claude (opens in new tab)

Linear

Auto-connect

Manage issues, projects & team workflows in Linear

By Linear (Linear Orbit, Inc.)

Add Linear in Claude (opens in new tab)