Planday

Manage Planday scheduling (Early access)

Add to Claude
(opens in new tab)

With early access, you can connect directly to your Planday account to manage scheduling, shifts, and team absences entirely through natural conversation.

Save time and streamline your daily operations by bringing instant workforce insights directly into your workflow. Instead of switching tabs, you can simply ask for what you need: check who is on shift next Saturday, see Anna’s remaining annual leave balance, or instantly verify James’s working-time compliance before booking his next shift. You can draft, assign, and publish shifts individually, or ask Claude to factor in upcoming events to help you quickly coordinate next week's schedule.

Core Capabilities:

Scheduling: View, create, assign, and publish shifts by department, employee, or date.

Employees: Look up staff groups, roles, and department structures.

Absence: Check live leave balances and review policies

Compliance: Check working-time rules on a schedule

Enterprise-Grade Security & Permissions:

Every action respects your existing Planday user permissions. Managers only access manager-level data, while employees only see their own information. No data is surfaced that would not normally be available to you inside the Planday app.

Securely connect via your standard Planday login with zero configuration required.

Tools

  • approve_shift_swap
  • assign_shift
  • create_draft_shift
  • get_working_time_rule
  • list_absence_accounts
  • list_absence_policies
  • list_departments
  • list_employees
  • list_shifts
  • list_working_time_rules
  • profile
  • publish_draft_shifts

Only use plugins from developers you trust. Anthropic does not control which tools developers make available and cannot verify that they will work as intended or that they won’t change.

View all plugins

Wispr Flow

Auto-connect

Your meetings, notes, and tasks from Wispr Flow — now native context for Claude.

By Wispr Flow

Add Wispr Flow in Claude (opens in new tab)

Notion

Auto-connect

Connect your Notion workspace to search, update, and power workflows across tools

By Notion

Add Notion in Claude (opens in new tab)

Atlassian

Auto-connect

Search, read and update Jira, Confluence, Bitbucket, Loom and other Atlassian apps with your existing Atlassian permissions.

By Atlassian

Add Atlassian in Claude (opens in new tab)

HubSpot

Auto-connect

CRM context for every answer, insight, and action

By HubSpot

Add HubSpot in Claude (opens in new tab)

Linear

Auto-connect

Manage issues, projects & team workflows in Linear

By Linear (Linear Orbit, Inc.)

Add Linear in Claude (opens in new tab)

Granola

Auto-connect

The AI notepad for meetings, now in Claude. Ask about your notes, transcripts and meeting context.

By Granola

Add Granola in Claude (opens in new tab)