PlanetScale

An authenticated hosted MCP server that accesses your PlanetScale organizations, databases, branches, schema, and Insights data. Query against your data, surface slow queries, and get organizational and account information.

  • Install in
  • Plugin source View source
  • Installs 2,633

Connect Claude directly to your PlanetScale databases with an authenticated MCP server. Browse your organizations, databases, branches, and schema. Run queries against your data, surface slow queries through PlanetScale Insights, and get organizational and account information — all from within Claude Code.

The plugin also includes expert database skills for MySQL, PostgreSQL, Vitess, and PlanetScale's sharded Postgres offering (Neki). These skills give Claude deep knowledge of schema design, indexing strategies, query optimization, transaction handling, sharding patterns, VSchema setup, online DDL operations, and production-safe migration workflows.

How to use: After installing, Claude can access your PlanetScale resources through natural language. Try prompts like:

  • "List all databases in my PlanetScale organization"
  • "Show the schema for the users table on the main branch"
  • "Find the slowest queries hitting my production database"
  • "Help me design an index strategy for this query pattern"
  • "What's the best way to run this schema migration safely on PlanetScale?"

Other plugins

Frontend Design

Frontend design skill for UI/UX implementation

Superpowers

Core skills library for Claude Code: TDD, debugging, collaboration patterns, and proven techniques

Code Review

Automated code review for pull requests using multiple specialized agents with confidence-based scoring

Context7

Upstash Context7 MCP server for up-to-date documentation lookup. Connects to Context7's hosted remote MCP server (https://mcp.context7.com/mcp) — no local Node.js or npx required — to pull version-specific documentation and code examples directly from source repositories into your LLM context. Authenticate with Context7 when prompted.

Code Simplifier

Agent that simplifies and refines code for clarity, consistency, and maintainability while preserving functionality

Playwright

Browser automation and end-to-end testing MCP server by Microsoft. Enables Claude to interact with web pages, take screenshots, fill forms, click elements, and perform automated browser testing workflows.