PlanetScale

Authenticated access to your Postgres and MySQL DB's

Add to Claude
(opens in new tab)

Access to your PlanetScale organizations, databases, branches, schema, and Insights data.

Tools

  • planetscale_list_organizations
  • planetscale_list_databases
  • planetscale_list_branches
  • planetscale_get_organization
  • planetscale_get_database
  • planetscale_get_branch
  • planetscale_get_branch_schema
  • planetscale_execute_read_query
  • planetscale_execute_write_query
  • planetscale_get_insights
  • planetscale_list_regions_for_organization
  • planetscale_list_cluster_size_skus
  • planetscale_list_invoices
  • planetscale_get_invoice_line_items
  • planetscale_search_documentation

Only use plugins from developers you trust. Anthropic does not control which tools developers make available and cannot verify that they will work as intended or that they won’t change.

View all plugins

Supabase

Auto-connect

Manage databases, authentication, and storage

By Supabase

Add Supabase in Claude (opens in new tab)

Cloudflare

Build websites and applications, and manage your Cloudflare account

By Cloudflare

Add Cloudflare in Claude (opens in new tab)

Notion

Auto-connect

Connect your Notion workspace to search, update, and power workflows across tools

By Notion

Add Notion in Claude (opens in new tab)

Atlassian

Auto-connect

Search, read and update Jira, Confluence, Bitbucket, Loom and other Atlassian apps with your existing Atlassian permissions.

By Atlassian

Add Atlassian in Claude (opens in new tab)

Superpowers

Core skills library for Claude Code: TDD, debugging, collaboration patterns, and proven techniques

Skills and hooks · obra/superpowers

Add Superpowers in Claude (opens in new tab)

Vercel

Auto-connect

Analyze, debug, and manage projects and deployments

By Vercel

Add Vercel in Claude (opens in new tab)