Planning Center

Interact with your church data

Add to Claude
(opens in new tab)

Connect Planning Center to Claude to interact with your ministry data through natural conversation. Each user connects with their own account, so Claude only sees what their Planning Center permissions allow.

Tools

  • groups_event_attendances
  • groups_events
  • groups_group_types
  • groups_memberships
  • groups_search
  • people_background_checks
  • people_church_campuses
  • people_current_organization
  • people_field_data
  • people_field_definitions
  • people_form_fields
  • people_form_submissions
  • people_form_submissions_create
  • people_forms
  • people_households
  • people_list_results
  • people_lists
  • people_note_categories
  • people_notes
  • people_notes_create
  • people_search
  • people_tabs
  • people_workflow_cards
  • people_workflow_categories

Only use plugins from developers you trust. Anthropic does not control which tools developers make available and cannot verify that they will work as intended or that they won’t change.

View all plugins

Google Calendar

Manage your schedule and coordinate meetings effortlessly

By Google

Add Google Calendar in Claude (opens in new tab)

Microsoft 365

Access SharePoint, OneDrive, Outlook, and Teams directly in Claude

By Anthropic

Add Microsoft 365 in Claude (opens in new tab)

Shopify

Build, manage, and analyze your Shopify store

By Shopify

Add Shopify in Claude (opens in new tab)

HubSpot

Auto-connect

CRM context for every answer, insight, and action

By HubSpot

Add HubSpot in Claude (opens in new tab)

monday.com

Auto-connect

monday.com project management & CRM for projects, tasks, portfolios, boards, workflows, milestones, dependencies, forms, dashboards, cross-project portfolio status, and critical paths.

By monday.com

Add monday.com in Claude (opens in new tab)

Wispr Flow

Auto-connect

Your meetings, notes, and tasks from Wispr Flow — now native context for Claude.

By Wispr Flow

Add Wispr Flow in Claude (opens in new tab)