Plaud

Search and extract insights from your Plaud recordings.

Add to Claude
(opens in new tab)

Plaud AI connects your voice recordings to Claude. Browse your recording library, read transcripts, get AI summaries, extract action items, and draft follow-up emails — all through natural conversation.

Tools

  • list_files
  • get_file
  • get_note
  • get_transcript
  • get_current_user

Only use plugins from developers you trust. Anthropic does not control which tools developers make available and cannot verify that they will work as intended or that they won’t change.

View all plugins

Notion

Auto-connect

Connect your Notion workspace to search, update, and power workflows across tools

By Notion

Add Notion in Claude (opens in new tab)

Zoom for Claude

Auto-connect

Search, recap, and act on your Zoom meetings

By Zoom

Add Zoom for Claude in Claude (opens in new tab)

Google Drive

Search, read, and upload files instantly

By Google

Add Google Drive in Claude (opens in new tab)

Microsoft 365

Access SharePoint, OneDrive, Outlook, and Teams directly in Claude

By Anthropic

Add Microsoft 365 in Claude (opens in new tab)

Slack

Auto-connect

Send messages, create canvases, and fetch Slack data

By Slack

Add Slack in Claude (opens in new tab)

Atlassian

Auto-connect

Search, read and update Jira, Confluence, Bitbucket, Loom and other Atlassian apps with your existing Atlassian permissions.

By Atlassian

Add Atlassian in Claude (opens in new tab)