Play Sheet Music

Ask Claude to generate and play some sheet music for you with a visual component

Add to Claude
(opens in new tab)

Ask Claude to generate and play some sheet music for you with a visual component.

View all plugins

Spotify

Music and podcast recommendations, just for you.

By Spotify

Add Spotify in Claude (opens in new tab)

Sonos

Control your Sonos system

By Sonos, Inc.

Add Sonos in Claude (opens in new tab)

Splice

Search Splice's sounds catalog, build stacks & more!

By Splice

Add Splice in Claude (opens in new tab)

Melon

Browse music charts & your personalized music picks

By Kakao Entertainment

Add Melon in Claude (opens in new tab)

Descript

Transcribe, edit, clean up, and clip videos and podcasts

By Descript

Add Descript in Claude (opens in new tab)

beehiiv

Connect your beehiiv workspace to draft, design, analyze, and more.

By beehiiv

Add beehiiv in Claude (opens in new tab)