Playground

Creates interactive HTML playgrounds — self-contained single-file explorers with visual controls, live preview, and prompt output with copy button

  • Install in
  • Plugin source View source
  • Installs 64,198

Generates interactive HTML playgrounds — self-contained single-file explorers with visual controls, a live preview panel, and a natural-language prompt output with a one-click copy button. Every playground is a single HTML file with all CSS and JavaScript inline, requiring no external dependencies.

Choose from six built-in templates: Design Playground for exploring visual components like buttons, cards, and typography; Data Explorer for constructing SQL queries, API calls, and regex patterns; Concept Map for knowledge mapping and educational tools; Document Critique for review workflows with approve/reject actions; Diff Review for line-by-line code review; and Code Map for visualizing codebase relationships and data flow.

Each playground ships with a dark theme, sensible defaults, 3–5 named presets, and instant live preview updates as you adjust controls. The generated prompt output uses qualitative, human-readable language rather than raw value dumps, making it ready to paste directly into Claude or other tools.

How to use: Invoke the skill with /playground followed by what you want to explore. Try prompts like: "create a playground for button design styles", "build a SQL query explorer for my users table", "make an interactive concept map for machine learning fundamentals", or "create a diff review tool for my PR changes".

Other plugins

Frontend Design

Frontend design skill for UI/UX implementation

Superpowers

Core skills library for Claude Code: TDD, debugging, collaboration patterns, and proven techniques

Code Review

Automated code review for pull requests using multiple specialized agents with confidence-based scoring

Context7

Upstash Context7 MCP server for up-to-date documentation lookup. Connects to Context7's hosted remote MCP server (https://mcp.context7.com/mcp) — no local Node.js or npx required — to pull version-specific documentation and code examples directly from source repositories into your LLM context. Authenticate with Context7 when prompted.

Code Simplifier

Agent that simplifies and refines code for clarity, consistency, and maintainability while preserving functionality

Playwright

Browser automation and end-to-end testing MCP server by Microsoft. Enables Claude to interact with web pages, take screenshots, fill forms, click elements, and perform automated browser testing workflows.