PlayMCP

Connect and use PlayMCP servers in your toolbox

Add to Claude
(opens in new tab)

You can add a variety of MCP servers, including Kakao services registered in PlayMCP, to your toolbox and use them through the Connector.

View all plugins

Wispr Flow

Auto-connect

Your meetings, notes, and tasks from Wispr Flow — now native context for Claude.

By Wispr Flow

Add Wispr Flow in Claude (opens in new tab)

Notion

Auto-connect

Connect your Notion workspace to search, update, and power workflows across tools

By Notion

Add Notion in Claude (opens in new tab)

Atlassian

Auto-connect

Search, read and update Jira, Confluence, Bitbucket, Loom and other Atlassian apps with your existing Atlassian permissions.

By Atlassian

Add Atlassian in Claude (opens in new tab)

HubSpot

Auto-connect

CRM context for every answer, insight, and action

By HubSpot

Add HubSpot in Claude (opens in new tab)

Linear

Auto-connect

Manage issues, projects & team workflows in Linear

By Linear (Linear Orbit, Inc.)

Add Linear in Claude (opens in new tab)

Granola

Auto-connect

The AI notepad for meetings, now in Claude. Ask about your notes, transcripts and meeting context.

By Granola

Add Granola in Claude (opens in new tab)