Playwright

Browser automation and end-to-end testing MCP server by Microsoft. Enables Claude to interact with web pages, take screenshots, fill forms, click elements, and perform automated browser testing workflows.

  • Install in
  • Plugin source View source
  • Installs 319,887

Playwright MCP enables Claude to automate browser interactions through structured accessibility data rather than screenshots. This provides fast, lightweight browser automation without requiring vision models—Claude works directly with the page's accessibility tree for deterministic, reliable interactions.

Key capabilities include navigating to URLs, clicking elements, filling forms, handling file uploads, managing browser dialogs, taking screenshots, generating PDFs, and running custom Playwright scripts. The server also provides tab management, network request inspection, console message retrieval, and comprehensive test assertion tools for end-to-end testing workflows.

How to use: Ask Claude to perform browser tasks naturally. Try prompts like "Navigate to example.com and take a screenshot", "Fill out the login form with username test@email.com", "Click the Submit button and wait for the confirmation message", or "Run an end-to-end test that verifies the checkout flow works correctly". Claude will use the appropriate browser automation tools to complete these tasks.

Other plugins

Frontend Design

Frontend design skill for UI/UX implementation

Superpowers

Core skills library for Claude Code: TDD, debugging, collaboration patterns, and proven techniques

Code Review

Automated code review for pull requests using multiple specialized agents with confidence-based scoring

Context7

Upstash Context7 MCP server for up-to-date documentation lookup. Connects to Context7's hosted remote MCP server (https://mcp.context7.com/mcp) — no local Node.js or npx required — to pull version-specific documentation and code examples directly from source repositories into your LLM context. Authenticate with Context7 when prompted.

Code Simplifier

Agent that simplifies and refines code for clarity, consistency, and maintainability while preserving functionality

GitHub

Official GitHub MCP server for repository management. Create issues, manage pull requests, review code, search repositories, and interact with GitHub's full API directly from Claude Code.