Pliant

Query and manage your Pliant corporate spend, cards, team, and accounting directly in Claude.

Add to Claude
(opens in new tab)

Pliant is a corporate card and spend management platform. Query and manage your Pliant data directly in Claude, within your existing Pliant permissions.

Key features:

• Spending: Explore transactions, account activity, and trends.

• Receipts: Find receipts and get your receipt-inbox address.

• Transactions: Comment, categorize, assign, and split.

• Accounting: Maintain suppliers, projects, categories, and VAT rates.

• Cards: Request cards, change limits, lock or unlock, approve requests.

• Members and teams: Invite and update members, organize teams and budgets.

Security: Claude only accesses data permitted by your Pliant role. Changes require your approval, and card requests and limit changes follow your organization's approval rules. The connector cannot transfer money or initiate payments.

Tools

  • add_team_members
  • approve_card_request
  • approve_limit_change_request
  • assign_card_project
  • assign_card_team
  • assign_project_team
  • attach_receipt
  • claim_card_copilot
  • code_transaction
  • create_accounting_dimension
  • create_beneficiary
  • create_custom_field
  • create_custom_field_option
  • create_team
  • create_transfer_draft
  • deactivate_custom_field
  • deactivate_custom_field_option
  • deactivate_member
  • deactivate_team
  • delete_accounting_dimension
  • delete_custom_field
  • delete_custom_field_option
  • delete_teams
  • demote_team_managers

Only use plugins from developers you trust. Anthropic does not control which tools developers make available and cannot verify that they will work as intended or that they won’t change.

View all plugins

Intuit QuickBooks

Categorize bank transactions, reconcile accounts, send invoices, and run reports with QuickBooks in Claude.

By Intuit QuickBooks

Add Intuit QuickBooks in Claude (opens in new tab)

Intuit Accountant Suite

Beta

Categorize, reconcile, close and report on QuickBooks client books, built for accounting and bookkeeping firms.

By Intuit QuickBooks

Add Intuit Accountant Suite in Claude (opens in new tab)

Pennylane

Ask Claude about your Pennylane data: invoices, bank transactions, ledger, financial statements and VAT, read-only.

By Pennylane

Add Pennylane in Claude (opens in new tab)

AnythingMCP

Connect Claude to SAP, weclapp, DATEV, Odoo, Etsy, Shopware, Billbee, Sendcloud, Deutsche Bahn, Telegram, Bundesbank & 180+ business APIs — or turn any REST, SOAP, GraphQL or SQL API into MCP tools.

By helpcode.ai

Add AnythingMCP in Claude (opens in new tab)

Gemini

Connect AI assistants to live crypto markets, prediction markets, your trading accounts, all through our secure read-only plugin

By Gemini Space Station, LLC

Add Gemini in Claude (opens in new tab)

etoro

etoro. Where Our Collective Intelligence Meets Your Claude

By etoro

Add etoro in Claude (opens in new tab)