Plintify

Il mestiere della documentazione edile italiana per Claude: computo metrico dalle carte del progetto, capitolato, POS, SAL, verbale dei nuovi prezzi, cronoprogramma, chiusura del cantiere e computi PriMus in XPWE, con la veste dei documenti di chi li emette.

Add to Claude
(opens in new tab)

What’s included

  • PlintifyConnects to app.plintify.com

  • capitolatoIl capitolato speciale d'appalto come lo scrive il progettista: lo schema di contratto e il capitolato in due parti dell'Allegato I.7, art. 32, del D.Lgs. 36/2023, ogni voce dell'elenco prezzi con la…
  • chiusura-cantiereLa lista di chiusura del cantiere come la tengono il direttore dei lavori e l'impresa: una riga per documento (agibilità e suoi allegati, dichiarazioni di conformità degli impianti, fascicolo dell'ope…
  • computoIl metodo del computista per scrivere un computo metrico o metrico estimativo dalle carte di un progetto (relazioni, capitolato, elenchi, tavole in PDF e disegni DWG estratti): la mappa delle carte co…
  • cronoprogrammaIl cronoprogramma dei lavori come lo fanno un progettista o un'impresa: le durate ricavate dalla manodopera (uomini-giorno = importo × incidenza ÷ costo giornaliero dell'operaio, durata = uomini-giorn…
  • dati-dello-studioCome leggere i dati dello studio quando Plintify è collegato a Claude (ci sono strumenti come elenca_documenti, cerca_nei_documenti, leggi_documento, elenca_fonti_di_prezzo, cerca_voci_di_prezzo, legg…
  • nuovi-prezziI nuovi prezzi in corso d'opera: l'analisi di ogni nuovo prezzo dai prezzi elementari con la loro fonte, con spese generali, utile ed eventuale ribasso, e la bozza del verbale di concordamento, in un…
View all plugins

Atlassian

Auto-connect

Search, read and update Jira, Confluence, Bitbucket, Loom and other Atlassian apps with your existing Atlassian permissions.

Add Atlassian in Claude (opens in new tab)

Superpowers

Core skills library for Claude Code: TDD, debugging, collaboration patterns, and proven techniques

Add Superpowers in Claude (opens in new tab)

Supabase

Auto-connect

Manage databases, authentication, and storage

Add Supabase in Claude (opens in new tab)

Linear

Auto-connect

Manage issues, projects & team workflows in Linear

Add Linear in Claude (opens in new tab)

Playwright

Browser automation and end-to-end testing MCP server by Microsoft. Enables Claude to interact with web pages, take screenshots, fill forms, click elements, and perform automated browser testing workflows.

Add Playwright in Claude (opens in new tab)

Cloudflare

Build websites and applications, and manage your Cloudflare account

Add Cloudflare in Claude (opens in new tab)