Plotly Cloud

Build and deploy Plotly Dash apps to Plotly Cloud from a conversation with Claude.

Add to Claude
(opens in new tab)

Plotly Cloud lets Claude create, deploy, and manage interactive Dash data apps without leaving the chat. Describe the dashboard or data app you want and Claude writes the code, deploys it to Plotly Cloud, and returns a live URL you can open and share in seconds.

Tools

  • authenticate
  • create_app
  • delete_app
  • get_app_logs
  • get_app_status
  • get_app_thumbnail
  • list_apps
  • publish_app
  • stop_app

Only use plugins from developers you trust. Anthropic does not control which tools developers make available and cannot verify that they will work as intended or that they won’t change.

View all plugins

Google Drive

Search, read, and upload files instantly

By Google

Add Google Drive in Claude (opens in new tab)

Opus Growth

Manage Google Ads, Meta Ads, Microsoft Advertising, TikTok Ads, LinkedIn Ads, ChatGPT Ads, Apple Ads, Snapchat Ads and Reddit Ads by chatting with AI

By Opus Growth

Add Opus Growth in Claude (opens in new tab)

Schedule posts, analyze, and manage social media with AI

By Metricool

Add Metricool Social Media Management in Claude (opens in new tab)

OpenAlex

Search 250M+ research papers, citations and authors

By OurResearch

Add OpenAlex in Claude (opens in new tab)

Buffer

Plan, schedule and analyze your social media posts

By Buffer

Add Buffer in Claude (opens in new tab)

Retiring January 2027. Send QuickBooks invoices, estimates, payment links; get reports, bills, customers, leads, payroll, benchmarks and loans. Move to Intuit QuickBooks to keep working in Claude.

By Intuit QuickBooks

Add [Retiring] Intuit QuickBooks in Claude (opens in new tab)