Ploy

Make your website self-optimizing. Grow revenue.

Add to Claude
(opens in new tab)

Ploy is an AI marketing platform that turns your website into a growth engine. Use Ploy in Claude to build and improve your site, grow traffic, and turn more visitors into customers.

With Ploy, you can:

Build and update pages that match your brand.

Improve your website’s visibility in search engines and AI answers.

Create personalized landing pages for campaigns and target accounts.

Review identified visitors and form submissions to find new leads.

Run marketing workflows using your connected tools and business data.

Start a task, check its progress, and give Ploy feedback directly in your conversation. Review the results and publish site updates or growth workflows when you’re ready.

Connect your Ploy account to get started.

More Info:

Documentation: https://docs.ploy.ai/

Support – direct link to support@ploy.ai

Tools

  • ploy_answer
  • ploy_artifact
  • ploy_artifacts
  • ploy_delete
  • ploy_document
  • ploy_documents
  • ploy_form_submissions
  • ploy_get
  • ploy_list
  • ploy_mark_read
  • ploy_questions
  • ploy_read
  • ploy_recover
  • ploy_send
  • ploy_site_publish
  • ploy_site_publish_status
  • ploy_site_status
  • ploy_sites
  • ploy_start
  • ploy_stop
  • ploy_update
  • ploy_upload
  • ploy_visitors
  • ploydb_column

Only use plugins from developers you trust. Anthropic does not control which tools developers make available and cannot verify that they will work as intended or that they won’t change.

View all plugins

HubSpot

Auto-connect

CRM context for every answer, insight, and action

Add HubSpot in Claude (opens in new tab)

Wispr Flow

Auto-connect

Your meetings, notes, and tasks from Wispr Flow — now native context for Claude.

Add Wispr Flow in Claude (opens in new tab)

Notion

Auto-connect

Connect your Notion workspace to search, update, and power workflows across tools

Add Notion in Claude (opens in new tab)

Atlassian

Auto-connect

Search, read and update Jira, Confluence, Bitbucket, Loom and other Atlassian apps with your existing Atlassian permissions.

Add Atlassian in Claude (opens in new tab)

Linear

Auto-connect

Manage issues, projects & team workflows in Linear

Add Linear in Claude (opens in new tab)

Granola

Auto-connect

The AI notepad for meetings, now in Claude. Ask about your notes, transcripts and meeting context.

Add Granola in Claude (opens in new tab)