Plugin Developer Toolkit

Plugin development toolkit with skills for creating agents, commands, hooks, MCP integrations, and comprehensive plugin structure guidance

  • Install in
  • Plugin source View source
  • Installs 67,663

A comprehensive development toolkit for building Claude Code plugins. Features 7 specialized skills covering hook development (PreToolUse, PostToolUse, Stop, and 6 other event types), MCP server integration (stdio, SSE, HTTP, WebSocket), plugin structure and settings, slash command creation, agent development, and skill authoring. Includes 12+ working examples, 6 production-ready validation scripts, and approximately 21,000 words of documentation.

The toolkit emphasizes security-first development, portable configurations using environment variables, and progressive disclosure patterns that balance context efficiency with comprehensive guidance when needed.

How to use: Run /plugin-dev:create-plugin to start an 8-phase guided workflow that walks you through discovery, planning, design, implementation, validation, testing, and documentation. Ask questions like "how do I create a PreToolUse hook?", "how do I set up an MCP server?", or "what's the best plugin structure?" to load the relevant skill automatically.

Other plugins

Frontend Design

Frontend design skill for UI/UX implementation

Superpowers

Core skills library for Claude Code: TDD, debugging, collaboration patterns, and proven techniques

Code Review

Automated code review for pull requests using multiple specialized agents with confidence-based scoring

Context7

Upstash Context7 MCP server for up-to-date documentation lookup. Connects to Context7's hosted remote MCP server (https://mcp.context7.com/mcp) — no local Node.js or npx required — to pull version-specific documentation and code examples directly from source repositories into your LLM context. Authenticate with Context7 when prompted.

Code Simplifier

Agent that simplifies and refines code for clarity, consistency, and maintainability while preserving functionality

Playwright

Browser automation and end-to-end testing MCP server by Microsoft. Enables Claude to interact with web pages, take screenshots, fill forms, click elements, and perform automated browser testing workflows.