Plus AI MCP

Highest-rated MCP for professional presentation makers

Add to Claude
(opens in new tab)

Plus AI is an AI agent and set of tools for professional presentation makers.

Create and edit professional PowerPoint presentations with Plus AI directly from Claude. Turn documents, notes, and source material into decks, use custom PowerPoint templates and example slides, and refine presentations through the Plus AI MCP.

With Plus AI, you can:

- Create native PowerPoint presentations in PPTX format.

- Upload custom PowerPoint templates and design references.

- Edit slide content and layouts in existing presentations.

- Generate charts, tables, diagrams, and icons.

- Apply updates to presentations using your templates.

- Find and use existing PowerPoint files in your Plus AI workspace.

- Preview slides in compatible Claude interfaces.

- Export editable PowerPoint files and PDF files.

Example requests:

“Use my PowerPoint template to create a presentation on the history of ChatGPT.”

“Give me three design-forward versions of slide 3.”

“Update this sales deck based on my call notes with ACME Corp.”

Connect your Plus AI account to get started. Presentation creation and editing require eligible account access and use your Plus AI credits.

Tools

  • continue_presentation_agent_session
  • create_presentation
  • create_presentation_with_agent
  • get_presentation_agent_session
  • list_files
  • open_presentation
  • upload_file

Only use plugins from developers you trust. Anthropic does not control which tools developers make available and cannot verify that they will work as intended or that they won’t change.

View all plugins

Wispr Flow

Auto-connect

Your meetings, notes, and tasks from Wispr Flow — now native context for Claude.

Add Wispr Flow in Claude (opens in new tab)

Notion

Auto-connect

Connect your Notion workspace to search, update, and power workflows across tools

Add Notion in Claude (opens in new tab)

Atlassian

Auto-connect

Search, read and update Jira, Confluence, Bitbucket, Loom and other Atlassian apps with your existing Atlassian permissions.

Add Atlassian in Claude (opens in new tab)

HubSpot

Auto-connect

CRM context for every answer, insight, and action

Add HubSpot in Claude (opens in new tab)

Linear

Auto-connect

Manage issues, projects & team workflows in Linear

Add Linear in Claude (opens in new tab)

Granola

Auto-connect

The AI notepad for meetings, now in Claude. Ask about your notes, transcripts and meeting context.

Add Granola in Claude (opens in new tab)