Pmitz

Add subscription plans, feature access and usage limits to an application with Pmitz, on your own server or in a sandbox.

Add to Claude
(opens in new tab)
  • Developer tierVerified plugins come from developers whose identity Anthropic has verified. Learn more. Verified
  • Made by Terpomo Software
  • Categories Engineering, APIs

What’s included

  • Pmitz LocalRuns on your computer
  • Pmitz SandboxConnects to pmitz-mcp.web.app

  • pmitzImplements subscription plans, feature access and usage limits in an application with Pmitz. Use when adding or changing plan entitlements, quotas, seat limits or usage tracking, in embedded Java or o…
View all plugins

Atlassian

Auto-connect

Search, read and update Jira, Confluence, Bitbucket, Loom and other Atlassian apps with your existing Atlassian permissions.

Add Atlassian in Claude (opens in new tab)

Superpowers

Core skills library for Claude Code: TDD, debugging, collaboration patterns, and proven techniques

Add Superpowers in Claude (opens in new tab)

Supabase

Auto-connect

Manage databases, authentication, and storage

Add Supabase in Claude (opens in new tab)

Vercel

Auto-connect

Analyze, debug, and manage projects and deployments

Add Vercel in Claude (opens in new tab)

Linear

Auto-connect

Manage issues, projects & team workflows in Linear

Add Linear in Claude (opens in new tab)

Context7

Up-to-date docs for LLMs and AI code editors

Add Context7 in Claude (opens in new tab)