Mojo — Pocket Capture

Talk to your leads, funnel, and capture setup

Add to Claude
(opens in new tab)

Pocket Capture turns field lead capture — QR codes, links, and forms at events, booths, and sites — into something you can just *ask about*. Connect it and talk to your own capture operation in plain language: who to follow up with, how a capture point is converting, whether adoption is growing, and whether anything in your setup is broken or going to waste.

It can also **propose** new capture forms and capture points for you — but it never creates anything on its own. Proposals land in Pocket Capture as drafts that you review and approve; nothing goes live until you say so.

The connector is **read by default** (every tool touching data tool is read-only), and it only ever sees your own captured leads and setup — never anything else. It's built **write** for the operator who wants more leverage over their pipeline, not more process.

Tools

  • capture_point_stats
  • capture_velocity
  • create_draft
  • data_quality
  • get_creation_contract
  • get_draft
  • get_lead
  • list_capture_points
  • list_drafts
  • list_forms
  • list_tasks
  • plan_for_goal
  • search_leads
  • setup_health
  • unused_capabilities
  • who_to_follow_up

Only use plugins from developers you trust. Anthropic does not control which tools developers make available and cannot verify that they will work as intended or that they won’t change.

View all plugins

Shopify

Build, manage, and analyze your Shopify store

By Shopify

Add Shopify in Claude (opens in new tab)

HubSpot

Auto-connect

CRM context for every answer, insight, and action

By HubSpot

Add HubSpot in Claude (opens in new tab)

monday.com

Auto-connect

monday.com project management & CRM for projects, tasks, portfolios, boards, workflows, milestones, dependencies, forms, dashboards, cross-project portfolio status, and critical paths.

By monday.com

Add monday.com in Claude (opens in new tab)

Retiring January 2027. Send QuickBooks invoices, estimates, payment links; get reports, bills, customers, leads, payroll, benchmarks and loans. Move to Intuit QuickBooks to keep working in Claude.

By Intuit QuickBooks

Add [Retiring] Intuit QuickBooks in Claude (opens in new tab)

Apollo.io

Auto-connect

Find leads by hiring and funding signals, enrich contacts, and manage outreach sequences

By Apollo.io

Add Apollo.io in Claude (opens in new tab)

Hostinger Connector

Manage your Hostinger services via Claude — deploy websites, launch eCommerce stores, configure domains and DNS, control VPS servers, run email marketing campaigns, and manage your subscriptions.

By Hostinger

Add Hostinger Connector in Claude (opens in new tab)