PocketSmith Complete Access

Search and categorise transactions, track your budgets and analyse spending trends, forecast your net worth and monitor your cashflow! Work with your live PocketSmith data in plain language.

Add to Claude
(opens in new tab)

PocketSmith is a leading personal finance software, trusted by over 380,000 users in 190 countries. We help Household CFOs around the world take control of their money and achieve their financial goals. With powerful forecasting, multi-currency support, and flexible budgeting tools, PocketSmith offers a highly customizable approach to money management.

This connector lets Claude have full secure access to your PocketSmith data, so that you can work with your finances in plain language.

Understand your money: search, filter and categorize your transactions in plain language. Investigate patterns across all your accounts, check balances, and review your categories, labels and saved searches.

Go beyond "what did I spend?": uncover unusual merchant and timing patterns, see what your spending reveals about your priorities and turn years of financial data into answers, stories and decisions that feel relevant to your life.

Get answers to questions like: "why does my cash flow dip next month?", "what changed our net worth most this year?" and "what does our spending suggest we valued, and which choices bought us the most joy, ease or security?"

Keep your budget in check: review budget performance, analyze spending trends across periods, find recurring expenses, plus access monthly reviews and financial health snapshots.

Plan ahead: use PocketSmith's forecasting engine to predict future cashflow and net worth, and manage the budget events that map out your future.

Keep things tidy: categorize your transactions, create new category rules, manage files and sync bank feeds.

Seamlessly jump to PocketSmith: describe the report you need to see in PocketSmith, and you'll get a deep link to that exact report in PocketSmith.

Claude connects to PocketSmith via OAuth - when you connect, you sign in with PocketSmith and can revoke access any time. A read-only version of this connector is also available, if you don't want Claude to ever modify your data.

Tools

  • assign_transaction_attachment
  • cash_flow_forecast
  • create_account
  • create_attachment
  • create_category
  • create_category_rule
  • create_event
  • create_institution
  • create_transaction
  • delete_account
  • delete_attachment
  • delete_category
  • delete_event
  • delete_forecast_cache
  • delete_institution
  • delete_transaction
  • financial_health_snapshot
  • find_recurring_expenses
  • forecast_accuracy
  • get_account
  • get_attachment
  • get_budget
  • get_budget_summary
  • get_category

Only use plugins from developers you trust. Anthropic does not control which tools developers make available and cannot verify that they will work as intended or that they won’t change.

View all plugins

Stripe

Payment processing and financial infrastructure tools

By Stripe

Add Stripe in Claude (opens in new tab)

Retiring January 2027. Send QuickBooks invoices, estimates, payment links; get reports, bills, customers, leads, payroll, benchmarks and loans. Move to Intuit QuickBooks to keep working in Claude.

By Intuit QuickBooks

Add [Retiring] Intuit QuickBooks in Claude (opens in new tab)

Interactive Brokers (IBKR)

Trade, invest, analyze, and manage global markets

By Interactive Brokers

Add Interactive Brokers (IBKR) in Claude (opens in new tab)

Era Context

Manage your personal finances using Claude

By Tinwell Labs Inc, DBA Era

Add Era Context in Claude (opens in new tab)

Intuit Credit Karma

Credit score factors & insights

By Intuit Credit Karma

Add Intuit Credit Karma in Claude (opens in new tab)

Webull

Your Global Multi-Asset Trading & Analysis Powerhouse

By Webull

Add Webull in Claude (opens in new tab)