PointOne

Timekeeping and firm intelligence

Add to Claude
(opens in new tab)

PointOne is an AI-powered timekeeping and billing-compliance platform for law firms. This connector allows Claude access to the signed-in user’s PointOne workspace, where it can find clients and matters, review billing guidelines and classification codes, summarize time, check existing compliance findings, and view active timers.

Users can also create, update, and archive their own time entries, start and stop timers, and submit eligible entries for billing after confirmation. Authorized administrators can request firm-wide summaries. All actions remain subject to the user’s permissions, firm settings, ownership restrictions, and ethical walls.

Tools

  • create_time_entries
  • delete_time_entry
  • get_active_timer
  • get_compliance_results
  • get_time_summary
  • get_user_info
  • list_codes
  • list_compliance_results
  • list_time_entries
  • list_timekeepers
  • release_time_entries
  • search_clients_matters
  • search_rules
  • start_timer
  • stop_timer
  • update_time_entry

Only use plugins from developers you trust. Anthropic does not control which tools developers make available and cannot verify that they will work as intended or that they won’t change.

View all plugins

Shopify

Build, manage, and analyze your Shopify store

By Shopify

Add Shopify in Claude (opens in new tab)

HubSpot

Auto-connect

CRM context for every answer, insight, and action

By HubSpot

Add HubSpot in Claude (opens in new tab)

monday.com

Auto-connect

monday.com project management & CRM for projects, tasks, portfolios, boards, workflows, milestones, dependencies, forms, dashboards, cross-project portfolio status, and critical paths.

By monday.com

Add monday.com in Claude (opens in new tab)

Retiring January 2027. Send QuickBooks invoices, estimates, payment links; get reports, bills, customers, leads, payroll, benchmarks and loans. Move to Intuit QuickBooks to keep working in Claude.

By Intuit QuickBooks

Add [Retiring] Intuit QuickBooks in Claude (opens in new tab)

Apollo.io

Auto-connect

Find leads by hiring and funding signals, enrich contacts, and manage outreach sequences

By Apollo.io

Add Apollo.io in Claude (opens in new tab)

Filevine

Connect Claude to Filevine through the Filevine API to securely access and work with Filevine data and functionality.

By Filevine

Add Filevine in Claude (opens in new tab)