Polar Analytics

Bring all your data in one place & connect it to Claude

Add to Claude
(opens in new tab)

Polar is the trusted data layer for commerce brands. Connect your Shopify, Meta, Google, Klaviyo, and 45+ other data sources into a unified semantic layer with validated metrics, custom business rules, and cross-platform attribution. Turn Claude into your data analyst. Get answers on ROAS, CAC, top-performing SKUs, profit margins, and more, with answers grounded in consistent, reconciled data instead of raw API pulls. Polar eliminates the "different answer every time" problem by applying your business definitions, exclusions, and attribution logic to every query. Supports multi-store setups and works with major e-commerce integrations.

Tools

  • get_context
  • list_dashboards
  • get_dashboard_details
  • list_dimensions
  • get_dimension_values
  • get_view_details
  • get_metrics
  • get_custom_dimension_details
  • generate_report
  • generate_app_report_link
  • rate_report

Only use plugins from developers you trust. Anthropic does not control which tools developers make available and cannot verify that they will work as intended or that they won’t change.

View all plugins

Shopify

Build, manage, and analyze your Shopify store

By Shopify

Add Shopify in Claude (opens in new tab)

Zillow

Search homes, rentals, neighborhoods, and affordability

By Zillow Inc.

Add Zillow in Claude (opens in new tab)

Squarespace

Find a domain name for your next idea, and run your Squarespace store's orders, products and customers, all from Claude.

By Squarespace

Add Squarespace in Claude (opens in new tab)

SlickTrip

Search flights, hotels and seats, then get alerted the moment a price drops.

By SlickTrip

Add SlickTrip in Claude (opens in new tab)

Kajabi

Build and grow your Kajabi business with Claude

By Kajabi

Add Kajabi in Claude (opens in new tab)

Helium 10

Access your Helium 10 data directly in Claude

By Helium 10

Add Helium 10 in Claude (opens in new tab)