Polly

Create polls, surveys, standups, Q&A, and more without leaving Claude

Add to Claude
(opens in new tab)

Polly brings team engagement and participation workflows directly into Claude. Create polls, surveys, recurring standups, live Q&A, team check-ins, and other interactive experiences, then retrieve and analyze the results — without switching between tools.

Then the capability section can reflect the breadth:

- Create polls, surveys, quizzes, and team check-ins

- Run recurring standups and pulse workflows

- Support Q&A and interactive team participation

- Retrieve responses and results

- Summarize feedback and identify themes

- Help draft questions, activities, and engagement formats

- Turn team responses into clear insights and next steps

Tools

  • cancel_draft
  • close_polly
  • create_polly
  • draft_polly
  • get_draft
  • get_polly
  • get_polly_results
  • list_pollys
  • reopen_polly
  • search_templates
  • send_reminder
  • update_polly

Only use plugins from developers you trust. Anthropic does not control which tools developers make available and cannot verify that they will work as intended or that they won’t change.

View all plugins

HubSpot

Auto-connect

CRM context for every answer, insight, and action

By HubSpot

Add HubSpot in Claude (opens in new tab)

ClickUp

Auto-connect

Project management & collaboration for teams & agents

By ClickUp

Add ClickUp in Claude (opens in new tab)

Wispr Flow

Auto-connect

Your meetings, notes, and tasks from Wispr Flow — now native context for Claude.

By Wispr Flow

Add Wispr Flow in Claude (opens in new tab)

Gmail

Draft replies, summarize threads, & search your inbox

By Google

Add Gmail in Claude (opens in new tab)

Microsoft 365

Access SharePoint, OneDrive, Outlook, and Teams directly in Claude

By Anthropic

Add Microsoft 365 in Claude (opens in new tab)

Slack

Auto-connect

Send messages, create canvases, and fetch Slack data

By Slack

Add Slack in Claude (opens in new tab)