Polywhaler

Whale trades, trade scores and Smart Money rankings for Polymarket and Kalshi, so Claude can research prediction market flow for you.

Add to Claude
(opens in new tab)

Polywhaler tracks the large trades behind prediction markets. Connect it and Claude can look up whale trades on Polymarket and Kalshi, see which wallets placed them, and read Polywhaler's analysis of that flow.

What you can ask about:

- Whale trades: the largest recent trades, filtered by market, category, side, size, wallet or date, with the trade score of each Polymarket buy and, once a market resolves, how the trade did.

- Wallets: a trader's record, open and closed positions, score history, and the clusters of wallets that appear to be one trader.

- Smart Money: wallets ranked by Smart Money Score, what they are buying, and net whale flow by category.

- Markets: events ranked by whale volume or by their buys with high trade scores, positions built from many smaller fills, Polymarket's crypto price markets, the Black Swan tail-risk radar and The Prophet's daily briefings.

- Forecasts: Polywhaler's hourly Bitcoin price forecast, fitted to Polymarket and Kalshi price markets, with its source markets and history.

- Your watchlist: the wallets you follow and where they agree. If you allow it when you connect, Claude can also follow and unfollow wallets for you.

Apart from your watchlist, every tool is read only. None of them can place orders, move money or access a trading account.

The trade score (0 to 100) reads one Polymarket buy: how large a stake it puts on long odds, the kind of market, its share of the market's volume, the wallet's age and the timing. It is about the buy, not the trader: a specialist can score high on a routine bet, and a high score is not evidence of insider trading. Trade and Smart Money scores are algorithmic estimates from public trading activity: they are not findings about any person and not financial advice.

Requires a Polywhaler account on the Quant plan. Each tool call counts as one request against the account's daily API quota.

Tools

  • add_to_watchlist
  • get_active_methodology
  • get_black_swan_status
  • get_btc_forecast
  • get_smart_money_flow
  • get_trade
  • get_usage
  • get_wallet
  • get_wallet_clusters
  • get_wallet_positions
  • get_wallet_score_history
  • list_aggregated_positions
  • list_btc_forecast_history
  • list_btc_forecast_markets
  • list_clusters
  • list_crypto_markets
  • list_insider_events
  • list_markets
  • list_oracle_editions
  • list_outcomes
  • list_smart_money_leaderboard
  • list_smart_money_trades
  • list_trades
  • list_wallet_trades

Only use plugins from developers you trust. Anthropic does not control which tools developers make available and cannot verify that they will work as intended or that they won’t change.

View all plugins

Google Cloud BigQuery

BigQuery: Advanced analytical insights for agents

By Google

Add Google Cloud BigQuery in Claude (opens in new tab)

Notion

Auto-connect

Connect your Notion workspace to search, update, and power workflows across tools

By Notion

Add Notion in Claude (opens in new tab)

Supabase

Auto-connect

Manage databases, authentication, and storage

By Supabase

Add Supabase in Claude (opens in new tab)

Airtable

Bring your structured data to Claude

By Airtable

Add Airtable in Claude (opens in new tab)

Cloudflare

Build websites and applications, and manage your Cloudflare account

By Cloudflare

Add Cloudflare in Claude (opens in new tab)

Lovable

Auto-connect

Build, iterate, inspect, and deploy Lovable apps

By Lovable

Add Lovable in Claude (opens in new tab)