Pop Ups & Forms - Poptin

Analyze popup and form performance, and rename, pause, resume, move to another domain, or delete existing popups and forms in Poptin.

Add to Claude
(opens in new tab)
  • Developer tierVerified plugins come from developers whose identity Anthropic has verified. Learn more. Verified
  • Made by Poptin
  • Categories Marketing, Websites

What’s included

  • Poptin Popups and FormsConnects to mcp.popt.in

  • analyze-poptin-popups-and-formsReview Poptin popup and embedded form performance and rankings using the connected Poptin account.
  • manage-poptin-popupsInspect and manage existing Poptin popups and embedded forms, including rename, pause, resume, domain changes, and deletion. Use also to explain current limits on popup creation and design; this launc…
View all plugins

Shopify

Build, manage, and analyze your Shopify store

Add Shopify in Claude (opens in new tab)

HubSpot

Auto-connect

CRM context for every answer, insight, and action

Add HubSpot in Claude (opens in new tab)

Schedule posts, analyze, and manage social media with AI

Add Metricool Social Media Management in Claude (opens in new tab)

Firecrawl

Search and extract web data

Add Firecrawl in Claude (opens in new tab)

Playwright

Browser automation and end-to-end testing MCP server by Microsoft. Enables Claude to interact with web pages, take screenshots, fill forms, click elements, and perform automated browser testing workflows.

Add Playwright in Claude (opens in new tab)

Windsor.ai

Instagram, Meta Ads, Google Ads, Google Analytics, Google Search Console, Google Business Profile, YouTube, TikTok, LinkedIn & 350+ sources. Report on them and manage ads and posts.

Add Windsor.ai in Claude (opens in new tab)