Popcorn

Connect your phone number to Claude and make calls.

Add to Claude
(opens in new tab)

Tell Claude who to call and what you need. Popcorn can call in another language, timezone, or schedule multiple calls at once. Approve the plan and your Assistant makes the call from your own number or a secret line. You get a summary when it’s done.

Your Popcorn Assistant also screens spam and takes messages. Ask Claude what a caller said, find a detail in a transcript, or catch up on follow ups from the week.

Try asking

• “Call Sky Tours in Rio and ask in Portuguese if we can move our booking to Tuesday.”

• “Call the camera shop in Tokyo when it opens and ask if they have the lens in stock.”

• “Call these three restaurants and see who has a table for six on Friday.”

• “Who called while I was on my flight, and what did they need?”

Tools

  • answer_question
  • cancel_call
  • edit_call
  • get_assistant_stats
  • get_assistant_status
  • get_call_details
  • get_call_status
  • get_data_usage
  • get_plan
  • get_transcript
  • list_agent_calls
  • list_calls
  • list_follow_ups
  • list_missed_calls
  • list_numbers
  • list_screened_calls
  • mark_call_read
  • pause_assistant
  • place_call
  • plan_call
  • resume_assistant
  • schedule_call
  • search_calls

Only use plugins from developers you trust. Anthropic does not control which tools developers make available and cannot verify that they will work as intended or that they won’t change.

View all plugins

Gmail

Draft replies, summarize threads, & search your inbox

Add Gmail in Claude (opens in new tab)

Microsoft 365

Access SharePoint, OneDrive, Outlook, and Teams directly in Claude

Add Microsoft 365 in Claude (opens in new tab)

Slack

Auto-connect

Send messages, create canvases, and fetch Slack data

Add Slack in Claude (opens in new tab)

ClickUp

Auto-connect

Project management & collaboration for teams & agents

Add ClickUp in Claude (opens in new tab)

Small Business

Pre-built small business workflows to help you run and grow your business. Supports a majority of the tools you already use. You approve every step that touches money or customers. Install and then ask Claude to help you get onboarded.

Add Small Business in Claude (opens in new tab)

Zoho Mail

Zoho Mail MCP Server lets AI assistants access and manage emails using natural language.

Add Zoho Mail in Claude (opens in new tab)