PopHIVE

Yale's harmonized US public health surveillance data

Add to Claude
(opens in new tab)

PopHIVE provides harmonized US public health surveillance data from the Yale School of Public Health. Ask about respiratory disease activity (RSV, flu, COVID, measles), chronic disease prevalence (diabetes, obesity), injury trends (overdose, firearm, heat illness), and childhood vaccination coverage across US states and counties. Signals are synthesized from CDC systems, Epic Cosmos, wastewater monitoring, Google Health Trends, and more. Every level, trend, rank, and correlation is computed server-side with full provenance, caveats, and a deep link to the matching pophive.org chart. All data is public, aggregate, and de-identified.

Tools

  • get_overview
  • get_current_status
  • get_trend
  • get_map
  • compare
  • get_coverage
  • get_data

Only use plugins from developers you trust. Anthropic does not control which tools developers make available and cannot verify that they will work as intended or that they won’t change.

View all plugins

PubMed

Search biomedical literature from PubMed

By Anthropic

Add PubMed in Claude (opens in new tab)

athletedata

Connect Garmin, WHOOP, Oura, Apple Health and 40+ apps so Claude can analyse your training, sleep and HRV and send workouts straight to your watch.

By HealthspanOS AG

Add athletedata in Claude (opens in new tab)

Clinical Trials

Access ClinicalTrials.gov data

By Anthropic

Add Clinical Trials in Claude (opens in new tab)

OpenAlex

Search 250M+ research papers, citations and authors

By OurResearch

Add OpenAlex in Claude (opens in new tab)

Hevy

Hevy is a mobile app for tracking gym workouts. Analyse your workouts, build programs and save them to Hevy.

By Hevy Studios S.L.

Add Hevy in Claude (opens in new tab)

bioRxiv

Access bioRxiv and medRxiv preprint data

By Anthropic

Add bioRxiv in Claude (opens in new tab)