PopHIVE Public Health Data

Access near real-time public health data from PopHIVE dashboards including immunizations, respiratory diseases, chronic conditions, hospital capacity, injury/overdose rates, and youth mental health trends.

Add to Claude
(opens in new tab)

Provides comprehensive access to PopHIVE's public health datasets from Yale School of Public Health. Includes childhood immunization data from CDC NIS and Epic Cosmos, respiratory disease surveillance from multiple CDC systems, wastewater monitoring, Google Health Trends, and chronic disease prevalence data. This version adds new datasets for hospital capacity, injury and overdose deaths, and youth mental health emergency department visits. Perfect for epidemiologists, public health researchers, policy makers, and anyone analyzing population health trends.

Tools

  • filter_data
  • compare_states
  • time_series_analysis
  • get_available_datasets
  • search_health_data

Only use plugins from developers you trust. Anthropic does not control which tools developers make available and cannot verify that they will work as intended or that they won’t change.

View all plugins

Google Drive

Search, read, and upload files instantly

Add Google Drive in Claude (opens in new tab)

Gmail

Draft replies, summarize threads, & search your inbox

Add Gmail in Claude (opens in new tab)

Google Calendar

Manage your schedule and coordinate meetings effortlessly

Add Google Calendar in Claude (opens in new tab)

Microsoft 365

Access SharePoint, OneDrive, Outlook, and Teams directly in Claude

Add Microsoft 365 in Claude (opens in new tab)

Canva

Auto-connect

Search, create, autofill, and export Canva designs

Add Canva in Claude (opens in new tab)

Slack

Auto-connect

Send messages, create canvases, and fetch Slack data

Add Slack in Claude (opens in new tab)