Email Marketing & Pop Ups - Poptin

Run email marketing campaigns and manage popups and forms with Poptin in Claude. Draft newsletters or promotional emails, choose an email template, and preview exactly who can receive each campaign. Build audience segments based on subscriber activity, compare pop up conversion rates by device, and pause or resume existing popups and forms. See which campaigns get the most clicks, use those insights to plan your next offer, and approve each send or schedule.

Add to Claude
(opens in new tab)

What’s included

  • PoptinConnects to mcp.popt.in

  • analyze-poptin-performanceReview Poptin popup and email campaign performance, inspect saved segments, and list contact-property definitions using the connected Poptin account.
  • manage-poptin-audiencesCreate, preview, update, and manage Poptin segments, contact properties, and subscription topics through Poptin MCP. Use for audience organization, not bulk contact import or campaign sending.
  • manage-poptin-email-campaignsCreate, edit and design Poptin email campaigns, review launch readiness, send approved tests, send or schedule with confirmation, and manage existing campaigns. Use for campaign work, not popup design…
  • manage-poptin-popupsInspect and manage existing Poptin popups and embedded forms, including rename, pause, resume, domain changes, and deletion. Use also to explain current limits on popup creation and design; this launc…
View all plugins

Small Business

Pre-built small business workflows to help you run and grow your business. Supports a majority of the tools you already use. You approve every step that touches money or customers. Install and then ask Claude to help you get onboarded.

Add Small Business in Claude (opens in new tab)

Gmail

Draft replies, summarize threads, & search your inbox

Add Gmail in Claude (opens in new tab)

Microsoft 365

Access SharePoint, OneDrive, Outlook, and Teams directly in Claude

Add Microsoft 365 in Claude (opens in new tab)

Canva

Auto-connect

Search, create, autofill, and export Canva designs

Add Canva in Claude (opens in new tab)

Slack

Auto-connect

Send messages, create canvases, and fetch Slack data

Add Slack in Claude (opens in new tab)

Figma

Auto-connect

Generate diagrams and better code from Figma context

Add Figma in Claude (opens in new tab)