Popups Design & Copy - Automations.app

Turn your website URL and brand kit into popup design, popup copy, and mobile-ready HTML previews. Write headlines, offers, calls to action, signup forms, and success messages. Design lead capture, newsletter, discount, exit-intent, and spin-the-wheel popups for creators, agencies, ecommerce, SaaS, and any industry. Plan targeting, accessibility checks, and A/B tests. Use the result with your popup builder or optionally prepare it for Poptin.

Other plugins

Frontend Design

Frontend design skill for UI/UX implementation

Superpowers

Core skills library for Claude Code: TDD, debugging, collaboration patterns, and proven techniques

Code Review

Automated code review for pull requests using multiple specialized agents with confidence-based scoring

Context7

Upstash Context7 MCP server for up-to-date documentation lookup. Connects to Context7's hosted remote MCP server (https://mcp.context7.com/mcp) — no local Node.js or npx required — to pull version-specific documentation and code examples directly from source repositories into your LLM context. Authenticate with Context7 when prompted.

Code Simplifier

Agent that simplifies and refines code for clarity, consistency, and maintainability while preserving functionality

Playwright

Browser automation and end-to-end testing MCP server by Microsoft. Enables Claude to interact with web pages, take screenshots, fill forms, click elements, and perform automated browser testing workflows.