Porkbun

Register and manage domains, DNS, DNSSEC, SSL, email forwarding, the marketplace, static hosting, and webhooks through the official Porkbun API.

Add to Claude
(opens in new tab)

The official Porkbun MCP server exposes the Porkbun v3 API as native tools for AI agents. Register, renew, and transfer domains; manage DNS and DNSSEC records; retrieve SSL bundles; configure nameservers, glue, URL forwarding, and domain contacts; provision and deploy Secure Static Hosting; and subscribe to signed webhooks — all from your assistant.

Built for autonomous use: write tools attach an Idempotency-Key so retries never double-charge, and per-key domain/IP allowlists let you scope a key to exactly what an agent should touch. The documentation-search and mock tools work with no credentials, and you can mint a free, isolated **sandbox** key to rehearse the full lifecycle without spending money or touching a real registry.

Tools

  • ping
  • check_domain
  • get_registration_requirements
  • get_pricing
  • list_marketplace
  • list_domains
  • get_domain
  • get_balance
  • get_api_settings
  • get_nameservers
  • list_dns_records
  • list_dnssec_records
  • list_url_forwards
  • list_glue_records
  • list_transfers
  • get_transfer_status
  • get_ssl_bundle
  • get_contacts
  • register_domain
  • renew_domain
  • transfer_domain
  • update_auto_renew
  • update_nameservers
  • update_contacts

Only use plugins from developers you trust. Anthropic does not control which tools developers make available and cannot verify that they will work as intended or that they won’t change.

View all plugins

Google Drive

Search, read, and upload files instantly

By Google

Add Google Drive in Claude (opens in new tab)

Gmail

Draft replies, summarize threads, & search your inbox

By Google

Add Gmail in Claude (opens in new tab)

Google Calendar

Manage your schedule and coordinate meetings effortlessly

By Google

Add Google Calendar in Claude (opens in new tab)

Microsoft 365

Access SharePoint, OneDrive, Outlook, and Teams directly in Claude

By Anthropic

Add Microsoft 365 in Claude (opens in new tab)

Canva

Auto-connect

Search, create, autofill, and export Canva designs

By Canva

Add Canva in Claude (opens in new tab)

Slack

Auto-connect

Send messages, create canvases, and fetch Slack data

By Slack

Add Slack in Claude (opens in new tab)