Port IO

Search your context lake and safely run actions

Add to Claude
(opens in new tab)

Connect Port's context lake and software catalog directly to Claude. Query services, dependencies, and ownership using natural language. Analyze scorecards and service health. Execute governed self-service actions and workflows with built-in guardrails.

Tools

  • list_blueprints
  • list_entities
  • list_scorecards
  • list_actions
  • run_action
  • search_port_knowledge_sources
  • load_skill
  • upsert_blueprint
  • upsert_entity
  • upsert_scorecard
  • upsert_action
  • list_integrations

Only use plugins from developers you trust. Anthropic does not control which tools developers make available and cannot verify that they will work as intended or that they won’t change.

View all plugins

Atlassian

Auto-connect

Search, read and update Jira, Confluence, Bitbucket, Loom and other Atlassian apps with your existing Atlassian permissions.

By Atlassian

Add Atlassian in Claude (opens in new tab)

Supabase

Auto-connect

Manage databases, authentication, and storage

By Supabase

Add Supabase in Claude (opens in new tab)

Vercel

Auto-connect

Analyze, debug, and manage projects and deployments

By Vercel

Add Vercel in Claude (opens in new tab)

Linear

Auto-connect

Manage issues, projects & team workflows in Linear

By Linear (Linear Orbit, Inc.)

Add Linear in Claude (opens in new tab)

Context7

Up-to-date docs for LLMs and AI code editors

By Context7

Add Context7 in Claude (opens in new tab)

Cloudflare

Build websites and applications, and manage your Cloudflare account

By Cloudflare

Add Cloudflare in Claude (opens in new tab)