PostHog

Query, analyze, and manage your PostHog insights

Add to Claude
(opens in new tab)

Connect to PostHog and work with your product data through natural conversation. Query analytics using HogQL or natural language, build and manage dashboards and insights, control feature flags, run and monitor experiments, create and analyze surveys, track errors, explore logs, and monitor LLM costs. Results include inline charts so you can visualize trends without leaving the conversation. Browse event and property definitions to understand your data model, search across all PostHog entities, and look up PostHog docs for instant context.

Tools

  • query-run
  • query-generate-hogql-from-question
  • insight-create-from-query
  • insight-get
  • insights-get-all
  • insight-update
  • insight-delete
  • insight-query
  • dashboard-create
  • dashboard-get
  • dashboards-get-all
  • dashboard-update
  • dashboard-delete
  • dashboard-reorder-tiles
  • add-insight-to-dashboard
  • create-feature-flag
  • feature-flag-get-definition
  • feature-flag-get-all
  • update-feature-flag
  • delete-feature-flag
  • experiment-create
  • experiment-get
  • experiment-get-all
  • experiment-results-get

Only use plugins from developers you trust. Anthropic does not control which tools developers make available and cannot verify that they will work as intended or that they won’t change.

View all plugins

Supabase

Auto-connect

Manage databases, authentication, and storage

By Supabase

Add Supabase in Claude (opens in new tab)

Vercel

Auto-connect

Analyze, debug, and manage projects and deployments

By Vercel

Add Vercel in Claude (opens in new tab)

Datadog

Auto-connect

Debug and resolve issues using Datadog telemetry

By Datadog

Add Datadog in Claude (opens in new tab)

Sentry

Search, query, and debug errors intelligently

By Sentry.io

Add Sentry in Claude (opens in new tab)

Hostinger Connector

Manage your Hostinger services via Claude — deploy websites, launch eCommerce stores, configure domains and DNS, control VPS servers, run email marketing campaigns, and manage your subscriptions.

By Hostinger

Add Hostinger Connector in Claude (opens in new tab)

Resend

Email for developers. The best way to reach humans instead of spam folders. Deliver transactional and marketing emails at scale.

By Resend

Add Resend in Claude (opens in new tab)