Postiz

Social media automation CLI: schedule posts, manage integrations, upload media, track analytics (28+ platforms)

  • Install in
  • Made by Nevo David
  • Installs 3,412

Postiz is a social media automation plugin that lets you schedule posts, manage integrations, upload media, and track analytics across 28+ platforms — including X, LinkedIn, Reddit, YouTube, TikTok, Instagram, Facebook, and more — all from within Claude Code. It provides a full suite of CLI commands for discovering connected accounts, creating multi-platform campaigns, and monitoring post performance.

Key features include multi-platform posting with a single command, threaded posts with follow-up comments and per-comment media, scheduled publishing with precise timestamps, platform-specific settings discovery (e.g. Reddit flairs, YouTube playlists), media uploads (images, videos, audio, documents), and analytics tracking for both platform-level and individual post engagement.

How to use: Set your POSTIZ_API_KEY environment variable, then try prompts like:

"List all my connected social media integrations" · "Schedule a post to LinkedIn and X for tomorrow at 9am announcing our new feature" · "Upload this image and create a post with it on Instagram" · "Show me analytics for my recent posts" · "Create a multi-platform campaign with a main post and follow-up comments" · "What Reddit flairs are available for my connected subreddit?"

The plugin supports both simple single-post workflows and advanced JSON-based campaigns with custom delays, draft mode, URL shortening, tags, and batch operations — making it well-suited for automated social media management at scale.

View all plugins

Google Drive

Search, read, and upload files instantly

Add Google Drive in Claude (opens in new tab)

Gmail

Draft replies, summarize threads, & search your inbox

Add Gmail in Claude (opens in new tab)

Google Calendar

Manage your schedule and coordinate meetings effortlessly

Add Google Calendar in Claude (opens in new tab)

Microsoft 365

Access SharePoint, OneDrive, Outlook, and Teams directly in Claude

Add Microsoft 365 in Claude (opens in new tab)

Canva

Auto-connect

Search, create, autofill, and export Canva designs

Add Canva in Claude (opens in new tab)

Slack

Auto-connect

Send messages, create canvases, and fetch Slack data

Add Slack in Claude (opens in new tab)