Postman

Full API lifecycle management for Claude Code. Sync collections, generate client code, discover APIs, run tests, create mocks, publish docs, and audit security. Powered by the Postman MCP Server.

  • Install in
  • Plugin source View source
  • Installs 20,482

Full API lifecycle management for Claude Code. Sync collections, generate client code, discover APIs, run tests, create mocks, publish docs, and audit security. Powered by the Postman MCP Server.

Other plugins

Frontend Design

Frontend design skill for UI/UX implementation

Superpowers

Core skills library for Claude Code: TDD, debugging, collaboration patterns, and proven techniques

Code Review

Automated code review for pull requests using multiple specialized agents with confidence-based scoring

Context7

Upstash Context7 MCP server for up-to-date documentation lookup. Connects to Context7's hosted remote MCP server (https://mcp.context7.com/mcp) — no local Node.js or npx required — to pull version-specific documentation and code examples directly from source repositories into your LLM context. Authenticate with Context7 when prompted.

Code Simplifier

Agent that simplifies and refines code for clarity, consistency, and maintainability while preserving functionality

Playwright

Browser automation and end-to-end testing MCP server by Microsoft. Enables Claude to interact with web pages, take screenshots, fill forms, click elements, and perform automated browser testing workflows.