Postman

Give API context to your coding agents

Add to Claude
(opens in new tab)

With Postman's MCP server, you can prompt AI to automate work across your Postman collections, environments, workspaces, and more.

Tools

  • createCollection
  • updateCollection
  • deleteCollection
  • getCollection
  • getAllCollections
  • createFolder
  • updateFolder
  • deleteFolder
  • getFolder
  • createRequest
  • updateRequest
  • deleteRequest
  • getRequest
  • createResponse
  • updateResponse
  • deleteResponse
  • getResponse
  • createEnvironment
  • updateEnvironment
  • deleteEnvironment
  • getEnvironment
  • getAllEnvironments
  • createWorkspace
  • updateWorkspace

Only use plugins from developers you trust. Anthropic does not control which tools developers make available and cannot verify that they will work as intended or that they won’t change.

View all plugins

Atlassian

Auto-connect

Search, read and update Jira, Confluence, Bitbucket, Loom and other Atlassian apps with your existing Atlassian permissions.

By Atlassian

Add Atlassian in Claude (opens in new tab)

Superpowers

Core skills library for Claude Code: TDD, debugging, collaboration patterns, and proven techniques

Skills and hooks · obra/superpowers

Add Superpowers in Claude (opens in new tab)

Supabase

Auto-connect

Manage databases, authentication, and storage

By Supabase

Add Supabase in Claude (opens in new tab)

Vercel

Auto-connect

Analyze, debug, and manage projects and deployments

By Vercel

Add Vercel in Claude (opens in new tab)

Linear

Auto-connect

Manage issues, projects & team workflows in Linear

By Linear (Linear Orbit, Inc.)

Add Linear in Claude (opens in new tab)

Context7

Up-to-date docs for LLMs and AI code editors

By Context7

Add Context7 in Claude (opens in new tab)