Postman

Work with Postman from your agent: bootstrap a repo's Postman setup, mock an API before it's implemented, run collection and governance checks in CI, monitor a live endpoint, deploy and debug Postman Flows, and publish generated API documentation.

Add to Claude
(opens in new tab)

What’s included

  • ai-readinessUse when assessing or improving how well AI agents can discover, call, and recover from errors with an API. Scores an existing Postman collection or OpenAPI spec and turns measured gaps into contract…
  • api-discoveryUse when finding an API, its owner or its consumers, integrating a public provider, locating existing Postman resources, or before changing or removing an HTTP endpoint or field that other services ma…
  • api-documentationUse when defining or improving an API contract, generating documentation from a collection or OpenAPI spec, publishing API docs, or sharing a documentation link. Makes auth, inputs, responses, and exa…
  • api-engineerUse when adding or changing the behavior of an HTTP API your service exposes, such as an endpoint, its request or response shape, status codes, auth or limits, however small the code edit. Settles the…
  • api-mockingUse when something needs an API that isn't built or reachable yet (a frontend, client or demo), when other teams should build against your API before it ships, or when asked to mock an API or fake a b…
  • api-monitoringUse when setting up recurring API checks, running or diagnosing a Postman Monitor, changing its schedule, or reaching private APIs through a self-hosted runner. Reuses collection assertions and their…

  • SessionStartRuns when a session starts
View all plugins

Supabase

Auto-connect

Manage databases, authentication, and storage

Add Supabase in Claude (opens in new tab)

Atlassian

Auto-connect

Search, read and update Jira, Confluence, Bitbucket, Loom and other Atlassian apps with your existing Atlassian permissions.

Add Atlassian in Claude (opens in new tab)

Superpowers

Core skills library for Claude Code: TDD, debugging, collaboration patterns, and proven techniques

Add Superpowers in Claude (opens in new tab)

Vercel

Auto-connect

Analyze, debug, and manage projects and deployments

Add Vercel in Claude (opens in new tab)

Linear

Auto-connect

Manage issues, projects & team workflows in Linear

Add Linear in Claude (opens in new tab)

Cloudflare

Build websites and applications, and manage your Cloudflare account

Add Cloudflare in Claude (opens in new tab)