Power BI Skills - Automations.app

Agent Skills for Power BI semantic models, DAX, Power Query, refresh, security, report design, performance, governance, and marketing analytics.

Add to Claude
(opens in new tab)

What’s included

  • power-bi-dax-measuresDraft and debug Power BI DAX measures, filter context, ratios, and subtotal behavior.
  • power-bi-incremental-refreshPlan incremental refresh policies, RangeStart and RangeEnd filters, and partition validation for Power BI.
  • power-bi-metric-reconciliationReconcile Power BI cost, conversion, revenue, and ROI reports with source exports and a metric contract.
  • power-bi-performance-diagnosticsDiagnose Power BI report slowness with Performance Analyzer and distinguish visual, DAX, model, and source bottlenecks.
  • power-bi-power-queryReview Power Query M transformations, data types, joins, query folding, and data quality for Power BI.
  • power-bi-refresh-triageDiagnose Power BI semantic-model refresh failures, stale reports, gateway issues, and source changes.
View all plugins

Notion

Auto-connect

Connect your Notion workspace to search, update, and power workflows across tools

Add Notion in Claude (opens in new tab)

Supabase

Auto-connect

Manage databases, authentication, and storage

Add Supabase in Claude (opens in new tab)

Cloudflare

Build websites and applications, and manage your Cloudflare account

Add Cloudflare in Claude (opens in new tab)

Small Business

Pre-built small business workflows to help you run and grow your business. Supports a majority of the tools you already use. You approve every step that touches money or customers. Install and then ask Claude to help you get onboarded.

Add Small Business in Claude (opens in new tab)

Lovable

Auto-connect

Build, iterate, inspect, and deploy Lovable apps

Add Lovable in Claude (opens in new tab)

Google Drive

Search, read, and upload files instantly

Add Google Drive in Claude (opens in new tab)