PowerPoint (By Anthropic)

Control Microsoft PowerPoint with AppleScript automation

Add to Claude
(opens in new tab)

This extension allows Claude to interact with Microsoft PowerPoint on macOS, enabling presentation creation, slide management, and content editing.

It uses macOS AppleScript automation to control PowerPoint and requires your explicit permission through macOS security prompts before accessing Microsoft PowerPoint. It is not affiliated with or endorsed by Microsoft Corporation.

Tools

  • create_presentation
  • open_presentation
  • add_slide
  • get_slide_content
  • set_slide_title
  • add_text_to_slide
  • insert_image
  • delete_slide
  • save_presentation
  • close_presentation
  • export_pdf

Only use plugins from developers you trust. Anthropic does not control which tools developers make available and cannot verify that they will work as intended or that they won’t change.

View all plugins

Google Drive

Search, read, and upload files instantly

By Google

Add Google Drive in Claude (opens in new tab)

Gmail

Draft replies, summarize threads, & search your inbox

By Google

Add Gmail in Claude (opens in new tab)

Google Calendar

Manage your schedule and coordinate meetings effortlessly

By Google

Add Google Calendar in Claude (opens in new tab)

Microsoft 365

Access SharePoint, OneDrive, Outlook, and Teams directly in Claude

By Anthropic

Add Microsoft 365 in Claude (opens in new tab)

Canva

Auto-connect

Search, create, autofill, and export Canva designs

By Canva

Add Canva in Claude (opens in new tab)

Slack

Auto-connect

Send messages, create canvases, and fetch Slack data

By Slack

Add Slack in Claude (opens in new tab)