PPC & Paid Media Skills - Automations.app

12 PPC and paid media agent skills for paid search, paid social, media buying, budget forecasting, campaign QA, creative testing, conversion measurement, attribution, and cross-channel optimization.

Add to Claude
(opens in new tab)
  • Developer tierVerified plugins come from developers whose identity Anthropic has verified. Learn more. Verified
  • Made by Automations.app
  • Categories Marketing, APIs

What’s included

  • ppc-ab-test-designDesign paid-media A/B tests, holdouts, and lift analyses with guardrails and predeclared decisions.
  • ppc-ad-creative-briefDraft a differentiated ad creative matrix for paid search or social with verifiable claims and a testable message.
  • ppc-agency-handoffPrepare an agency or in-house PPC handoff with permission, ownership, quality controls and decision history.
  • ppc-audience-segmentationPlan compliant prospecting, retargeting, exclusions, and audience tests without uploading lists.
  • ppc-budget-forecastBuild low/base/high media forecasts, budget allocations, and pacing plans without changing spend.
  • ppc-channel-strategyPlan PPC and paid media across paid search, paid social, and retargeting when selecting channels, funnel roles, or first tests.
View all plugins

Schedule posts, analyze, and manage social media with AI

Add Metricool Social Media Management in Claude (opens in new tab)

Windsor.ai

Instagram, Meta Ads, Google Ads, Google Analytics, Google Search Console, Google Business Profile, YouTube, TikTok, LinkedIn & 350+ sources. Report on them and manage ads and posts.

Add Windsor.ai in Claude (opens in new tab)

Small Business

Pre-built small business workflows to help you run and grow your business. Supports a majority of the tools you already use. You approve every step that touches money or customers. Install and then ask Claude to help you get onboarded.

Add Small Business in Claude (opens in new tab)

Windsor.ai for Social Media

Analyze and post organic social content across Instagram, Facebook, TikTok, YouTube, LinkedIn, Threads and Google Business Profile. Reply to comments and reviews, update videos and listings.

Add Windsor.ai for Social Media in Claude (opens in new tab)

Analyze Instagram, Meta Ads (Facebook Ads), Google Ads, Google Analytics 4, YouTube, Search Console, TikTok, Google Business Profile and Facebook Pages in Claude, Cowork and Claude Code through Windsor.ai, along with LinkedIn, Shopify, Google Merchant Center, Amazon, Threads, Microsoft Ads, GoHighLevel, HubSpot, Salesforce, Stripe and the rest of Windsor.ai's 350+ sources, and make changes on many of them. Report on campaigns, keywords, search terms, quality score, impression share, ROAS and

Add Windsor.ai Ads and Marketing Data in Claude (opens in new tab)

Adspirer

Cross-platform ad management for Google Ads, Meta Ads, TikTok Ads, and LinkedIn Ads. 91 tools for keyword research, campaign creation, performance analysis, and budget optimization.

Add Adspirer in Claude (opens in new tab)