PR Review Toolkit

Comprehensive PR review agents specializing in comments, tests, error handling, type design, code quality, and code simplification

  • Install in
  • Plugin source View source
  • Installs 114,856

A comprehensive suite of six specialized agents for thorough pull request reviews. Each agent focuses on a specific aspect of code quality: comment accuracy, test coverage, error handling, type design, code guidelines, and simplification opportunities.

The toolkit includes: Comment Analyzer verifies documentation accuracy against actual code; PR Test Analyzer identifies gaps in test coverage and prioritizes missing tests by impact; Silent Failure Hunter detects hidden error handling issues and inadequate logging; Type Design Analyzer evaluates type invariants and encapsulation quality; Code Reviewer validates compliance with project guidelines; and Code Simplifier suggests clarity improvements while preserving functionality.

How to use: The agents activate based on your requests. Try prompts like "Check if the tests cover all edge cases" to trigger the test analyzer, "Review the error handling in this module" for silent failure detection, "Are my code comments accurate?" for documentation review, or "Review my code before I create this PR" for a comprehensive quality check across all dimensions.

Other plugins

Frontend Design

Frontend design skill for UI/UX implementation

Superpowers

Core skills library for Claude Code: TDD, debugging, collaboration patterns, and proven techniques

Code Review

Automated code review for pull requests using multiple specialized agents with confidence-based scoring

Context7

Upstash Context7 MCP server for up-to-date documentation lookup. Connects to Context7's hosted remote MCP server (https://mcp.context7.com/mcp) — no local Node.js or npx required — to pull version-specific documentation and code examples directly from source repositories into your LLM context. Authenticate with Context7 when prompted.

Code Simplifier

Agent that simplifies and refines code for clarity, consistency, and maintainability while preserving functionality

Playwright

Browser automation and end-to-end testing MCP server by Microsoft. Enables Claude to interact with web pages, take screenshots, fill forms, click elements, and perform automated browser testing workflows.