Prefect

Inspect Prefect workflows

Add to Claude
(opens in new tab)

Connect Prefect Cloud to inspect workflows, diagnose failed, late, or stuck runs, review workspace and worker health, and search current Prefect documentation and release notes. The hosted tools are read-only.

Tools

  • docs_get_release_notes
  • docs_search_prefect
  • get_automations
  • get_dashboard
  • get_deployments
  • get_flow_run_logs
  • get_flow_runs
  • get_flows
  • get_identity
  • get_object_schema
  • get_task_runs
  • get_work_pools
  • list_authorized_workspaces
  • orientation
  • read_events

Only use plugins from developers you trust. Anthropic does not control which tools developers make available and cannot verify that they will work as intended or that they won’t change.

View all plugins

Vercel

Auto-connect

Analyze, debug, and manage projects and deployments

By Vercel

Add Vercel in Claude (opens in new tab)

Supabase

Auto-connect

Manage databases, authentication, and storage

By Supabase

Add Supabase in Claude (opens in new tab)

Context7

Up-to-date docs for LLMs and AI code editors

By Context7

Add Context7 in Claude (opens in new tab)

Zapier

Automate workflows across 10k+ apps. Run one-off actions or build automations with triggers and actions for Facebook Lead Ads, Typeform, LinkedIn, Instagram, YouTube, Google Ads, Telegram, webhooks.

By Zapier

Add Zapier in Claude (opens in new tab)

Datadog

Auto-connect

Debug and resolve issues using Datadog telemetry

By Datadog

Add Datadog in Claude (opens in new tab)

Netlify

Create, deploy, manage, and secure websites on Netlify.

By Netlify

Add Netlify in Claude (opens in new tab)