Presentations & Slides Design - Automations.app

23 original presentation design skills for PowerPoint, Google Slides and other decks: story structure, slide layouts, typography, visual systems, charts, accessible design, investor and sales decks, marketing strategy, research, speaking notes, redesign and export QA.

Add to Claude
(opens in new tab)

What’s included

  • executive-board-update-deckPrepare concise executive and board review presentations with decision-focused metrics, risks and follow-through.
  • marketing-strategy-deckCreate actionable marketing strategy and campaign presentations grounded in audience, objectives, channel choices and measurement.
  • pitch-deck-storyBuild or revise investor pitch decks with a coherent proposition, evidence, market, business model, milestones and precise ask.
  • presentation-briefTurn a rough presentation request into a decision-ready brief, with audience, purpose, context, deck type, output format and scope.
  • presentation-story-architectureBuild a coherent slide narrative, story arc and action-oriented slide outline from authorized notes, research or a brief.
  • product-roadmap-deckCreate product strategy, roadmap and release-readiness slides with dependencies, milestones, tradeoffs and honest commitments.
View all plugins

Adobe

Design, combine, and edit with Adobe pro tools

Add Adobe in Claude (opens in new tab)

Small Business

Pre-built small business workflows to help you run and grow your business. Supports a majority of the tools you already use. You approve every step that touches money or customers. Install and then ask Claude to help you get onboarded.

Add Small Business in Claude (opens in new tab)

Miro

Access and create new content on Miro boards

Add Miro in Claude (opens in new tab)

Google Drive

Search, read, and upload files instantly

Add Google Drive in Claude (opens in new tab)

Microsoft 365

Access SharePoint, OneDrive, Outlook, and Teams directly in Claude

Add Microsoft 365 in Claude (opens in new tab)

Canva

Auto-connect

Search, create, autofill, and export Canva designs

Add Canva in Claude (opens in new tab)