Preset CLI Skills

Preset CLI skills for explicit shell, scripting, and CI/CD workflows driven by the `sup` CLI (PyPI package `superset-sup`). Use only for CLI workflows; do not use for MCP-only work or as a substitute for direct API calls when the user wants HTTP/SDK code.

  • Install in
  • Plugin source View source
  • Installs 301

Preset CLI skills for explicit shell, scripting, and CI/CD workflows driven by the `sup` CLI (PyPI package `superset-sup`). Use only for CLI workflows; do not use for MCP-only work or as a substitute for direct API calls when the user wants HTTP/SDK code.

Other plugins

Frontend Design

Frontend design skill for UI/UX implementation

Superpowers

Core skills library for Claude Code: TDD, debugging, collaboration patterns, and proven techniques

Code Review

Automated code review for pull requests using multiple specialized agents with confidence-based scoring

Context7

Upstash Context7 MCP server for up-to-date documentation lookup. Connects to Context7's hosted remote MCP server (https://mcp.context7.com/mcp) — no local Node.js or npx required — to pull version-specific documentation and code examples directly from source repositories into your LLM context. Authenticate with Context7 when prompted.

Code Simplifier

Agent that simplifies and refines code for clarity, consistency, and maintainability while preserving functionality

Playwright

Browser automation and end-to-end testing MCP server by Microsoft. Enables Claude to interact with web pages, take screenshots, fill forms, click elements, and perform automated browser testing workflows.