Print on Demand Listings for Etsy

Write Etsy titles, 13 tags and descriptions for print on demand products. Works with your Printify shop: Claude reads the product, researches keywords, writes the text and, after you approve it, saves it back to the product in Printify.

Add to Claude
(opens in new tab)

What’s included

  • MakeboxConnects to mcp.makebox.ai

  • check-design-rightsCheck a print on demand design or quote for brands, characters, song lyrics, teams and famous people before listing it on Etsy. Use when a seller asks whether they can sell a design, quote or fan art,…
  • check-pod-productsCheck print on demand products in Printify for standard titles, missing tags, thin descriptions and copied text, and list what to fix first. Use when a seller asks which POD products need better text,…
  • find-pod-keywordsFind Etsy keywords and tags for a print on demand design or theme, with estimated searches and competition. Use when a seller plans a new T-shirt, mug or poster design, looks for a POD niche, or needs…
  • write-many-pod-listingsWrite Etsy listing text for a group of print on demand products at once, up to 20 Printify products, each with its own title and tags. Use when a seller has many POD products, a new collection or a bu…
  • write-pod-listingWrite an Etsy title, 13 tags and description for one print on demand product, such as a Printify T-shirt, mug or poster, and save it to Printify after approval. Use when a seller wants better listing…
View all plugins

Small Business

Pre-built small business workflows to help you run and grow your business. Supports a majority of the tools you already use. You approve every step that touches money or customers. Install and then ask Claude to help you get onboarded.

Add Small Business in Claude (opens in new tab)

Adobe

Design, combine, and edit with Adobe pro tools

Add Adobe in Claude (opens in new tab)

Miro

Access and create new content on Miro boards

Add Miro in Claude (opens in new tab)

Google Drive

Search, read, and upload files instantly

Add Google Drive in Claude (opens in new tab)

Microsoft 365

Access SharePoint, OneDrive, Outlook, and Teams directly in Claude

Add Microsoft 365 in Claude (opens in new tab)

Canva

Auto-connect

Search, create, autofill, and export Canva designs

Add Canva in Claude (opens in new tab)