Revalidata Contracts

Revalidata – Contract Deadline Reader

Add to Claude
(opens in new tab)

Give your AI agent a contract reader. Revalidata reads leases, mortgages, insurance policies, HOA documents, purchase agreements, construction contracts and loan modifications, and lists each deadline and critical date it finds: the date, what happens if it is missed, and the passage it was read from where one was captured. It can miss dates; how often is measured and published at https://revalidata.com/accuracy. Remote MCP server with OAuth sign-in. The first 3 contracts are free, then $0.50 each.

Tools

  • prism_buy_credits
  • prism_get_account
  • prism_get_contract
  • prism_list_contracts
  • prism_review_contract
  • prism_send_feedback
  • prism_unlock_contract
  • prism_upcoming_deadlines

Only use plugins from developers you trust. Anthropic does not control which tools developers make available and cannot verify that they will work as intended or that they won’t change.

View all plugins

Google Cloud BigQuery

BigQuery: Advanced analytical insights for agents

By Google

Add Google Cloud BigQuery in Claude (opens in new tab)

Notion

Auto-connect

Connect your Notion workspace to search, update, and power workflows across tools

By Notion

Add Notion in Claude (opens in new tab)

Supabase

Auto-connect

Manage databases, authentication, and storage

By Supabase

Add Supabase in Claude (opens in new tab)

Airtable

Bring your structured data to Claude

By Airtable

Add Airtable in Claude (opens in new tab)

Cloudflare

Build websites and applications, and manage your Cloudflare account

By Cloudflare

Add Cloudflare in Claude (opens in new tab)

Lovable

Auto-connect

Build, iterate, inspect, and deploy Lovable apps

By Lovable

Add Lovable in Claude (opens in new tab)