Prisma

Prisma MCP integration for Postgres database management, schema migrations, SQL queries, and connection string management. Provision Prisma Postgres databases, run migrations, and interact with your data directly.

  • Install in
  • Plugin source View source
  • Installs 7,867

Prisma MCP integration brings natural language database management to Claude Code. Connect to Prisma Postgres databases to provision new instances, run schema migrations, execute SQL queries, analyze data, and manage connection strings — all through conversational prompts. The plugin configures both a local MCP server (via npx prisma mcp) and a remote hosted server at mcp.prisma.io, giving you flexibility for local development and cloud workflows.

Key capabilities include creating and configuring databases, executing queries and analyzing results, managing schema migrations, handling backups and connection strings, and opening Prisma Studio to browse your data. The integration supports enterprise-grade security with OAuth, and is compliant with GDPR, HIPAA, ISO 27001, and SOC 2.

How to use: Once installed, interact with your Postgres databases using natural language prompts like:

  • "Set up this project with a new database in us-east-1"
  • "Show me all users who signed up this week and their activity levels"
  • "Check my migration status and create a new user preferences table"
  • "Create a new database from the most recent backup"
  • "Open Prisma Studio and show me the data in my users table"

Other plugins

Frontend Design

Frontend design skill for UI/UX implementation

Superpowers

Core skills library for Claude Code: TDD, debugging, collaboration patterns, and proven techniques

Code Review

Automated code review for pull requests using multiple specialized agents with confidence-based scoring

Context7

Upstash Context7 MCP server for up-to-date documentation lookup. Connects to Context7's hosted remote MCP server (https://mcp.context7.com/mcp) — no local Node.js or npx required — to pull version-specific documentation and code examples directly from source repositories into your LLM context. Authenticate with Context7 when prompted.

Code Simplifier

Agent that simplifies and refines code for clarity, consistency, and maintainability while preserving functionality

Playwright

Browser automation and end-to-end testing MCP server by Microsoft. Enables Claude to interact with web pages, take screenshots, fill forms, click elements, and perform automated browser testing workflows.