Privacy.com

Manage virtual cards and track your spending patterns

Add to Claude
(opens in new tab)

Create new Merchant-Locked and Single-Use virtual cards, manage card settings in bulk, and track your spending patterns directly from Claude. Leverage an AI-powered virtual card agent that helps you make changes programmatically and at scale—giving you deeper control over your payments with features like spend limits, card pausing, and closing.

Tools

  • get_card
  • get_pan
  • list_cards
  • list_transactions
  • close_card
  • create_card
  • pause_card
  • unpause_card
  • update_card_memo
  • update_card_spend_limit

Only use plugins from developers you trust. Anthropic does not control which tools developers make available and cannot verify that they will work as intended or that they won’t change.

View all plugins

Stripe

Payment processing and financial infrastructure tools

By Stripe

Add Stripe in Claude (opens in new tab)

Retiring January 2027. Send QuickBooks invoices, estimates, payment links; get reports, bills, customers, leads, payroll, benchmarks and loans. Move to Intuit QuickBooks to keep working in Claude.

By Intuit QuickBooks

Add [Retiring] Intuit QuickBooks in Claude (opens in new tab)

Interactive Brokers (IBKR)

Trade, invest, analyze, and manage global markets

By Interactive Brokers

Add Interactive Brokers (IBKR) in Claude (opens in new tab)

Era Context

Manage your personal finances using Claude

By Tinwell Labs Inc, DBA Era

Add Era Context in Claude (opens in new tab)

PocketSmith Complete Access

Search and categorise transactions, track your budgets and analyse spending trends, forecast your net worth and monitor your cashflow! Work with your live PocketSmith data in plain language.

By PocketSmith Ltd

Add PocketSmith Complete Access in Claude (opens in new tab)

Intuit Credit Karma

Credit score factors & insights

By Intuit Credit Karma

Add Intuit Credit Karma in Claude (opens in new tab)