Privacy Legal

Triages processing activities, generates PIAs, reviews DPAs as controller or processor, drafts DSAR responses within statutory timelines, and monitors policy drift against practice.

Add to Claude
(opens in new tab)

What’s included

  • cold-start-interviewRun the cold-start interview — learns your privacy practice and writes CLAUDE.md from your policy, DPA template, and a reference PIA. Use on first run, when CLAUDE.md is missing or has placeholders, o…
  • customizeGuided customization of your privacy practice profile — change one thing without re-running the whole cold-start interview. Adjust risk posture, escalation contacts, DPA playbook, privacy policy commi…
  • dpa-reviewReview a Data Processing Agreement against your DPA playbook — auto-detects whether you're processor or controller and applies the right half of the playbook. Use when the user says "review this DPA",…
  • dsar-responseWalk through a Data Subject Access Request (or deletion, portability, correction request) and draft the response — verify identity, locate data system-by-system, assess exemptions, draft the acknowled…
  • matter-workspaceManage matter workspaces — create, list, switch, close, or detach (practice-level). Keeps one client or engagement's context separate from every other for multi-client practitioners. Use when the user…
  • pia-generationGenerate a Privacy Impact Assessment in house format for a new feature, product, or processing activity, using the structure learned from your seed PIA. Use when the user says "write a PIA", "privacy…
View all plugins

Atlassian

Auto-connect

Search, read and update Jira, Confluence, Bitbucket, Loom and other Atlassian apps with your existing Atlassian permissions.

Add Atlassian in Claude (opens in new tab)

Linear

Auto-connect

Manage issues, projects & team workflows in Linear

Add Linear in Claude (opens in new tab)

ClickUp

Auto-connect

Project management & collaboration for teams & agents

Add ClickUp in Claude (opens in new tab)

monday.com

Auto-connect

monday.com project management & CRM for projects, tasks, portfolios, boards, workflows, milestones, dependencies, forms, dashboards, cross-project portfolio status, and critical paths.

Add monday.com in Claude (opens in new tab)

Small Business

Pre-built small business workflows to help you run and grow your business. Supports a majority of the tools you already use. You approve every step that touches money or customers. Install and then ask Claude to help you get onboarded.

Add Small Business in Claude (opens in new tab)

Google Drive

Search, read, and upload files instantly

Add Google Drive in Claude (opens in new tab)