Private Equity

Private equity deal sourcing and workflow tools: company discovery, CRM integration, and founder outreach

Add to Claude
(opens in new tab)

Screen deals, run due diligence, build IC memos, and track portfolio performance for private equity workflows.

You can use Private Equity to:

Deal Sourcing:
"Source acquisition targets in the healthcare IT space with $20-50M revenue"

IC Memo:
"Draft an investment committee memo for our Series C investment in Acme Corp"

Due Diligence:
"Generate a due diligence checklist for a mid-market manufacturing acquisition"

Portfolio Monitoring:
"Build a quarterly portfolio monitoring dashboard for our Fund III companies"

What’s included

  • ai-readinessScan the portfolio for the highest-leverage AI opportunities and rank where to deploy operating-partner time. Ingests quarterly updates and financials across multiple portfolio companies, identifies q…
  • dd-checklistGenerate and track comprehensive due diligence checklists tailored to the target company's sector, deal type, and complexity. Covers all major workstreams with request lists, status tracking, and red…
  • dd-meeting-prepPrepare for due diligence meetings — management presentations, expert network calls, customer references, and advisor sessions. Generates targeted question lists, benchmarks to reference, and red flag…
  • deal-screeningQuickly screen inbound deal flow — CIMs, teasers, and broker materials — against the fund's investment criteria. Extracts key deal metrics, runs a pass/fail framework, and outputs a one-page screening…
  • deal-sourcingPE deal sourcing workflow — discover target companies, check CRM for existing relationships, and draft personalized founder outreach emails. Use when sourcing new deals, prospecting companies in a sec…
  • ic-memoDraft a structured investment committee memo for PE deal approval. Synthesizes due diligence findings, financial analysis, and deal terms into a professional IC-ready document. Use when preparing for…

  • /ai-readinessScan the portfolio for the highest-leverage AI opportunities
  • /dd-checklistGenerate a due diligence checklist
  • /dd-prepPrep for a diligence meeting or expert call
  • /ic-memoDraft an investment committee memo
  • /portfolioReview portfolio company performance
  • /returnsBuild IRR/MOIC sensitivity tables
View all plugins

Small Business

Pre-built small business workflows to help you run and grow your business. Supports a majority of the tools you already use. You approve every step that touches money or customers. Install and then ask Claude to help you get onboarded.

Add Small Business in Claude (opens in new tab)

HubSpot

Auto-connect

CRM context for every answer, insight, and action

Add HubSpot in Claude (opens in new tab)

monday.com

Auto-connect

monday.com project management & CRM for projects, tasks, portfolios, boards, workflows, milestones, dependencies, forms, dashboards, cross-project portfolio status, and critical paths.

Add monday.com in Claude (opens in new tab)

Retiring January 2027. Send QuickBooks invoices, estimates, payment links; get reports, bills, customers, leads, payroll, benchmarks and loans. Move to Intuit QuickBooks to keep working in Claude.

Add [Retiring] Intuit QuickBooks in Claude (opens in new tab)

Notion

Auto-connect

Connect your Notion workspace to search, update, and power workflows across tools

Add Notion in Claude (opens in new tab)

Atlassian

Auto-connect

Search, read and update Jira, Confluence, Bitbucket, Loom and other Atlassian apps with your existing Atlassian permissions.

Add Atlassian in Claude (opens in new tab)