PrivCo Data

PrivCo private-company intelligence: 17 MCP tools (company/people/funding/deal search, profiles, financials, contacts) plus a skill that teaches Claude the filter semantics and workflows.

Add to Claude
(opens in new tab)

What’s included

  • Privco Data MCPRuns on your computer

  • privco-mcp-searchUse the PrivCo MCP tools (`mcp__privco-data-mcp__*`) correctly for company / people / funding queries. Covers the non-obvious filter semantics (full state name, industry vs keyword, sorting enum, summ…
View all plugins

HubSpot

Auto-connect

CRM context for every answer, insight, and action

Add HubSpot in Claude (opens in new tab)

Small Business

Pre-built small business workflows to help you run and grow your business. Supports a majority of the tools you already use. You approve every step that touches money or customers. Install and then ask Claude to help you get onboarded.

Add Small Business in Claude (opens in new tab)

Shopify

Build, manage, and analyze your Shopify store

Add Shopify in Claude (opens in new tab)

monday.com

Auto-connect

monday.com project management & CRM for projects, tasks, portfolios, boards, workflows, milestones, dependencies, forms, dashboards, cross-project portfolio status, and critical paths.

Add monday.com in Claude (opens in new tab)

Stripe

Payment processing and financial infrastructure tools

Add Stripe in Claude (opens in new tab)

Ready-to-run workflows for financial advisors in Claude Cowork, drawing live data from the tools their firm already uses through third-party connectors. The plugin holds no client data, and the advisor approves any write back to an external system. Claude gathers, organizes, summarizes, compares and presents information, while the advisor exercises judgment, makes the recommendation and gives the advice. For financial professional use only; not investment, legal, or tax advice.

Add Claude for Financial Advisors in Claude (opens in new tab)