Process Street

Explore and update your Process Street data

Add to Claude
(opens in new tab)

Ask questions about your workflows, runs, tasks, users, and data sets, and take action on them safely. You can retrieve workflow details, inspect run history, check task status, update form fields, trigger new runs, and complete tasks. This provides real operational context and a controllable, auditable way to work inside your existing processes, making it easier for teams to get answers and take action directly within Process Street.

Tools

  • assignTask
  • assignWorkflowRun
  • createDataSetRecord
  • createWorkflowRun
  • deleteDataSetRecord
  • deleteWorkflowRun
  • getDataSetRecord
  • getTask
  • getWorkflowRun
  • listApprovals
  • listDataSetRecords
  • listDataSets
  • listFormFieldOptions
  • listFormFieldValues
  • listFormFieldValuesByTask
  • listFormFields
  • listTaskAssignees
  • listTasks
  • listTasksByWorkflowRun
  • listUsers
  • listWorkflowRunAssignees
  • listWorkflowRuns
  • listWorkflowTasksByWorkflow
  • listWorkflows

Only use plugins from developers you trust. Anthropic does not control which tools developers make available and cannot verify that they will work as intended or that they won’t change.

View all plugins

Notion

Auto-connect

Connect your Notion workspace to search, update, and power workflows across tools

By Notion

Add Notion in Claude (opens in new tab)

Atlassian

Auto-connect

Search, read and update Jira, Confluence, Bitbucket, Loom and other Atlassian apps with your existing Atlassian permissions.

By Atlassian

Add Atlassian in Claude (opens in new tab)

Supabase

Auto-connect

Manage databases, authentication, and storage

By Supabase

Add Supabase in Claude (opens in new tab)

HubSpot

Auto-connect

CRM context for every answer, insight, and action

By HubSpot

Add HubSpot in Claude (opens in new tab)

Linear

Auto-connect

Manage issues, projects & team workflows in Linear

By Linear (Linear Orbit, Inc.)

Add Linear in Claude (opens in new tab)

Asana

Auto-connect

Connect to Asana to coordinate tasks, projects, and goals

By Asana

Add Asana in Claude (opens in new tab)