Product Hunt

Explore over a decade of Product Hunt launches, compare tools using community reviews, and discover startups worth researching. Create and manage your own launches in Claude.

Add to Claude
(opens in new tab)

Discover and research software using more than a decade of Product Hunt launch history. Compare tools using community ratings and reviews, browse past leaderboards, and shortlist recent startups for investment research.

Built something new? Found a tool the world needs to know about? Share it with the Product Hunt community. Create and manage launches and hunts right from your assistant.

Tools

  • find_alternatives
  • find_investable_startups
  • get_categories
  • get_launch
  • get_launch_context
  • get_leaderboard
  • get_my_account
  • get_product_profile
  • get_products
  • list_my_launches
  • open_launch_editor
  • prepare_launch_asset
  • search_launches
  • semantic_product_search
  • start_launch
  • submit_feedback
  • submit_launch
  • update_launch

Only use plugins from developers you trust. Anthropic does not control which tools developers make available and cannot verify that they will work as intended or that they won’t change.

View all plugins

Notion

Auto-connect

Connect your Notion workspace to search, update, and power workflows across tools

Add Notion in Claude (opens in new tab)

Supabase

Auto-connect

Manage databases, authentication, and storage

Add Supabase in Claude (opens in new tab)

Small Business

Pre-built small business workflows to help you run and grow your business. Supports a majority of the tools you already use. You approve every step that touches money or customers. Install and then ask Claude to help you get onboarded.

Add Small Business in Claude (opens in new tab)

Cloudflare

Build websites and applications, and manage your Cloudflare account

Add Cloudflare in Claude (opens in new tab)

Airtable

Bring your structured data to Claude

Add Airtable in Claude (opens in new tab)

Lovable

Auto-connect

Build, iterate, inspect, and deploy Lovable apps

Add Lovable in Claude (opens in new tab)