Product Legal

Reviews product launches against your risk calibration, answers 'is this a problem?' questions in minutes, checks marketing copy for claims that need substantiation, and flags upcoming launches that need legal eyes before anyone asks.

Add to Claude
(opens in new tab)

What’s included

  • cold-start-interviewCold-start interview — connects to your launch tracker, reads past reviews, learns your risk calibration. Use on fresh install, when onboarding product counsel, or when the plugin config has placehold…
  • customizeGuided customization of your product counsel practice profile — change one thing without re-running the whole cold-start interview. Adjust risk calibration, escalation contacts, launch review framewor…
  • feature-risk-assessmentDeeper risk assessment for a single feature or product area when the launch review found something that needs more than a line item. Structured analysis: what could go wrong, how likely, how bad, what…
  • is-this-a-problemFast "is this a problem?" answer for the quick Slack question — pattern-matches against your calibration. Use when the user says "is this a problem", "quick question", "can we do X", "do I need legal…
  • launch-reviewFull launch review against your framework and risk calibration. Use when the user says "review this launch", "legal review for [feature]", "can we ship this", "what are the legal issues with [product]…
  • marketing-claims-reviewReview marketing copy for claims that need substantiation, reframing, or cutting. Use when the user says "review this marketing copy", "check these claims", "can we say this", "is this puffery or a pr…
  • matter-workspaceManage matter workspaces — new, list, switch, close, or detach (practice-level). Use when working across multiple clients or matters in private practice and you need to create, list, switch, close, or…

  • launch-watcherMonitors the launch tracker (Jira/Linear) for upcoming launches that likely need legal review, flags them before product counsel gets surprised. Runs daily. Trigger: "what launches are coming", "what…
View all plugins

Atlassian

Auto-connect

Search, read and update Jira, Confluence, Bitbucket, Loom and other Atlassian apps with your existing Atlassian permissions.

Add Atlassian in Claude (opens in new tab)

Linear

Auto-connect

Manage issues, projects & team workflows in Linear

Add Linear in Claude (opens in new tab)

ClickUp

Auto-connect

Project management & collaboration for teams & agents

Add ClickUp in Claude (opens in new tab)

monday.com

Auto-connect

monday.com project management & CRM for projects, tasks, portfolios, boards, workflows, milestones, dependencies, forms, dashboards, cross-project portfolio status, and critical paths.

Add monday.com in Claude (opens in new tab)

Small Business

Pre-built small business workflows to help you run and grow your business. Supports a majority of the tools you already use. You approve every step that touches money or customers. Install and then ask Claude to help you get onboarded.

Add Small Business in Claude (opens in new tab)

Google Drive

Search, read, and upload files instantly

Add Google Drive in Claude (opens in new tab)