Product Management

Write feature specs, plan roadmaps, and synthesize user research faster. Keep stakeholders updated and stay ahead of the competitive landscape.

Add to Claude
(opens in new tab)

Product Management covers the full PM workflow: writing feature specs, managing roadmaps, communicating with stakeholders, synthesizing user research, analyzing competitors, and tracking product metrics.

Use /write-spec to generate structured PRDs from a problem statement or feature idea, complete with user stories, requirements prioritization, and success metrics. Plan and reprioritize your roadmap with /roadmap-update, supporting Now/Next/Later, quarterly themes, and OKR-aligned formats.

Generate tailored stakeholder updates with /stakeholder-update — for executives, engineering, or customers. Turn interview notes and survey data into structured insights with /synthesize-research, create competitive analysis briefs with /competitive-brief, and review product metrics with /metrics-review.

Connect your project tracker, chat, knowledge base, design tools, analytics, and user feedback platforms via MCP for the richest experience.

Other plugins

Slack

Slack AI tools for users and developers: interact with your workspace via the Slack MCP server and use skills to develop Slack apps.

Data

Write SQL, explore datasets, and generate insights faster. Build visualizations and dashboards, and turn raw data into clear stories for stakeholders.

Adobe

Brings together Adobe Creative Cloud tools for images, vectors, design, and video. Edit multiple assets at once, adapt for different platforms, and complete multi-step creative workflows for polished results.

ZoomInfo

Search companies and contacts, enrich leads, find lookalikes, and get AI-ranked contact recommendations. Pre-built skills chain multiple ZoomInfo tools into complete B2B sales workflows.

Apollo

Prospect, enrich leads, load outreach sequences, and query sales analytics with Apollo.io — one-click MCP server integration for Claude Code and Cowork.

BigQuery

Connect, query, and generate data insights for BigQuery datasets and data.