Product Pricing for Etsy

Price your Etsy products: see every Etsy fee for your country, what is left for you, and the price you need for the profit you want. Check free shipping and Offsite Ads, or connect your shop and use the prices of your own listings.

Add to Claude
(opens in new tab)

What’s included

  • MakeboxConnects to mcp.makebox.ai

  • calculate-etsy-feesCalculate all Etsy fees and the profit for an order by country: listing, transaction, payment processing, regulatory and Offsite Ads. Use when a seller asks what Etsy takes, how much they keep, or wan…
  • explain-etsy-billExplain the fees and charges on an Etsy payment account or monthly statement, add them up by type, and show what is left. Use when a seller asks why Etsy charged them, what a fee line means, or sends…
  • free-shipping-priceWork out the Etsy price when shipping is included in it, and show what free shipping does to profit for one item and for several in one order. Use when a seller wants to offer free shipping, add shipp…
  • offsite-ads-checkShow what the Etsy Offsite Ads fee does to the profit of an order and explain the 12% and 15% rates. Use when a seller asks about Offsite Ads fees, opting out, or why a fee on an order is so high.
  • price-for-target-profitWork out the Etsy price needed to earn a chosen profit or margin after all fees and costs. Use when a seller asks what to charge, how to price an item, the minimum price, or break-even on Etsy.
View all plugins

Shopify

Build, manage, and analyze your Shopify store

Add Shopify in Claude (opens in new tab)

HubSpot

Auto-connect

CRM context for every answer, insight, and action

Add HubSpot in Claude (opens in new tab)

Small Business

Pre-built small business workflows to help you run and grow your business. Supports a majority of the tools you already use. You approve every step that touches money or customers. Install and then ask Claude to help you get onboarded.

Add Small Business in Claude (opens in new tab)

Stripe

Payment processing and financial infrastructure tools

Add Stripe in Claude (opens in new tab)

MakeBox for Etsy

Etsy SEO, listing creation, keyword research and shop management for Etsy sellers. After installing, sign in to MakeBox once (in Codex: Settings, Plugins, MCPs, makebox, Authenticate); your Etsy shop is connected in MakeBox, never through this plugin.

Add MakeBox for Etsy in Claude (opens in new tab)

Squarespace

Find a domain name for your next idea, and run your Squarespace store's orders, products and customers, all from Claude.

Add Squarespace in Claude (opens in new tab)