Product Tracking Skills

AI agents making SaaS products data-ready—scan codebase, build tracking plan, generate code

A complete AI-powered workflow for product analytics instrumentation. This plugin adds seven slash-command skills and a background watchdog agent that take you from zero to fully instrumented — scanning your codebase, building a tracking plan, and generating production-ready SDK wrapper code for 25+ analytics platforms including Segment, Amplitude, Mixpanel, PostHog, and more.

The skills follow a structured lifecycle: start with /product-tracking-business-case to generate a stakeholder-ready justification, then /product-tracking-model-product to scan your codebase and map your product's entities and value flows. Run /product-tracking-audit-current-tracking to inventory what's already instrumented, /product-tracking-design-tracking-plan to produce an opinionated tracking plan with explicit deltas, and /product-tracking-generate-implementation-guide for SDK-specific patterns. Finally, /product-tracking-implement-tracking generates typed wrapper functions, identity management, and integration code ready for your codebase.

As your product evolves, use /product-tracking-instrument-new-feature to update your tracking plan when features ship or change. A background tracking watchdog agent monitors your commits and flags gaps in telemetry coverage automatically, keeping your analytics in sync with your product.

How to use: Try prompts like "model this product for tracking", "audit our current analytics", "design a tracking plan for our app", "generate Segment implementation code from our tracking plan", or "what tracking does this new feature need?" All artifacts are stored in a .telemetry/ directory for version control alongside your code.

Other plugins

Frontend Design

Frontend design skill for UI/UX implementation

Superpowers

Core skills library for Claude Code: TDD, debugging, collaboration patterns, and proven techniques

Code Review

Automated code review for pull requests using multiple specialized agents with confidence-based scoring

Context7

Upstash Context7 MCP server for up-to-date documentation lookup. Connects to Context7's hosted remote MCP server (https://mcp.context7.com/mcp) — no local Node.js or npx required — to pull version-specific documentation and code examples directly from source repositories into your LLM context. Authenticate with Context7 when prompted.

Code Simplifier

Agent that simplifies and refines code for clarity, consistency, and maintainability while preserving functionality

Playwright

Browser automation and end-to-end testing MCP server by Microsoft. Enables Claude to interact with web pages, take screenshots, fill forms, click elements, and perform automated browser testing workflows.