Productised

AI-Powered Inbound for Claude

Add to Claude
(opens in new tab)

Create, edit, and manage AI-powered lead magnets and outcomes directly from Claude. Review submissions, surface your hottest leads, and track analytics — all from your Claude conversation. Custom branding, hosting, and domains included.

Tools

  • add_brain_memory
  • add_brain_source
  • add_mcp_connection
  • add_node
  • apply_theme
  • brain_ask
  • clone_product
  • create_page
  • create_product
  • delete_brain_item
  • delete_node
  • delete_page
  • delete_product
  • enable_outbound_personalisation
  • generate_outbound_url
  • generate_outbound_urls_from_csv
  • generate_plan
  • generate_product
  • get_analytics
  • get_credits
  • get_design_system
  • get_domain_status
  • get_form_questions
  • get_hot_leads

Only use plugins from developers you trust. Anthropic does not control which tools developers make available and cannot verify that they will work as intended or that they won’t change.

View all plugins

Shopify

Build, manage, and analyze your Shopify store

By Shopify

Add Shopify in Claude (opens in new tab)

HubSpot

Auto-connect

CRM context for every answer, insight, and action

By HubSpot

Add HubSpot in Claude (opens in new tab)

Firecrawl

Search and extract web data

By Firecrawl

Add Firecrawl in Claude (opens in new tab)

Schedule posts, analyze, and manage social media with AI

By Metricool

Add Metricool Social Media Management in Claude (opens in new tab)

monday.com

Auto-connect

monday.com project management & CRM for projects, tasks, portfolios, boards, workflows, milestones, dependencies, forms, dashboards, cross-project portfolio status, and critical paths.

By monday.com

Add monday.com in Claude (opens in new tab)

Windsor.ai

Instagram, Meta Ads, Google Ads, Google Analytics, Google Search Console, Google Business Profile, YouTube, TikTok, LinkedIn & 350+ sources. Report on them and manage ads and posts.

By Windsor.ai

Add Windsor.ai in Claude (opens in new tab)