Productive

Run projects, tasks, time tracking, budgets, and invoicing in your Productive workspace, straight from chat.

Add to Claude
(opens in new tab)

Productive is the agency management platform that connects sales, projects, resourcing, time tracking, budgeting, and invoicing in one place. This connector gives Claude secure access to your Productive workspace so you can get answers and get work done without switching tabs.

Ask about your open tasks, log time against a project, check where a budget stands, or draft a page. Claude works with your live data and respects the same permissions you have in the app.

What you can do:

Project management. Create and update projects, tasks, and subtasks, including assignees, due dates, statuses, and dependencies.

Time tracking. Log, update, and delete time entries, start and stop timers, and manage timesheet submissions.

Budgeting and finances. Read and create invoices, expenses, payments, and purchase orders, and check budget and margin status.

Sales CRM. Access and update your deals pipeline, companies, contacts, and proposals.

Resourcing. View team bookings, time off, and service allocations.

People and organization. Look up people, teams, roles, and reporting structure.

Docs. Create, edit, and delete pages and comments.

Reporting. Query reports across budgets, time, financials, projects, and people.

Access and security. Each user connects individually with their own Productive login, and the connection authorizes access only to that account. One connection covers one Productive organization at a time. A separate Sandbox server is available for testing without touching live data.

Tools

  • create_resource
  • delete_resource
  • describe_report
  • describe_resource
  • get_current_person_and_organization
  • load_resource
  • load_skills
  • perform_action
  • productive_domain
  • query_report
  • query_resources
  • read_file_from_url
  • search_organization_data
  • search_project_data
  • search_records
  • search_resource
  • update_resource

Only use plugins from developers you trust. Anthropic does not control which tools developers make available and cannot verify that they will work as intended or that they won’t change.

View all plugins

monday.com

Auto-connect

monday.com project management & CRM for projects, tasks, portfolios, boards, workflows, milestones, dependencies, forms, dashboards, cross-project portfolio status, and critical paths.

By monday.com

Add monday.com in Claude (opens in new tab)

Atlassian

Auto-connect

Search, read and update Jira, Confluence, Bitbucket, Loom and other Atlassian apps with your existing Atlassian permissions.

By Atlassian

Add Atlassian in Claude (opens in new tab)

HubSpot

Auto-connect

CRM context for every answer, insight, and action

By HubSpot

Add HubSpot in Claude (opens in new tab)

Linear

Auto-connect

Manage issues, projects & team workflows in Linear

By Linear (Linear Orbit, Inc.)

Add Linear in Claude (opens in new tab)

ClickUp

Auto-connect

Project management & collaboration for teams & agents

By ClickUp

Add ClickUp in Claude (opens in new tab)

Retiring January 2027. Send QuickBooks invoices, estimates, payment links; get reports, bills, customers, leads, payroll, benchmarks and loans. Move to Intuit QuickBooks to keep working in Claude.

By Intuit QuickBooks

Add [Retiring] Intuit QuickBooks in Claude (opens in new tab)