Productivity

Manage tasks, plan your day, and build up memory of important context about your work. Syncs with your calendar, email, and chat to keep everything organized and on track.

Add to Claude
(opens in new tab)

Productivity gives Claude a persistent understanding of your work through task management, workplace memory, and a visual dashboard. Claude learns your people, projects, and terminology so it acts like a colleague, not a chatbot.

The plugin manages a markdown task list that Claude reads, writes, and executes against. Add tasks naturally in conversation and Claude tracks status, triages stale items, and syncs with external tools. A two-tier memory system teaches Claude your shorthand — say "ask todd to do the PSR for oracle" and Claude knows exactly who, what, and which deal.

Use /start to initialize tasks, memory, and the visual dashboard. Use /update for quick triage of stale items and memory gap checks, or /update --comprehensive for a deep scan of email, calendar, and chat to surface missed todos and suggest new memories.

Connect your chat, email, calendar, knowledge base, and project tracker via MCP for automatic action item discovery and task syncing.

Other plugins

Slack

Slack AI tools for users and developers: interact with your workspace via the Slack MCP server and use skills to develop Slack apps.

Data

Write SQL, explore datasets, and generate insights faster. Build visualizations and dashboards, and turn raw data into clear stories for stakeholders.

Adobe

Brings together Adobe Creative Cloud tools for images, vectors, design, and video. Edit multiple assets at once, adapt for different platforms, and complete multi-step creative workflows for polished results.

ZoomInfo

Search companies and contacts, enrich leads, find lookalikes, and get AI-ranked contact recommendations. Pre-built skills chain multiple ZoomInfo tools into complete B2B sales workflows.

Apollo

Prospect, enrich leads, load outreach sequences, and query sales analytics with Apollo.io — one-click MCP server integration for Claude Code and Cowork.

BigQuery

Connect, query, and generate data insights for BigQuery datasets and data.