Profound

Pull Profound Visibility, Citation, & AI Bot Visit Data

Add to Claude
(opens in new tab)

Access all of your Profound data: visibility, citations, and AI bot traffic directly from Claude. Build automated reports, alerts, and other workflows to power your marketing data.

Tools

  • search_docs
  • execute

Only use plugins from developers you trust. Anthropic does not control which tools developers make available and cannot verify that they will work as intended or that they won’t change.

View all plugins

Schedule posts, analyze, and manage social media with AI

Add Metricool Social Media Management in Claude (opens in new tab)

Windsor.ai

Instagram, Meta Ads, Google Ads, Google Analytics, Google Search Console, Google Business Profile, YouTube, TikTok, LinkedIn & 350+ sources. Report on them and manage ads and posts.

Add Windsor.ai in Claude (opens in new tab)

Windsor.ai for Social Media

Analyze and post organic social content across Instagram, Facebook, TikTok, YouTube, LinkedIn, Threads and Google Business Profile. Reply to comments and reviews, update videos and listings.

Add Windsor.ai for Social Media in Claude (opens in new tab)

Marketing

Create content, plan campaigns, and analyze performance across marketing channels. Maintain brand voice consistency, track competitors, and report on what's working.

Add Marketing in Claude (opens in new tab)

Analyze & manage ad campaigns & social. PPC, SEO, ecommerce & social media analytics. Google Ads, Meta Ads, Facebook Ads, TikTok Ads, LinkedIn Ads, Instagram, Google Analytics, Search Console & more

Add Supermetrics Marketing Analytics in Claude (opens in new tab)

Buffer

Plan, schedule and analyze your social media posts

Add Buffer in Claude (opens in new tab)