Project Artifact

Generate and publish a project status artifact — an opinionated, tabbed status page (overview & success criteria, the workstream sequence, next steps, plus background / plan / risks & open questions / decisions-FAQ when they earn a tab) published via the built-in Artifact tool to a default-private claude.ai page the user can share with teammates. Each artifact is backed by a per-project config, so 'refresh the artifact' re-gathers live state, redeploys the same URL, and reports only the delta.

  • Install in
  • Plugin source View source
  • Installs 1,034

Generate a polished, tabbed project status page and publish it as a shareable claude.ai artifact. Designed for migrations, launches, research efforts, and any initiative with multiple workstreams tracked over time. The artifact includes an overview with success criteria, a workstream sequence view, a persistent "next steps" strip, and optional tabs for background, plan, risks, and decisions — each included only when substantive.

Each artifact is backed by a per-project config stored on your machine. When you refresh, the plugin re-gathers live state, redeploys to the same URL, and reports only what changed since the last render. Your team always sees the latest status at a single stable link. Pages default to private and can be shared from the claude.ai viewer.

For PR-driven software projects, the plugin automatically sequences pull requests to show dependency order and pulls live PR status, CI check results, and unresolved review threads via the gh CLI. Status pills (done, now, next, warn) give an at-a-glance view of progress. The page supports light and dark mode, is fully responsive, and embeds all styles inline — no external dependencies.

How to use: Run /project-artifact my-project and point it at your project sources (repos, docs, trackers). The plugin gathers context, generates a self-contained HTML page, and publishes it as a private artifact. To update it later, just say "refresh the artifact" — it redeploys to the same URL with a delta summary of what changed. Requires the built-in Artifact tool (claude.ai login). The gh CLI is optional but recommended for GitHub-based projects.

Other plugins

Frontend Design

Frontend design skill for UI/UX implementation

Superpowers

Core skills library for Claude Code: TDD, debugging, collaboration patterns, and proven techniques

Code Review

Automated code review for pull requests using multiple specialized agents with confidence-based scoring

Context7

Upstash Context7 MCP server for up-to-date documentation lookup. Connects to Context7's hosted remote MCP server (https://mcp.context7.com/mcp) — no local Node.js or npx required — to pull version-specific documentation and code examples directly from source repositories into your LLM context. Authenticate with Context7 when prompted.

Code Simplifier

Agent that simplifies and refines code for clarity, consistency, and maintainability while preserving functionality

Playwright

Browser automation and end-to-end testing MCP server by Microsoft. Enables Claude to interact with web pages, take screenshots, fill forms, click elements, and perform automated browser testing workflows.