Promptless

Search, read, and edit your documentation

Add to Claude
(opens in new tab)

Connect Promptless to Claude to keep your documentation accurate and up to date without leaving your conversations. Claude can search across every page, read and edit content directly, and ship changes. Perfect for fixing outdated pages after a product change, drafting new content alongside the code it documents, or reorganizing sections as your product grows.

Tools

  • answer_task_question
  • close_suggestion
  • connect_integration
  • edit_documentation_file
  • get_account_status
  • get_suggestion_diff
  • get_task_status
  • list_doc_collections
  • list_documentation_files
  • list_recent_tasks
  • read_documentation_file
  • request_changes
  • search_documentation
  • search_suggestions
  • send_task_message
  • submit_documentation_task
  • update_suggestion
  • wait_for_task_update
  • write_documentation_file

Only use plugins from developers you trust. Anthropic does not control which tools developers make available and cannot verify that they will work as intended or that they won’t change.

View all plugins

Atlassian

Auto-connect

Search, read and update Jira, Confluence, Bitbucket, Loom and other Atlassian apps with your existing Atlassian permissions.

By Atlassian

Add Atlassian in Claude (opens in new tab)

HubSpot

Auto-connect

CRM context for every answer, insight, and action

By HubSpot

Add HubSpot in Claude (opens in new tab)

Linear

Auto-connect

Manage issues, projects & team workflows in Linear

By Linear (Linear Orbit, Inc.)

Add Linear in Claude (opens in new tab)

Wispr Flow

Auto-connect

Your meetings, notes, and tasks from Wispr Flow — now native context for Claude.

By Wispr Flow

Add Wispr Flow in Claude (opens in new tab)

Notion

Auto-connect

Connect your Notion workspace to search, update, and power workflows across tools

By Notion

Add Notion in Claude (opens in new tab)

Supabase

Auto-connect

Manage databases, authentication, and storage

By Supabase

Add Supabase in Claude (opens in new tab)