PropertyMe
Anthropic verifiedConnect PropertyMe to Claude to access deeper insights and get more from your portfolios. Connected data includes properties, jobs, tasks, inspections, contacts and more.
Other plugins
Frontend Design
Anthropic verifiedFrontend design skill for UI/UX implementation
Superpowers
Anthropic verifiedCore skills library for Claude Code: TDD, debugging, collaboration patterns, and proven techniques
Code Review
Anthropic verifiedAutomated code review for pull requests using multiple specialized agents with confidence-based scoring
Context7
Anthropic verifiedUpstash Context7 MCP server for up-to-date documentation lookup. Connects to Context7's hosted remote MCP server (https://mcp.context7.com/mcp) — no local Node.js or npx required — to pull version-specific documentation and code examples directly from source repositories into your LLM context. Authenticate with Context7 when prompted.
Code Simplifier
Anthropic verifiedAgent that simplifies and refines code for clarity, consistency, and maintainability while preserving functionality
Playwright
Anthropic verifiedBrowser automation and end-to-end testing MCP server by Microsoft. Enables Claude to interact with web pages, take screenshots, fill forms, click elements, and perform automated browser testing workflows.