Proposal & eSign Proposals - Automations.app

Write business proposals and marketing proposals, draft contracts and client documents, and prepare them for e-signature. Plan signature fields and signing order, review signed PDFs, and identify when eIDAS requirements need a closer look.

Add to Claude
(opens in new tab)
  • Developer tierVerified plugins come from developers whose identity Anthropic has verified. Learn more. Verified
  • Made by Automations.app

What’s included

  • contracts-and-client-documentsTurn confirmed proposal terms into drafts for contracts, client documents, renewals, handoffs or changes.
  • creative-and-digital-proposalsWrite client proposals for design, UX, web builds, IT, cybersecurity, CRM, software, and other digital services.
  • esign-proposals-and-documentsPrepare proposals, contracts and documents for e-sign, plan signer order and signature fields, review signed PDF evidence, and identify eIDAS questions.
  • events-and-field-services-proposalsWrite event, photography, catering, construction, field services, facilities, and logistics proposals.
  • marketing-proposalsWrite marketing proposals for paid ads, SEO, CRO, social, PR, email, copywriting, and content programs.
  • pricing-and-proposal-optionsBuild quote tables, commercial options, milestone invoices and assumptions for proposals.
View all plugins

Google Drive

Search, read, and upload files instantly

Add Google Drive in Claude (opens in new tab)

Microsoft 365

Access SharePoint, OneDrive, Outlook, and Teams directly in Claude

Add Microsoft 365 in Claude (opens in new tab)

Slack

Auto-connect

Send messages, create canvases, and fetch Slack data

Add Slack in Claude (opens in new tab)

Notion

Auto-connect

Connect your Notion workspace to search, update, and power workflows across tools

Add Notion in Claude (opens in new tab)

Atlassian

Auto-connect

Search, read and update Jira, Confluence, Bitbucket, Loom and other Atlassian apps with your existing Atlassian permissions.

Add Atlassian in Claude (opens in new tab)

HubSpot

Auto-connect

CRM context for every answer, insight, and action

Add HubSpot in Claude (opens in new tab)