Propper

Create, send, and track agreements for e-signature — generate documents from templates, place signature fields, route for signing, and monitor status.

Add to Claude
(opens in new tab)

What’s included

  • PropperConnects to mcp.propper.ai

  • agreement-starter-packInstall a library of ready-to-use agreement templates — mutual and one-way NDA, contractor and consulting agreements, SOW, MSA, offer letter, waiver, and settlement release. Use when someone needs a t…
  • agreement-workflowsShared vocabulary for agreement work — recipient roles and signing order, the confirmation wording required before anything that emails a signer or destroys data, and the boundary between extracting f…
  • build-gen-templateTurn a document that gets rewritten for every customer into a reusable template — find the values that change between copies, replace them with merge fields, declare the data behind them, and embed si…
  • compare-contract-versionsCompare two versions of the same agreement and report exactly what changed — clauses added, removed or reworded, altered amounts, dates and party names, renumbered sections, and changes to the signatu…
  • embed-signing-in-your-appBuild e-signature into an application — authenticate against the API, create an agreement and place fields from code, let a user sign inside your own UI instead of leaving for email, and receive signe…
  • extract-contract-datesPull every date, deadline and notice window out of an agreement and turn them into a dated list — effective date, term and expiry, auto-renewal with the notice deadline that precedes it, termination r…
View all plugins

Google Drive

Search, read, and upload files instantly

Add Google Drive in Claude (opens in new tab)

Microsoft 365

Access SharePoint, OneDrive, Outlook, and Teams directly in Claude

Add Microsoft 365 in Claude (opens in new tab)

Slack

Auto-connect

Send messages, create canvases, and fetch Slack data

Add Slack in Claude (opens in new tab)

Notion

Auto-connect

Connect your Notion workspace to search, update, and power workflows across tools

Add Notion in Claude (opens in new tab)

Atlassian

Auto-connect

Search, read and update Jira, Confluence, Bitbucket, Loom and other Atlassian apps with your existing Atlassian permissions.

Add Atlassian in Claude (opens in new tab)

Linear

Auto-connect

Manage issues, projects & team workflows in Linear

Add Linear in Claude (opens in new tab)