Proxy Mail QA

Test inboxes for your app's sign-up, login-code, magic-link and password-reset emails. Get an address, the code or link the moment it arrives (never the rest of the email), and why an email didn't come.

Add to Claude
(opens in new tab)

What’s included

  • Proxymail QaConnects to api.proxymail.qa

  • account-email-auditAudits every account email an app sends - sign-up verification and its resend, password reset, sign-in code or magic link, invite, email change - with Proxy Mail QA. Triggers each one in the app, chec…
  • age-and-region-testingTests an app's age gate, parental consent, 18+ or 21+ content and country rules with Proxy Mail QA test accounts that each have an exact age or a country - under 13, teenagers, someone who turns 18 to…
  • auth-regression-packRun a repeatable check of an app's sign-up, password reset and invitation emails and links with Proxy Mail QA, including link reuse and replaced links, ending in a report that says what changed since…
  • email-delivery-troubleshootingFinds out why an app's sign-up, verification, login-code, magic-link, password-reset or invite emails aren't arriving, and fixes the cause. Covers email providers in sandbox or test mode (Amazon SES,…
  • marketing-email-testingTest an app's marketing and offer emails with Proxy Mail QA - welcome coupons and checkout, one offer per person, unsubscribing that sticks, consent rules by country, welcome series timing and spam ri…
  • mobile-sign-up-testingTests sign-up, email verification codes, magic links and password resets in iOS, Android, React Native, Expo and Flutter apps with disposable Proxy Mail QA inboxes, either by driving the iOS Simulator…
View all plugins

Superpowers

Core skills library for Claude Code: TDD, debugging, collaboration patterns, and proven techniques

Add Superpowers in Claude (opens in new tab)

Supabase

Auto-connect

Manage databases, authentication, and storage

Add Supabase in Claude (opens in new tab)

Cloudflare

Build websites and applications, and manage your Cloudflare account

Add Cloudflare in Claude (opens in new tab)

Playwright

Browser automation and end-to-end testing MCP server by Microsoft. Enables Claude to interact with web pages, take screenshots, fill forms, click elements, and perform automated browser testing workflows.

Add Playwright in Claude (opens in new tab)

Gmail

Draft replies, summarize threads, & search your inbox

Add Gmail in Claude (opens in new tab)

Microsoft 365

Access SharePoint, OneDrive, Outlook, and Teams directly in Claude

Add Microsoft 365 in Claude (opens in new tab)