Public Holdings

View your Public portfolio, market data and preflight trades

Add to Claude
(opens in new tab)

Bring your Public investment portfolio directly into Claude. With this connector, you can check your holdings, research assets, and preflight trades across equities, options, bonds, and crypto—all from inside Claude. There are no commissions, and you can earn rebates on every stock and ETF options contract you trade. Bypass the friction of switching apps, and execute your entire investing strategy with simple prompts in plain English.

Tools

  • check_setup
  • get_accounts
  • get_all_instruments
  • get_bond_details
  • get_current_event
  • get_event_categories
  • get_event_contract_bars
  • get_event_details
  • get_event_summary
  • get_history
  • get_instrument
  • get_option_chain
  • get_option_expirations
  • get_option_greek
  • get_option_greeks
  • get_order
  • get_orders
  • get_portfolio
  • get_price_history
  • get_quotes
  • get_strategy_quote
  • get_tax_lots
  • get_tax_lots_csv
  • get_tax_lots_for_symbol

Only use plugins from developers you trust. Anthropic does not control which tools developers make available and cannot verify that they will work as intended or that they won’t change.

View all plugins

Intuit Accountant Suite

Beta

Categorize, reconcile, close and report on QuickBooks client books, built for accounting and bookkeeping firms.

Add Intuit Accountant Suite in Claude (opens in new tab)

Intuit QuickBooks

Categorize bank transactions, reconcile accounts, send invoices, and run reports with QuickBooks in Claude.

Add Intuit QuickBooks in Claude (opens in new tab)

Pennylane

Ask Claude about your Pennylane data: invoices, bank transactions, ledger, financial statements and VAT, read-only.

Add Pennylane in Claude (opens in new tab)

AnythingMCP

Connect Claude to SAP, weclapp, DATEV, Odoo, Etsy, Shopware, Billbee, Sendcloud, Deutsche Bahn, Telegram, Bundesbank & 180+ business APIs — or turn any REST, SOAP, GraphQL or SQL API into MCP tools.

Add AnythingMCP in Claude (opens in new tab)

Gemini

Connect AI assistants to live crypto markets, prediction markets, your trading accounts, all through our secure read-only plugin

Add Gemini in Claude (opens in new tab)

etoro

etoro. Where Our Collective Intelligence Meets Your Claude

Add etoro in Claude (opens in new tab)