PubMatic

Manage campaigns, deals, reporting, and inventory in PubMatic directly from Claude using natural language.

Add to Claude
(opens in new tab)

The PubMatic MCP connector brings agentic AdTech into Claude. Connect your PubMatic account to run reporting, troubleshoot and manage deals, and configure inventory through conversational prompts.

Available tools depend on your PubMatic account type. The connector shows only the tools your authenticated account is entitled to.

Key capabilities:

Reporting and insights (Publisher): publisher performance and deal troubleshooting

Fee transparency (Buyer or Activate Advertister): advertiser fee transparency

Campaign and media-buy management (Buyer or Activate Advertister): create, update, and monitor Activate media buys, and set up brand lift studies

Deal and PMP operations (Publisher): create, update, pause, and resume deals

Catalog and targeting (Buyer or Activate Advertister): geo-locations, devices, ad sizes, creatives, audiences, products, and deal lists

DSP onboarding (Demand Partner): submit DSP details and go-live configuration

Inventory (Publisher): create sites and ad tags

Tools

  • deal_management
  • deal_troubleshooting
  • publisher_reporting
  • sites_and_adtags

Only use plugins from developers you trust. Anthropic does not control which tools developers make available and cannot verify that they will work as intended or that they won’t change.

View all plugins

vidIQ

Research and create for YouTube, Instagram & TikTok

By vidIQ

Add vidIQ in Claude (opens in new tab)

Picsart Media Studio

Turn your clips and photos into finished videos

By PicsArt, Inc.

Add Picsart Media Studio in Claude (opens in new tab)

Zillow

Search homes, rentals, neighborhoods, and affordability

By Zillow Inc.

Add Zillow in Claude (opens in new tab)

Motion

Browse existing Motion chats, messages, job status, and saved exports.

By Mosaic

Add Motion in Claude (opens in new tab)

Eddie AI

Turn hours of footage into a story you can share. Multicam? Synced. Separate audio? Handled. A-roll and B-roll? Logged. Everything else? Eddie's got your back.

By Press Play Labs, Inc.

Add Eddie AI in Claude (opens in new tab)

Taplio

Run your LinkedIn by talking to Claude. Schedule content, pull inspiration from 5M+ viral posts, and get your analytics as plain answers.

By Taplio

Add Taplio in Claude (opens in new tab)