PubMedPubMed MCP server for searching biomedical literature and research articlesAdd to Claude (opens in new tab)Developer tierVerified plugins come from developers whose identity Anthropic has verified. Learn more. VerifiedCategories Data, Research, Health and life sciences, Medicine, Papers and articles, Reference docsWhat’s includedConnectors (1)PubMedConnects to pubmed.mcp.claude.comConnect PubMed (opens in new tab)Related pluginsView all pluginsPubMedAnthropic verifiedSearch biomedical literature from PubMedAdd PubMed in Claude (opens in new tab)VercelAnthropic verifiedAuto-connectAnalyze, debug, and manage projects and deploymentsAdd Vercel in Claude (opens in new tab)FirecrawlAnthropic verifiedSearch and extract web dataAdd Firecrawl in Claude (opens in new tab)Context7Anthropic verifiedUp-to-date docs for LLMs and AI code editorsAdd Context7 in Claude (opens in new tab)StripeAnthropic verifiedPayment processing and financial infrastructure toolsAdd Stripe in Claude (opens in new tab)ConsensusAnthropic verifiedExplore scientific researchAdd Consensus in Claude (opens in new tab)View more