PubMed

Search biomedical literature from PubMed

Add to Claude
(opens in new tab)

Provides access to PubMed's biomedical citations and PubMed Central's full-text archive. Search articles, retrieve metadata and abstracts, access full-text content (when available in PMC), find related research, and more.

Tools

  • search_articles
  • get_article_metadata
  • find_related_articles
  • lookup_article_by_citation
  • convert_article_ids
  • get_full_text_article
  • get_copyright_status
View all plugins

Firecrawl

Search and extract web data

By Firecrawl

Add Firecrawl in Claude (opens in new tab)

Consensus

Explore scientific research

By Consensus

Add Consensus in Claude (opens in new tab)

Amass Connector

Life sciences intelligence, unified — publications, trials, drugs, genes, regulatory approvals, and patents in one cross-linked connector

By Amass technologies Aps

Add Amass Connector in Claude (opens in new tab)

bioRxiv

Access bioRxiv and medRxiv preprint data

By Anthropic

Add bioRxiv in Claude (opens in new tab)

Elicit

Search and analyze scientific papers

By Elicit, inc.

Add Elicit in Claude (opens in new tab)

Maven Bio

Biopharma catalysts, pipelines, trials, deals, and the citable primary sources behind them

By Maven Bio

Add Maven Bio in Claude (opens in new tab)