Pulumi

Build cloud infrastructure with Pulumi. Skills for writing infrastructure as code, troubleshooting deployments, managing secrets, and migrating from Terraform, CloudFormation, AWS CDK, or Azure ARM.

Add to Claude
(opens in new tab)

What’s included

  • cloudformation-to-pulumiConvert, migrate, or import AWS CloudFormation stacks or templates into Pulumi programs. Load this skill whenever a user wants to move from CloudFormation to Pulumi, convert a CFN template, import exi…
  • package-usageTrack which stacks across a Pulumi organization use a specific package and at what versions. Use for cross-stack audits, identifying outdated or unmaintained package versions across many stacks, findi…
  • provider-upgradeUpgrade any Pulumi provider to a newer version and reconcile the resulting diff. Use when users want to upgrade or update a provider (including editing package.json, requirements.txt, pyproject.toml,…
  • pulumi-arm-to-pulumiConvert or migrate Azure ARM (Azure Resource Manager) templates, Bicep templates, or code to Pulumi, including importing existing Azure resources. This skill MUST be loaded whenever a user requests mi…
  • pulumi-automation-apiLoad this skill when a user asks how to run Pulumi programmatically, embed Pulumi in an application, orchestrate multiple stacks in code, build a self-service infrastructure portal, replace pulumi CLI…
  • pulumi-best-practicesLoad when the user is writing, reviewing, or debugging Pulumi TypeScript/Python programs; asks about Output<T> or apply() usage; wants to create ComponentResource classes; needs to refactor resources…
View all plugins

Supabase

Auto-connect

Manage databases, authentication, and storage

Add Supabase in Claude (opens in new tab)

Vercel

Auto-connect

Analyze, debug, and manage projects and deployments

Add Vercel in Claude (opens in new tab)

Cloudflare

Build websites and applications, and manage your Cloudflare account

Add Cloudflare in Claude (opens in new tab)

Netlify

Create, deploy, manage, and secure websites on Netlify.

Add Netlify in Claude (opens in new tab)

Superpowers

Core skills library for Claude Code: TDD, debugging, collaboration patterns, and proven techniques

Add Superpowers in Claude (opens in new tab)

Playwright

Browser automation and end-to-end testing MCP server by Microsoft. Enables Claude to interact with web pages, take screenshots, fill forms, click elements, and perform automated browser testing workflows.

Add Playwright in Claude (opens in new tab)