Pursuit

Find & Win Public Sector Opportunities Early

Add to Claude
(opens in new tab)

By the time a government RFP posts, it's usually wired for a vendor who has been in the room for months, favoring relationships over merit. Pursuit helps sellers generate more pipeline by surfacing verifiable buying intent 6-18 months before a solicitation exists. We monitor 170,000+ public sector entities across council meetings, budget documents, strategic plans, and FOIA procurement data to surface buying signals to GTM teams. And we don't just signal opportunities, we route them into your workflows so you’re constantly generating pipeline.

Tools

  • create-product
  • create-worksheet
  • get-document
  • get-entity-research
  • get-radar-profile
  • invite-user
  • list-authority-level-filter
  • list-entity-research
  • list-filter-options
  • list-persona-filter
  • list-products
  • manage-authority-level-filter
  • manage-persona-filter
  • preview-signals
  • query-graphql
  • radar-action
  • research-column
  • run-play
  • run-research
  • search-api
  • search-contacts
  • search-documents
  • search-entities
  • update-product

Only use plugins from developers you trust. Anthropic does not control which tools developers make available and cannot verify that they will work as intended or that they won’t change.

View all plugins

HubSpot

Auto-connect

CRM context for every answer, insight, and action

By HubSpot

Add HubSpot in Claude (opens in new tab)

Schedule posts, analyze, and manage social media with AI

By Metricool

Add Metricool Social Media Management in Claude (opens in new tab)

Windsor.ai

Instagram, Meta Ads, Google Ads, Google Analytics, Google Search Console, Google Business Profile, YouTube, TikTok, LinkedIn & 350+ sources. Report on them and manage ads and posts.

By Windsor.ai

Add Windsor.ai in Claude (opens in new tab)

Windsor.ai for Social Media

Analyze and post organic social content across Instagram, Facebook, TikTok, YouTube, LinkedIn, Threads and Google Business Profile. Reply to comments and reviews, update videos and listings.

By Windsor.ai

Add Windsor.ai for Social Media in Claude (opens in new tab)

Apollo.io

Auto-connect

Find leads by hiring and funding signals, enrich contacts, and manage outreach sequences

By Apollo.io

Add Apollo.io in Claude (opens in new tab)

Jotform

Create forms, surveys, quizzes & analyze submissions

By Jotform

Add Jotform in Claude (opens in new tab)