Pushwoosh ManyMoney

Drive your Pushwoosh project in natural language — build segments, presets, and customer journeys, diagnose delivery, and analyze campaign performance, right from your AI client.

Add to Claude
(opens in new tab)

Pushwoosh ManyMoney connects your AI client to your Pushwoosh project so you can plan, build, launch, and analyze cross-channel messaging with natural-language prompts. Create audience segments and events, draft push, email, SMS, and in-app presets, build and adjust Customer Journeys, diagnose why a message failed, and generate revenue and campaign analytics — without leaving your chat or writing SQL. It also manages apps, API tokens, access, and integrations such as Stripe, Meta, Segment, and Shopify. Every action runs under your own Pushwoosh permissions. To prevent accidental broadcasts, sending live messages is intentionally not exposed.

Tools

  • archive_journey
  • archive_journey_v2
  • cancel_message
  • check_device
  • clone_email_template
  • clone_filter
  • clone_journeys
  • clone_line_preset
  • clone_push_preset
  • clone_rich_media
  • compile_filter
  • connect_legacy_email_template
  • connect_meta_ad_accounts
  • connect_meta_integration
  • connect_stripe_integration
  • create_account_group
  • create_account_invite
  • create_api_token
  • create_application
  • create_application_group
  • create_campaign
  • create_cloud_page
  • create_dashboard
  • create_dashboard_widget

Only use plugins from developers you trust. Anthropic does not control which tools developers make available and cannot verify that they will work as intended or that they won’t change.

View all plugins

Gmail

Draft replies, summarize threads, & search your inbox

Add Gmail in Claude (opens in new tab)

Microsoft 365

Access SharePoint, OneDrive, Outlook, and Teams directly in Claude

Add Microsoft 365 in Claude (opens in new tab)

Slack

Auto-connect

Send messages, create canvases, and fetch Slack data

Add Slack in Claude (opens in new tab)

Schedule posts, analyze, and manage social media with AI

Add Metricool Social Media Management in Claude (opens in new tab)

ClickUp

Auto-connect

Project management & collaboration for teams & agents

Add ClickUp in Claude (opens in new tab)

Windsor.ai

Instagram, Meta Ads, Google Ads, Google Analytics, Google Search Console, Google Business Profile, YouTube, TikTok, LinkedIn & 350+ sources. Report on them and manage ads and posts.

Add Windsor.ai in Claude (opens in new tab)