Pydantic AI

Write accurate Pydantic AI code from the start. Up-to-date patterns, decision trees, and common gotchas for agents, t...

  • Install in
  • Plugin source View source
  • Installs 5,251

Write accurate Pydantic AI code from the start. Up-to-date patterns, decision trees, and common gotchas for agents, tools, structured output, streaming, and multi-agent apps.

Other plugins

Frontend Design

Frontend design skill for UI/UX implementation

Superpowers

Core skills library for Claude Code: TDD, debugging, collaboration patterns, and proven techniques

Code Review

Automated code review for pull requests using multiple specialized agents with confidence-based scoring

Context7

Upstash Context7 MCP server for up-to-date documentation lookup. Connects to Context7's hosted remote MCP server (https://mcp.context7.com/mcp) — no local Node.js or npx required — to pull version-specific documentation and code examples directly from source repositories into your LLM context. Authenticate with Context7 when prompted.

Code Simplifier

Agent that simplifies and refines code for clarity, consistency, and maintainability while preserving functionality

Playwright

Browser automation and end-to-end testing MCP server by Microsoft. Enables Claude to interact with web pages, take screenshots, fill forms, click elements, and perform automated browser testing workflows.