Pylon

Search and manage Pylon support issues

Add to Claude
(opens in new tab)

Access Pylon's customer support platform directly from Claude to search, manage, and resolve customer issues. Stay on top of your support queue while connecting Claude's insights to real customer conversations.

Tools

  • create_issue
  • get_account
  • get_contact
  • get_issue
  • get_issue_messages
  • get_user
  • search_accounts
  • search_issues
  • update_account
  • update_issue

Only use plugins from developers you trust. Anthropic does not control which tools developers make available and cannot verify that they will work as intended or that they won’t change.

View all plugins

ClickUp

Auto-connect

Project management & collaboration for teams & agents

By ClickUp

Add ClickUp in Claude (opens in new tab)

Gmail

Draft replies, summarize threads, & search your inbox

By Google

Add Gmail in Claude (opens in new tab)

Microsoft 365

Access SharePoint, OneDrive, Outlook, and Teams directly in Claude

By Anthropic

Add Microsoft 365 in Claude (opens in new tab)

Slack

Auto-connect

Send messages, create canvases, and fetch Slack data

By Slack

Add Slack in Claude (opens in new tab)

Atlassian

Auto-connect

Search, read and update Jira, Confluence, Bitbucket, Loom and other Atlassian apps with your existing Atlassian permissions.

By Atlassian

Add Atlassian in Claude (opens in new tab)

HubSpot

Auto-connect

CRM context for every answer, insight, and action

By HubSpot

Add HubSpot in Claude (opens in new tab)