Pyright LSP

Python language server (Pyright) for type checking and code intelligence

  • Install in
  • Plugin source View source
  • Installs 109,778

Pyright LSP integrates Microsoft's high-performance Python static type checker into Claude Code. It provides real-time type checking, error detection, and code intelligence for Python projects of any size, including support for both .py and .pyi stub files.

Key features include static type analysis without runtime execution, real-time type error detection and reporting, code diagnostics and quality feedback, and type inference for unannotated code. Pyright is designed for performance and can efficiently analyze large Python codebases.

How to use: Once installed, the language server activates automatically when you open Python files. Claude will use Pyright diagnostics to identify type errors and provide more accurate code suggestions. You can ask Claude things like "check this file for type errors" or "what type issues are in my Python code" to leverage the type checking capabilities.

Other plugins

Frontend Design

Frontend design skill for UI/UX implementation

Superpowers

Core skills library for Claude Code: TDD, debugging, collaboration patterns, and proven techniques

Code Review

Automated code review for pull requests using multiple specialized agents with confidence-based scoring

Context7

Upstash Context7 MCP server for up-to-date documentation lookup. Connects to Context7's hosted remote MCP server (https://mcp.context7.com/mcp) — no local Node.js or npx required — to pull version-specific documentation and code examples directly from source repositories into your LLM context. Authenticate with Context7 when prompted.

Code Simplifier

Agent that simplifies and refines code for clarity, consistency, and maintainability while preserving functionality

Playwright

Browser automation and end-to-end testing MCP server by Microsoft. Enables Claude to interact with web pages, take screenshots, fill forms, click elements, and perform automated browser testing workflows.