Pyvar Alm

33 functions: Duration gap, NII/EVE, IRRBB 6 shocks, repricing, NMD, FTP

Add to Claude
(opens in new tab)

What’s included

pyvar-almRun pyvar's 33 ALM and balance-sheet functions on the live pyvar.com API: duration gap, NII and EVE simulation, the six BCBS IRRBB shocks, repricing gap, non-maturity deposit and prepayment models, fu…Skill
View all plugins

Stripe

Payment processing and financial infrastructure tools

Add Stripe in Claude (opens in new tab)

Small Business

Pre-built small business workflows to help you run and grow your business. Supports a majority of the tools you already use. You approve every step that touches money or customers. Install and then ask Claude to help you get onboarded.

Add Small Business in Claude (opens in new tab)

Intuit QuickBooks

Do your QuickBooks Online bookkeeping in Claude. New to QuickBooks? Create your company right in Claude and connect your bank to get started. Categorize and match transactions, reconcile accounts, and run reports like P&L, balance sheet, cash flow and A/R and A/P aging. Create and send invoices, estimates and payment links, and record bills, expenses and payments, always with a preview and your confirmation first. Switch between companies in one conversation.

Add Intuit QuickBooks in Claude (opens in new tab)

Intuit Accountant Suite

Beta

Bring your client books and firm permissions into Claude. Don't have an Intuit Accountant Suite account? Create a free account to get started. Switch between clients in one conversation with the same role-based access. Categorize and match transactions, reconcile accounts, close the books, and run reports like P&L, balance sheet and A/R and A/P aging. You choose which actions need your approval, with a full audit log of completed work. Running a small business? Use Intuit QuickBooks instead.

Add Intuit Accountant Suite in Claude (opens in new tab)

This connector is retiring. It leaves the directory on Dec 22, 2026 and stops working in January 2027. To keep using QuickBooks in Claude, connect Intuit QuickBooks, or Intuit Accountant Suite [Beta] if you're an accountant. Then move your automations and skills over and disconnect this connector. Until it retires, you can still send invoices, estimates and payment links, and get reports, bills, customers, payroll and loan details.

Add [Retiring] Intuit QuickBooks in Claude (opens in new tab)

freee

Official freee plugin to work with freee Accounting, HR, Invoice and other freee products through the freee Remote MCP server, with API references and task recipes. freee API を MCP 経由で操作するためのスキル。詳細なAPIリファレンスと freee-mcp を使用した API 呼び出しガイドを提供。

Add freee in Claude (opens in new tab)