Pyvar Arch API Gateway

Arch: FastAPI, Pydantic v2, JWT and API-key auth, orjson, rate limiting, OpenAPI

Add to Claude
(opens in new tab)
  • Developer tierVerified plugins come from developers whose identity Anthropic has verified. Learn more. Verified
  • Categories Engineering, APIs, Code

What’s included

pyvar-arch-api-gatewayArchitecture notes for contributors to the pyvar codebase (github.com/fibtecltd/pyvar): how the pyvar API gateway is built: FastAPI routers and route conventions, Pydantic v2 request models, session-t…Skill
View all plugins

Superpowers

Core skills library for Claude Code: TDD, debugging, collaboration patterns, and proven techniques

Add Superpowers in Claude (opens in new tab)

Supabase

Auto-connect

Manage databases, authentication, and storage

Add Supabase in Claude (opens in new tab)

Cloudflare

Build websites and applications, and manage your Cloudflare account

Add Cloudflare in Claude (opens in new tab)

Playwright

Browser automation and end-to-end testing MCP server by Microsoft. Enables Claude to interact with web pages, take screenshots, fill forms, click elements, and perform automated browser testing workflows.

Add Playwright in Claude (opens in new tab)

Atlassian

Auto-connect

Search, read and update Jira, Confluence, Bitbucket, Loom and other Atlassian apps with your existing Atlassian permissions.

Add Atlassian in Claude (opens in new tab)

Figma

Auto-connect

Generate diagrams and better code from Figma context

Add Figma in Claude (opens in new tab)