Pyvar Arch Compute

Arch: NumPy/Numba JIT, SciPy, Dask, Ray, Celery+Redis task dispatch

Add to Claude
(opens in new tab)
  • Developer tierVerified plugins come from developers whose identity Anthropic has verified. Learn more. Verified
  • Categories Engineering, Code

What’s included

pyvar-arch-computeArchitecture notes for contributors to the pyvar codebase (github.com/fibtecltd/pyvar): how the pyvar compute workers are built: the Numba Monte Carlo kernel, SciPy GARCH fitting and Celery task dispa…Skill
View all plugins

Superpowers

Core skills library for Claude Code: TDD, debugging, collaboration patterns, and proven techniques

Add Superpowers in Claude (opens in new tab)

Supabase

Auto-connect

Manage databases, authentication, and storage

Add Supabase in Claude (opens in new tab)

Cloudflare

Build websites and applications, and manage your Cloudflare account

Add Cloudflare in Claude (opens in new tab)

Playwright

Browser automation and end-to-end testing MCP server by Microsoft. Enables Claude to interact with web pages, take screenshots, fill forms, click elements, and perform automated browser testing workflows.

Add Playwright in Claude (opens in new tab)

Atlassian

Auto-connect

Search, read and update Jira, Confluence, Bitbucket, Loom and other Atlassian apps with your existing Atlassian permissions.

Add Atlassian in Claude (opens in new tab)

Figma

Auto-connect

Generate diagrams and better code from Figma context

Add Figma in Claude (opens in new tab)