Pyvar Arch Data Ingestion
Anthropic verifiedArch: Polars lazy scan, PyArrow, Parquet, Arrow IPC, schema validation
- Plugin sourceView source
Other plugins
Frontend Design
Anthropic verifiedFrontend design skill for UI/UX implementation
Superpowers
Anthropic verifiedCore skills library for Claude Code: TDD, debugging, collaboration patterns, and proven techniques
Code Review
Anthropic verifiedAutomated code review for pull requests using multiple specialized agents with confidence-based scoring
Context7
Anthropic verifiedUpstash Context7 MCP server for up-to-date documentation lookup. Connects to Context7's hosted remote MCP server (https://mcp.context7.com/mcp) — no local Node.js or npx required — to pull version-specific documentation and code examples directly from source repositories into your LLM context. Authenticate with Context7 when prompted.
Code Simplifier
Anthropic verifiedAgent that simplifies and refines code for clarity, consistency, and maintainability while preserving functionality
Playwright
Anthropic verifiedBrowser automation and end-to-end testing MCP server by Microsoft. Enables Claude to interact with web pages, take screenshots, fill forms, click elements, and perform automated browser testing workflows.