Pyvar Arch Observability
Anthropic verifiedArch: Prometheus, Grafana, Sentry, Bandit, input validation security
Other plugins
Frontend Design
Anthropic verifiedFrontend design skill for UI/UX implementation
Superpowers
Anthropic verifiedCore skills library for Claude Code: TDD, debugging, collaboration patterns, and proven techniques
Code Review
Anthropic verifiedAutomated code review for pull requests using multiple specialized agents with confidence-based scoring
Context7
Anthropic verifiedUpstash Context7 MCP server for up-to-date documentation lookup. Connects to Context7's hosted remote MCP server (https://mcp.context7.com/mcp) — no local Node.js or npx required — to pull version-specific documentation and code examples directly from source repositories into your LLM context. Authenticate with Context7 when prompted.
Code Simplifier
Anthropic verifiedAgent that simplifies and refines code for clarity, consistency, and maintainability while preserving functionality
Playwright
Anthropic verifiedBrowser automation and end-to-end testing MCP server by Microsoft. Enables Claude to interact with web pages, take screenshots, fill forms, click elements, and perform automated browser testing workflows.