Pyvar Arch Storage

Arch: Redis cache, PostgreSQL/SQLAlchemy, S3/MinIO Parquet object store

Add to Claude
(opens in new tab)

What’s included

pyvar-arch-storageArchitecture notes for contributors to the pyvar codebase (github.com/fibtecltd/pyvar): how pyvar stores results: the fail-open Redis result cache, SQLAlchemy async models and the VaRJob audit table,…Skill
View all plugins

Supabase

Auto-connect

Manage databases, authentication, and storage

Add Supabase in Claude (opens in new tab)

Cloudflare

Build websites and applications, and manage your Cloudflare account

Add Cloudflare in Claude (opens in new tab)

Vercel

Auto-connect

Analyze, debug, and manage projects and deployments

Add Vercel in Claude (opens in new tab)

Netlify

Create, deploy, manage, and secure websites on Netlify.

Add Netlify in Claude (opens in new tab)

Datadog

Auto-connect

Debug and resolve issues using Datadog telemetry

Add Datadog in Claude (opens in new tab)

Notion

Auto-connect

Connect your Notion workspace to search, update, and power workflows across tools

Add Notion in Claude (opens in new tab)