Pyvar Credit Risk

55 functions: PD/LGD/EAD, IRB/SA, XVA full suite, IFRS 9 ECL, CDS, SA-CCR, scoring

Add to Claude
(opens in new tab)

What’s included

pyvar-credit-riskRun pyvar's 55 credit-risk functions on the live pyvar.com API: expected loss, PD/LGD/EAD, Vasicek and Monte Carlo credit VaR, IRB and standardised capital, SA-CCR and XVA (CVA/DVA/FVA), CDS pricing,…Skill
View all plugins

Stripe

Payment processing and financial infrastructure tools

Add Stripe in Claude (opens in new tab)

Small Business

Pre-built small business workflows to help you run and grow your business. Supports a majority of the tools you already use. You approve every step that touches money or customers. Install and then ask Claude to help you get onboarded.

Add Small Business in Claude (opens in new tab)

Intuit QuickBooks

Do your QuickBooks Online bookkeeping in Claude. New to QuickBooks? Create your company right in Claude and connect your bank to get started. Categorize and match transactions, reconcile accounts, and run reports like P&L, balance sheet, cash flow and A/R and A/P aging. Create and send invoices, estimates and payment links, and record bills, expenses and payments, always with a preview and your confirmation first. Switch between companies in one conversation.

Add Intuit QuickBooks in Claude (opens in new tab)

Intuit Accountant Suite

Beta

Bring your client books and firm permissions into Claude. Don't have an Intuit Accountant Suite account? Create a free account to get started. Switch between clients in one conversation with the same role-based access. Categorize and match transactions, reconcile accounts, close the books, and run reports like P&L, balance sheet and A/R and A/P aging. You choose which actions need your approval, with a full audit log of completed work. Running a small business? Use Intuit QuickBooks instead.

Add Intuit Accountant Suite in Claude (opens in new tab)

This connector is retiring. It leaves the directory on Dec 22, 2026 and stops working in January 2027. To keep using QuickBooks in Claude, connect Intuit QuickBooks, or Intuit Accountant Suite [Beta] if you're an accountant. Then move your automations and skills over and disconnect this connector. Until it retires, you can still send invoices, estimates and payment links, and get reports, bills, customers, payroll and loan details.

Add [Retiring] Intuit QuickBooks in Claude (opens in new tab)

freee

Official freee plugin to work with freee Accounting, HR, Invoice and other freee products through the freee Remote MCP server, with API references and task recipes. freee API を MCP 経由で操作するためのスキル。詳細なAPIリファレンスと freee-mcp を使用した API 呼び出しガイドを提供。

Add freee in Claude (opens in new tab)