Pyvar Derivatives

62 functions: BS/Heston/SABR/Dupire/LSM, exotic options, bonds, IRS/CDS, FX

Add to Claude
(opens in new tab)

What’s included

pyvar-derivativesRun pyvar's 62 derivatives-pricing functions on the live pyvar.com API: Black-Scholes and tree options, Heston/SABR/Dupire/rough-vol models, exotic Monte Carlo options, bonds and duration, yield curve…Skill
View all plugins

Stripe

Payment processing and financial infrastructure tools

Add Stripe in Claude (opens in new tab)

Small Business

Pre-built small business workflows to help you run and grow your business. Supports a majority of the tools you already use. You approve every step that touches money or customers. Install and then ask Claude to help you get onboarded.

Add Small Business in Claude (opens in new tab)

FXMacroData

Official economic data, release calendars and actual release times, with source-linked charts, release replays and FX backtests.

Add FXMacroData in Claude (opens in new tab)

Intuit QuickBooks

Do your QuickBooks Online bookkeeping in Claude. New to QuickBooks? Create your company right in Claude and connect your bank to get started. Categorize and match transactions, reconcile accounts, and run reports like P&L, balance sheet, cash flow and A/R and A/P aging. Create and send invoices, estimates and payment links, and record bills, expenses and payments, always with a preview and your confirmation first. Switch between companies in one conversation.

Add Intuit QuickBooks in Claude (opens in new tab)

Intuit Accountant Suite

Beta

Bring your client books and firm permissions into Claude. Don't have an Intuit Accountant Suite account? Create a free account to get started. Switch between clients in one conversation with the same role-based access. Categorize and match transactions, reconcile accounts, close the books, and run reports like P&L, balance sheet and A/R and A/P aging. You choose which actions need your approval, with a full audit log of completed work. Running a small business? Use Intuit QuickBooks instead.

Add Intuit Accountant Suite in Claude (opens in new tab)

This connector is retiring. It leaves the directory on Dec 22, 2026 and stops working in January 2027. To keep using QuickBooks in Claude, connect Intuit QuickBooks, or Intuit Accountant Suite [Beta] if you're an accountant. Then move your automations and skills over and disconnect this connector. Until it retires, you can still send invoices, estimates and payment links, and get reports, bills, customers, payroll and loan details.

Add [Retiring] Intuit QuickBooks in Claude (opens in new tab)