Pyvar Liquidity Risk

40 functions: LCR, NSFR, HQLA, cash flow, ILAAP, intraday, LiqVaR

Add to Claude
(opens in new tab)

What’s included

pyvar-liquidity-riskRun pyvar's 40 liquidity-risk functions on the live pyvar.com API: LCR and NSFR, HQLA classification, cash-flow ladders, stress scenarios, survival horizon, intraday liquidity, funding concentration a…Skill
View all plugins

Stripe

Payment processing and financial infrastructure tools

Add Stripe in Claude (opens in new tab)

Small Business

Pre-built small business workflows to help you run and grow your business. Supports a majority of the tools you already use. You approve every step that touches money or customers. Install and then ask Claude to help you get onboarded.

Add Small Business in Claude (opens in new tab)

Intuit QuickBooks

Do your QuickBooks Online bookkeeping in Claude. New to QuickBooks? Create your company right in Claude and connect your bank to get started. Categorize and match transactions, reconcile accounts, and run reports like P&L, balance sheet, cash flow and A/R and A/P aging. Create and send invoices, estimates and payment links, and record bills, expenses and payments, always with a preview and your confirmation first. Switch between companies in one conversation.

Add Intuit QuickBooks in Claude (opens in new tab)

Intuit Accountant Suite

Beta

Bring your client books and firm permissions into Claude. Don't have an Intuit Accountant Suite account? Create a free account to get started. Switch between clients in one conversation with the same role-based access. Categorize and match transactions, reconcile accounts, close the books, and run reports like P&L, balance sheet and A/R and A/P aging. You choose which actions need your approval, with a full audit log of completed work. Running a small business? Use Intuit QuickBooks instead.

Add Intuit Accountant Suite in Claude (opens in new tab)

This connector is retiring. It leaves the directory on Dec 22, 2026 and stops working in January 2027. To keep using QuickBooks in Claude, connect Intuit QuickBooks, or Intuit Accountant Suite [Beta] if you're an accountant. Then move your automations and skills over and disconnect this connector. Until it retires, you can still send invoices, estimates and payment links, and get reports, bills, customers, payroll and loan details.

Add [Retiring] Intuit QuickBooks in Claude (opens in new tab)

freee

Official freee plugin to work with freee Accounting, HR, Invoice and other freee products through the freee Remote MCP server, with API references and task recipes. freee API を MCP 経由で操作するためのスキル。詳細なAPIリファレンスと freee-mcp を使用した API 呼び出しガイドを提供。

Add freee in Claude (opens in new tab)