Pyvar Market Risk

71 functions: VaR, ES, stress, Greeks, P&L attribution, backtesting, GARCH, FRTB SA/IMA

Add to Claude
(opens in new tab)

What’s included

pyvar-market-riskRun pyvar's 71 market-risk functions on the live pyvar.com API: historical, parametric and filtered VaR, Expected Shortfall, stress tests, Greeks, P&L attribution, Basel backtesting (traffic light, Ku…Skill
View all plugins

Stripe

Payment processing and financial infrastructure tools

Add Stripe in Claude (opens in new tab)

Small Business

Pre-built small business workflows to help you run and grow your business. Supports a majority of the tools you already use. You approve every step that touches money or customers. Install and then ask Claude to help you get onboarded.

Add Small Business in Claude (opens in new tab)

Intuit QuickBooks

Do your QuickBooks Online bookkeeping in Claude. New to QuickBooks? Create your company right in Claude and connect your bank to get started. Categorize and match transactions, reconcile accounts, and run reports like P&L, balance sheet, cash flow and A/R and A/P aging. Create and send invoices, estimates and payment links, and record bills, expenses and payments, always with a preview and your confirmation first. Switch between companies in one conversation.

Add Intuit QuickBooks in Claude (opens in new tab)

Intuit Accountant Suite

Beta

Bring your client books and firm permissions into Claude. Don't have an Intuit Accountant Suite account? Create a free account to get started. Switch between clients in one conversation with the same role-based access. Categorize and match transactions, reconcile accounts, close the books, and run reports like P&L, balance sheet and A/R and A/P aging. You choose which actions need your approval, with a full audit log of completed work. Running a small business? Use Intuit QuickBooks instead.

Add Intuit Accountant Suite in Claude (opens in new tab)

This connector is retiring. It leaves the directory on Dec 22, 2026 and stops working in January 2027. To keep using QuickBooks in Claude, connect Intuit QuickBooks, or Intuit Accountant Suite [Beta] if you're an accountant. Then move your automations and skills over and disconnect this connector. Until it retires, you can still send invoices, estimates and payment links, and get reports, bills, customers, payroll and loan details.

Add [Retiring] Intuit QuickBooks in Claude (opens in new tab)

freee

Official freee plugin to work with freee Accounting, HR, Invoice and other freee products through the freee Remote MCP server, with API references and task recipes. freee API を MCP 経由で操作するためのスキル。詳細なAPIリファレンスと freee-mcp を使用した API 呼び出しガイドを提供。

Add freee in Claude (opens in new tab)