Pyvar Operational Risk

44 functions: LDA, AMA, SMA, RCSA, KRI, scenario, BEICF, cyber/model/IT risk

Add to Claude
(opens in new tab)

What’s included

pyvar-operational-riskRun pyvar's 44 operational-risk functions on the live pyvar.com API: Basel SMA capital, loss distribution approach (LDA/AMA) and OpVaR, RCSA scoring, KRI breach detection, scenario analysis, BEICF and…Skill
View all plugins

Notion

Auto-connect

Connect your Notion workspace to search, update, and power workflows across tools

Add Notion in Claude (opens in new tab)

Supabase

Auto-connect

Manage databases, authentication, and storage

Add Supabase in Claude (opens in new tab)

Small Business

Pre-built small business workflows to help you run and grow your business. Supports a majority of the tools you already use. You approve every step that touches money or customers. Install and then ask Claude to help you get onboarded.

Add Small Business in Claude (opens in new tab)

Cloudflare

Build websites and applications, and manage your Cloudflare account

Add Cloudflare in Claude (opens in new tab)

Airtable

Bring your structured data to Claude

Add Airtable in Claude (opens in new tab)

Lovable

Auto-connect

Build, iterate, inspect, and deploy Lovable apps

Add Lovable in Claude (opens in new tab)