Pyvar Portfolio Analytics

50 functions: Markowitz/BL/risk-parity, Sharpe/Sortino, Brinson, FF5, PCA, HMM, ESG

Add to Claude
(opens in new tab)
  • Developer tierVerified plugins come from developers whose identity Anthropic has verified. Learn more. Verified
  • Categories Finance, Finances

What’s included

pyvar-portfolio-analyticsRun pyvar's 50 portfolio-analytics functions on the live pyvar.com API: Markowitz, Black-Litterman and risk-parity optimisation, Sharpe/Sortino/drawdown, Brinson attribution, Fama-French factor models…Skill
View all plugins

Stripe

Payment processing and financial infrastructure tools

Add Stripe in Claude (opens in new tab)

Small Business

Pre-built small business workflows to help you run and grow your business. Supports a majority of the tools you already use. You approve every step that touches money or customers. Install and then ask Claude to help you get onboarded.

Add Small Business in Claude (opens in new tab)

Retiring January 2027. Send QuickBooks invoices, estimates, payment links; get reports, bills, customers, leads, payroll, benchmarks and loans. Move to Intuit QuickBooks to keep working in Claude.

Add [Retiring] Intuit QuickBooks in Claude (opens in new tab)

Xero

Access your Xero financials from any conversation

Add Xero in Claude (opens in new tab)

NetSuite

Connect Claude to NetSuite data for analysis & insights

Add NetSuite in Claude (opens in new tab)

freee

freeeの各種プロダクトへのデータ下書作成、自動登録、登録済みデータの分析 / Draft, register, and analyze data across freee products

Add freee in Claude (opens in new tab)