Pyvar Regulatory

30 functions: Basel III/IV, FRTB, ICAAP/SREP, MiFID II, EMIR, Solvency II, CRR2

Add to Claude
(opens in new tab)

What’s included

pyvar-regulatoryRun pyvar's 30 regulatory-capital functions on the live pyvar.com API: Basel III/IV ratios and output floor, ICAAP/SREP Pillar 2, FRTB, MiFID II, EMIR/SFTR, AIFMD/UCITS/Solvency II and CRR2 buffers. U…Skill
View all plugins

Stripe

Payment processing and financial infrastructure tools

Add Stripe in Claude (opens in new tab)

Small Business

Pre-built small business workflows to help you run and grow your business. Supports a majority of the tools you already use. You approve every step that touches money or customers. Install and then ask Claude to help you get onboarded.

Add Small Business in Claude (opens in new tab)

Intuit QuickBooks

Do your QuickBooks Online bookkeeping in Claude. New to QuickBooks? Create your company right in Claude and connect your bank to get started. Categorize and match transactions, reconcile accounts, and run reports like P&L, balance sheet, cash flow and A/R and A/P aging. Create and send invoices, estimates and payment links, and record bills, expenses and payments, always with a preview and your confirmation first. Switch between companies in one conversation.

Add Intuit QuickBooks in Claude (opens in new tab)

Intuit Accountant Suite

Beta

Bring your client books and firm permissions into Claude. Don't have an Intuit Accountant Suite account? Create a free account to get started. Switch between clients in one conversation with the same role-based access. Categorize and match transactions, reconcile accounts, close the books, and run reports like P&L, balance sheet and A/R and A/P aging. You choose which actions need your approval, with a full audit log of completed work. Running a small business? Use Intuit QuickBooks instead.

Add Intuit Accountant Suite in Claude (opens in new tab)

This connector is retiring. It leaves the directory on Dec 22, 2026 and stops working in January 2027. To keep using QuickBooks in Claude, connect Intuit QuickBooks, or Intuit Accountant Suite [Beta] if you're an accountant. Then move your automations and skills over and disconnect this connector. Until it retires, you can still send invoices, estimates and payment links, and get reports, bills, customers, payroll and loan details.

Add [Retiring] Intuit QuickBooks in Claude (opens in new tab)

freee

Official freee plugin to work with freee Accounting, HR, Invoice and other freee products through the freee Remote MCP server, with API references and task recipes. freee API を MCP 経由で操作するためのスキル。詳細なAPIリファレンスと freee-mcp を使用した API 呼び出しガイドを提供。

Add freee in Claude (opens in new tab)