Qase Test Management

Comprehensive integration with the Qase Test Management Platform. Manage test cases, runs, plans, suites, environments, and milestones.

Add to Claude
(opens in new tab)

Comprehensive integration with the Qase Test Management Platform. Manage test cases, runs, plans, suites, environments, and milestones.

Tools

  • qase_api
  • qase_case_upsert
  • qase_ci_report
  • qase_defect_upsert
  • qase_discover_tools
  • qase_get
  • qase_project_context
  • qase_regression_run
  • qase_result_record
  • qase_run_upsert
  • qase_triage_defect
  • qql_help
  • qql_search

Only use plugins from developers you trust. Anthropic does not control which tools developers make available and cannot verify that they will work as intended or that they won’t change.

View all plugins

Google Drive

Search, read, and upload files instantly

By Google

Add Google Drive in Claude (opens in new tab)

Gmail

Draft replies, summarize threads, & search your inbox

By Google

Add Gmail in Claude (opens in new tab)

Google Calendar

Manage your schedule and coordinate meetings effortlessly

By Google

Add Google Calendar in Claude (opens in new tab)

Microsoft 365

Access SharePoint, OneDrive, Outlook, and Teams directly in Claude

By Anthropic

Add Microsoft 365 in Claude (opens in new tab)

Canva

Auto-connect

Search, create, autofill, and export Canva designs

By Canva

Add Canva in Claude (opens in new tab)

Slack

Auto-connect

Send messages, create canvases, and fetch Slack data

By Slack

Add Slack in Claude (opens in new tab)