Qdrant Skills

Agent skills for Qdrant vector search covering scaling, performance optimization, search quality, monitoring, deploym...

  • Install in
  • Made by Qdrant
  • Installs 1,542

Agent skills for Qdrant vector search covering scaling, performance optimization, search quality, monitoring, deployment, model migration, version upgrades, and SDK usage across Python, TypeScript, Rust, Go, .NET, and Java.

View all plugins

Google Drive

Search, read, and upload files instantly

Add Google Drive in Claude (opens in new tab)

Gmail

Draft replies, summarize threads, & search your inbox

Add Gmail in Claude (opens in new tab)

Google Calendar

Manage your schedule and coordinate meetings effortlessly

Add Google Calendar in Claude (opens in new tab)

Microsoft 365

Access SharePoint, OneDrive, Outlook, and Teams directly in Claude

Add Microsoft 365 in Claude (opens in new tab)

Canva

Auto-connect

Search, create, autofill, and export Canva designs

Add Canva in Claude (opens in new tab)

Slack

Auto-connect

Send messages, create canvases, and fetch Slack data

Add Slack in Claude (opens in new tab)