Qlane

AI QA that runs your app in a browser on every pull request: set up a test target, read what it found on a pull request, and plan tests for a local diff.

Add to Claude
(opens in new tab)

What’s included

  • bugsShow what Qlane found on a pull request or a recent test run — defects, failing and blocked cases, the steps to reproduce them and their evidence — then locate the likely cause in this repository and…
  • setup-envSet up Qlane testing for this repository — find or create its Qlane project, create or fix a test target, have the developer enter its variables and test credentials on a Qlane page, run a configurati…
  • test-local-changesTest uncommitted local changes before opening a pull request. Asks Qlane to plan what should be tested for the current diff, then exercises those cases against the running app — driving the browser, r…
View all plugins

Supabase

Auto-connect

Manage databases, authentication, and storage

Add Supabase in Claude (opens in new tab)

Superpowers

Core skills library for Claude Code: TDD, debugging, collaboration patterns, and proven techniques

Add Superpowers in Claude (opens in new tab)

Vercel

Auto-connect

Analyze, debug, and manage projects and deployments

Add Vercel in Claude (opens in new tab)

Cloudflare

Build websites and applications, and manage your Cloudflare account

Add Cloudflare in Claude (opens in new tab)

Playwright

Browser automation and end-to-end testing MCP server by Microsoft. Enables Claude to interact with web pages, take screenshots, fill forms, click elements, and perform automated browser testing workflows.

Add Playwright in Claude (opens in new tab)

Datadog

Auto-connect

Debug and resolve issues using Datadog telemetry

Add Datadog in Claude (opens in new tab)