Qlane

AI writes your code. Qlane runs the app and tests it.

Add to Claude
(opens in new tab)

AI writes your code; Qlane runs the app and tests it in a real browser. From a conversation, set up testing for a repository and check that the app starts. Turn a diff into a test plan, start a test run, or start a QA baseline that explores the app and writes its test cases. Then read what a run found: each failed case with what went wrong, the steps to repeat it and its evidence. Runs start on a pull request or whenever you ask.

Tools

  • archive_test_case
  • create_environment
  • create_project
  • create_test_cases
  • create_test_plan
  • draft_test_cases
  • get_boot_check
  • get_environment
  • get_project
  • get_qa_baseline
  • get_test_case
  • get_test_case_drafts
  • get_test_plan
  • get_test_result
  • get_test_session
  • list_defects
  • list_environments
  • list_projects
  • list_source_repositories
  • list_test_cases
  • list_test_sessions
  • request_environment_variables
  • request_test_credentials
  • resolve_project

Only use plugins from developers you trust. Anthropic does not control which tools developers make available and cannot verify that they will work as intended or that they won’t change.

View all plugins

Atlassian

Auto-connect

Search, read and update Jira, Confluence, Bitbucket, Loom and other Atlassian apps with your existing Atlassian permissions.

By Atlassian

Add Atlassian in Claude (opens in new tab)

Superpowers

Core skills library for Claude Code: TDD, debugging, collaboration patterns, and proven techniques

Skills and hooks · obra/superpowers

Add Superpowers in Claude (opens in new tab)

Supabase

Auto-connect

Manage databases, authentication, and storage

By Supabase

Add Supabase in Claude (opens in new tab)

Vercel

Auto-connect

Analyze, debug, and manage projects and deployments

By Vercel

Add Vercel in Claude (opens in new tab)

Linear

Auto-connect

Manage issues, projects & team workflows in Linear

By Linear (Linear Orbit, Inc.)

Add Linear in Claude (opens in new tab)

Context7

Up-to-date docs for LLMs and AI code editors

By Context7

Add Context7 in Claude (opens in new tab)