Qlik

Unlock the power of your trusted data from Qlik

Add to Claude
(opens in new tab)

Connect to your Qlik Cloud tenant to work with trusted, governed data and analytics.

Search and explore apps, datasets, and data products; inspect schemas, profiles, and trust scores; query and filter data with natural language; and build dashboards by creating sheets, charts, and KPIs. Manage governed assets like glossary terms, master dimensions and measures, and trace lineage end-to-end.

Qlik MCP combines Claude's reasoning with Qlik's analytics engine so decisions are grounded in your organization's approved data.

Tools

  • qlik_add_chart
  • qlik_add_filter
  • qlik_cancel_app_reload
  • qlik_clear_selections
  • qlik_create_app
  • qlik_create_automation
  • qlik_create_bookmark
  • qlik_create_data_object
  • qlik_create_data_product
  • qlik_create_dimension
  • qlik_create_glossary
  • qlik_create_glossary_category
  • qlik_create_glossary_term
  • qlik_create_glossary_term_links
  • qlik_create_measure
  • qlik_create_sheet
  • qlik_delete_automation
  • qlik_delete_bookmark
  • qlik_delete_data_product
  • qlik_delete_dimension
  • qlik_delete_glossary_term
  • qlik_delete_measure
  • qlik_describe_app
  • qlik_describe_exclusion

Only use plugins from developers you trust. Anthropic does not control which tools developers make available and cannot verify that they will work as intended or that they won’t change.

View all plugins

Google Cloud BigQuery

BigQuery: Advanced analytical insights for agents

By Google

Add Google Cloud BigQuery in Claude (opens in new tab)

Notion

Auto-connect

Connect your Notion workspace to search, update, and power workflows across tools

By Notion

Add Notion in Claude (opens in new tab)

Supabase

Auto-connect

Manage databases, authentication, and storage

By Supabase

Add Supabase in Claude (opens in new tab)

Airtable

Bring your structured data to Claude

By Airtable

Add Airtable in Claude (opens in new tab)

Cloudflare

Build websites and applications, and manage your Cloudflare account

By Cloudflare

Add Cloudflare in Claude (opens in new tab)

Lovable

Auto-connect

Build, iterate, inspect, and deploy Lovable apps

By Lovable

Add Lovable in Claude (opens in new tab)