Qodo

Bring Qodo's codebase intelligence, coding standards, and code review into your coding agent.

  • Install in
  • Plugin sourceView source
  • Installs11,807

Qodo brings shift-left code review directly into your Claude Code workflow. It connects to Qodo's AI-powered code quality platform to retrieve relevant coding rules before you write or refactor code, and to resolve PR review feedback without leaving your agent session. The plugin enforces your organization's coding standards consistently across your entire development lifecycle.

The qodo-get-rules skill automatically fetches the most relevant coding rules for your current task using semantic search. When you're about to write, edit, or refactor code, it queries Qodo's rules database and returns applicable standards ranked by relevance, with severity levels (error, warning, recommendation) so you know which rules are strict requirements and which are advisory.

The qodo-pr-resolver skill fetches AI-generated review comments from Qodo on your current branch's pull request, then lets you fix issues interactively or in batch mode. It supports GitHub, GitLab, Bitbucket, Azure DevOps, and Gerrit. It includes safety features like oscillation prevention (detecting when a fix would reverse a prior decision) and automatic deduplication of findings across multiple review rounds.

How to use: Run /qodo-get-rules before starting a coding task to load relevant coding standards — the skill also triggers automatically during code generation and refactoring. Use /qodo-pr-resolver to pull in Qodo's review comments on your current branch's PR and fix them one by one or all at once. Requires a Qodo API key configured in ~/.qodo/config.json (get one at app.qodo.ai).

Other plugins

Frontend Design

Frontend design skill for UI/UX implementation

Superpowers

Core skills library for Claude Code: TDD, debugging, collaboration patterns, and proven techniques

Code Review

Automated code review for pull requests using multiple specialized agents with confidence-based scoring

Context7

Upstash Context7 MCP server for up-to-date documentation lookup. Connects to Context7's hosted remote MCP server (https://mcp.context7.com/mcp) — no local Node.js or npx required — to pull version-specific documentation and code examples directly from source repositories into your LLM context. Authenticate with Context7 when prompted.

Code Simplifier

Agent that simplifies and refines code for clarity, consistency, and maintainability while preserving functionality

Playwright

Browser automation and end-to-end testing MCP server by Microsoft. Enables Claude to interact with web pages, take screenshots, fill forms, click elements, and perform automated browser testing workflows.