Qodo Skills

Qodo Skills: AI agents that integrate code quality, testing, security, and compliance checks into your SDLC.

  • Install in
  • Plugin source View source
  • Installs 1,160

Qodo Skills brings shift-left code review capabilities into your development workflow. It connects Claude Code to the Qodo platform, letting you fetch and enforce repository-specific coding rules before you commit, and resolve Qodo PR review issues directly from your terminal. Rules are organized by severity—ERROR (mandatory), WARNING (recommended), and RECOMMENDATION (optional)—and are scoped hierarchically across organization, repository, and path levels.

The plugin includes two core skills: get-qodo-rules fetches your team's coding standards from the Qodo API and applies them during code generation, refactoring, and review tasks. qodo-pr-resolver pulls Qodo review comments from open pull requests and lets you fix issues interactively or in batch mode, with automatic commits and PR summary comments. It supports GitHub, GitLab, Bitbucket, and Azure DevOps.

How to use: Say get qodo rules or load coding rules before writing or modifying code to enforce your team's standards. To resolve PR feedback, say resolve pr, qodo fix, or fix qodo issues while on a branch with an open pull request. The resolver will display outstanding issues and let you choose manual review or auto-fix mode.

Other plugins

Frontend Design

Frontend design skill for UI/UX implementation

Superpowers

Core skills library for Claude Code: TDD, debugging, collaboration patterns, and proven techniques

Code Review

Automated code review for pull requests using multiple specialized agents with confidence-based scoring

Context7

Upstash Context7 MCP server for up-to-date documentation lookup. Connects to Context7's hosted remote MCP server (https://mcp.context7.com/mcp) — no local Node.js or npx required — to pull version-specific documentation and code examples directly from source repositories into your LLM context. Authenticate with Context7 when prompted.

Code Simplifier

Agent that simplifies and refines code for clarity, consistency, and maintainability while preserving functionality

Playwright

Browser automation and end-to-end testing MCP server by Microsoft. Enables Claude to interact with web pages, take screenshots, fill forms, click elements, and perform automated browser testing workflows.