Qodo Standards

Optional Qodo rules discovery and standards administration workflows.

Add to Claude
(opens in new tab)
  • Developer tierVerified plugins come from developers whose identity Anthropic has verified. Learn more. Verified
  • Categories Engineering, Code

What’s included

  • qodo-get-rulesRetrieve and apply Qodo coding rules relevant to implementation, planning, refactoring, or code review. Use on "get rules", "load qodo rules", or "relevant standards" and when starting a concrete codi…
  • qodo-manage-standardsDiscover, configure, and manage Qodo Review Standards using managed tools through MCP or the CLI. Use to set up a skills/plugin repository for reviews, map review skills to target repositories, change…
View all plugins

Superpowers

Core skills library for Claude Code: TDD, debugging, collaboration patterns, and proven techniques

Add Superpowers in Claude (opens in new tab)

Supabase

Auto-connect

Manage databases, authentication, and storage

Add Supabase in Claude (opens in new tab)

Cloudflare

Build websites and applications, and manage your Cloudflare account

Add Cloudflare in Claude (opens in new tab)

Playwright

Browser automation and end-to-end testing MCP server by Microsoft. Enables Claude to interact with web pages, take screenshots, fill forms, click elements, and perform automated browser testing workflows.

Add Playwright in Claude (opens in new tab)

Atlassian

Auto-connect

Search, read and update Jira, Confluence, Bitbucket, Loom and other Atlassian apps with your existing Atlassian permissions.

Add Atlassian in Claude (opens in new tab)

Figma

Auto-connect

Generate diagrams and better code from Figma context

Add Figma in Claude (opens in new tab)