Qonto

Manage your Qonto business finances from Claude

Add to Claude
(opens in new tab)

Qonto MCP brings your business account into Claude. Once connected, Claude can browse your transactions, statements, and bank accounts; manage clients, products, and quotes; issue and track client invoices and credit notes; review pending supplier invoices; manage debit, virtual, and flash cards; and handle team expense requests. Every action runs with the same access you already have in the Qonto app.

Tools

  • approve_request
  • change_card_status
  • change_client_invoice_status
  • change_supplier_invoice_status
  • create_card
  • create_card_request
  • create_client
  • create_client_invoice
  • create_credit_note
  • create_membership
  • create_multi_transfer_request
  • create_product
  • create_quote
  • create_team
  • decline_request
  • delete_client
  • delete_client_invoice
  • delete_quote
  • get_attachment
  • get_authenticated_membership
  • get_card_iframe_url
  • get_client
  • get_client_invoice
  • get_credit_note

Only use plugins from developers you trust. Anthropic does not control which tools developers make available and cannot verify that they will work as intended or that they won’t change.

View all plugins

Retiring January 2027. Send QuickBooks invoices, estimates, payment links; get reports, bills, customers, leads, payroll, benchmarks and loans. Move to Intuit QuickBooks to keep working in Claude.

By Intuit QuickBooks

Add [Retiring] Intuit QuickBooks in Claude (opens in new tab)

Stripe

Payment processing and financial infrastructure tools

By Stripe

Add Stripe in Claude (opens in new tab)

Shopify

Build, manage, and analyze your Shopify store

By Shopify

Add Shopify in Claude (opens in new tab)

HubSpot

Auto-connect

CRM context for every answer, insight, and action

By HubSpot

Add HubSpot in Claude (opens in new tab)

monday.com

Auto-connect

monday.com project management & CRM for projects, tasks, portfolios, boards, workflows, milestones, dependencies, forms, dashboards, cross-project portfolio status, and critical paths.

By monday.com

Add monday.com in Claude (opens in new tab)

Apollo.io

Auto-connect

Find leads by hiring and funding signals, enrich contacts, and manage outreach sequences

By Apollo.io

Add Apollo.io in Claude (opens in new tab)