Qrp

A local cryptographic inventory for developers and AI agents that carries verifiable coverage and its own limits inside the CBOM.

Add to Claude
(opens in new tab)

What’s included

  • QrpRuns on your computer

  • pqc-scanInventory the cryptography in a codebase that a quantum computer would break, and report what the scan could not read. Use when asked about post-quantum readiness, cryptographic inventory, a CBOM, or…
View all plugins

Superpowers

Core skills library for Claude Code: TDD, debugging, collaboration patterns, and proven techniques

Add Superpowers in Claude (opens in new tab)

Supabase

Auto-connect

Manage databases, authentication, and storage

Add Supabase in Claude (opens in new tab)

Playwright

Browser automation and end-to-end testing MCP server by Microsoft. Enables Claude to interact with web pages, take screenshots, fill forms, click elements, and perform automated browser testing workflows.

Add Playwright in Claude (opens in new tab)

Cloudflare

Build websites and applications, and manage your Cloudflare account

Add Cloudflare in Claude (opens in new tab)

Atlassian

Auto-connect

Search, read and update Jira, Confluence, Bitbucket, Loom and other Atlassian apps with your existing Atlassian permissions.

Add Atlassian in Claude (opens in new tab)

Figma

Auto-connect

Generate diagrams and better code from Figma context

Add Figma in Claude (opens in new tab)