Qt Development Skills

Agentic engineering skills for Qt software development, including Qt C++/QML code review, QML coding, and Qt C++/QML code documentation. These skills use AI and can make mistakes. Always double-check the output carefully.

  • Install in
  • Plugin source View source
  • Installs 2,629

Agentic engineering skills for Qt software development — Qt C++/QML code review, QML coding, and Qt C++/QML code documentation.

Other plugins

Frontend Design

Frontend design skill for UI/UX implementation

Superpowers

Core skills library for Claude Code: TDD, debugging, collaboration patterns, and proven techniques

Code Review

Automated code review for pull requests using multiple specialized agents with confidence-based scoring

Context7

Upstash Context7 MCP server for up-to-date documentation lookup. Connects to Context7's hosted remote MCP server (https://mcp.context7.com/mcp) — no local Node.js or npx required — to pull version-specific documentation and code examples directly from source repositories into your LLM context. Authenticate with Context7 when prompted.

Code Simplifier

Agent that simplifies and refines code for clarity, consistency, and maintainability while preserving functionality

Playwright

Browser automation and end-to-end testing MCP server by Microsoft. Enables Claude to interact with web pages, take screenshots, fill forms, click elements, and perform automated browser testing workflows.