Qualia Connect

Your closings, in conversation

Add to Claude
(opens in new tab)

Qualia Connect is where real estate agents, lenders and other parties to a closing work with their title company. This plugin connects your assistant to your Connect account so you can see which orders need attention, check an order's status, tasks and messages, read the documents your title company shared, message the people on the order, and place new title orders with a title company you work with. Messages and orders are shown to you in full and sent only after you confirm

Tools

  • ask_document_question
  • draft_message
  • get_current_user
  • get_document
  • get_order_details
  • list_orders
  • list_title_companies
  • missing_functionality
  • place_order
  • send_message
  • show_order_progress

Only use plugins from developers you trust. Anthropic does not control which tools developers make available and cannot verify that they will work as intended or that they won’t change.

View all plugins

Wispr Flow

Auto-connect

Your meetings, notes, and tasks from Wispr Flow — now native context for Claude.

Add Wispr Flow in Claude (opens in new tab)

Notion

Auto-connect

Connect your Notion workspace to search, update, and power workflows across tools

Add Notion in Claude (opens in new tab)

Atlassian

Auto-connect

Search, read and update Jira, Confluence, Bitbucket, Loom and other Atlassian apps with your existing Atlassian permissions.

Add Atlassian in Claude (opens in new tab)

HubSpot

Auto-connect

CRM context for every answer, insight, and action

Add HubSpot in Claude (opens in new tab)

Linear

Auto-connect

Manage issues, projects & team workflows in Linear

Add Linear in Claude (opens in new tab)

Granola

Auto-connect

The AI notepad for meetings, now in Claude. Ask about your notes, transcripts and meeting context.

Add Granola in Claude (opens in new tab)