Quality Supervisor

Agentic QA quality-intelligence for Qase: coverage gaps, failure triage and root-cause, flakiness vs. regression, release-readiness gating, a visual quality pulse for any period, branch impact analysis with a regression checklist, and linking autotests to Qase cases by meaning — driven through the Qase MCP server, with Qase as the system of record.

Add to Claude
(opens in new tab)

What’s included

  • QaseConnects to mcp.qase.io

  • analyzing-change-impactAnalyze what a feature branch changes and produce a QA-facing impact analysis plus a regression/new checklist, grounded in the project's existing Qase cases. Use when the user asks for an impact analy…
  • analyzing-test-coverageFind where a Qase project's test coverage is thin. Use when the user asks about test coverage or coverage gaps; what isn't tested, untested areas, or what is missing tests; which cases are still manua…
  • analyzing-test-flakinessFind genuinely flaky tests in a Qase project — cases that both pass and fail — and separate them from tests that are simply broken. Use when the user asks which tests are flaky, unreliable, unstable,…
  • assessing-release-readinessProduce an evidence-backed go / no-go assessment for a Qase release scope — a milestone, a test plan, or a set of runs. Use when the user asks whether they are ready to ship, release, or cut a version…
  • linking-test-casesLink a repository's autotests to Qase test cases by meaning: propose a mapping for confirmation, write the confirmed case IDs into the test code in each Qase reporter's own syntax, and mark the linked…
  • prioritizing-automation-candidatesRank a Qase project's manual test cases by how much manual QA time automating them would save, recommend at which layer to automate each (e2e, API, unit), and — with the team's own effort figures — co…
  • reporting-quality-pulseBuild a visual "Quality Pulse" report card for a Qase project over any period the user chooses — daily, weekly, biweekly, monthly, sprint, or a custom date range. A styled HTML card summarizing test e…
  • triaging-test-failuresTriage the failures in a Qase test run: cluster them by error signature, separate real product bugs from automation, environment, and flaky noise, and file defects. Use when the user asks to triage a…

  • /quality-reportRun a full Quality Supervisor sweep on a Qase project and produce a consolidated quality report.

  • quality-supervisorAutonomous QA quality supervisor for Qase. Routes quality questions to the right analysis — coverage gaps, failure triage, flakiness, or release readiness — and produces evidence-backed reports. Invok…

  • PreToolUseRuns before a tool call
View all plugins

Supabase

Auto-connect

Manage databases, authentication, and storage

Add Supabase in Claude (opens in new tab)

Vercel

Auto-connect

Analyze, debug, and manage projects and deployments

Add Vercel in Claude (opens in new tab)

Superpowers

Core skills library for Claude Code: TDD, debugging, collaboration patterns, and proven techniques

Add Superpowers in Claude (opens in new tab)

Cloudflare

Build websites and applications, and manage your Cloudflare account

Add Cloudflare in Claude (opens in new tab)

Playwright

Browser automation and end-to-end testing MCP server by Microsoft. Enables Claude to interact with web pages, take screenshots, fill forms, click elements, and perform automated browser testing workflows.

Add Playwright in Claude (opens in new tab)

Netlify

Create, deploy, manage, and secure websites on Netlify.

Add Netlify in Claude (opens in new tab)