QuanterLab

Test trading rules in words, check them on years they never saw, scan an index for candidates, run your saved strategies and follow one as a simulated paper trade, through your QuanterLab account.

Other plugins

Frontend Design

Frontend design skill for UI/UX implementation

Superpowers

Core skills library for Claude Code: TDD, debugging, collaboration patterns, and proven techniques

Code Review

Automated code review for pull requests using multiple specialized agents with confidence-based scoring

Context7

Upstash Context7 MCP server for up-to-date documentation lookup. Connects to Context7's hosted remote MCP server (https://mcp.context7.com/mcp) — no local Node.js or npx required — to pull version-specific documentation and code examples directly from source repositories into your LLM context. Authenticate with Context7 when prompted.

Code Simplifier

Agent that simplifies and refines code for clarity, consistency, and maintainability while preserving functionality

Playwright

Browser automation and end-to-end testing MCP server by Microsoft. Enables Claude to interact with web pages, take screenshots, fill forms, click elements, and perform automated browser testing workflows.