Quarkus Agent

MCP server for AI coding agents to create, manage, and interact with Quarkus applications. Provides tools for project...

  • Install in
  • Made by Quarkus
  • Plugin source View source
  • Installs 1,076

MCP server for AI coding agents to create, manage, and interact with Quarkus applications. Provides tools for project scaffolding, dev mode lifecycle, extension skills, Dev MCP proxy, and documentation search.

Other plugins

Frontend Design

Frontend design skill for UI/UX implementation

Superpowers

Core skills library for Claude Code: TDD, debugging, collaboration patterns, and proven techniques

Code Review

Automated code review for pull requests using multiple specialized agents with confidence-based scoring

Context7

Upstash Context7 MCP server for up-to-date documentation lookup. Connects to Context7's hosted remote MCP server (https://mcp.context7.com/mcp) — no local Node.js or npx required — to pull version-specific documentation and code examples directly from source repositories into your LLM context. Authenticate with Context7 when prompted.

Code Simplifier

Agent that simplifies and refines code for clarity, consistency, and maintainability while preserving functionality

Playwright

Browser automation and end-to-end testing MCP server by Microsoft. Enables Claude to interact with web pages, take screenshots, fill forms, click elements, and perform automated browser testing workflows.