Quartr

Financial data and AI infrastructure for company research.

Add to Claude
(opens in new tab)

Quartr is the first-party data layer for institutional finance. Everything said and published by public companies, structured for AI and delivered in real time. Access live and historical earnings calls, transcripts with speaker identification, slide presentations, filings, reports, and event summaries from public companies across 65+ markets. Best-in-class reliability and timeliness. Ideal for financial research, investment analysis, and building data-driven workflows on institutional-grade public company data.

Tools

  • search_companies
  • get_company
  • list_companies
  • list_related_companies
  • list_events
  • get_event
  • list_event_types
  • list_documents
  • read_document
  • read_live_transcript
  • search_documents
  • get_financials
  • get_document_summary
  • get_event_summary
  • list_watchlists
  • get_watchlist
  • create_watchlist
  • rename_watchlist
  • delete_watchlist
  • add_to_watchlist
  • remove_from_watchlist
  • list_keywords
  • create_keyword
  • update_keyword

Only use plugins from developers you trust. Anthropic does not control which tools developers make available and cannot verify that they will work as intended or that they won’t change.

View all plugins

Microsoft 365

Access SharePoint, OneDrive, Outlook, and Teams directly in Claude

By Anthropic

Add Microsoft 365 in Claude (opens in new tab)

Google Drive

Search, read, and upload files instantly

By Google

Add Google Drive in Claude (opens in new tab)

Google Calendar

Manage your schedule and coordinate meetings effortlessly

By Google

Add Google Calendar in Claude (opens in new tab)

Slack

Auto-connect

Send messages, create canvases, and fetch Slack data

By Slack

Add Slack in Claude (opens in new tab)

Notion

Auto-connect

Connect your Notion workspace to search, update, and power workflows across tools

By Notion

Add Notion in Claude (opens in new tab)

Atlassian

Auto-connect

Search, read and update Jira, Confluence, Bitbucket, Loom and other Atlassian apps with your existing Atlassian permissions.

By Atlassian

Add Atlassian in Claude (opens in new tab)