Questrade

Connect Claude to your Questrade brokerage account to check your portfolio, get real-time market data, and explore trades.

Add to Claude
(opens in new tab)

The Questrade MCP server gives Claude a natural-language interface to your Questrade brokerage account. Read your portfolio, get live market data, and discuss potential trades, all through conversation.

Tools

  • create_custom_index
  • create_flow
  • create_option_instruction
  • create_order_instruction
  • create_watchlist
  • edit_custom_index
  • edit_watchlist
  • get_account_activities
  • get_balance_sheet
  • get_balance_sheet_account
  • get_balances
  • get_custom_index
  • get_flow
  • get_flow_history
  • get_historical_data
  • get_instruction
  • get_option_chain
  • get_option_expiries
  • get_order_history
  • get_portfolio
  • get_positions
  • get_quotes
  • get_watchlist
  • list_accounts

Only use plugins from developers you trust. Anthropic does not control which tools developers make available and cannot verify that they will work as intended or that they won’t change.

View all plugins

Intuit Accountant Suite

Beta

Categorize, reconcile, close and report on QuickBooks client books, built for accounting and bookkeeping firms.

Add Intuit Accountant Suite in Claude (opens in new tab)

Intuit QuickBooks

Categorize bank transactions, reconcile accounts, send invoices, and run reports with QuickBooks in Claude.

Add Intuit QuickBooks in Claude (opens in new tab)

Pennylane

Ask Claude about your Pennylane data: invoices, bank transactions, ledger, financial statements and VAT, read-only.

Add Pennylane in Claude (opens in new tab)

AnythingMCP

Connect Claude to SAP, weclapp, DATEV, Odoo, Etsy, Shopware, Billbee, Sendcloud, Deutsche Bahn, Telegram, Bundesbank & 180+ business APIs — or turn any REST, SOAP, GraphQL or SQL API into MCP tools.

Add AnythingMCP in Claude (opens in new tab)

Gemini

Connect AI assistants to live crypto markets, prediction markets, your trading accounts, all through our secure read-only plugin

Add Gemini in Claude (opens in new tab)

etoro

etoro. Where Our Collective Intelligence Meets Your Claude

Add etoro in Claude (opens in new tab)