[Retiring] Intuit QuickBooks

Retiring January 2027. Send QuickBooks invoices, estimates, payment links; get reports, bills, customers, leads, payroll, benchmarks and loans. Move to Intuit QuickBooks to keep working in Claude.

Add to Claude
(opens in new tab)

This connector is retiring. It will be removed from the directory on Dec 22, 2026, and will stop working in January 2027. To keep using QuickBooks in Claude, connect Intuit QuickBooks. Accountants: connect Intuit Accountant Suite [Beta]. Once connected, migrate your automations and skills and then disconnect from [Retiring] Intuit QuickBooks.

QuickBooks turns your business' financial data into clear, decision-ready insights, and now takes action on it, too. Analyze profitability, cash flow, and balance sheet health, and benchmark your performance against similar businesses in your industry and region. See who owes you money and which bills are coming due with A/R and A/P aging, and break down sales by customer or product to find what is driving revenue. Create, update, send, duplicate, and schedule invoices and estimates. Add customers and products, generate, and send payment links and reminders, always with a clear preview and your confirmation before anything is sent. Get fast read-only answers on payroll and QuickBooks Capital. Look up payroll details, and when you need to, add an employee or set base pay. Check your QuickBooks Capital loans and peer lending benchmarks.

Tools

  • profit-loss-generator
  • cash-flow-generator
  • benchmarking-against-industry
  • profit-loss-quickbooks-account
  • cash-flow-quickbooks-account
  • benchmarking-quickbooks-account
  • company-info
  • quickbooks-transaction-import
  • quickbooks-import-status
  • quickbooks-profile-info-update
  • industry-recommendation
  • qbo_accounting_get_balance_sheet
  • qbo_accounting_get_ar_aging_summary
  • qbo_accounting_get_ar_aging_detail
  • qbo_accounting_get_sales_by_customer_summary
  • qbo_accounting_get_sales_by_product_summary
  • qbo_accounting_get_product_service_list
  • qbo_contact_create_customer
  • qbo_contact_search_customer
  • qbo_sales_create_invoice
  • qbo_sales_update_invoice
  • qbo_sales_delete_invoice
  • qbo_sales_duplicate_invoice
  • qbo_sales_get_invoices

Only use plugins from developers you trust. Anthropic does not control which tools developers make available and cannot verify that they will work as intended or that they won’t change.

View all plugins

Stripe

Payment processing and financial infrastructure tools

By Stripe

Add Stripe in Claude (opens in new tab)

Shopify

Build, manage, and analyze your Shopify store

By Shopify

Add Shopify in Claude (opens in new tab)

HubSpot

Auto-connect

CRM context for every answer, insight, and action

By HubSpot

Add HubSpot in Claude (opens in new tab)

monday.com

Auto-connect

monday.com project management & CRM for projects, tasks, portfolios, boards, workflows, milestones, dependencies, forms, dashboards, cross-project portfolio status, and critical paths.

By monday.com

Add monday.com in Claude (opens in new tab)

Apollo.io

Auto-connect

Find leads by hiring and funding signals, enrich contacts, and manage outreach sequences

By Apollo.io

Add Apollo.io in Claude (opens in new tab)

Qonto

Manage your Qonto business finances from Claude

By Qonto

Add Qonto in Claude (opens in new tab)