Intuit QuickBooks

Do your QuickBooks Online bookkeeping in Claude. New to QuickBooks? Create your company right in Claude and connect your bank to get started. Categorize and match transactions, reconcile accounts, and run reports like P&L, balance sheet, cash flow and A/R and A/P aging. Create and send invoices, estimates and payment links, and record bills, expenses and payments, always with a preview and your confirmation first. Switch between companies in one conversation.

Other plugins

Frontend Design

Frontend design skill for UI/UX implementation

Superpowers

Core skills library for Claude Code: TDD, debugging, collaboration patterns, and proven techniques

Code Review

Automated code review for pull requests using multiple specialized agents with confidence-based scoring

Context7

Upstash Context7 MCP server for up-to-date documentation lookup. Connects to Context7's hosted remote MCP server (https://mcp.context7.com/mcp) — no local Node.js or npx required — to pull version-specific documentation and code examples directly from source repositories into your LLM context. Authenticate with Context7 when prompted.

Code Simplifier

Agent that simplifies and refines code for clarity, consistency, and maintainability while preserving functionality

Playwright

Browser automation and end-to-end testing MCP server by Microsoft. Enables Claude to interact with web pages, take screenshots, fill forms, click elements, and perform automated browser testing workflows.