Quickchat AI

Build a customer support AI Agent from your website, try it with a real customer question, and put it live on your site, WhatsApp, Discord, Telegram, Instagram, Slack or email. Review its conversations, CSAT and handoffs, triage what needs a human, and improve its knowledge, settings, AI Actions and Procedures without leaving Claude. Sign in to Quickchat, or create a free account, when you first connect.

Other plugins

Frontend Design

Frontend design skill for UI/UX implementation

Superpowers

Core skills library for Claude Code: TDD, debugging, collaboration patterns, and proven techniques

Code Review

Automated code review for pull requests using multiple specialized agents with confidence-based scoring

Context7

Upstash Context7 MCP server for up-to-date documentation lookup. Connects to Context7's hosted remote MCP server (https://mcp.context7.com/mcp) — no local Node.js or npx required — to pull version-specific documentation and code examples directly from source repositories into your LLM context. Authenticate with Context7 when prompted.

Code Simplifier

Agent that simplifies and refines code for clarity, consistency, and maintainability while preserving functionality

Playwright

Browser automation and end-to-end testing MCP server by Microsoft. Enables Claude to interact with web pages, take screenshots, fill forms, click elements, and perform automated browser testing workflows.