QuickNode

Manage blockchain infrastructure right in Claude

Add to Claude
(opens in new tab)

Quicknode brings enterprise blockchain infrastructure management into Claude through a single connector. You can manage endpoints across 80+ chains and 135+ networks, monitor logs and usage, configure rate limits and security controls, and handle billing visibility from natural language.

Tools

  • list-endpoints
  • get-endpoint
  • create-endpoint
  • delete-endpoint
  • list-endpoint-security
  • update-endpoint-security-options
  • create-security-rule
  • delete-security-rule
  • update-endpoint-rate-limits
  • list-endpoint-method-rate-limits
  • create-endpoint-method-rate-limit
  • update-endpoint-method-rate-limit
  • delete-endpoint-method-rate-limit
  • list-endpoint-logs
  • get-endpoint-log-details
  • get-endpoint-metrics
  • get-rpc-usage
  • get-billing
  • list-chains

Only use plugins from developers you trust. Anthropic does not control which tools developers make available and cannot verify that they will work as intended or that they won’t change.

View all plugins

monday.com

monday.com project management & CRM for projects, tasks, portfolios, boards, workflows, milestones, dependencies, forms, dashboards, cross-project portfolio status, and critical paths.

By monday.com

Add monday.com in Claude (opens in new tab)

ElevenLabs

Manage your ElevenAgents voice agents in your chat

By ElevenLabs

Add ElevenLabs in Claude (opens in new tab)

Convex

Get Convex setup instructions, integration guidance, and scaling advice directly in Claude.

By Convex

Add Convex in Claude (opens in new tab)

Microsoft Learn

Search trusted Microsoft docs to power your development

By Microsoft

Add Microsoft Learn in Claude (opens in new tab)

WordPress

Build & publish with WordPress

By Automattic (WordPress.com)

Add WordPress in Claude (opens in new tab)

Netlify

Create, deploy, manage, and secure websites on Netlify.

By Netlify

Add Netlify in Claude (opens in new tab)