QuickStart

AI-powered accounting

Add to Claude
(opens in new tab)

Spend less time managing your finances and more time building your company. QuickStart brings your accounting, banking, subscriptions, SaaS metrics, and reporting into Claude so you can understand what’s happening in your business, get answers from your financial data, and take action without jumping between tools. Built for early-stage tech startups, with a path to NetSuite as you grow.

Tools

  • configure_report
  • create_record
  • delete_record
  • describe_report
  • discover_preferences
  • execute_record_action
  • execute_record_transform
  • get_record_apply_candidates
  • get_record_model
  • list_record_attachments
  • list_records
  • notifications
  • read_preferences
  • read_record
  • read_record_sublist
  • report_catalog
  • report_filter_values
  • run_report
  • set_preferences
  • set_record_attachment
  • submit_contact_support_request
  • todo_list
  • update_record
  • upload_temporary_file

Only use plugins from developers you trust. Anthropic does not control which tools developers make available and cannot verify that they will work as intended or that they won’t change.

View all plugins

Gemini

Connect AI assistants to live crypto markets, prediction markets, your trading accounts, all through our secure read-only plugin

By Gemini Space Station, LLC

Add Gemini in Claude (opens in new tab)

NetSuite

Connect Claude to NetSuite data for analysis & insights

By Oracle NetSuite

Add NetSuite in Claude (opens in new tab)

Polywhaler

Whale trades, trade scores and Smart Money rankings for Polymarket and Kalshi, so Claude can research prediction market flow for you.

By Polywhaler

Add Polywhaler in Claude (opens in new tab)

Retiring January 2027. Send QuickBooks invoices, estimates, payment links; get reports, bills, customers, leads, payroll, benchmarks and loans. Move to Intuit QuickBooks to keep working in Claude.

By Intuit QuickBooks

Add [Retiring] Intuit QuickBooks in Claude (opens in new tab)

Xero

Access your Xero financials from any conversation

By Xero Limited

Add Xero in Claude (opens in new tab)

Interactive Brokers (IBKR)

Trade, invest, analyze, and manage global markets

By Interactive Brokers

Add Interactive Brokers (IBKR) in Claude (opens in new tab)