Quinbook

Talk to your quinbook ticketing system in plain language — bookings, slots, calendar, contacts, coupons and cart/order operations as tools for Claude.

Add to Claude
(opens in new tab)

MCP server exposing the quinbook API. Read tools for slots, orders, coupons and contacts; write tools for cart, order lifecycle and contacts that execute immediately (the bundled skills require confirming with the user first). OAuth login with your own quinbook credentials; multi-tenant via me_switch_company.

View all plugins

Google Drive

Search, read, and upload files instantly

By Google

Add Google Drive in Claude (opens in new tab)

Gmail

Draft replies, summarize threads, & search your inbox

By Google

Add Gmail in Claude (opens in new tab)

Google Calendar

Manage your schedule and coordinate meetings effortlessly

By Google

Add Google Calendar in Claude (opens in new tab)

Microsoft 365

Access SharePoint, OneDrive, Outlook, and Teams directly in Claude

By Anthropic

Add Microsoft 365 in Claude (opens in new tab)

Canva

Auto-connect

Search, create, autofill, and export Canva designs

By Canva

Add Canva in Claude (opens in new tab)

Slack

Auto-connect

Send messages, create canvases, and fetch Slack data

By Slack

Add Slack in Claude (opens in new tab)