Quizlet

Flashcards, instantly

Add to Claude
(opens in new tab)

Turn any prompt, file, or set of notes into flashcards — right inside Claude. Ask for a flashcard set on any topic and Quizlet handles the rest.

Cramming for an exam or doing a quick review between classes? Instantly generate flashcards to review within Claude, or open the full set in Quizlet for different study modes. Teaching a class? Review the flashcards then turn it into a free in-class or at-home activity in seconds.

Tools

  • generate-flashcards
  • get-flashcards-generation-status

Only use plugins from developers you trust. Anthropic does not control which tools developers make available and cannot verify that they will work as intended or that they won’t change.

View all plugins

Jotform

Create forms, surveys, quizzes & analyze submissions

By Jotform

Add Jotform in Claude (opens in new tab)

OpenAlex

Search 250M+ research papers, citations and authors

By OurResearch

Add OpenAlex in Claude (opens in new tab)

Claude Academy

Search, read, and work through Claude Academy courses and tutorials

By Anthropic

Add Claude Academy in Claude (opens in new tab)

Kahoot!

Create kahoots instantly

By Kahoot! ASA

Add Kahoot! in Claude (opens in new tab)

Menti

Make Mentimeter presentations

By Mentimeter

Add Menti in Claude (opens in new tab)

Lacuna Research

Literature search over 2.3M ML and AI papers with full text, author profiles and research directions.

By Tiptree Systems

Add Lacuna Research in Claude (opens in new tab)