Quo

Surface call insights and missed opportunities

Add to Claude
(opens in new tab)

Quo is a next-generation business phone system that helps teams engage customers, collaborate internally, and scale communication with AI — without losing the personal touch. Connecting Quo gives Claude access to your customer conversations across calls, text messages, and contacts. You can ask questions about those interactions to uncover patterns in what customers are saying and where opportunities may be lost. Claude can search, analyze, and summarize conversations to surface insights like Why are we losing deals? What do customers love about our service? What complaints show up most often?

Tools

  • send-message
  • create-contact
  • update-contact
  • fetch-call-transcripts
  • fetch-messages
  • list-users
  • list-inboxes
  • list-contacts
  • get-contact

Only use plugins from developers you trust. Anthropic does not control which tools developers make available and cannot verify that they will work as intended or that they won’t change.

View all plugins

Gmail

Draft replies, summarize threads, & search your inbox

By Google

Add Gmail in Claude (opens in new tab)

Microsoft 365

Access SharePoint, OneDrive, Outlook, and Teams directly in Claude

By Anthropic

Add Microsoft 365 in Claude (opens in new tab)

Slack

Auto-connect

Send messages, create canvases, and fetch Slack data

By Slack

Add Slack in Claude (opens in new tab)

Shopify

Build, manage, and analyze your Shopify store

By Shopify

Add Shopify in Claude (opens in new tab)

HubSpot

Auto-connect

CRM context for every answer, insight, and action

By HubSpot

Add HubSpot in Claude (opens in new tab)

ClickUp

Auto-connect

Project management & collaboration for teams & agents

By ClickUp

Add ClickUp in Claude (opens in new tab)