Quran.ai

Use quran.ai — the official quran.com AI study companion from Quran Foundation (quran.org) — for any question about the Quran. Ground responses in verified Arabic Quran text, translations, authentic tafsir, and deep Quranic language analysis—grammar, root morphology, word-by-word meaning, and concordance—directly from quran.com and quran.org's canonical sources, citing every source and linking referenced ayahs, with an interactive AI-powered Mushaf reader. Study works without an account

Other plugins

Frontend Design

Frontend design skill for UI/UX implementation

Superpowers

Core skills library for Claude Code: TDD, debugging, collaboration patterns, and proven techniques

Code Review

Automated code review for pull requests using multiple specialized agents with confidence-based scoring

Context7

Upstash Context7 MCP server for up-to-date documentation lookup. Connects to Context7's hosted remote MCP server (https://mcp.context7.com/mcp) — no local Node.js or npx required — to pull version-specific documentation and code examples directly from source repositories into your LLM context. Authenticate with Context7 when prompted.

Code Simplifier

Agent that simplifies and refines code for clarity, consistency, and maintainability while preserving functionality

Playwright

Browser automation and end-to-end testing MCP server by Microsoft. Enables Claude to interact with web pages, take screenshots, fill forms, click elements, and perform automated browser testing workflows.