Radix Underwriting

Skills for the Radix Underwriting MCP server, with the server connection bundled.

Add to Claude
(opens in new tab)

What’s included

  • Radix UnderwritingConnects to underwriting-mcp.radix.com

  • create-deal-from-docsCreate and fill in a Radix deal from whatever the user provides about a property - an offering memorandum (OM), flyer, broker teaser or email, a property website, or just a rent roll and/or T12 - and…
  • expense-benchmarkBenchmark a Radix deal's operating expenses against its 10 closest comparable deals in the same account (matched on year built, building type, asset class and quality, then market and size) - each exp…
  • occupancy-forecastBuild a forward 30/60/90-day occupancy view for a Radix deal from its latest rent roll, using only committed changes - signed future leases (scheduled move-ins), notices to vacate (confirmed move-outs…
  • rent-roll-compareCompare two rent rolls for the same Radix deal (two as-of dates) and report what changed - occupancy, move-ins and move-outs, renewals vs. new leases, lease trade-out, rents vs. market, concessions, m…
View all plugins

Notion

Auto-connect

Connect your Notion workspace to search, update, and power workflows across tools

Add Notion in Claude (opens in new tab)

Small Business

Pre-built small business workflows to help you run and grow your business. Supports a majority of the tools you already use. You approve every step that touches money or customers. Install and then ask Claude to help you get onboarded.

Add Small Business in Claude (opens in new tab)

Google Drive

Search, read, and upload files instantly

Add Google Drive in Claude (opens in new tab)

Microsoft 365

Access SharePoint, OneDrive, Outlook, and Teams directly in Claude

Add Microsoft 365 in Claude (opens in new tab)

Slack

Auto-connect

Send messages, create canvases, and fetch Slack data

Add Slack in Claude (opens in new tab)

Atlassian

Auto-connect

Search, read and update Jira, Confluence, Bitbucket, Loom and other Atlassian apps with your existing Atlassian permissions.

Add Atlassian in Claude (opens in new tab)