RailCore

Live Indian Railways answers in Claude: train running status, station boards, trains between stations, seats, fares, coach position and PNR status, with saved trips and alerts. Connects to the RailCore server and adds skills for planning a journey, the travel day and tracking a trip.

Add to Claude
(opens in new tab)
  • Developer tierVerified plugins come from developers whose identity Anthropic has verified. Learn more. Verified
  • Made by RailCore
  • Categories Travel, Trips

What’s included

  • plan-train-journeyPlan an Indian Railways train journey between two places on a date with RailCore. Use when someone asks which train to take, how to get from one Indian city or station to another by train, or wants tr…
  • track-my-tripTrack an Indian Railways PNR with RailCore so the person gets alerts when its status, chart or platform changes, list the trips they track, or stop tracking one. Use when someone asks to watch, follow…
  • travel-dayHelp a passenger on the day they travel on an Indian Railways train, from their PNR, with RailCore. Use when someone says they are travelling today or tomorrow, asks where their train is, which platfo…
View all plugins

Booking.com

Find hotels, homes and more

Add Booking.com in Claude (opens in new tab)

Expedia

Plan travel: search flights and hotels with real-time prices and maps

Add Expedia in Claude (opens in new tab)

Kiwi.com

Search flights in Claude

Add Kiwi.com in Claude (opens in new tab)

AccuWeather®

Hyper-local forecasts & alerts

Add AccuWeather® in Claude (opens in new tab)

lastminute.com

Search, compare and book flights, dynamic packages (flight + hotel) and hotels across global airlines and hotel suppliers.

Add lastminute.com in Claude (opens in new tab)

SlickTrip

Search flights, hotels and seats, then get alerted the moment a price drops.

Add SlickTrip in Claude (opens in new tab)