RailCore

Live Indian Railways answers in Claude: train running status, station boards, trains between stations, seats, fares, coach position and PNR status, with saved trips and alerts.

Add to Claude
(opens in new tab)

RailCore answers Indian Railways questions with live and timetable data, in the conversation.

Ask where a train is right now, which trains leave a station in the next few hours, or which trains run between two places on a date. Check seats and fares for a class, and when it is waitlisted, see confirmed options from a nearby halt, another day, another class or another train. Find where your coach stops on the platform and where the accessible coaches are. Get a train's timetable, food halts, the stations near a place, and how busy trains look around a date. Check a PNR, track it for alerts when the waitlist moves or the chart is prepared, or watch a train to know when it reaches a station.

Cards show the live train on its route, the station board, trains between stations, a seat calendar, the coach order and your trip.

You sign in with a RailCore account, which you can create during sign-in. Saved trips, train watches and preferences belong to that account, and you can disconnect Claude at any time under Account, Sign-in and security, Connected apps on railcore.tech.

RailCore is independent and is not affiliated with IRCTC or Indian Railways. It cannot book, cancel or pay for tickets; tickets are booked on IRCTC. Live positions can lag by a few minutes, and every answer says when it was last updated. Seat checks pause during IRCTC's nightly maintenance, about 11:45 PM to 12:20 AM IST.

Tools

  • accessibility_help
  • check_pnr_status
  • check_seat_availability
  • find_confirmed_seats
  • find_station
  • find_train
  • find_trains_between
  • food_at_halts
  • get_coach_position
  • get_fare
  • get_live_train_status
  • get_my_preferences
  • get_station_board
  • get_train_schedule
  • list_my_trips
  • list_my_watches
  • railmadad_complaint_draft
  • read_ticket_text
  • rush_signal
  • set_my_preferences
  • stations_near
  • stop_tracking_pnr
  • stop_watching_train
  • track_pnr

Only use plugins from developers you trust. Anthropic does not control which tools developers make available and cannot verify that they will work as intended or that they won’t change.

View all plugins

AccuWeather®

Hyper-local forecasts & alerts

By AccuWeather Inc.

Add AccuWeather® in Claude (opens in new tab)

SlickTrip

Search flights, hotels and seats, then get alerted the moment a price drops.

By SlickTrip

Add SlickTrip in Claude (opens in new tab)

eDreams

Find flights and hotels

By eDreams ODIGEO

Add eDreams in Claude (opens in new tab)

Mapbox

Location infrastructure for AI. Build maps, dashboards, and apps with live location data.

By Mapbox

Add Mapbox in Claude (opens in new tab)

Don't book before checking here: same hotels often 20% cheaper, every airline in the world, real trip costs. Then we book it for you.

By LetsFG

Add LetsFG | Book the best flights or hotels in Claude (opens in new tab)

Tineo

Connect Tineo to Claude to review trips, flights, hotels and activities, and add or update itinerary details. Organize and share plans with friends in Tineo.

By Tineo LLC

Add Tineo in Claude (opens in new tab)