Rails Query

Run read-only database queries against a Ruby on Rails 8.2+ app's database via `rails query` — ActiveRecord or SQL, s...

  • Install in
  • Made by Lewis Buckley
  • Installs 76

Run read-only database queries against a Ruby on Rails 8.2+ app's database via `rails query` — ActiveRecord or SQL, schema/model introspection, EXPLAIN, pagination, and remote execution via Kamal.

View all plugins

Google Drive

Search, read, and upload files instantly

Add Google Drive in Claude (opens in new tab)

Gmail

Draft replies, summarize threads, & search your inbox

Add Gmail in Claude (opens in new tab)

Google Calendar

Manage your schedule and coordinate meetings effortlessly

Add Google Calendar in Claude (opens in new tab)

Microsoft 365

Access SharePoint, OneDrive, Outlook, and Teams directly in Claude

Add Microsoft 365 in Claude (opens in new tab)

Canva

Auto-connect

Search, create, autofill, and export Canva designs

Add Canva in Claude (opens in new tab)

Slack

Auto-connect

Send messages, create canvases, and fetch Slack data

Add Slack in Claude (opens in new tab)