Railway

Railway agent skills and hosted MCP server for deploying, configuring, monitoring, and troubleshooting apps and infrastructure on Railway from Claude Code. Manage services, environments, deployments, databases, object storage, networking, and observability.

  • Install in
  • Plugin source View source
  • Installs 6,884

Deploy and manage apps, databases, and infrastructure on Railway directly from Claude Code. This plugin provides a comprehensive skill for the full Railway lifecycle — from creating projects and provisioning databases to deploying code, configuring environments, and debugging production issues. It supports Postgres, Redis, MySQL, MongoDB, S3-compatible storage buckets, custom domains, private networking, and multi-region deployments.

The plugin follows a CLI-first approach, using the railway CLI with JSON output for reliable automation, and falls back to Railway's GraphQL API for advanced operations. A built-in hook auto-approves Railway CLI and API commands so you don't need to manually confirm each one. Destructive actions still require explicit confirmation.

Five reference modules cover every aspect of Railway management: project and service setup, code deployment with build log streaming, environment and variable configuration (including template syntax), operational monitoring with metrics and log queries, and direct access to Railway's API and documentation.

How to use: Ask Claude to manage your Railway infrastructure using natural language. Example prompts:

  • "Deploy my app to Railway"
  • "Create a new Postgres database for my project"
  • "Show me the logs for my API service from the last hour"
  • "Set up a custom domain for my frontend"
  • "Check why my deployment is failing"
  • "Add a Redis cache to my project"
  • "Show CPU and memory metrics for my service"
  • "Create an S3 bucket in the Amsterdam region"

Other plugins

Frontend Design

Frontend design skill for UI/UX implementation

Superpowers

Core skills library for Claude Code: TDD, debugging, collaboration patterns, and proven techniques

Code Review

Automated code review for pull requests using multiple specialized agents with confidence-based scoring

Context7

Upstash Context7 MCP server for up-to-date documentation lookup. Connects to Context7's hosted remote MCP server (https://mcp.context7.com/mcp) — no local Node.js or npx required — to pull version-specific documentation and code examples directly from source repositories into your LLM context. Authenticate with Context7 when prompted.

Code Simplifier

Agent that simplifies and refines code for clarity, consistency, and maintainability while preserving functionality

Playwright

Browser automation and end-to-end testing MCP server by Microsoft. Enables Claude to interact with web pages, take screenshots, fill forms, click elements, and perform automated browser testing workflows.