Raindrop

Monitor your Agent

Add to Claude
(opens in new tab)

Raindrop’s MCP server puts your whole Raindrop org in your coding assistant: query events, signals, issues, conversations, and memory directly, or hand the investigation to Raindrop Triage (our expert investigator for AI applications) and go from “something looks off” to a code fix without leaving your editor.

Tools

  • add_dataset_rows
  • annotate_dashboard
  • annotate_items
  • apply_auto_tune_run
  • ask_agent_question
  • auto_tune_code_signal
  • clear_eval_label
  • compare_eval_runs
  • count_matches
  • create_dashboard
  • create_dataset
  • create_eval
  • create_eval_suite
  • create_memory
  • create_rql_signal
  • create_signal
  • delete_eval
  • delete_eval_runs
  • delete_memory
  • dismiss_stumble
  • edit_dashboard
  • export_eval_labels
  • get_agent_conversation
  • get_agent_progress

Only use plugins from developers you trust. Anthropic does not control which tools developers make available and cannot verify that they will work as intended or that they won’t change.

View all plugins

Notion

Auto-connect

Connect your Notion workspace to search, update, and power workflows across tools

By Notion

Add Notion in Claude (opens in new tab)

Atlassian

Auto-connect

Search, read and update Jira, Confluence, Bitbucket, Loom and other Atlassian apps with your existing Atlassian permissions.

By Atlassian

Add Atlassian in Claude (opens in new tab)

Supabase

Auto-connect

Manage databases, authentication, and storage

By Supabase

Add Supabase in Claude (opens in new tab)

Linear

Auto-connect

Manage issues, projects & team workflows in Linear

By Linear (Linear Orbit, Inc.)

Add Linear in Claude (opens in new tab)

Cloudflare

Build websites and applications, and manage your Cloudflare account

By Cloudflare

Add Cloudflare in Claude (opens in new tab)

Wispr Flow

Auto-connect

Your meetings, notes, and tasks from Wispr Flow — now native context for Claude.

By Wispr Flow

Add Wispr Flow in Claude (opens in new tab)