RainFocus

Manage attendees, sessions, exhibitors, and meetings for your RainFocus-powered events — all from Claude.

Add to Claude
(opens in new tab)

RainFocus™ is the enterprise platform for event marketing and management, powering large-scale conferences, trade shows, and field events. This connector gives Claude access to your RainFocus event data through MCP Profiles, the OAuth-secured AI agent connectivity layer within RainFocus Nexus, configured through the Integration Suite.

With this connector, Claude can look up attendees and speakers, query session schedules and room assignments, check session and room capacity, monitor on-site check-in status, and review exhibitor and booth records, all live from your event, without CSV exports or manual API wiring. Write actions are enabled individually by your RainFocus admin, tool by tool, so Claude only gets the write access a given use case actually needs.

What you can do with this connector:

- Look up attendees by name, email, company, or custom attribute

- Query session schedules, speaker rosters, and room or session capacity

- Review and update exhibitor and booth records, including staff assignments

- Check session attendance and interest data to spot demand patterns across sessions

- Identify scheduling conflicts across speakers or sessions

- Create and manage meetings, add participants, and check availability for meeting programs

- Create and update accounts, and manage registration codes

Requires a RainFocus™ account with Integration Suite access and a configured MCP Profile.

Tools

  • get_account_load
  • get_attendee_load
  • get_attribute_load
  • get_attribute_search
  • get_attributevalue_load
  • get_boothDataDump
  • get_booth_load
  • get_entityDataDump_attendee
  • get_entityDataDump_exhibitor
  • get_entityDataDump_session
  • get_exhibitorInterestDataDump
  • get_exhibitor_load
  • get_interestDataDump
  • get_meetingProgram
  • get_meeting_load
  • get_room_load
  • get_rooms
  • get_scheduleDataDump
  • get_sessionAttendance
  • get_session_attendance
  • get_session_load
  • post_room_store
  • post_sessionTime_store
  • post_session_store

Only use plugins from developers you trust. Anthropic does not control which tools developers make available and cannot verify that they will work as intended or that they won’t change.

View all plugins

Notion

Auto-connect

Connect your Notion workspace to search, update, and power workflows across tools

By Notion

Add Notion in Claude (opens in new tab)

HubSpot

Auto-connect

CRM context for every answer, insight, and action

By HubSpot

Add HubSpot in Claude (opens in new tab)

Wispr Flow

Auto-connect

Your meetings, notes, and tasks from Wispr Flow — now native context for Claude.

By Wispr Flow

Add Wispr Flow in Claude (opens in new tab)

Google Cloud BigQuery

BigQuery: Advanced analytical insights for agents

By Google

Add Google Cloud BigQuery in Claude (opens in new tab)

Atlassian

Auto-connect

Search, read and update Jira, Confluence, Bitbucket, Loom and other Atlassian apps with your existing Atlassian permissions.

By Atlassian

Add Atlassian in Claude (opens in new tab)

Supabase

Auto-connect

Manage databases, authentication, and storage

By Supabase

Add Supabase in Claude (opens in new tab)