Rally's MCP server connects Rally to your agentic recruitment workflow. Search your participant pool using natural language, manage studies and interview sessions, access recorded transcripts and survey responses, and draft new studies through conversation. All access respects your existing Rally permissions—your assistant sees only what your account is authorized to view. Designed for research teams who want to accelerate synthesis, recruiting, and study planning without leaving their AI environment.
Tools
- add_interview_guest
- add_people_to_study
- append_note_to_participant
- build_external_panel_audience
- build_recruiting
- build_screener
- build_study
- build_survey
- cancel_incentive
- cancel_interview
- cancel_message_campaign
- change_interview_host
- check_recruiting_feasibility
- close_study
- create_population
- decide_external_panel_applicants
- draft_message
- edit_study_message_template
- get_consent_forms
- get_current_user
- get_interview
- get_interview_brief
- get_my_availability
- get_participant_email_activity
Only use plugins from developers you trust. Anthropic does not control which tools developers make available and cannot verify that they will work as intended or that they won’t change.
