Ralph Loop

Continuous self-referential AI loops for interactive iterative development, implementing the Ralph Wiggum technique. Run Claude in a while-true loop with the same prompt until task completion.

  • Install in
  • Plugin source View source
  • Installs 196,527

Ralph Loop enables iterative, self-referential AI development loops where Claude works on the same task repeatedly until completion. The plugin intercepts session exits via a stop hook and automatically re-feeds your prompt while preserving all file modifications and git history between iterations. This creates autonomous improvement cycles where Claude can refine its work based on test failures and previous attempts.

The technique is ideal for well-defined projects with clear success criteria, greenfield development with automated verification, and any task amenable to iterative refinement. Claude reads its own past work to inform improvements, creating a powerful feedback loop for autonomous problem-solving.

How to use: Start an iterative session with /ralph-loop "your prompt here" --max-iterations 10 --completion-promise "DONE". The loop continues until Claude outputs the completion promise or reaches the iteration limit. Cancel anytime with /cancel-ralph. Write prompts with explicit completion criteria and success metrics for best results.

Other plugins

Frontend Design

Frontend design skill for UI/UX implementation

Superpowers

Core skills library for Claude Code: TDD, debugging, collaboration patterns, and proven techniques

Code Review

Automated code review for pull requests using multiple specialized agents with confidence-based scoring

Context7

Upstash Context7 MCP server for up-to-date documentation lookup. Connects to Context7's hosted remote MCP server (https://mcp.context7.com/mcp) — no local Node.js or npx required — to pull version-specific documentation and code examples directly from source repositories into your LLM context. Authenticate with Context7 when prompted.

Code Simplifier

Agent that simplifies and refines code for clarity, consistency, and maintainability while preserving functionality

Playwright

Browser automation and end-to-end testing MCP server by Microsoft. Enables Claude to interact with web pages, take screenshots, fill forms, click elements, and perform automated browser testing workflows.