Ramp

Analyze spend and handle expenses, bills and approvals in Ramp

Add to Claude
(opens in new tab)

Connect your Ramp account to analyze spend and handle receipts, expenses, bills and more. Admins can also manage approvals, cards and accounting across the company.

Tools

  • execute_query
  • clear_table
  • load_spend_export
  • load_spend_exports
  • load_purchase_orders
  • load_cards
  • load_limits
  • load_entities
  • load_departments
  • load_users
  • load_memos
  • load_locations
  • load_spend_programs
  • load_vendors
  • get_ramp_categories
  • submit_feedback
  • get_current_user

Only use plugins from developers you trust. Anthropic does not control which tools developers make available and cannot verify that they will work as intended or that they won’t change.

View all plugins

Stripe

Payment processing and financial infrastructure tools

By Stripe

Add Stripe in Claude (opens in new tab)

Retiring January 2027. Send QuickBooks invoices, estimates, payment links; get reports, bills, customers, leads, payroll, benchmarks and loans. Move to Intuit QuickBooks to keep working in Claude.

By Intuit QuickBooks

Add [Retiring] Intuit QuickBooks in Claude (opens in new tab)

Xero

Access your Xero financials from any conversation

By Xero Limited

Add Xero in Claude (opens in new tab)

NetSuite

Connect Claude to NetSuite data for analysis & insights

By Oracle NetSuite

Add NetSuite in Claude (opens in new tab)

freee

freeeの各種プロダクトへのデータ下書作成、自動登録、登録済みデータの分析 / Draft, register, and analyze data across freee products

By freee K.K.

Add freee in Claude (opens in new tab)

Zoho Books

Zoho Books MCP for Smart Finance Ops

By Zoho

Add Zoho Books in Claude (opens in new tab)