Ramp Data

Search and analyze Ramp spend across 50,000+ businesses

Add to Claude
(opens in new tab)

Ramp Data MCP enables Claude users to access Ramp Data from billions of dollars in real corporate spend across 50,000+ businesses, including Ramp Rate (vendor adoption, pricing, and switching trends) and the AI Index (how businesses are spending on AI). Ramp Data is used by founders, procurement leads, researchers, investors, and policy analysts and is cited by leading publications like NYT, WSJ, Bloomberg, and more.

Tools

  • ramp_rate_list_categories
  • ramp_rate_get_category_summary
  • ramp_rate_get_category_vendors
  • ramp_rate_resolve_vendor
  • ramp_rate_get_vendor_profile
  • ramp_rate_compare_vendors
  • ai_index_get_adoption
  • ai_index_get_adoption_by_sector
  • ai_index_get_adoption_by_size

Only use plugins from developers you trust. Anthropic does not control which tools developers make available and cannot verify that they will work as intended or that they won’t change.

View all plugins

Intuit QuickBooks

Categorize bank transactions, reconcile accounts, send invoices, and run reports with QuickBooks in Claude.

By Intuit QuickBooks

Add Intuit QuickBooks in Claude (opens in new tab)

Intuit Accountant Suite

Beta

Categorize, reconcile, close and report on QuickBooks client books, built for accounting and bookkeeping firms.

By Intuit QuickBooks

Add Intuit Accountant Suite in Claude (opens in new tab)

Pennylane

Ask Claude about your Pennylane data: invoices, bank transactions, ledger, financial statements and VAT, read-only.

By Pennylane

Add Pennylane in Claude (opens in new tab)

AnythingMCP

Connect Claude to SAP, weclapp, DATEV, Odoo, Etsy, Shopware, Billbee, Sendcloud, Deutsche Bahn, Telegram, Bundesbank & 180+ business APIs — or turn any REST, SOAP, GraphQL or SQL API into MCP tools.

By helpcode.ai

Add AnythingMCP in Claude (opens in new tab)

Gemini

Connect AI assistants to live crypto markets, prediction markets, your trading accounts, all through our secure read-only plugin

By Gemini Space Station, LLC

Add Gemini in Claude (opens in new tab)

etoro

etoro. Where Our Collective Intelligence Meets Your Claude

By etoro

Add etoro in Claude (opens in new tab)