Rapid7 Bulk Export

Export and analyze Rapid7 InsightVM vulnerability data via SQL queries

Add to Claude
(opens in new tab)

Connects to the Rapid7 Bulk Export API to fetch vulnerability and asset data, loads it into a local DuckDB database, and exposes SQL query tools for AI-powered security analysis. Supports export reuse, EPSS-based prioritization, and cross-cloud vulnerability tracking.

Tools

  • start_rapid7_export
  • check_rapid7_export_status
  • download_rapid7_export
  • load_rapid7_parquet
  • query_rapid7
  • get_rapid7_schema
  • get_rapid7_stats
  • list_rapid7_exports

Only use plugins from developers you trust. Anthropic does not control which tools developers make available and cannot verify that they will work as intended or that they won’t change.

View all plugins

Google Drive

Search, read, and upload files instantly

By Google

Add Google Drive in Claude (opens in new tab)

Gmail

Draft replies, summarize threads, & search your inbox

By Google

Add Gmail in Claude (opens in new tab)

Google Calendar

Manage your schedule and coordinate meetings effortlessly

By Google

Add Google Calendar in Claude (opens in new tab)

Microsoft 365

Access SharePoint, OneDrive, Outlook, and Teams directly in Claude

By Anthropic

Add Microsoft 365 in Claude (opens in new tab)

Canva

Auto-connect

Search, create, autofill, and export Canva designs

By Canva

Add Canva in Claude (opens in new tab)

Slack

Auto-connect

Send messages, create canvases, and fetch Slack data

By Slack

Add Slack in Claude (opens in new tab)