Rapid7 Platform MCP

The MCP for the Rapid7 platform

Add to Claude
(opens in new tab)

Allow your AI product to connect to your Rapid7 data using the secure MCP gateway.

Tools

  • mcpidrcore.mcp_idr_core_get_health_metrics
  • mcpidrcore.mcp_idr_core_get_investigation
  • mcpidrcore.mcp_idr_core_list_investigation_alerts
  • mcpidrcore.mcp_idr_core_list_investigations
  • mcplogsearch.mcp_log_search_inspect_log
  • mcplogsearch.mcp_log_search_list_logs
  • mcplogsearch.mcp_log_search_list_pcqs
  • mcplogsearch.mcp_log_search_query_logs_poll
  • mcplogsearch.mcp_log_search_query_logs_start
  • mcplogsearch.mcp_log_search_query_pcq

Only use plugins from developers you trust. Anthropic does not control which tools developers make available and cannot verify that they will work as intended or that they won’t change.

View all plugins

Google Drive

Search, read, and upload files instantly

Add Google Drive in Claude (opens in new tab)

Gmail

Draft replies, summarize threads, & search your inbox

Add Gmail in Claude (opens in new tab)

Google Calendar

Manage your schedule and coordinate meetings effortlessly

Add Google Calendar in Claude (opens in new tab)

Microsoft 365

Access SharePoint, OneDrive, Outlook, and Teams directly in Claude

Add Microsoft 365 in Claude (opens in new tab)

Canva

Auto-connect

Search, create, autofill, and export Canva designs

Add Canva in Claude (opens in new tab)

Slack

Auto-connect

Send messages, create canvases, and fetch Slack data

Add Slack in Claude (opens in new tab)