Ratehub Mortgage

Find and compare Canada’s best mortgage rates

Add to Claude
(opens in new tab)

Ratehub makes it easy to compare the best mortgage rates in Canada in seconds. Instantly find the lowest fixed and variable mortgage rates from the Big Banks and top mortgage lenders.

Customize your results based on home price, down payment, and location to see personalized mortgage rates you can actually qualify for. Easily compare options side by side and find the best rate for your budget.

Whether you’re a first-time home buyer, renewing your mortgage, or refinancing, this tool compares real-time mortgage rates to help save you time and money.

Try asking:

What are the lowest mortgage rates in Ontario right now?

What is the best 5-year fixed rate from top 6 banks?

Show me the best variable rate options for a $600K mortgage in B.C

Tools

  • get_heloc_rates
  • get_purchase_rates
  • get_refinance_rates
  • get_renewal_rates

Only use plugins from developers you trust. Anthropic does not control which tools developers make available and cannot verify that they will work as intended or that they won’t change.

View all plugins

Interactive Brokers (IBKR)

Trade, invest, analyze, and manage global markets

By Interactive Brokers

Add Interactive Brokers (IBKR) in Claude (opens in new tab)

CoinGecko

Live crypto prices, charts, trends, and sector rankings, powered by CoinGecko.

By Gecko Labs Pte Ltd

Add CoinGecko in Claude (opens in new tab)

Era Context

Manage your personal finances using Claude

By Tinwell Labs Inc, DBA Era

Add Era Context in Claude (opens in new tab)

Crypto.com

Real time prices, orders, charts, and more for crypto

By Crypto.com

Add Crypto.com in Claude (opens in new tab)

PocketSmith Complete Access

Search and categorise transactions, track your budgets and analyse spending trends, forecast your net worth and monitor your cashflow! Work with your live PocketSmith data in plain language.

By PocketSmith Ltd

Add PocketSmith Complete Access in Claude (opens in new tab)

Intuit Credit Karma

Credit score factors & insights

By Intuit Credit Karma

Add Intuit Credit Karma in Claude (opens in new tab)