RavenDB

Read-only MCP diagnostics server for RavenDB.

Add to Claude
(opens in new tab)

A local, read-only MCP diagnostics server for RavenDB. Point it at a cluster and your AI agent can inspect cluster, database, index, task, storage, and performance state, plus logs, support packages, and read-only data, across 21 read-only tools. Connection-string secrets are masked in the returned JSON.

View all plugins

Google Drive

Search, read, and upload files instantly

By Google

Add Google Drive in Claude (opens in new tab)

Gmail

Draft replies, summarize threads, & search your inbox

By Google

Add Gmail in Claude (opens in new tab)

Google Calendar

Manage your schedule and coordinate meetings effortlessly

By Google

Add Google Calendar in Claude (opens in new tab)

Microsoft 365

Access SharePoint, OneDrive, Outlook, and Teams directly in Claude

By Anthropic

Add Microsoft 365 in Claude (opens in new tab)

Canva

Auto-connect

Search, create, autofill, and export Canva designs

By Canva

Add Canva in Claude (opens in new tab)

Slack

Auto-connect

Send messages, create canvases, and fetch Slack data

By Slack

Add Slack in Claude (opens in new tab)