Ravio

Compensation data you can trust, directly in Claude

Add to Claude
(opens in new tab)

Ravio gives People and Reward teams trusted compensation benchmarks built from live employee records, synced directly from companies' own HR systems, with a transparent methodology behind every insight.

The Ravio MCP securely connects Claude to that data, alongside your own pay and salary bands, so you can put it to work. Price a role, find flight risks across a team, model band scenarios, or draft an offer letter for your top candidate, all in one conversation.

The Ravio MCP requires an Admin, HR, Market Analyst, or Recruiter role on a paid Ravio plan.

Tools

  • add_geographical_location_to_band_location
  • add_job_titles_to_band_group
  • add_role_to_equal_value_category
  • calculate_equity_upside
  • calculate_hourly_pay
  • calculate_vesting_schedule
  • check_euptd_first_time_setup
  • check_euptd_readiness
  • create_band_group
  • create_band_location
  • create_bands_from_market
  • create_equal_value_categories
  • create_scenario
  • delete_band_group
  • delete_band_location
  • delete_bands
  • delete_scenario
  • explain_band_market_target
  • explain_benchmark_differential
  • explain_category_gender_pay_gap
  • explain_employee_target
  • find_benchmarking_locations
  • find_job_positions
  • get_band_issues

Only use plugins from developers you trust. Anthropic does not control which tools developers make available and cannot verify that they will work as intended or that they won’t change.

View all plugins

Notion

Auto-connect

Connect your Notion workspace to search, update, and power workflows across tools

By Notion

Add Notion in Claude (opens in new tab)

Wispr Flow

Auto-connect

Your meetings, notes, and tasks from Wispr Flow — now native context for Claude.

By Wispr Flow

Add Wispr Flow in Claude (opens in new tab)

Google Cloud BigQuery

BigQuery: Advanced analytical insights for agents

By Google

Add Google Cloud BigQuery in Claude (opens in new tab)

Atlassian

Auto-connect

Search, read and update Jira, Confluence, Bitbucket, Loom and other Atlassian apps with your existing Atlassian permissions.

By Atlassian

Add Atlassian in Claude (opens in new tab)

Supabase

Auto-connect

Manage databases, authentication, and storage

By Supabase

Add Supabase in Claude (opens in new tab)

HubSpot

Auto-connect

CRM context for every answer, insight, and action

By HubSpot

Add HubSpot in Claude (opens in new tab)