Razorpay

Turn Claude into your Razorpay Dashboard Assistant

Add to Claude
(opens in new tab)

Access your Razorpay merchant data directly from Claude. Query payments, orders, refunds, and settlements instantly through natural conversation. Track QR code transactions, monitor payment links, review payout history, and generate settlement reconciliation reports—all without leaving your AI workflow. Transform Claude into your intelligent merchant dashboard that retrieves real-time business insights, helping you understand payment trends and reconcile transactions faster, with less friction.

Tools

  • fetch_payment
  • fetch_all_payments
  • fetch_payment_card_details
  • fetch_order
  • fetch_all_orders
  • fetch_order_payments
  • fetch_payment_link
  • fetch_all_payment_links
  • fetch_qr_code
  • fetch_all_qr_codes
  • fetch_qr_codes_by_customer_id
  • fetch_qr_codes_by_payment_id
  • fetch_payments_for_qr_code
  • fetch_refund
  • fetch_all_refunds
  • fetch_multiple_refunds_for_payment
  • fetch_specific_refund_for_payment
  • fetch_settlement_with_id
  • fetch_all_settlements
  • fetch_instant_settlement_with_id
  • fetch_all_instant_settlements
  • fetch_settlement_recon_details
  • fetch_payout_with_id
  • fetch_all_payouts

Only use plugins from developers you trust. Anthropic does not control which tools developers make available and cannot verify that they will work as intended or that they won’t change.

View all plugins

Stripe

Payment processing and financial infrastructure tools

By Stripe

Add Stripe in Claude (opens in new tab)

Retiring January 2027. Send QuickBooks invoices, estimates, payment links; get reports, bills, customers, leads, payroll, benchmarks and loans. Move to Intuit QuickBooks to keep working in Claude.

By Intuit QuickBooks

Add [Retiring] Intuit QuickBooks in Claude (opens in new tab)

Xero

Access your Xero financials from any conversation

By Xero Limited

Add Xero in Claude (opens in new tab)

NetSuite

Connect Claude to NetSuite data for analysis & insights

By Oracle NetSuite

Add NetSuite in Claude (opens in new tab)

freee

freeeの各種プロダクトへのデータ下書作成、自動登録、登録済みデータの分析 / Draft, register, and analyze data across freee products

By freee K.K.

Add freee in Claude (opens in new tab)

Ramp

Auto-connect

Analyze spend and handle expenses, bills and approvals in Ramp

By Ramp

Add Ramp in Claude (opens in new tab)