Shop by Razorpay

Enable Agentic Commerce across Diverse Set of Merchants in India from Product Discovery to Payments

Add to Claude
(opens in new tab)

Shop across thousands of Indian D2C brands in one integration, across Shopify, Fynd and other commerce-platform stores. Browse, compare, add to cart, and check out via Razorpay's secure hosted checkout pages.

Tools

  • add_to_cart
  • apply_offer
  • clear_cart
  • complete_checkout
  • create_checkout
  • get_address
  • get_offers
  • get_order_status
  • get_product_details
  • remove_from_cart
  • remove_offer
  • search_products
  • update_cart_item
  • view_cart

Only use plugins from developers you trust. Anthropic does not control which tools developers make available and cannot verify that they will work as intended or that they won’t change.

View all plugins

Shopify

Build, manage, and analyze your Shopify store

By Shopify

Add Shopify in Claude (opens in new tab)

Zillow

Search homes, rentals, neighborhoods, and affordability

By Zillow Inc.

Add Zillow in Claude (opens in new tab)

Squarespace

Find a domain name for your next idea, and run your Squarespace store's orders, products and customers, all from Claude.

By Squarespace

Add Squarespace in Claude (opens in new tab)

SlickTrip

Search flights, hotels and seats, then get alerted the moment a price drops.

By SlickTrip

Add SlickTrip in Claude (opens in new tab)

Kajabi

Build and grow your Kajabi business with Claude

By Kajabi

Add Kajabi in Claude (opens in new tab)

Bling MCP

Access and manage your Bling directly in Claude.

By Bling

Add Bling MCP in Claude (opens in new tab)