React Aria

Build accessible UI components with React Aria.

Add to Claude
(opens in new tab)

Provides tools for browsing the React Aria documentation. Uses the React Aria documentation content available at https://react-aria.adobe.com.

Tools

  • list_react_aria_pages
  • get_react_aria_page_info
  • get_react_aria_page

Only use plugins from developers you trust. Anthropic does not control which tools developers make available and cannot verify that they will work as intended or that they won’t change.

View all plugins

Google Drive

Search, read, and upload files instantly

By Google

Add Google Drive in Claude (opens in new tab)

Gmail

Draft replies, summarize threads, & search your inbox

By Google

Add Gmail in Claude (opens in new tab)

Google Calendar

Manage your schedule and coordinate meetings effortlessly

By Google

Add Google Calendar in Claude (opens in new tab)

Microsoft 365

Access SharePoint, OneDrive, Outlook, and Teams directly in Claude

By Anthropic

Add Microsoft 365 in Claude (opens in new tab)

Canva

Auto-connect

Search, create, autofill, and export Canva designs

By Canva

Add Canva in Claude (opens in new tab)

Slack

Auto-connect

Send messages, create canvases, and fetch Slack data

By Slack

Add Slack in Claude (opens in new tab)