React Spectrum (S2)

Build apps with Adobe's React Spectrum component library.

Add to Claude
(opens in new tab)

Provides tools for browsing the React Spectrum (S2) documentation, including listing and reading pages, searching for available icons and illustrations, and looking up available styling token values. Uses the React Spectrum documentation content available at https://react-spectrum.adobe.com.

Tools

  • list_s2_pages
  • get_s2_page_info
  • get_s2_page
  • search_s2_icons
  • search_s2_illustrations
  • get_style_macro_property_values

Only use plugins from developers you trust. Anthropic does not control which tools developers make available and cannot verify that they will work as intended or that they won’t change.

View all plugins

Google Drive

Search, read, and upload files instantly

By Google

Add Google Drive in Claude (opens in new tab)

Gmail

Draft replies, summarize threads, & search your inbox

By Google

Add Gmail in Claude (opens in new tab)

Google Calendar

Manage your schedule and coordinate meetings effortlessly

By Google

Add Google Calendar in Claude (opens in new tab)

Microsoft 365

Access SharePoint, OneDrive, Outlook, and Teams directly in Claude

By Anthropic

Add Microsoft 365 in Claude (opens in new tab)

Canva

Auto-connect

Search, create, autofill, and export Canva designs

By Canva

Add Canva in Claude (opens in new tab)

Slack

Auto-connect

Send messages, create canvases, and fetch Slack data

By Slack

Add Slack in Claude (opens in new tab)