Read AI – AI Meeting Notes, Transcripts & Summaries

Meeting notes, transcripts & action items in Claude

Add to Claude
(opens in new tab)

Read AI is an AI meeting notetaker and meeting intelligence platform that brings your meeting notes, transcripts, summaries, and action items directly into Claude. Connect Read AI to search, retrieve, and work with meetings from Zoom, Microsoft Teams, Google Meet, and video conference platforms — no copy-paste required.

Use it to draft follow-up emails from a sales call, turn a customer interview transcript into product requirements, recap a week of standups, prep for your next meeting with context from the last one, or update your CRM with call notes — all inside Claude.

Read AI is built consent-first: participants are notified when meetings are captured, and enterprise-grade privacy, security, and compliance controls (SOC 2 Type II) govern how meeting data is handled. Requires a Read AI account; works with free and paid plans.

Tools

  • get_meeting_by_id
  • list_meetings
  • create_meeting_agent
  • share_meeting_report
  • get_folder
  • list_folder_items
  • list_folders
  • search_meeting_agent
  • add_folder_items
  • create_folder
  • delete_folder
  • remove_folder_items
  • share_folder
  • update_folder
  • open_microphone_recorder

Only use plugins from developers you trust. Anthropic does not control which tools developers make available and cannot verify that they will work as intended or that they won’t change.

View all plugins

Notion

Auto-connect

Connect your Notion workspace to search, update, and power workflows across tools

By Notion

Add Notion in Claude (opens in new tab)

Granola

Auto-connect

The AI notepad for meetings, now in Claude. Ask about your notes, transcripts and meeting context.

By Granola

Add Granola in Claude (opens in new tab)

Zoom for Claude

Auto-connect

Search, recap, and act on your Zoom meetings

By Zoom

Add Zoom for Claude in Claude (opens in new tab)

Wispr Flow

Auto-connect

Your meetings, notes, and tasks from Wispr Flow — now native context for Claude.

By Wispr Flow

Add Wispr Flow in Claude (opens in new tab)

Your meeting notes, transcripts, and context – now part of every Claude conversation

By Fathom

Add Fathom – Your Meeting Intelligence Layer in Claude (opens in new tab)

Plaud

Search and extract insights from your Plaud recordings.

By Plaud

Add Plaud in Claude (opens in new tab)