Read and Send iMessages

Send, read, and manage messages through Apple's Messages app

Add to Claude
(opens in new tab)

This extension allows Claude to interact with your macOS iMessage app, enabling sending, reading, and managing messages. Ask Claude to summarize your recent messages, help you understand what's most important.

It uses macOS automation features to interact with the Messages app and requires your explicit permission through macOS security prompts before accessing Messages or Contacts. It is not affiliated with or endorsed by Apple Inc.

Tools

  • send_imessage
  • search_contacts
  • read_imessages
  • get_unread_imessages

Only use plugins from developers you trust. Anthropic does not control which tools developers make available and cannot verify that they will work as intended or that they won’t change.

View all plugins

Google Drive

Search, read, and upload files instantly

By Google

Add Google Drive in Claude (opens in new tab)

Gmail

Draft replies, summarize threads, & search your inbox

By Google

Add Gmail in Claude (opens in new tab)

Google Calendar

Manage your schedule and coordinate meetings effortlessly

By Google

Add Google Calendar in Claude (opens in new tab)

Microsoft 365

Access SharePoint, OneDrive, Outlook, and Teams directly in Claude

By Anthropic

Add Microsoft 365 in Claude (opens in new tab)

Canva

Auto-connect

Search, create, autofill, and export Canva designs

By Canva

Add Canva in Claude (opens in new tab)

Slack

Auto-connect

Send messages, create canvases, and fetch Slack data

By Slack

Add Slack in Claude (opens in new tab)