Read and Write Apple Notes

Read, write, and manage notes in Apple Notes

Add to Claude
(opens in new tab)

This extension allows Claude to interact with your macOS Notes app, enabling creating, reading, updating, and listing notes.

It uses macOS automation features to interact with the Messages app and requires your explicit permission through macOS security prompts before accessing Messages or Contacts. It is not affiliated with or endorsed by Apple Inc.

Tools

  • list_notes
  • get_note_content
  • add_note
  • update_note_content

Only use plugins from developers you trust. Anthropic does not control which tools developers make available and cannot verify that they will work as intended or that they won’t change.

View all plugins

Google Drive

Search, read, and upload files instantly

By Google

Add Google Drive in Claude (opens in new tab)

Gmail

Draft replies, summarize threads, & search your inbox

By Google

Add Gmail in Claude (opens in new tab)

Google Calendar

Manage your schedule and coordinate meetings effortlessly

By Google

Add Google Calendar in Claude (opens in new tab)

Microsoft 365

Access SharePoint, OneDrive, Outlook, and Teams directly in Claude

By Anthropic

Add Microsoft 365 in Claude (opens in new tab)

Canva

Auto-connect

Search, create, autofill, and export Canva designs

By Canva

Add Canva in Claude (opens in new tab)

Slack

Auto-connect

Send messages, create canvases, and fetch Slack data

By Slack

Add Slack in Claude (opens in new tab)