Readwise

Save, read, search, and learn

Add to Claude
(opens in new tab)

Access your full library of Readwise highlights and Reader documents: search them semantically, save new documents, create new highlights, move documents, tag them, etc. Using the exposed tools, you can trivially triage your library, organize your library, and give Claude access to every word of everything you've read.

Tools

  • readwise_search_highlights
  • readwise_create_highlights
  • readwise_list_highlights
  • readwise_update_highlight
  • readwise_delete_highlight
  • readwise_get_daily_review
  • reader_search_documents
  • reader_create_document
  • reader_list_documents
  • reader_get_document_details
  • reader_list_tags
  • reader_add_tags_to_document
  • reader_remove_tags_from_document
  • reader_move_documents
  • reader_bulk_edit_document_metadata
  • reader_get_document_highlights
  • reader_add_tags_to_highlight
  • reader_remove_tags_from_highlight
  • reader_set_highlight_notes
  • reader_create_highlight
  • reader_export_documents
  • reader_get_export_documents_status

Only use plugins from developers you trust. Anthropic does not control which tools developers make available and cannot verify that they will work as intended or that they won’t change.

View all plugins

Notion

Auto-connect

Connect your Notion workspace to search, update, and power workflows across tools

By Notion

Add Notion in Claude (opens in new tab)

Granola

Auto-connect

The AI notepad for meetings, now in Claude. Ask about your notes, transcripts and meeting context.

By Granola

Add Granola in Claude (opens in new tab)

PubMed

Search biomedical literature from PubMed

By Anthropic

Add PubMed in Claude (opens in new tab)

Firecrawl

Search and extract web data

By Firecrawl

Add Firecrawl in Claude (opens in new tab)

Zoom for Claude

Auto-connect

Search, recap, and act on your Zoom meetings

By Zoom

Add Zoom for Claude in Claude (opens in new tab)

Wispr Flow

Auto-connect

Your meetings, notes, and tasks from Wispr Flow — now native context for Claude.

By Wispr Flow

Add Wispr Flow in Claude (opens in new tab)