Real City Map Design for Minecraft

Walk down your own street in Minecraft: name a town and get a world with its real streets, houses and hills. Not an official Minecraft product. Not approved by or associated with Mojang or Microsoft.

Add to Claude
(opens in new tab)
  • Developer tierVerified plugins come from developers whose identity Anthropic has verified. Learn more. Verified
  • Made by Pagespool

What’s included

  • Pagespool for ArnisConnects to api.pagespool.com

  • real-city-map-design-for-minecraftUse when someone wants a real town, city, neighborhood, street or landmark in Minecraft, or asks how to get a real map, Google Maps or OpenStreetMap into it: their hometown to walk through, a real cit…
View all plugins

Canva

Auto-connect

Search, create, autofill, and export Canva designs

Add Canva in Claude (opens in new tab)

Figma

Auto-connect

Generate diagrams and better code from Figma context

Add Figma in Claude (opens in new tab)

Frontend Design

Frontend design skill for UI/UX implementation

Add Frontend Design in Claude (opens in new tab)

vidIQ

Research and create for YouTube, Instagram & TikTok

Add vidIQ in Claude (opens in new tab)

Adobe

Design, combine, and edit with Adobe pro tools

Add Adobe in Claude (opens in new tab)

Design

Accelerate design workflows — critique, design system management, UX writing, accessibility audits, research synthesis, and dev handoff. From exploration to pixel-perfect specs.

Add Design in Claude (opens in new tab)