Realize Plugin

Query Realize campaigns, pull performance reports, and create/update campaigns, ad items, and conversion rules through natural language — powered by the Realize remote MCP.

Add to Claude
(opens in new tab)

What’s included

  • Realize MCPConnects to mcp.realize.com

  • accountsDiscover Realize accounts and capture the account_id required by every other Realize MCP tool. Must run before any campaign or report query.
  • campaignsList and inspect Realize campaigns and their creatives/items. Use after an account_id is resolved.
  • diagnose-trackingDiagnose whether the Taboola Pixel on an advertiser's site is installed correctly, actually firing, and feeding conversions into Realize — and route the fix. Covers both the base pixel ("pixel shows i…
  • discoveryLook up Realize targeting metadata, audiences, publishers, conversion rules, time zones, and CTA types. Use when the user asks "what X is available" or needs an opaque ID before going to the Realize U…
  • manage-campaignsCreate and update Realize campaigns, native + display items, and account-level conversion rules via the Realize MCP write tools. Activates on any write-intent request — create, edit, pause/resume, lau…
  • optimize-campaignDiagnose a Realize campaign that's underperforming or had a discrete performance event, and prescribe fixes. Walks 5 mandatory pre-checks then routes to RCA (when something broke on a specific date) o…

  • realize-analystUse when the user asks about Realize campaigns, accounts, conversion tracking, or performance data in natural language. Routes the request to the right Realize MCP tool(s), enforces the search_account…
View all plugins

Supabase

Auto-connect

Manage databases, authentication, and storage

Add Supabase in Claude (opens in new tab)

Shopify

Build, manage, and analyze your Shopify store

Add Shopify in Claude (opens in new tab)

Vercel

Auto-connect

Analyze, debug, and manage projects and deployments

Add Vercel in Claude (opens in new tab)

Schedule posts, analyze, and manage social media with AI

Add Metricool Social Media Management in Claude (opens in new tab)

Windsor.ai

Instagram, Meta Ads, Google Ads, Google Analytics, Google Search Console, Google Business Profile, YouTube, TikTok, LinkedIn & 350+ sources. Report on them and manage ads and posts.

Add Windsor.ai in Claude (opens in new tab)

Zapier

Automate workflows across 10k+ apps. Run one-off actions or build automations with triggers and actions for Facebook Lead Ads, Typeform, LinkedIn, Instagram, YouTube, Google Ads, Telegram, webhooks.

Add Zapier in Claude (opens in new tab)