Receipts

A personal Claude Code impact report for justifying your usage to a manager or a self-review: what you shipped, which projects it went to, and each project's share of your usage. Reads your ~/.claude/projects transcripts and runs read-only git locally; only counts and project names are sent to write it up, and the report stays on your machine.

  • Install in
  • Plugin source View source
  • Installs 195

Generate a personal Claude Code impact report from your local ~/.claude/projects transcripts, cross-referenced against your local git history — what you shipped, which projects it went to, and each project's share of your usage — for justifying usage to a manager or a self-review. Reads your session transcripts and runs read-only git commands in the projects they mention; mining is local and only a small aggregate summary (counts and project names) is sent to write the report, which is saved to your home directory and published nowhere.

Other plugins

Frontend Design

Frontend design skill for UI/UX implementation

Superpowers

Core skills library for Claude Code: TDD, debugging, collaboration patterns, and proven techniques

Code Review

Automated code review for pull requests using multiple specialized agents with confidence-based scoring

Context7

Upstash Context7 MCP server for up-to-date documentation lookup. Connects to Context7's hosted remote MCP server (https://mcp.context7.com/mcp) — no local Node.js or npx required — to pull version-specific documentation and code examples directly from source repositories into your LLM context. Authenticate with Context7 when prompted.

Code Simplifier

Agent that simplifies and refines code for clarity, consistency, and maintainability while preserving functionality

Playwright

Browser automation and end-to-end testing MCP server by Microsoft. Enables Claude to interact with web pages, take screenshots, fill forms, click elements, and perform automated browser testing workflows.