Recipe360

Your AI runs your data workflows the same way every time, on any model, with a record of every run. Your data stays on your computer.

Add to Claude
(opens in new tab)

What’s included

  • Recipe360Runs on your computer

  • recipe360Runs a person's repeatable data workflows (recipes) through Recipe360 so the result is identical every time, on any model, with proof. Use it when the person asks to run, repeat, review or audit a dat…
View all plugins

Google Drive

Search, read, and upload files instantly

Add Google Drive in Claude (opens in new tab)

Microsoft 365

Access SharePoint, OneDrive, Outlook, and Teams directly in Claude

Add Microsoft 365 in Claude (opens in new tab)

Slack

Auto-connect

Send messages, create canvases, and fetch Slack data

Add Slack in Claude (opens in new tab)

Notion

Auto-connect

Connect your Notion workspace to search, update, and power workflows across tools

Add Notion in Claude (opens in new tab)

Atlassian

Auto-connect

Search, read and update Jira, Confluence, Bitbucket, Loom and other Atlassian apps with your existing Atlassian permissions.

Add Atlassian in Claude (opens in new tab)

Supabase

Auto-connect

Manage databases, authentication, and storage

Add Supabase in Claude (opens in new tab)