Reclaim.ai

Advanced scheduling for personal and work calendars

Add to Claude
(opens in new tab)

Reclaim.ai brings intelligent time management directly into Claude, helping you plan, protect, and optimize your schedule. With support for Microsoft Outlook and Google Calendar, it supports complex workflows like finding time to meet with coworkers, resolving conflicts on your calendar, and helping you block out time to get work done. All calendar changes are drafted for you to review holistically, with the option to visually see how your optimized schedule before applying it.

Tools

  • add_event
  • add_video_conference
  • apply_changes
  • cancel_event
  • change_rsvp
  • create_reclaim_task
  • delete_reclaim_task
  • find_open_time
  • focus_stats
  • get_at_risk_tasks
  • get_event_details
  • get_org_relationships
  • get_pending_changes
  • get_schedule
  • get_suggested_tasks
  • get_user_preferences
  • get_zoom_meeting_summary
  • log_task
  • reschedule_event
  • search_contacts
  • search_reclaim_tasks
  • start_task
  • stop_task
  • suggested_times

Only use plugins from developers you trust. Anthropic does not control which tools developers make available and cannot verify that they will work as intended or that they won’t change.

View all plugins

Wispr Flow

Auto-connect

Your meetings, notes, and tasks from Wispr Flow — now native context for Claude.

By Wispr Flow

Add Wispr Flow in Claude (opens in new tab)

Google Calendar

Manage your schedule and coordinate meetings effortlessly

By Google

Add Google Calendar in Claude (opens in new tab)

Microsoft 365

Access SharePoint, OneDrive, Outlook, and Teams directly in Claude

By Anthropic

Add Microsoft 365 in Claude (opens in new tab)

Atlassian

Auto-connect

Search, read and update Jira, Confluence, Bitbucket, Loom and other Atlassian apps with your existing Atlassian permissions.

By Atlassian

Add Atlassian in Claude (opens in new tab)

HubSpot

Auto-connect

CRM context for every answer, insight, and action

By HubSpot

Add HubSpot in Claude (opens in new tab)

Linear

Auto-connect

Manage issues, projects & team workflows in Linear

By Linear (Linear Orbit, Inc.)

Add Linear in Claude (opens in new tab)