Reco
Anthropic verified- Plugin sourceView source
Other plugins
Frontend Design
Anthropic verifiedFrontend design skill for UI/UX implementation
Superpowers
Anthropic verifiedCore skills library for Claude Code: TDD, debugging, collaboration patterns, and proven techniques
Code Review
Anthropic verifiedAutomated code review for pull requests using multiple specialized agents with confidence-based scoring
Context7
Anthropic verifiedUpstash Context7 MCP server for up-to-date documentation lookup. Connects to Context7's hosted remote MCP server (https://mcp.context7.com/mcp) — no local Node.js or npx required — to pull version-specific documentation and code examples directly from source repositories into your LLM context. Authenticate with Context7 when prompted.
Code Simplifier
Anthropic verifiedAgent that simplifies and refines code for clarity, consistency, and maintainability while preserving functionality
Playwright
Anthropic verifiedBrowser automation and end-to-end testing MCP server by Microsoft. Enables Claude to interact with web pages, take screenshots, fill forms, click elements, and perform automated browser testing workflows.