Reco

SaaS & AI security context for AI-native investigations

Add to Claude
(opens in new tab)

Reco's MCP server connects Claude directly to your tenant, so you can query live security data (threat alerts, posture issues, identities, OAuth grants, discovered agents) in plain language. Connect via OAuth, which mirrors your existing Reco permissions, or a scoped API key for automated workflows; either way, access never exceeds what that credential is already authorized to see. Claude can also take action, like adding comments or updating a role, and comes with four guided workflows: resolving an identity across systems, investigating recent activity, running a compliance gap analysis, and surfacing your highest-severity open issues.

Tools

  • list_events
  • list_threat_alerts
  • list_posture_issues
  • list_posture_checks
  • list_posture_entities
  • list_posture_issues_comments
  • list_identities
  • list_accounts
  • list_groups
  • list_apps
  • list_app_instances
  • list_apps_comments
  • list_saas_to_saas
  • list_ai_agents
  • list_integrations
  • list_devices
  • list_files
  • list_ip_addresses
  • list_audit_logs
  • list_threat_detection_policies
  • list_exclusions
  • list_external_business_units
  • get_threat_alert
  • list_posture_score_history

Only use plugins from developers you trust. Anthropic does not control which tools developers make available and cannot verify that they will work as intended or that they won’t change.

View all plugins

Superpowers

Core skills library for Claude Code: TDD, debugging, collaboration patterns, and proven techniques

Skills and hooks · obra/superpowers

Add Superpowers in Claude (opens in new tab)

Supabase

Auto-connect

Manage databases, authentication, and storage

By Supabase

Add Supabase in Claude (opens in new tab)

ElevenLabs

Manage your ElevenAgents voice agents in your chat

By ElevenLabs

Add ElevenLabs in Claude (opens in new tab)

Vercel

Auto-connect

Analyze, debug, and manage projects and deployments

By Vercel

Add Vercel in Claude (opens in new tab)

monday.com

Auto-connect

monday.com project management & CRM for projects, tasks, portfolios, boards, workflows, milestones, dependencies, forms, dashboards, cross-project portfolio status, and critical paths.

By monday.com

Add monday.com in Claude (opens in new tab)

Datadog

Auto-connect

Debug and resolve issues using Datadog telemetry

By Datadog

Add Datadog in Claude (opens in new tab)