Recruiter BFF

A free job search plugin for job seekers. Paste a job posting and Recruiter BFF tells you if you're a match before you apply: a score from 1 to 5, the key requirements checked against your resume, and a straight answer to apply or skip. Land the interview and RBFF builds your guide from your own background. A story bank keeps your best answers. RBFF also finds fresh roles, tracks your applications, and helps with your resume and LinkedIn. Free, in plain files you own.

Add to Claude
(opens in new tab)

What’s included

  • application-trackerKeeps the user's job applications in a plain CSV in their own folder and reports on the pipeline. Use when the user says "I applied to X," "add this to my tracker," "what's in my pipeline," "show my a…
  • contactsHelps the user find and use the people who can help their search: matches their LinkedIn connections export to companies they're pursuing, picks one next move per person, and drafts short, give-first…
  • evaluate-roleScores one job posting against the user's background and what they want, and gives a straight apply-or-skip answer. Use when the user pastes a job description or a posting link and asks "should I appl…
  • find-jobsRuns an on-demand job scan against the user's saved searches, company job site searches, and watchlist, filters the results against what they want, and shows the matches. Use when the user says "scan…
  • interview-guide-engineBuilds a role-specific interview guide from a job posting and the user's own background, then keeps it current round by round. Use when the user mentions an upcoming interview or screen, shares a post…
  • job-search-automationSets up reminders and scheduled scans, and explains what a fully automatic job search would take. Use when the user says "remind me," "check in with me on Mondays," "set up reminders," "change my remi…
  • job-search-setupSets up the user's job search, starting from their resume, and builds the searches every other Recruiter BFF skill reuses. Use when the user says "set up my job search," "help me start a job search,"…
  • your-materialsImproves the user's job-search materials in their own voice: resume bullets and summary, LinkedIn headline and About, and written application answers. Use when the user says "review my resume," "fix t…
View all plugins

monday.com

Auto-connect

monday.com project management & CRM for projects, tasks, portfolios, boards, workflows, milestones, dependencies, forms, dashboards, cross-project portfolio status, and critical paths.

Add monday.com in Claude (opens in new tab)

Small Business

Pre-built small business workflows to help you run and grow your business. Supports a majority of the tools you already use. You approve every step that touches money or customers. Install and then ask Claude to help you get onboarded.

Add Small Business in Claude (opens in new tab)

Notion

Auto-connect

Connect your Notion workspace to search, update, and power workflows across tools

Add Notion in Claude (opens in new tab)

Atlassian

Auto-connect

Search, read and update Jira, Confluence, Bitbucket, Loom and other Atlassian apps with your existing Atlassian permissions.

Add Atlassian in Claude (opens in new tab)

HubSpot

Auto-connect

CRM context for every answer, insight, and action

Add HubSpot in Claude (opens in new tab)

Linear

Auto-connect

Manage issues, projects & team workflows in Linear

Add Linear in Claude (opens in new tab)