Redacta

Pseudonymise patient identifiers and PII in text, and restore them — on-device, nothing leaves your machine.

Add to Claude
(opens in new tab)

Redacta replaces patient identifiers and personal data (NHS numbers with Modulus-11 validation, names, dates of birth, MRNs, emails, phones, postcodes, plus general PII like URLs, IPs, payment cards and account numbers) with labelled tokens, so text can be safely shared or processed by AI. It includes a HIPAA Safe Harbor mode and is fully reversible via a token map. All processing happens locally in the server process — it makes no network calls and stores nothing.

Tools

  • redact
  • reinstate
  • self_check

Only use plugins from developers you trust. Anthropic does not control which tools developers make available and cannot verify that they will work as intended or that they won’t change.

View all plugins

Google Drive

Search, read, and upload files instantly

Add Google Drive in Claude (opens in new tab)

Gmail

Draft replies, summarize threads, & search your inbox

Add Gmail in Claude (opens in new tab)

Google Calendar

Manage your schedule and coordinate meetings effortlessly

Add Google Calendar in Claude (opens in new tab)

Microsoft 365

Access SharePoint, OneDrive, Outlook, and Teams directly in Claude

Add Microsoft 365 in Claude (opens in new tab)

Canva

Auto-connect

Search, create, autofill, and export Canva designs

Add Canva in Claude (opens in new tab)

Slack

Auto-connect

Send messages, create canvases, and fetch Slack data

Add Slack in Claude (opens in new tab)