Reddit Ads by Markifact

Create, manage and report on Reddit Ads in Claude. Markifact's Reddit Ads MCP builds campaigns, ad groups and image, video, carousel and text ads, targets communities, interests and keywords, manages budgets and audiences, and pulls reports. Every change waits for your approval.

Other plugins

Frontend Design

Frontend design skill for UI/UX implementation

Superpowers

Core skills library for Claude Code: TDD, debugging, collaboration patterns, and proven techniques

Code Review

Automated code review for pull requests using multiple specialized agents with confidence-based scoring

Context7

Upstash Context7 MCP server for up-to-date documentation lookup. Connects to Context7's hosted remote MCP server (https://mcp.context7.com/mcp) — no local Node.js or npx required — to pull version-specific documentation and code examples directly from source repositories into your LLM context. Authenticate with Context7 when prompted.

Code Simplifier

Agent that simplifies and refines code for clarity, consistency, and maintainability while preserving functionality

Playwright

Browser automation and end-to-end testing MCP server by Microsoft. Enables Claude to interact with web pages, take screenshots, fill forms, click elements, and perform automated browser testing workflows.