Reddit Ads Optimizer – Automations.app

Audit Reddit Ads, review community and keyword targeting, draft transparent Reddit ad creative, and diagnose Reddit Pixel, Conversions API, attribution, CPA, and budget pacing with nine read-only skills.

Add to Claude
(opens in new tab)

What’s included

  • reddit-ads-action-planTurn Reddit Ads evidence into a prioritized human-reviewed action plan.
  • reddit-ads-ads-policyReview Reddit paid ad copy, claims, audience context and disclosures against official policy.
  • reddit-ads-budget-pacingReview Reddit Ads delivery and marginal efficiency without changing spend.
  • reddit-ads-community-targetingMap Reddit communities, interests and keywords to hypotheses without scraping or inferring personal traits.
  • reddit-ads-landing-pageReview mobile ad destinations, promise match and conversion friction.
  • reddit-ads-objectives-experimentsChoose a measurable Reddit Ads objective and draft a one-variable comparison.
View all plugins

Shopify

Build, manage, and analyze your Shopify store

Add Shopify in Claude (opens in new tab)

HubSpot

Auto-connect

CRM context for every answer, insight, and action

Add HubSpot in Claude (opens in new tab)

Firecrawl

Search and extract web data

Add Firecrawl in Claude (opens in new tab)

Schedule posts, analyze, and manage social media with AI

Add Metricool Social Media Management in Claude (opens in new tab)

Windsor.ai

Instagram, Meta Ads, Google Ads, Google Analytics, Google Search Console, Google Business Profile, YouTube, TikTok, LinkedIn & 350+ sources. Report on them and manage ads and posts.

Add Windsor.ai in Claude (opens in new tab)

Playwright

Browser automation and end-to-end testing MCP server by Microsoft. Enables Claude to interact with web pages, take screenshots, fill forms, click elements, and perform automated browser testing workflows.

Add Playwright in Claude (opens in new tab)