Reddit MCP Buddy

Browse Reddit directly in Claude Desktop. Search posts, analyze users, explore communities - no API keys needed.

Add to Claude
(opens in new tab)

Reddit MCP Buddy brings the entire Reddit ecosystem to Claude Desktop with zero configuration required.

**Key Features:**

• Browse any subreddit with sorting options (hot, new, top, rising)

• Search Reddit content across all communities

• Analyze user profiles with karma and post history

• Get full post details including comments

• Understand Reddit culture and terminology

**Why Choose Reddit MCP Buddy:**

• **No API Keys Required** - Works instantly in anonymous mode

• **Smart Caching** - Fast responses with intelligent caching

• **Rate Limit Optimized** - Up to 100 requests/minute with authentication

• **Clean Data** - Only real Reddit data, no fake metrics

• **Cross-Platform** - Works on Windows, macOS, and Linux

**Perfect for:**

• Market research and trend analysis

• Community sentiment monitoring

• Content discovery and curation

• User behavior analysis

• Real-time discussion tracking

Tools

  • browse_subreddit
  • search_reddit
  • get_post_details
  • user_analysis
  • reddit_explain

Only use plugins from developers you trust. Anthropic does not control which tools developers make available and cannot verify that they will work as intended or that they won’t change.

View all plugins

Google Drive

Search, read, and upload files instantly

By Google

Add Google Drive in Claude (opens in new tab)

Gmail

Draft replies, summarize threads, & search your inbox

By Google

Add Gmail in Claude (opens in new tab)

Google Calendar

Manage your schedule and coordinate meetings effortlessly

By Google

Add Google Calendar in Claude (opens in new tab)

Microsoft 365

Access SharePoint, OneDrive, Outlook, and Teams directly in Claude

By Anthropic

Add Microsoft 365 in Claude (opens in new tab)

Canva

Auto-connect

Search, create, autofill, and export Canva designs

By Canva

Add Canva in Claude (opens in new tab)

Slack

Auto-connect

Send messages, create canvases, and fetch Slack data

By Slack

Add Slack in Claude (opens in new tab)