Redis Development

Redis development best practices — data structures, query engine, vector search, caching, and performance optimization, plus live lookup of the official redis.io documentation

  • Install in
  • Plugin source View source
  • Installs 2,878

Redis development best practices — data structures, query engine, vector search, caching, and performance optimization

Other plugins

Frontend Design

Frontend design skill for UI/UX implementation

Superpowers

Core skills library for Claude Code: TDD, debugging, collaboration patterns, and proven techniques

Code Review

Automated code review for pull requests using multiple specialized agents with confidence-based scoring

Context7

Upstash Context7 MCP server for up-to-date documentation lookup. Connects to Context7's hosted remote MCP server (https://mcp.context7.com/mcp) — no local Node.js or npx required — to pull version-specific documentation and code examples directly from source repositories into your LLM context. Authenticate with Context7 when prompted.

Code Simplifier

Agent that simplifies and refines code for clarity, consistency, and maintainability while preserving functionality

Playwright

Browser automation and end-to-end testing MCP server by Microsoft. Enables Claude to interact with web pages, take screenshots, fill forms, click elements, and perform automated browser testing workflows.