Redo

Manage returns, analytics and the rest of your Redo store from Claude.

Add to Claude
(opens in new tab)

What’s included

  • RedoConnects to mcp.getredo.com

  • redo-analyticsUse when a Redo merchant asks for numbers about their store, such as return rates, refunds, exchanges, top returned products, trends over time, or a custom report, or wants to save, schedule or export…
  • redo-process-returnUse when a Redo merchant wants to accept, reject, refund, restock, approve, close or reopen a return, or asks why a return can't be processed. Covers finding the return, confirming each item with the…
View all plugins

Small Business

Pre-built small business workflows to help you run and grow your business. Supports a majority of the tools you already use. You approve every step that touches money or customers. Install and then ask Claude to help you get onboarded.

Skills · anthropics/knowledge-work-plugins

Add Small Business in Claude (opens in new tab)

Atlassian

Auto-connect

Search, read and update Jira, Confluence, Bitbucket, Loom and other Atlassian apps with your existing Atlassian permissions.

By Atlassian

Add Atlassian in Claude (opens in new tab)

Shopify

Build, manage, and analyze your Shopify store

By Shopify

Add Shopify in Claude (opens in new tab)

HubSpot

Auto-connect

CRM context for every answer, insight, and action

By HubSpot

Add HubSpot in Claude (opens in new tab)

Linear

Auto-connect

Manage issues, projects & team workflows in Linear

By Linear (Linear Orbit, Inc.)

Add Linear in Claude (opens in new tab)

Asana

Auto-connect

Connect to Asana to coordinate tasks, projects, and goals

By Asana

Add Asana in Claude (opens in new tab)