Redocly

Write, lint and document APIs with Redocly. Skills for Redocly CLI, lint rules and Redocly docs projects, plus live search across the Redocly documentation through the Redocly MCP server.

Add to Claude
(opens in new tab)

What’s included

  • RedoclyConnects to redocly.com

  • recheck-configUse when you create or tune the recheck block and recheck/* presets in redocly.yaml for a project — choose presets, set severities from measured counts, add exceptions, adopt a baseline, and validate…
  • recheck-lintUse when you write or edit Markdown in a project whose redocly.yaml has a recheck block or a recheck/* preset in extends — run redocly recheck on the touched files before you commit them or hand them…
  • redoclySet up, write, preview, and publish documentation with Redocly, and work on existing Redocly projects. Use when the user wants to set up Redocly in a repository, create a docs site, document an API fr…
  • redocly-api-docsUse when adding or changing API reference docs in a Redocly project: rendering an OpenAPI, AsyncAPI, GraphQL, or SOAP (WSDL) description, its URL and place in the sidebar or navbar, code samples, the…
  • redocly-authoringUse when writing or changing content in a Redocly project: adding, moving, or renaming pages, choosing file names and URLs, links and images, page titles and front matter, Markdoc tags such as admonit…
  • redocly-cliRedocly CLI for OpenAPI, AsyncAPI, Arazzo, and Overlay descriptions, and for Markdown docs. Use when the user wants to lint, bundle, split, or join an API description, apply decorators or overlays, bu…
  • redocly-lint-rulesImplement a Redocly CLI lint rule in a user's redocly.yaml or custom plugin for an OpenAPI, AsyncAPI, Arazzo, Overlay, OpenRPC, or GraphQL description. Use when the user wants a convention enforced, a…
View all plugins

Atlassian

Auto-connect

Search, read and update Jira, Confluence, Bitbucket, Loom and other Atlassian apps with your existing Atlassian permissions.

Add Atlassian in Claude (opens in new tab)

Superpowers

Core skills library for Claude Code: TDD, debugging, collaboration patterns, and proven techniques

Add Superpowers in Claude (opens in new tab)

Supabase

Auto-connect

Manage databases, authentication, and storage

Add Supabase in Claude (opens in new tab)

Vercel

Auto-connect

Analyze, debug, and manage projects and deployments

Add Vercel in Claude (opens in new tab)

Linear

Auto-connect

Manage issues, projects & team workflows in Linear

Add Linear in Claude (opens in new tab)

Context7

Up-to-date docs for LLMs and AI code editors

Add Context7 in Claude (opens in new tab)