Referent

Legal AI Native CRM for law firms. Connects Claude to your firm's workspace over MCP: clients, matters, tasks, time tracking, calendar, documents, and billing.

Add to Claude
(opens in new tab)

What’s included

  • ReferentConnects to mcp.referent.law

  • billing-prepAssemble and review a pre-bill in Referent before an invoice goes to a client — collecting unbilled time and disbursements, auditing narratives, flagging write-off candidates, and checking the bill ag…
  • matter-briefGet up to speed on a matter in Referent — status, chronology, upcoming deadlines, recent documents and correspondence, open tasks, and financial position. Use when the user asks what is happening on a…
  • matter-intakeRun new client and new matter intake in Referent — conflicts check, party capture, scope and fee terms, opening the matter, and preparing an engagement letter for the lawyer to sign. Use when the user…
  • time-entryCapture billable time into Referent and write client-ready narratives. Use when the user wants to log time, bill hours, record what they worked on, reconstruct a timesheet from the day's work, or clea…
View all plugins

Small Business

Pre-built small business workflows to help you run and grow your business. Supports a majority of the tools you already use. You approve every step that touches money or customers. Install and then ask Claude to help you get onboarded.

Add Small Business in Claude (opens in new tab)

ClickUp

Auto-connect

Project management & collaboration for teams & agents

Add ClickUp in Claude (opens in new tab)

monday.com

Auto-connect

monday.com project management & CRM for projects, tasks, portfolios, boards, workflows, milestones, dependencies, forms, dashboards, cross-project portfolio status, and critical paths.

Add monday.com in Claude (opens in new tab)

Microsoft 365

Access SharePoint, OneDrive, Outlook, and Teams directly in Claude

Add Microsoft 365 in Claude (opens in new tab)

Slack

Auto-connect

Send messages, create canvases, and fetch Slack data

Add Slack in Claude (opens in new tab)

Atlassian

Auto-connect

Search, read and update Jira, Confluence, Bitbucket, Loom and other Atlassian apps with your existing Atlassian permissions.

Add Atlassian in Claude (opens in new tab)