Regulatory Legal

Watches regulatory feeds, diffs new rules against your policy library, tracks comment deadlines and open gaps, and writes the digest your team reads Monday morning.

Add to Claude
(opens in new tab)

What’s included

  • cold-start-interviewCold-start interview — builds your watchlist, indexes the policy library, and learns your materiality threshold so the monitor surfaces signal instead of noise. Use on fresh install, when reconfigurin…
  • commentsReview open NPRM comment periods, log decisions, track deadlines. Use when an NPRM has a comment window open and you need to surface deadlines, decide whether to file, or record a filing / not-filing…
  • customizeGuided customization of your regulatory practice profile — change one thing without re-running the whole cold-start interview. Adjust watched regulators, policy library index, materiality threshold, g…
  • gap-surfacerReference: shared gap- and comment-tracker framework backing /regulatory-legal:gaps and /regulatory-legal:comments. Tracks open policy gaps with remediation status, ingests gaps from policy-diff, surf…
  • gapsOpen gaps tracker — what's flagged and not yet closed. Use when the user asks "what gaps are open", "gap tracker", "remediation status", or wants to close (--close GAP-ID) or risk-accept (--accept GAP…
  • matter-workspaceManage matter workspaces — create, list, switch, close, or detach the active matter (practice-level). Use when working across multiple clients or matters and you need to keep one engagement's context…

  • reg-change-monitorScheduled agent that checks regulatory feeds and posts a filtered digest. Runs per the cadence in ~/.claude/plugins/config/claude-for-legal/regulatory-legal/CLAUDE.md. Filters by materiality threshold…
View all plugins

Atlassian

Auto-connect

Search, read and update Jira, Confluence, Bitbucket, Loom and other Atlassian apps with your existing Atlassian permissions.

Add Atlassian in Claude (opens in new tab)

Linear

Auto-connect

Manage issues, projects & team workflows in Linear

Add Linear in Claude (opens in new tab)

ClickUp

Auto-connect

Project management & collaboration for teams & agents

Add ClickUp in Claude (opens in new tab)

monday.com

Auto-connect

monday.com project management & CRM for projects, tasks, portfolios, boards, workflows, milestones, dependencies, forms, dashboards, cross-project portfolio status, and critical paths.

Add monday.com in Claude (opens in new tab)

Small Business

Pre-built small business workflows to help you run and grow your business. Supports a majority of the tools you already use. You approve every step that touches money or customers. Install and then ask Claude to help you get onboarded.

Add Small Business in Claude (opens in new tab)

Google Drive

Search, read, and upload files instantly

Add Google Drive in Claude (opens in new tab)