Relativity

Organize Data. Discover the Truth. Act on It.

Add to Claude
(opens in new tab)

Stand up matters, manage workspaces, govern access, and analyze usage in RelativityOne.

Tools

  • relone_connection_status
  • relone_list_clients
  • relone_list_matters
  • relone_create_client
  • relone_edit_client
  • relone_create_matter
  • relone_edit_matter
  • relone_list_users
  • relone_list_groups
  • relone_list_workspace_templates
  • relone_add_user_to_group
  • relone_remove_user_from_group
  • relone_list_user_groups
  • relone_list_group_users
  • relone_list_workspaces
  • relone_get_workspace
  • relone_create_workspace
  • relone_get_workspace_create_job
  • relone_wait_for_workspace_create_job
  • relone_add_workspace_group
  • relone_remove_workspace_group
  • relone_list_workspace_groups
  • relone_edit_workspace
  • relone_list_object_types

Only use plugins from developers you trust. Anthropic does not control which tools developers make available and cannot verify that they will work as intended or that they won’t change.

View all plugins

iManage Work

Governed knowledge. AI ready.

By iManage LLC

Add iManage Work in Claude (opens in new tab)

CoCounsel Legal

Thomson Reuters CoCounsel Legal, in Claude

By Thomson Reuters

Add CoCounsel Legal in Claude (opens in new tab)

Arca FDA, Trials & PubMed

Free biomedical research and regulatory intelligence: FDA guidance, warning letters, drug labels, device approvals & scientific literature, with original-source citations. No account needed.

By Arca

Add Arca FDA, Trials & PubMed in Claude (opens in new tab)

Filevine

Connect Claude to Filevine through the Filevine API to securely access and work with Filevine data and functionality.

By Filevine

Add Filevine in Claude (opens in new tab)

8am MyCase

Connect your MyCase practice data to Claude — look up and update matters, contacts, tasks, time, and billing without leaving your AI workspace.

By 8am

Add 8am MyCase in Claude (opens in new tab)

NetDocuments

Securely access your documents in NetDocuments

By NetDocuments

Add NetDocuments in Claude (opens in new tab)