RelayOrb

Generate RelayOrb gateway configurations, check request reservations against app budgets, and set up local MCP recording.

Add to Claude
(opens in new tab)

What’s included

  • RelayorbConnects to mcp.relayorb.com

  • relayorbSet up RelayOrb model routes, configure app rates and spending limits, diagnose held reservations, and record or replay a local stdio MCP server.
View all plugins

Supabase

Auto-connect

Manage databases, authentication, and storage

Add Supabase in Claude (opens in new tab)

Vercel

Auto-connect

Analyze, debug, and manage projects and deployments

Add Vercel in Claude (opens in new tab)

Cloudflare

Build websites and applications, and manage your Cloudflare account

Add Cloudflare in Claude (opens in new tab)

Datadog

Auto-connect

Debug and resolve issues using Datadog telemetry

Add Datadog in Claude (opens in new tab)

Netlify

Create, deploy, manage, and secure websites on Netlify.

Add Netlify in Claude (opens in new tab)

Atlassian

Auto-connect

Search, read and update Jira, Confluence, Bitbucket, Loom and other Atlassian apps with your existing Atlassian permissions.

Add Atlassian in Claude (opens in new tab)