Remember

Continuous memory for Claude Code: extracts, summarizes, compresses conversations into tiered daily logs.

Continuous memory for Claude Code. This plugin automatically captures your sessions, compresses them through Claude Haiku into tiered daily logs, and reloads context when you start a new session. Claude remembers what you worked on yesterday — the files you changed, decisions you made, and where you left off — without any manual effort.

The memory pipeline works in layers: sessions are extracted and filtered, then summarized by Haiku into daily buffers. Hourly compression consolidates same-day entries, and daily consolidation organizes everything into 7-day "recent" and older "archive" files. On session start, relevant memory is automatically injected into Claude's context. You can also define a persistent identity file so Claude maintains consistent personality and conventions across sessions. Typical cost is less than $0.01 per session save.

The plugin installs SessionStart and PostToolUse hooks that run automatically in the background. It includes a Python-based processing pipeline for extraction, summarization, and consolidation, along with shell scripts for orchestration with built-in locking and cooldowns.

How to use: After installing, the plugin works automatically — sessions are saved and restored via hooks with no manual intervention needed. Use the /remember slash command to create a concise handoff document capturing your current project state, next steps, and important context for the next session. Example prompts: /remember to save a handoff before ending your session, or simply start a new session and Claude will already have context from your previous work.

Other plugins

Frontend Design

Frontend design skill for UI/UX implementation

Superpowers

Core skills library for Claude Code: TDD, debugging, collaboration patterns, and proven techniques

Code Review

Automated code review for pull requests using multiple specialized agents with confidence-based scoring

Context7

Upstash Context7 MCP server for up-to-date documentation lookup. Connects to Context7's hosted remote MCP server (https://mcp.context7.com/mcp) — no local Node.js or npx required — to pull version-specific documentation and code examples directly from source repositories into your LLM context. Authenticate with Context7 when prompted.

Code Simplifier

Agent that simplifies and refines code for clarity, consistency, and maintainability while preserving functionality

Playwright

Browser automation and end-to-end testing MCP server by Microsoft. Enables Claude to interact with web pages, take screenshots, fill forms, click elements, and perform automated browser testing workflows.