Remesh

Research conversations with real people at scale. Design studies, recruit audiences, launch conversations, and explore results without leaving your workflow.

Add to Claude
(opens in new tab)

Remesh is a research platform for structured conversations with hundreds of real participants at once, combining open-ended responses with polls, rankings, and audience segmentation.

The Remesh connector securely links your Remesh workspace so you can work across the full research loop:

Design and launch. Turn a research objective into a discussion guide, build and refine questions, recruit targeted audiences, and schedule conversations.

Analyze and synthesize. Explore results across topics, sentiment, poll statistics, and audience segments. Pull verbatim responses and findings from one or many studies into summaries, briefs, and reports grounded in what participants actually said.

Access is permissioned through your Remesh account, so you only see the workspaces and conversations your account can access. Requires a Remesh subscription.

Tools

  • apply_recruit_audience
  • continue_auto_dg_flow
  • create_conversation
  • create_conversation_messages
  • create_sections
  • delete_message
  • delete_section
  • duplicate_conversation
  • duplicate_message
  • duplicate_section
  • estimate_audience_count
  • export_conversation_data
  • get_analysis_result
  • get_basic_question_info
  • get_basic_segment_info
  • get_conversation
  • get_conversation_messages
  • get_conversation_meta_stats
  • get_correlation_matrix
  • get_crosstab_participant_stats
  • get_message
  • get_quantitative_stats
  • get_relevant_insights
  • get_relevant_responses_and_poll_results

Only use plugins from developers you trust. Anthropic does not control which tools developers make available and cannot verify that they will work as intended or that they won’t change.

View all plugins

Google Cloud BigQuery

BigQuery: Advanced analytical insights for agents

By Google

Add Google Cloud BigQuery in Claude (opens in new tab)

Notion

Auto-connect

Connect your Notion workspace to search, update, and power workflows across tools

By Notion

Add Notion in Claude (opens in new tab)

Supabase

Auto-connect

Manage databases, authentication, and storage

By Supabase

Add Supabase in Claude (opens in new tab)

HubSpot

Auto-connect

CRM context for every answer, insight, and action

By HubSpot

Add HubSpot in Claude (opens in new tab)

Schedule posts, analyze, and manage social media with AI

By Metricool

Add Metricool Social Media Management in Claude (opens in new tab)

Windsor.ai

Instagram, Meta Ads, Google Ads, Google Analytics, Google Search Console, Google Business Profile, YouTube, TikTok, LinkedIn & 350+ sources. Report on them and manage ads and posts.

By Windsor.ai

Add Windsor.ai in Claude (opens in new tab)