Remote.com

Access Remote's HR, payroll, contractor, time-off, and expense tools directly from Claude Code via the Remote MCP server.

Add to Claude
(opens in new tab)

What’s included

  • remote-api-authAuthenticate to the Remote.com REST API and obtain access tokens for an integration. Use when setting up API access, choosing between customer (API token) and partner (OAuth) auth, implementing the fo…
  • remote-api-formsBuild and validate request bodies for Remote.com's dynamic JSON-Schema form endpoints - the schema-first mechanism behind most REST writes. Use when fetching a form schema (GET /v1/countries/{country_…
  • remote-api-integrationBuild integrations that call the Remote.com REST API (developer.remote.com) - global HR/payroll/EOR. Use when finding the right endpoint or scope, reading an endpoint's contract, calling REST endpoint…
  • remote-api-onboarding
  • remote-api-webhooksReceive and verify Remote.com webhooks in an integration. Use when subscribing to events (POST /v1/webhook-callbacks), building a receiver, verifying the X-Remote-Signature HMAC, parsing the flat even…
  • remote-payroll-and-payslipsView payslips, salary history, and payroll breakdowns in Remote for employees and employers. Use when the user mentions payslips, pay stubs, paychecks, salary, net pay, deductions, payroll period, pay…
  • remote-reportingCreate and download reports via tools for employers. Use when asked about reports, reporting library, report builder, payroll reports, exporting report data, CSV/XLS/XLSX downloads, filtered report ru…
  • remote-time-off-workflowSubmit, approve, decline, or cancel time-off requests, check leave balances, and manage public holidays in Remote. Use when the user mentions PTO, vacation, sick days, leave, days off, time-off balanc…
View all plugins

Small Business

Pre-built small business workflows to help you run and grow your business. Supports a majority of the tools you already use. You approve every step that touches money or customers. Install and then ask Claude to help you get onboarded.

Add Small Business in Claude (opens in new tab)

HubSpot

Auto-connect

CRM context for every answer, insight, and action

Add HubSpot in Claude (opens in new tab)

ClickUp

Auto-connect

Project management & collaboration for teams & agents

Add ClickUp in Claude (opens in new tab)

monday.com

Auto-connect

monday.com project management & CRM for projects, tasks, portfolios, boards, workflows, milestones, dependencies, forms, dashboards, cross-project portfolio status, and critical paths.

Add monday.com in Claude (opens in new tab)

Gmail

Draft replies, summarize threads, & search your inbox

Add Gmail in Claude (opens in new tab)

Microsoft 365

Access SharePoint, OneDrive, Outlook, and Teams directly in Claude

Add Microsoft 365 in Claude (opens in new tab)