Remote

Connect any AI to your Remote employment infrastructure

Add to Claude
(opens in new tab)

Remote operates global employment - contracts, payroll, compliance, legal entities, org structure, and time off. Remote MCP gives any AI tool a live, secure connection to that infrastructure. Query workforce data in natural language, build compliance dashboards, plan reorgs, audit contracts, and automate HR workflows.

Tools

  • get_personal_information
  • get_home_address
  • get_emergency_contact
  • get_default_bank_account
  • list_bank_accounts
  • get_employee_personal_info
  • get_payroll_calendar
  • list_employee_payslip_files
  • get_payslip_breakdown
  • list_employee_payroll_outputs
  • get_employee_time_balance
  • get_timeoff_leave_policies_summary
  • list_employee_timeoffs
  • get_employee_timeoff
  • list_paid_timeoff_days
  • list_employee_holidays
  • get_work_calendar
  • list_employee_expenses
  • get_employee_expense_stats
  • list_contractor_invoices
  • get_contractor_invoice
  • list_employee_career_goals
  • list_career_feedback
  • list_employee_documents

Only use plugins from developers you trust. Anthropic does not control which tools developers make available and cannot verify that they will work as intended or that they won’t change.

View all plugins

Small Business

Pre-built small business workflows to help you run and grow your business. Supports a majority of the tools you already use. You approve every step that touches money or customers. Install and then ask Claude to help you get onboarded.

Skills · anthropics/knowledge-work-plugins

Add Small Business in Claude (opens in new tab)

Stripe

Payment processing and financial infrastructure tools

By Stripe

Add Stripe in Claude (opens in new tab)

Retiring January 2027. Send QuickBooks invoices, estimates, payment links; get reports, bills, customers, leads, payroll, benchmarks and loans. Move to Intuit QuickBooks to keep working in Claude.

By Intuit QuickBooks

Add [Retiring] Intuit QuickBooks in Claude (opens in new tab)

Gusto

Query and analyze your Gusto data

By Gusto

Add Gusto in Claude (opens in new tab)

Human Resources

Streamline people operations — recruiting, onboarding, performance reviews, compensation analysis, and policy guidance. Maintain compliance and keep your team running smoothly.

Skills · anthropics/knowledge-work-plugins

Add Human Resources in Claude (opens in new tab)

Deel

Manage your global workforce, right in Claude.

By Deel

Add Deel in Claude (opens in new tab)