Render

Deploy, debug, and monitor applications on Render. Includes skills, an agent, slash commands, a render.yaml validation hook, and the Render MCP server preconfigured over OAuth.

  • Install in
  • Plugin source View source
  • Installs 331

Deploy, debug, and monitor applications on Render. Includes skills, an agent, slash commands, and a render.yaml validation hook.

Other plugins

Frontend Design

Frontend design skill for UI/UX implementation

Superpowers

Core skills library for Claude Code: TDD, debugging, collaboration patterns, and proven techniques

Code Review

Automated code review for pull requests using multiple specialized agents with confidence-based scoring

Context7

Upstash Context7 MCP server for up-to-date documentation lookup. Connects to Context7's hosted remote MCP server (https://mcp.context7.com/mcp) — no local Node.js or npx required — to pull version-specific documentation and code examples directly from source repositories into your LLM context. Authenticate with Context7 when prompted.

Code Simplifier

Agent that simplifies and refines code for clarity, consistency, and maintainability while preserving functionality

Playwright

Browser automation and end-to-end testing MCP server by Microsoft. Enables Claude to interact with web pages, take screenshots, fill forms, click elements, and perform automated browser testing workflows.