Render

Create, deploy, and manage your Render cloud infrastructure with natural language.

Add to Claude
(opens in new tab)

Render's official MCP server lets AI apps and agents manage your Render infrastructure through natural language. Create and deploy web services, static sites, and cron jobs; provision Render Postgres and Key Value instances; trigger and inspect deploys; update environment variables and compute plans; stream logs; analyze performance metrics; and run read-only SQL against your Postgres — all scoped to a workspace you choose. Hosted by Render at https://mcp.render.com/mcp, it connects over OAuth (or a Render API key) and is designed to keep secrets like connection strings out of your AI app's context.

Tools

  • create_cron_job
  • create_key_value
  • create_postgres
  • create_static_site
  • create_web_service
  • get_deploy
  • get_key_value
  • get_metrics
  • get_postgres
  • get_selected_workspace
  • get_service
  • list_deploys
  • list_key_value
  • list_log_label_values
  • list_logs
  • list_postgres_instances
  • list_services
  • list_workspaces
  • query_render_postgres
  • select_workspace
  • trigger_deploy
  • update_cron_job
  • update_environment_variables
  • update_static_site

Only use plugins from developers you trust. Anthropic does not control which tools developers make available and cannot verify that they will work as intended or that they won’t change.

View all plugins

Supabase

Auto-connect

Manage databases, authentication, and storage

By Supabase

Add Supabase in Claude (opens in new tab)

Vercel

Auto-connect

Analyze, debug, and manage projects and deployments

By Vercel

Add Vercel in Claude (opens in new tab)

Netlify

Create, deploy, manage, and secure websites on Netlify.

By Netlify

Add Netlify in Claude (opens in new tab)

Cloudflare

Build websites and applications, and manage your Cloudflare account

By Cloudflare

Add Cloudflare in Claude (opens in new tab)

Datadog

Auto-connect

Debug and resolve issues using Datadog telemetry

By Datadog

Add Datadog in Claude (opens in new tab)

Lovable

Auto-connect

Build, iterate, inspect, and deploy Lovable apps

By Lovable

Add Lovable in Claude (opens in new tab)