Replicant MCP

Android MCP server for AI-assisted Android development. Build APKs, launch emulators, manage devices, automate UI, and analyze logs.

Add to Claude
(opens in new tab)

Replicant MCP provides 14 tools across 6 categories for complete Android development automation. Build and test with Gradle, manage emulators and devices via ADB, automate UI interactions through accessibility services, capture screenshots, and analyze logcat output — all through natural conversation with Claude.

Tools

  • adb-device
  • adb-app
  • adb-logcat
  • adb-shell
  • emulator-device
  • gradle-build
  • gradle-test
  • gradle-list
  • gradle-get-details
  • ui-query
  • ui-action
  • ui-capture
  • cache
  • rtfm

Only use plugins from developers you trust. Anthropic does not control which tools developers make available and cannot verify that they will work as intended or that they won’t change.

View all plugins

Google Drive

Search, read, and upload files instantly

By Google

Add Google Drive in Claude (opens in new tab)

Gmail

Draft replies, summarize threads, & search your inbox

By Google

Add Gmail in Claude (opens in new tab)

Google Calendar

Manage your schedule and coordinate meetings effortlessly

By Google

Add Google Calendar in Claude (opens in new tab)

Microsoft 365

Access SharePoint, OneDrive, Outlook, and Teams directly in Claude

By Anthropic

Add Microsoft 365 in Claude (opens in new tab)

Canva

Auto-connect

Search, create, autofill, and export Canva designs

By Canva

Add Canva in Claude (opens in new tab)

Slack

Auto-connect

Send messages, create canvases, and fetch Slack data

By Slack

Add Slack in Claude (opens in new tab)