Replit

Turn ideas into apps and websites instantly

Add to Claude
(opens in new tab)

Replit's MCP server lets users create, update, and manage full-stack web and mobile applications directly from Claude using natural language. Powered by Replit Agent, it transforms prompts into live, deployed apps — complete with databases, authentication, and custom domains. Users can iterate on their apps conversationally, ask the Agent questions about their project, and access a live preview URL as the app builds. No coding experience required. The server supports OAuth 2.0 authentication and Streamable HTTP transport, integrating seamlessly with Replit's cloud development platform.

Tools

  • create_app_from_prompt
  • resolve_app_by_name
  • update_app_using_prompt
  • ask_question
  • import-claude-design-from-url

Only use plugins from developers you trust. Anthropic does not control which tools developers make available and cannot verify that they will work as intended or that they won’t change.

View all plugins

Lovable

Auto-connect

Build, iterate, inspect, and deploy Lovable apps

By Lovable

Add Lovable in Claude (opens in new tab)

Figma

Auto-connect

Generate diagrams and better code from Figma context

By Figma

Add Figma in Claude (opens in new tab)

Supabase

Auto-connect

Manage databases, authentication, and storage

By Supabase

Add Supabase in Claude (opens in new tab)

Shopify

Build, manage, and analyze your Shopify store

By Shopify

Add Shopify in Claude (opens in new tab)

HubSpot

Auto-connect

CRM context for every answer, insight, and action

By HubSpot

Add HubSpot in Claude (opens in new tab)

Firecrawl

Search and extract web data

By Firecrawl

Add Firecrawl in Claude (opens in new tab)