Reply.io MCP for Claude

Run your Reply.io outreach from Claude: build sequences, manage contacts, approve Jason AI SDR drafts, and track performance.

Add to Claude
(opens in new tab)

Reply MCP connects your Reply.io account to Claude, so you can run outreach without opening the dashboard. Sign in with your Reply account, and Claude works with the same data you already have access to.

What you can do:

- Build sequences from scratch: create them, add email and LinkedIn steps, add A/B variants, set schedules and sending accounts

- Start, pause, and archive sequences, and figure out why one isn't sending

- Add and update contacts and companies, enroll them in sequences, mark them as replied or opted out

- Pull sequence stats and compare performance across sequences

- Read and reply to inbox threads

- Work with Jason AI SDR: approve, reject, or regenerate drafts, and manage playbooks, offers, and knowledge bases

- Manage mailboxes, warm-up, signatures, sending limits, and domain blacklists

- Set up automation triggers, tasks, call settings, and CRM integrations

Claude checks with you before high-impact actions like archiving a sequence or changing its owner, so nothing big happens without your OK.

Tools

  • reply_add_account_note
  • reply_add_blacklist_domains
  • reply_add_contact_note
  • reply_add_contact_to_sequence
  • reply_add_knowledge_base_source
  • reply_add_sequence_steps
  • reply_approve_message
  • reply_archive_sequence
  • reply_assign_email_account_to_sequence
  • reply_assign_email_account_to_sequence_contacts
  • reply_assign_schedule_to_sequence
  • reply_attach_knowledge_base_to_sequence
  • reply_attach_offer_to_sequence
  • reply_attach_playbook_to_sequence
  • reply_blacklist_contact
  • reply_bulk_approve_messages
  • reply_bulk_tag_email_accounts
  • reply_change_contact_owner
  • reply_change_inbox_category
  • reply_change_sequence_owner
  • reply_change_status_in_sequence
  • reply_compare_sequence_performance
  • reply_complete_task
  • reply_connect_email_account_warmup

Only use plugins from developers you trust. Anthropic does not control which tools developers make available and cannot verify that they will work as intended or that they won’t change.

View all plugins

HubSpot

Auto-connect

CRM context for every answer, insight, and action

Add HubSpot in Claude (opens in new tab)

ClickUp

Auto-connect

Project management & collaboration for teams & agents

Add ClickUp in Claude (opens in new tab)

Small Business

Pre-built small business workflows to help you run and grow your business. Supports a majority of the tools you already use. You approve every step that touches money or customers. Install and then ask Claude to help you get onboarded.

Add Small Business in Claude (opens in new tab)

Wispr Flow

Auto-connect

Your meetings, notes, and tasks from Wispr Flow — now native context for Claude.

Add Wispr Flow in Claude (opens in new tab)

Gmail

Draft replies, summarize threads, & search your inbox

Add Gmail in Claude (opens in new tab)

Microsoft 365

Access SharePoint, OneDrive, Outlook, and Teams directly in Claude

Add Microsoft 365 in Claude (opens in new tab)