Reprise

Build product tours & live sales demos

Add to Claude
(opens in new tab)

Inject demo data and capture screens to create interactive product demos. Use your demos live on a call or share externally with an AI-powered avatar tour guide.

Tools

  • clone_debug_errors
  • clone_debug_routes
  • clone_debug_start
  • clone_debug_stop
  • clone_get
  • clone_list
  • clone_path_get
  • clone_request_analyze
  • clone_request_content
  • clone_request_content_write
  • clone_request_get
  • clone_request_search
  • clone_request_set_active
  • clone_session_end
  • clone_snippet_compare_routes
  • clone_snippet_read
  • clone_snippet_write
  • injection_adapter_read
  • injection_adapter_write
  • injection_capture_analyze
  • injection_capture_build
  • injection_capture_inspect
  • injection_dataset_add_sources
  • injection_dataset_create

Only use plugins from developers you trust. Anthropic does not control which tools developers make available and cannot verify that they will work as intended or that they won’t change.

View all plugins

HubSpot

Auto-connect

CRM context for every answer, insight, and action

By HubSpot

Add HubSpot in Claude (opens in new tab)

Apollo.io

Auto-connect

Find leads by hiring and funding signals, enrich contacts, and manage outreach sequences

By Apollo.io

Add Apollo.io in Claude (opens in new tab)

Salesforce - Beta

Sell, serve, and operate at scale with Salesforce.

By Salesforce

Add Salesforce - Beta in Claude (opens in new tab)

Pipedrive

Find deals, update records, manage activities and work with your live CRM data using natural language.

By Pipedrive

Add Pipedrive in Claude (opens in new tab)

Jotform

Create forms, surveys, quizzes & analyze submissions

By Jotform

Add Jotform in Claude (opens in new tab)

Tally

Create beautiful forms

By Tally Forms

Add Tally in Claude (opens in new tab)