Research Report Writer

Ask a question and get a short report with the source beside each figure. Claude takes your links or finds sources, reads the text of the most important PDFs and web pages, shows where they disagree and lists what it could not read.

Add to Claude
(opens in new tab)

What’s included

  • Pagespool for MarkItDownConnects to api.pagespool.com

  • research-reportAnswers a research question with figures and quotes taken from the text of the sources. Use whenever someone asks for a report, briefing, literature review, comparison or fact check, or wants real num…
View all plugins

Google Drive

Search, read, and upload files instantly

Add Google Drive in Claude (opens in new tab)

Microsoft 365

Access SharePoint, OneDrive, Outlook, and Teams directly in Claude

Add Microsoft 365 in Claude (opens in new tab)

Slack

Auto-connect

Send messages, create canvases, and fetch Slack data

Add Slack in Claude (opens in new tab)

Notion

Auto-connect

Connect your Notion workspace to search, update, and power workflows across tools

Add Notion in Claude (opens in new tab)

Atlassian

Auto-connect

Search, read and update Jira, Confluence, Bitbucket, Loom and other Atlassian apps with your existing Atlassian permissions.

Add Atlassian in Claude (opens in new tab)

Vercel

Auto-connect

Analyze, debug, and manage projects and deployments

Add Vercel in Claude (opens in new tab)