Resend

Send and receive emails, build with React Email, follow deliverability best practices

Add to Claude
(opens in new tab)
  • Developer tierVerified plugins come from developers whose identity Anthropic has verified. Learn more. Verified
  • Install in
  • Installs 3,577

Agent skills for working with Resend to send and receive emails — email API integration, agent inbox, CLI, React Email components, and deliverability best practices. Includes the Resend MCP server.

What’s included

  • agent-email-inboxUse when building any system where email content triggers actions — AI agent inboxes, automated support handlers, email-to-task pipelines, or any workflow processing untrusted inbound email. Always us…
  • email-best-practicesUse when building email features, emails going to spam, high bounce rates, setting up SPF/DKIM/DMARC authentication, implementing email capture, ensuring compliance (CAN-SPAM, GDPR, CASL), handling we…
  • react-emailUse when building HTML email templates with React components, adding a visual email editor to an application using the React Email visual editor, rendering emails to HTML, or sending emails with Resen…
  • resendUse when working with the Resend email API — sending transactional emails (single or batch), receiving inbound emails via webhooks, managing email templates, tracking delivery events, managing domains…
  • resend-cliOperate the Resend platform from the terminal — send emails (including React Email .tsx templates via --react-email), manage domains, contacts, broadcasts, templates, webhooks, API keys, logs, automat…
View all plugins

Small Business

Pre-built small business workflows to help you run and grow your business. Supports a majority of the tools you already use. You approve every step that touches money or customers. Install and then ask Claude to help you get onboarded.

Add Small Business in Claude (opens in new tab)

Gmail

Draft replies, summarize threads, & search your inbox

Add Gmail in Claude (opens in new tab)

Microsoft 365

Access SharePoint, OneDrive, Outlook, and Teams directly in Claude

Add Microsoft 365 in Claude (opens in new tab)

Slack

Auto-connect

Send messages, create canvases, and fetch Slack data

Add Slack in Claude (opens in new tab)

ClickUp

Auto-connect

Project management & collaboration for teams & agents

Add ClickUp in Claude (opens in new tab)

Productivity

Manage tasks, plan your day, and build up memory of important context about your work. Syncs with your calendar, email, and chat to keep everything organized and on track.

Add Productivity in Claude (opens in new tab)