Resend

Email for developers. The best way to reach humans instead of spam folders. Deliver transactional and marketing emails at scale.

Add to Claude
(opens in new tab)

Resend's connector MCP server gives your AI agent native access to the full Resend platform through a single integration. You can manage all aspects of your email infrastructure using natural language.

Emails: Send, list, get, cancel, update, and batch send emails. Supports HTML, plain text, attachments (local file, URL, or base64), CC/BCC, reply-to, scheduling, tags, and topic-based sending.

Received Emails: List and read inbound emails. List and download received email attachments.

Templates: Create, list, get, update, publish, duplicate, and remove email templates. Supports composing template content and {{{VARIABLE}}} placeholders.

Contacts: Create, list, get, update, and remove contacts. Manage segment memberships, topic subscriptions, and CSV contact imports. Supports custom contact properties.

Broadcasts: Create, send, list, get, update, and remove broadcast campaigns. Supports scheduling, personalization placeholders, and preview text.

Automations: Create, list, get, update, and remove automations. Review the runs of an automation.

Events: Send events to trigger automations for a contact. Create, update, and remove event definitions.

Domains: Create, list, get, update, remove, and verify sender domains. Configure tracking, TLS, and sending/receiving capabilities. Create and verify domain claims.

Segments: Create, list, get, and remove audience segments.

Topics: Create, list, get, update, and remove subscription topics.

Contact Properties: Create, list, get, update, and remove custom contact attributes.

API Keys: Create, list, and remove API keys.

Webhooks: Create, list, get, update, and remove webhooks for event notifications.

Logs: List and inspect API request logs, including full request and response bodies.

Editor: Connect to (and disconnect from) the visual editor in the Resend dashboard, and read a draft's content while collaborating on broadcasts and templates.

Tools

  • add-contact-to-segment
  • cancel-email
  • compose-broadcast
  • compose-template
  • connect-to-editor
  • create-api-key
  • create-automation
  • create-broadcast
  • create-contact
  • create-contact-import
  • create-contact-property
  • create-domain
  • create-domain-claim
  • create-segment
  • create-template
  • create-topic
  • create-webhook
  • disconnect-from-editor
  • duplicate-template
  • get-automation
  • get-automation-runs
  • get-broadcast
  • get-contact
  • get-contact-import

Only use plugins from developers you trust. Anthropic does not control which tools developers make available and cannot verify that they will work as intended or that they won’t change.

View all plugins

Supabase

Auto-connect

Manage databases, authentication, and storage

By Supabase

Add Supabase in Claude (opens in new tab)

Vercel

Auto-connect

Analyze, debug, and manage projects and deployments

By Vercel

Add Vercel in Claude (opens in new tab)

Small Business

Pre-built small business workflows to help you run and grow your business. Supports a majority of the tools you already use. You approve every step that touches money or customers. Install and then ask Claude to help you get onboarded.

Skills · anthropics/knowledge-work-plugins

Add Small Business in Claude (opens in new tab)

Datadog

Auto-connect

Debug and resolve issues using Datadog telemetry

By Datadog

Add Datadog in Claude (opens in new tab)

Sentry

Search, query, and debug errors intelligently

By Sentry.io

Add Sentry in Claude (opens in new tab)

Gmail

Draft replies, summarize threads, & search your inbox

By Google

Add Gmail in Claude (opens in new tab)