Resolume Arena MCP Server

Control Resolume Arena using natural language

Add to Claude
(opens in new tab)

The official Resolume MCP server lets AI assistants control Arena in real time. Use it to build and manage your compositions. You can load sources, apply or remove effects. Add and remove layers, columns, groups — all through natural language. Requires Resolume Arena 7.26+

View all plugins

Google Drive

Search, read, and upload files instantly

Add Google Drive in Claude (opens in new tab)

Gmail

Draft replies, summarize threads, & search your inbox

Add Gmail in Claude (opens in new tab)

Google Calendar

Manage your schedule and coordinate meetings effortlessly

Add Google Calendar in Claude (opens in new tab)

Microsoft 365

Access SharePoint, OneDrive, Outlook, and Teams directly in Claude

Add Microsoft 365 in Claude (opens in new tab)

Canva

Auto-connect

Search, create, autofill, and export Canva designs

Add Canva in Claude (opens in new tab)

Slack

Auto-connect

Send messages, create canvases, and fetch Slack data

Add Slack in Claude (opens in new tab)