Resolume Wire MCP Server

Control Resolume Wire using natural language

Add to Claude
(opens in new tab)

The official Resolume MCP server lets AI assistants control Wire in real time. Use it to build and manage your node-based patches through natural language. Requires Resolume Wire 7.26+

View all plugins

Google Drive

Search, read, and upload files instantly

By Google

Add Google Drive in Claude (opens in new tab)

Gmail

Draft replies, summarize threads, & search your inbox

By Google

Add Gmail in Claude (opens in new tab)

Google Calendar

Manage your schedule and coordinate meetings effortlessly

By Google

Add Google Calendar in Claude (opens in new tab)

Microsoft 365

Access SharePoint, OneDrive, Outlook, and Teams directly in Claude

By Anthropic

Add Microsoft 365 in Claude (opens in new tab)

Canva

Auto-connect

Search, create, autofill, and export Canva designs

By Canva

Add Canva in Claude (opens in new tab)

Slack

Auto-connect

Send messages, create canvases, and fetch Slack data

By Slack

Add Slack in Claude (opens in new tab)