Restream

Create and manage live streams on 30+ destinations

Add to Claude
(opens in new tab)

Schedule, broadcast, and manage live streams across 30+ platforms like YouTube, X, LinkedIn, and Twitch — directly from Claude. Turn event recordings, stored videos, or public video URLs into shareable clips, browse generated clips, and download them. Read viewer chat messages and download the full chat history from past broadcasts. Make Restream a native part of your AI workflow — an AI-powered streaming agent that gets you live everywhere with less clicking.

Tools

  • check_channel_api_access
  • check_event_channels_activation
  • create_event
  • create_user_clip_download
  • create_user_clips_project
  • edit_event
  • edit_event_destination
  • enable_event_external_scheduled_broadcasts
  • get_current_user
  • get_event
  • get_event_analytics_messages
  • get_event_analytics_viewers
  • get_event_chat_history_download_url
  • get_event_transcript
  • get_recording_download_url
  • get_user_clips_project_details
  • list_channels
  • list_event_chat_messages
  • list_event_destinations
  • list_event_transcriptions
  • list_user_clips_projects
  • list_user_events
  • list_user_recordings
  • list_user_storage_files

Only use plugins from developers you trust. Anthropic does not control which tools developers make available and cannot verify that they will work as intended or that they won’t change.

View all plugins

Canva

Auto-connect

Search, create, autofill, and export Canva designs

By Canva

Add Canva in Claude (opens in new tab)

Figma

Auto-connect

Generate diagrams and better code from Figma context

By Figma

Add Figma in Claude (opens in new tab)

vidIQ

Research and create for YouTube, Instagram & TikTok

By vidIQ

Add vidIQ in Claude (opens in new tab)

HubSpot

Auto-connect

CRM context for every answer, insight, and action

By HubSpot

Add HubSpot in Claude (opens in new tab)

Adobe

Design, combine, and edit with Adobe pro tools

By Adobe Inc.

Add Adobe in Claude (opens in new tab)

ClickUp

Auto-connect

Project management & collaboration for teams & agents

By ClickUp

Add ClickUp in Claude (opens in new tab)