Resy

Find and book restaurants instantly

Add to Claude
(opens in new tab)

Resy makes it easy to discover and book restaurant reservations across the United States. Just share what you're looking for, and instantly browse top restaurants, check real-time availability, and secure a table in seconds. Whether it's a last-minute dinner or a special night out, Resy helps you get a seat at the places you love.

View all plugins

Google Calendar

Manage your schedule and coordinate meetings effortlessly

By Google

Add Google Calendar in Claude (opens in new tab)

Microsoft 365

Access SharePoint, OneDrive, Outlook, and Teams directly in Claude

By Anthropic

Add Microsoft 365 in Claude (opens in new tab)

Wispr Flow

Auto-connect

Your meetings, notes, and tasks from Wispr Flow — now native context for Claude.

By Wispr Flow

Add Wispr Flow in Claude (opens in new tab)

Calendly

Manage scheduling and access meeting recaps

By Calendly

Add Calendly in Claude (opens in new tab)

Superhuman Mail

Auto-connect

The best email & calendar assistant for Gmail & Outlook

By Superhuman Mail

Add Superhuman Mail in Claude (opens in new tab)

Instacart

Groceries and more delivered as fast as 30 minutes

By Instacart

Add Instacart in Claude (opens in new tab)