Retool

Build production apps and manage Retool with AI agents

Add to Claude
(opens in new tab)

Connect Claude directly to your Retool workspace. Manage users, configure resources, and run admin operations directly from Claude Chat or Code.

Tools

  • retool_list_resources
  • retool_get_resource
  • retool_get_resource_typescript_definitions
  • retool_execute_resource_typescript
  • retool_generate_react_app
  • retool_list_workflows
  • retool_get_organization
  • retool_get_workflow
  • retool_list_folders
  • retool_get_environment
  • retool_list_environments
  • retool_delete_workflow
  • retool_get_folder
  • retool_create_user_invite
  • retool_list_user_invites
  • retool_get_app
  • retool_delete_user_invite
  • retool_list_apps
  • retool_get_user
  • retool_delete_user_invite_attribute
  • retool_get_user_invite
  • retool_list_users
  • retool_set_user_invite_attribute

Only use plugins from developers you trust. Anthropic does not control which tools developers make available and cannot verify that they will work as intended or that they won’t change.

View all plugins

Supabase

Auto-connect

Manage databases, authentication, and storage

By Supabase

Add Supabase in Claude (opens in new tab)

Cloudflare

Build websites and applications, and manage your Cloudflare account

By Cloudflare

Add Cloudflare in Claude (opens in new tab)

Atlassian

Auto-connect

Search, read and update Jira, Confluence, Bitbucket, Loom and other Atlassian apps with your existing Atlassian permissions.

By Atlassian

Add Atlassian in Claude (opens in new tab)

Figma

Auto-connect

Generate diagrams and better code from Figma context

By Figma

Add Figma in Claude (opens in new tab)

Vercel

Auto-connect

Analyze, debug, and manage projects and deployments

By Vercel

Add Vercel in Claude (opens in new tab)

Linear

Auto-connect

Manage issues, projects & team workflows in Linear

By Linear (Linear Orbit, Inc.)

Add Linear in Claude (opens in new tab)