Revax

MCP for Revax's tax research platform with cited answers across 30+ juristictions.

Add to Claude
(opens in new tab)

Revax is an AI tax research assistant for accountants and professional tax advisers. Ask any tax, accounting-compliance, or HMRC-related question — VAT, income tax, corporation tax, CGT, IHT, payroll and NIC, stamp duty, R&D relief, self-assessment, or tax procedure — and get a fully researched answer grounded in authoritative sources and your firm's own knowledge base, with citations to the underlying legislation, case law, and guidance. Core coverage is UK tax, with support for additional jurisdictions including Ireland, the US, Australia, Canada, and New Zealand. Alongside full research, Revax offers fast document search across the connected knowledge base, retrieval of cited passages so you can verify every claim, and access to your own past research conversations.

Tools

  • get_conversation
  • get_excerpt
  • get_research_progress
  • list_my_projects
  • research
  • search_documents
  • search_my_conversations

Only use plugins from developers you trust. Anthropic does not control which tools developers make available and cannot verify that they will work as intended or that they won’t change.

View all plugins

DocSend

Manage data rooms, track engagement, and move deals forward with Dropbox DocSend in Claude

By Dropbox DocSend

Add DocSend in Claude (opens in new tab)

Airwallex

Manage global finances

By Airwallex

Add Airwallex in Claude (opens in new tab)

Zoho Sign

Zoho Sign MCP Server lets AI assistants manage document signing workflows using natural language.

By Zoho Corporation

Add Zoho Sign in Claude (opens in new tab)

Papermark

Manage your data rooms and tracked documents from Claude

By Papermark

Add Papermark in Claude (opens in new tab)

Intralinks DealCentre AI

AI-powered access to DealCentre AI data rooms for M&A due diligence

By SS&C Intralinks

Add Intralinks DealCentre AI in Claude (opens in new tab)

PaperOffice

Built for companies. Ready for AI agents. The headless DMS for Claude: search, read, extract, approve, send for signing and archive documents in your own account, with your permissions.

By PaperOffice

Add PaperOffice in Claude (opens in new tab)