Revealed

Always-on sales intelligence for healthcare

Add to Claude
(opens in new tab)

Revealed is an always-on account intelligence layer for commercial teams selling into healthcare and life sciences. Connect it to Claude and pull your buying-group map, the latest change signals on your target accounts and the people in them, and ranked next-best-action recommendations — without leaving your workspace. Sales, Marketing, and RevOps teams use it to run daily triage, prep for meetings, prioritize accounts, and ground outreach in a real, recent signal. The connector is read-only: it surfaces account and signal data from Revealed into Claude and never writes back to Revealed or touches your CRM, email, or calendar. Access is scoped to your own Revealed workspace and account book. Requires a Revealed account.

Tools

  • get_account
  • get_account_brief
  • get_company_signal
  • get_company_signals_by_tag
  • get_person
  • list_accounts
  • list_people
  • list_personas
  • list_tracked_signals
  • mcp_status
  • plan_usage
  • recent_changes
  • recommended_actions
  • top_actions

Only use plugins from developers you trust. Anthropic does not control which tools developers make available and cannot verify that they will work as intended or that they won’t change.

View all plugins

HubSpot

Auto-connect

CRM context for every answer, insight, and action

By HubSpot

Add HubSpot in Claude (opens in new tab)

Apollo.io

Auto-connect

Find leads by hiring and funding signals, enrich contacts, and manage outreach sequences

By Apollo.io

Add Apollo.io in Claude (opens in new tab)

Shopify

Build, manage, and analyze your Shopify store

By Shopify

Add Shopify in Claude (opens in new tab)

monday.com

Auto-connect

monday.com project management & CRM for projects, tasks, portfolios, boards, workflows, milestones, dependencies, forms, dashboards, cross-project portfolio status, and critical paths.

By monday.com

Add monday.com in Claude (opens in new tab)

Retiring January 2027. Send QuickBooks invoices, estimates, payment links; get reports, bills, customers, leads, payroll, benchmarks and loans. Move to Intuit QuickBooks to keep working in Claude.

By Intuit QuickBooks

Add [Retiring] Intuit QuickBooks in Claude (opens in new tab)

Salesforce - Beta

Sell, serve, and operate at scale with Salesforce.

By Salesforce

Add Salesforce - Beta in Claude (opens in new tab)