RevenueCat

Set up RevenueCat, integrate it, and access data.

  • Install in
  • Plugin source View source
  • Installs 3,381

Manage your RevenueCat in-app purchase backend directly from Claude Code. This plugin connects to the RevenueCat MCP server via OAuth, giving you full control over projects, apps, products, entitlements, offerings, and webhooks without leaving your development workflow. It supports iOS, Android, and Web platforms.

The plugin includes four slash commands: /rc:status gives a quick overview of your project configuration with counts and health indicators for apps, products, entitlements, and offerings; /rc:create-app walks you through setting up an iOS or Android app with store credentials and SDK code snippets; /rc:create-product guides you through creating subscriptions, consumables, or one-time purchases; and /rc:apikey retrieves your public SDK keys with ready-to-use Swift, Kotlin, or JavaScript code.

Three specialized agents handle more involved tasks. The Project Bootstrap agent automates full project setup from scratch — tell it your platforms and monetization model, and it creates apps, products, entitlements, and offerings in the correct dependency order. The Troubleshooting agent systematically diagnoses subscription and purchase issues, checking product configuration, entitlement wiring, webhook setup, and platform-specific gotchas like iOS 18.x StoreKit bugs. The Paywall Builder agent creates styled paywalls integrated with your app's design system.

How to use: Try prompts like /rc:status to see your project overview, /rc:create-app ios com.myapp.bundle to set up an iOS app, /rc:create-product subscription monthly to create a monthly subscription, or ask "help me set up RevenueCat from scratch" to launch the bootstrap agent. For debugging, say "my users can't restore purchases on Android" to engage the troubleshooting agent.

Other plugins

Frontend Design

Frontend design skill for UI/UX implementation

Superpowers

Core skills library for Claude Code: TDD, debugging, collaboration patterns, and proven techniques

Code Review

Automated code review for pull requests using multiple specialized agents with confidence-based scoring

Context7

Upstash Context7 MCP server for up-to-date documentation lookup. Connects to Context7's hosted remote MCP server (https://mcp.context7.com/mcp) — no local Node.js or npx required — to pull version-specific documentation and code examples directly from source repositories into your LLM context. Authenticate with Context7 when prompted.

Code Simplifier

Agent that simplifies and refines code for clarity, consistency, and maintainability while preserving functionality

Playwright

Browser automation and end-to-end testing MCP server by Microsoft. Enables Claude to interact with web pages, take screenshots, fill forms, click elements, and perform automated browser testing workflows.