Review Replies for Etsy

Write replies to Etsy reviews in your own voice. Claude reads your recent reviews, drafts a polite answer for each one, helps with bad reviews, and shows what buyers praise or complain about most.

Add to Claude
(opens in new tab)

What’s included

  • MakeboxConnects to mcp.makebox.ai

  • buyer-follow-upsShow which Etsy buyers are due a message, such as a thank-you, shipping note or review request, with the text ready to send. Use when a seller wants to follow up on orders, thank buyers, ask for revie…
  • handle-bad-reviewAnswer a negative or unfair Etsy review calmly, with a public reply and a private message to the buyer. Use when a seller got a 1, 2 or 3 star review, is upset about a review, or asks how to respond t…
  • reply-to-reviewsDraft public replies to Etsy reviews in the seller's voice and the buyer's language. Use when a seller wants to answer, respond to or thank for reviews, or asks for a reply to a pasted review.
  • review-patternsSummarize Etsy reviews: what buyers praise, what they complain about, and what to fix in the listing or packing. Use when a seller asks what customers say, wants review insights, common complaints, or…
  • use-reviews-in-listingUse what buyers say in Etsy reviews to improve a listing: answer common questions, fix unclear facts and use buyers' own words. Use when a seller wants to turn reviews into better descriptions, FAQs o…
View all plugins

HubSpot

Auto-connect

CRM context for every answer, insight, and action

Add HubSpot in Claude (opens in new tab)

Shopify

Build, manage, and analyze your Shopify store

Add Shopify in Claude (opens in new tab)

monday.com

Auto-connect

monday.com project management & CRM for projects, tasks, portfolios, boards, workflows, milestones, dependencies, forms, dashboards, cross-project portfolio status, and critical paths.

Add monday.com in Claude (opens in new tab)

Small Business

Pre-built small business workflows to help you run and grow your business. Supports a majority of the tools you already use. You approve every step that touches money or customers. Install and then ask Claude to help you get onboarded.

Add Small Business in Claude (opens in new tab)

Atlassian

Auto-connect

Search, read and update Jira, Confluence, Bitbucket, Loom and other Atlassian apps with your existing Atlassian permissions.

Add Atlassian in Claude (opens in new tab)

Linear

Auto-connect

Manage issues, projects & team workflows in Linear

Add Linear in Claude (opens in new tab)