Revnu

Your AI growth agent for GTM: marketing, sales, SEO, AI search, content, ads and launches

Add to Claude
(opens in new tab)

The Revnu connector lets Claude hand go-to-market work to Revnu, an AI growth agent that works like a growth hire or a marketing team for your business. Ask in plain words, like "get us more customers" or "why aren't signups growing?", and Revnu picks up the job with its own memory of your company, your ICP and what has worked before.

Claude can delegate GTM, marketing and sales work: growth and marketing strategy, positioning, messaging and pricing, market and competitor research, researching potential customers, SEO and content marketing, AEO and GEO so you get cited in ChatGPT, Claude and Google AI answers, blog and social media posts, Google and Meta ad campaigns, product launches, and follow-ups, retention and upsell with your existing customers. Revnu does the work and reports back in the conversation.

Claude can also read your account: browse leads, pipeline and results, see what's waiting for your review, and list, pause or delete existing workflows.

Anything to publish, post, launch or send goes to your review queue, and you approve each item yourself in the Revnu app inside Claude.

Tools

  • agent_message_status
  • agent_status
  • agent_thread
  • ask_revnu
  • blocklist_add
  • blocklist_list
  • blocklist_remove
  • customer_sync
  • lead_get
  • lead_note_add
  • lead_update
  • leads_list
  • results_get
  • review_answer
  • review_dismiss
  • review_get
  • review_list
  • review_request_changes
  • review_search
  • review_send
  • review_snooze
  • whoami
  • workflow_delete
  • workflow_pause

Only use plugins from developers you trust. Anthropic does not control which tools developers make available and cannot verify that they will work as intended or that they won’t change.

View all plugins

Atlassian

Auto-connect

Search, read and update Jira, Confluence, Bitbucket, Loom and other Atlassian apps with your existing Atlassian permissions.

By Atlassian

Add Atlassian in Claude (opens in new tab)

HubSpot

Auto-connect

CRM context for every answer, insight, and action

By HubSpot

Add HubSpot in Claude (opens in new tab)

Linear

Auto-connect

Manage issues, projects & team workflows in Linear

By Linear (Linear Orbit, Inc.)

Add Linear in Claude (opens in new tab)

Wispr Flow

Auto-connect

Your meetings, notes, and tasks from Wispr Flow — now native context for Claude.

By Wispr Flow

Add Wispr Flow in Claude (opens in new tab)

Notion

Auto-connect

Connect your Notion workspace to search, update, and power workflows across tools

By Notion

Add Notion in Claude (opens in new tab)

Supabase

Auto-connect

Manage databases, authentication, and storage

By Supabase

Add Supabase in Claude (opens in new tab)