Revolut X

Check balances, view orders, analyze markets, and backtest trading strategies on Revolut X. All through natural language in Claude.

Add to Claude
(opens in new tab)
  • Developer tierVerified plugins come from developers whose identity Anthropic has verified. Learn more. Verified
  • Made by Revolut LTD.

Check balances, view orders, analyze markets, and backtest trading strategies on Revolut X. All through natural language in Claude.

Tools

  • get_instructions
  • get_trading_setup
  • generate_keypair
  • configure_api_key
  • get_cli_install_command
  • check_auth_status
  • get_balances
  • get_currencies
  • get_currency_pairs
  • get_order_book
  • get_tickers
  • get_candles
  • get_public_trades
  • get_active_orders
  • get_historical_orders
  • get_order_fills
  • grid_backtest
  • grid_optimize
  • get_order_by_id
  • list_kb_articles
  • search_kb

Only use plugins from developers you trust. Anthropic does not control which tools developers make available and cannot verify that they will work as intended or that they won’t change.

View all plugins

Google Drive

Search, read, and upload files instantly

By Google

Add Google Drive in Claude (opens in new tab)

Gmail

Draft replies, summarize threads, & search your inbox

By Google

Add Gmail in Claude (opens in new tab)

Google Calendar

Manage your schedule and coordinate meetings effortlessly

By Google

Add Google Calendar in Claude (opens in new tab)

Microsoft 365

Access SharePoint, OneDrive, Outlook, and Teams directly in Claude

By Anthropic

Add Microsoft 365 in Claude (opens in new tab)

Canva

Auto-connect

Search, create, autofill, and export Canva designs

By Canva

Add Canva in Claude (opens in new tab)

Slack

Auto-connect

Send messages, create canvases, and fetch Slack data

By Slack

Add Slack in Claude (opens in new tab)