Revolut X

Manage your crypto portfolio

Add to Claude
(opens in new tab)

Revolut X helps Claude look up the signed-in user's exchange balances and working/finished orders, inspect a single order and its fills, and read live market catalog, tickers, candles, order-book depth, and public trades. It does not place, replace, or cancel orders.

Tools

  • revx_get_balances
  • revx_get_active_orders
  • revx_get_historical_orders
  • revx_get_order
  • revx_get_order_fills
  • revx_get_transactions
  • revx_get_transaction
  • revx_get_currencies
  • revx_get_pairs
  • revx_get_tickers
  • revx_get_candles
  • revx_get_order_book
  • revx_get_all_trades
  • revx_get_sub_accounts
  • revx_get_trading_volume

Only use plugins from developers you trust. Anthropic does not control which tools developers make available and cannot verify that they will work as intended or that they won’t change.

View all plugins

Intuit QuickBooks

Categorize bank transactions, reconcile accounts, send invoices, and run reports with QuickBooks in Claude.

Add Intuit QuickBooks in Claude (opens in new tab)

Intuit Accountant Suite

Beta

Categorize, reconcile, close and report on QuickBooks client books, built for accounting and bookkeeping firms.

Add Intuit Accountant Suite in Claude (opens in new tab)

Pennylane

Ask Claude about your Pennylane data: invoices, bank transactions, ledger, financial statements and VAT, read-only.

Add Pennylane in Claude (opens in new tab)

AnythingMCP

Connect Claude to SAP, weclapp, DATEV, Odoo, Etsy, Shopware, Billbee, Sendcloud, Deutsche Bahn, Telegram, Bundesbank & 180+ business APIs — or turn any REST, SOAP, GraphQL or SQL API into MCP tools.

Add AnythingMCP in Claude (opens in new tab)

Gemini

Connect AI assistants to live crypto markets, prediction markets, your trading accounts, all through our secure read-only plugin

Add Gemini in Claude (opens in new tab)

etoro

etoro. Where Our Collective Intelligence Meets Your Claude

Add etoro in Claude (opens in new tab)