Revvity Signals AI

Natural language access to Signals electronic notebook

Add to Claude
(opens in new tab)

Connect Claude.AI assistants to the Revvity Signals scientific intelligence platform. The Signals AI MCP Server combines foundation-model reasoning with trusted scientific intelligence from Signals, ChemDraw, BioDesign and related scientific systems, enabling natural-language interaction with experiments, compounds, sequences, materials and scientific results. Go beyond search to generate insights, summaries, reports, comparisons and recommendations grounded in trusted scientific data, provenance and workflow context, turning information into understanding, decisions and action.

Tools

  • Revvity Signals AI Connector

Only use plugins from developers you trust. Anthropic does not control which tools developers make available and cannot verify that they will work as intended or that they won’t change.

View all plugins

PubMed

Search biomedical literature from PubMed

Add PubMed in Claude (opens in new tab)

athletedata

Connect Garmin, WHOOP, Oura, Apple Health and 40+ apps so Claude can analyse your training, sleep and HRV and send workouts straight to your watch.

Add athletedata in Claude (opens in new tab)

OpenAlex

Search 250M+ research papers, citations and authors

Add OpenAlex in Claude (opens in new tab)

Hevy

Hevy is a mobile app for tracking gym workouts. Analyse your workouts, build programs and save them to Hevy.

Add Hevy in Claude (opens in new tab)

Arca FDA, Trials & PubMed

Free biomedical research and regulatory intelligence: FDA guidance, warning letters, drug labels, device approvals & scientific literature, with original-source citations. No account needed.

Add Arca FDA, Trials & PubMed in Claude (opens in new tab)

IHME GBD

Explore IHME Global Burden of Disease data: causes of death, disease burden, and risk factors worldwide.

Add IHME GBD in Claude (opens in new tab)