Revyl

Browse Revyl Atlas, your team's shared record of how your app behaves, and run live iOS and Android cloud devices from Claude.

Add to Claude
(opens in new tab)

Revyl Atlas is your team's shared record of how your software actually behaves, built from what agents and people run on real devices. Connect Revyl to list your organization's apps and their latest builds, open the Atlas map of an app's screens and flows, check which device sessions are running, start and stop live iOS and Android cloud devices, and capture screenshots of a running device to check a change.

Sign in with your Revyl account and choose the organization to connect; no API key or local install is needed. Starting a device uses your organization's device time, so Claude starts one only when you ask. Building apps and running tests stay in the Revyl CLI.

Tools

  • list_apps
  • list_device_sessions
  • open_revyl_workspace
  • screenshot
  • start_device_session
  • stop_device_session

Only use plugins from developers you trust. Anthropic does not control which tools developers make available and cannot verify that they will work as intended or that they won’t change.

View all plugins

Atlassian

Auto-connect

Search, read and update Jira, Confluence, Bitbucket, Loom and other Atlassian apps with your existing Atlassian permissions.

By Atlassian

Add Atlassian in Claude (opens in new tab)

Supabase

Auto-connect

Manage databases, authentication, and storage

By Supabase

Add Supabase in Claude (opens in new tab)

Vercel

Auto-connect

Analyze, debug, and manage projects and deployments

By Vercel

Add Vercel in Claude (opens in new tab)

Linear

Auto-connect

Manage issues, projects & team workflows in Linear

By Linear (Linear Orbit, Inc.)

Add Linear in Claude (opens in new tab)

Context7

Up-to-date docs for LLMs and AI code editors

By Context7

Add Context7 in Claude (opens in new tab)

Cloudflare

Build websites and applications, and manage your Cloudflare account

By Cloudflare

Add Cloudflare in Claude (opens in new tab)