Rhizome AI

Answer any FDA, EMA, or other HA question with exact, page-level citations and exhaustive research

Add to Claude
(opens in new tab)

Rhizome is an AI Regulatory Coworker that researches comprehensively to answer based on facts it can directly tie to >130 indexed health authority databases.

Customers use it to:

- Build regulatory strategies

- Understand clinical expectations

- Keep an eye on competitive intel

- Write and review HA-facing documents

Our datasets cover:

- FDA: drug, biologic and device approvals (Drugs@FDA, Purple Book, Orange Book, 510(k)/De Novo, PMA), DailyMed labels, guidance (incl. product-specific), advisory committees, CRLs, warning and untitled letters, 483s and inspections, recalls, orphan designations, clinical trials, CFR and Federal Register

- EMA and EU: EPARs, guidelines, committee documents, orphan and PIP decisions, CTIS and EU CTR trials, EudraLex, MDCG guidance, EUDAMED

- UK MHRA, Health Canada, Swissmedic, TGA and BfArM/PEI (Germany): approvals, assessment reports, guidance, regulations, clinical trials

- International standards: ICH, IMDRF, PIC/S, ISO and GHWP

- US market access: CMS coverage decisions, HCPCS codes and Part B drug pricing

- Competitive context: SEC filings, patents and PTAB decisions, PubMed, and RAPS/DIA news

Enterprise accounts can also search 50+ more databases, all translated to English:

- Japan PMDA: reviews, guidance, the Japanese Pharmacopoeia, jRCT/UMIN trials

- China NMPA/CDE: product reviews, CDE acceptances, guidance, regulations, announcements, consultations, clinical trials (incl. ChiCTR), human genetic resources rules

- South Korea MFDS: reviews, drug/biologic/device regulations, guidance, notifications, clinical trials

- Brazil ANVISA: guidance, legislation, clinical research guidance and CONEP resolutions

- Taiwan TFDA/CDE: guidance, announcements, drug safety communications, regulatory notices and drug/device laws

- More: Argentina ANMAT, India CDSCO, South Africa SAHPRA, Saudi SFDA, Türkiye TİTCK, Israel MoH and UAE EDE

- FDA adverse events: FAERS and MAUDE

- Health Canada: clinical study reports (PRCI)

Tools

  • rhizome_conversation_message
  • rhizome_conversation_wait
  • rhizome_conversation_read
  • rhizome_conversation_list
  • get_rhizome_conversation
  • rhizome_document_read
  • rhizome_search
  • rhizome_dataset_list
  • rhizome_conversation_display
  • rhizome_conversation_stop

Only use plugins from developers you trust. Anthropic does not control which tools developers make available and cannot verify that they will work as intended or that they won’t change.

View all plugins

Vercel

Auto-connect

Analyze, debug, and manage projects and deployments

By Vercel

Add Vercel in Claude (opens in new tab)

PubMed

Search biomedical literature from PubMed

By Anthropic

Add PubMed in Claude (opens in new tab)

Context7

Up-to-date docs for LLMs and AI code editors

By Context7

Add Context7 in Claude (opens in new tab)

Stripe

Payment processing and financial infrastructure tools

By Stripe

Add Stripe in Claude (opens in new tab)

Microsoft Learn

Search trusted Microsoft docs to power your development

By Microsoft

Add Microsoft Learn in Claude (opens in new tab)

Clinical Trials

Access ClinicalTrials.gov data

By Anthropic

Add Clinical Trials in Claude (opens in new tab)