RIA Sign

Electronic document signing via WhatsApp

Add to Claude
(opens in new tab)

RIA Sign lets you send documents for electronic signature and track them from Claude. Signers receive the request on WhatsApp and sign inside a native WhatsApp Flow or on a mobile web page, with no app install or account required.

What you can do:

- Send a PDF for signature to one or more signers, with signing order and optional identity checks (selfie and ID photo)

- Draft a contract from a plain-language description, or send contract text you already have

- Save reusable contract templates with placeholders that each signer fills in when signing

- Track envelope status, send reminders, cancel envelopes, and download the signed PDF

- List your contacts, templates, and usage

Signatures follow Brazilian law (Lei 14.063/2020 and MP 2.200-2/2001) at the simple or advanced level. Each completed document gets a certificate page with an audit trail, an RFC 3161 timestamp, a server signature, and a public verification link.

Authentication uses OAuth with your RIA Sign account. Sending a document dispatches real WhatsApp messages to the signers.

Tools

  • analyze_contract
  • cancel_envelope
  • download_signed_pdf
  • edit_template
  • generate_contract
  • get_envelope
  • get_template
  • get_usage
  • list_contacts
  • list_envelopes
  • list_templates
  • request_upload_url
  • save_template
  • send_contract_text
  • send_document
  • send_reminder
  • send_structured_contract
  • send_template
  • upgrade_plan
  • upload_file

Only use plugins from developers you trust. Anthropic does not control which tools developers make available and cannot verify that they will work as intended or that they won’t change.

View all plugins

Atlassian

Auto-connect

Search, read and update Jira, Confluence, Bitbucket, Loom and other Atlassian apps with your existing Atlassian permissions.

Add Atlassian in Claude (opens in new tab)

HubSpot

Auto-connect

CRM context for every answer, insight, and action

Add HubSpot in Claude (opens in new tab)

Linear

Auto-connect

Manage issues, projects & team workflows in Linear

Add Linear in Claude (opens in new tab)

ClickUp

Auto-connect

Project management & collaboration for teams & agents

Add ClickUp in Claude (opens in new tab)

Small Business

Pre-built small business workflows to help you run and grow your business. Supports a majority of the tools you already use. You approve every step that touches money or customers. Install and then ask Claude to help you get onboarded.

Add Small Business in Claude (opens in new tab)

Wispr Flow

Auto-connect

Your meetings, notes, and tasks from Wispr Flow — now native context for Claude.

Add Wispr Flow in Claude (opens in new tab)