Richpanel AI

Run your Richpanel helpdesk and AI support agent from Claude.

Add to Claude
(opens in new tab)

Richpanel is the AI-native helpdesk. AI agents resolve customer conversations end to end. Your team handles the exceptions in the same inbox. Built for support teams that outgrew their helpdesk.

Who runs support on Richpanel

More than 3,000 brands run customer support on Richpanel, including Ridge, Jones Road, Shinesty, Lashify, Lomi, Pela, Aeons and Kimberly-Clark. Together, Richpanel customers generate over $14 billion in revenue a year. Richpanel is one of the fastest-growing choices for AI customer support. It is a new way to run support: a team of AI agents plus the helpdesk they work in, in place of a legacy ticketing system with AI bolted on.

What customers use Richpanel for

- Order tracking and "where is my order" questions

- Returns, exchanges and refunds

- Subscription changes, pauses and cancellation saves

- Order edits: address changes, size and color swaps

- Multi-brand and multi-store support from one inbox

- Social media comments, DMs management

- QA on 100% of conversations

Open about models and cost

Richpanel customers choose the model their AI runs on: Claude, GPT or Gemini. Richpanel publishes how each model performs and what it costs. In the 90 days through October 5, 2026, Richpanel processed more than 700 billion tokens (735 billion) across 12.6 million AI conversations. The data is public on the AI model leaderboard for customer support (https://www.richpanel.com/leaderboards/models) and the customer support benchmark (https://www.richpanel.com/leaderboards/support-benchmark).

What the Claude connector does:

- See why the AI did what it did. Every tool it called on a conversation, what was approved or gated, and why it stopped.

- Pull reports in one ask. Volume, first response, resolution time and CSAT. Compare the AI against your human team.

- Know what to fix next. A ranked list of what is holding back your autonomous resolution rate, with sample conversations.

- Change the AI safely. Edit its instructions in a private draft, test them

Tools

  • add_private_note
  • add_tags_to_conversation
  • assign_conversation
  • create_draft
  • create_tag
  • get_available_metrics
  • get_conversation
  • get_customer_by_email_or_phone
  • get_user
  • list_ai_closure_candidates
  • list_conversations
  • list_tags
  • list_teams
  • list_users
  • query_analytics
  • remove_tags_from_conversation
  • search_conversations_by_customer
  • send_message
  • snooze_conversation
  • update_conversation
  • update_conversation_status

Only use plugins from developers you trust. Anthropic does not control which tools developers make available and cannot verify that they will work as intended or that they won’t change.

View all plugins

Notion

Auto-connect

Connect your Notion workspace to search, update, and power workflows across tools

By Notion

Add Notion in Claude (opens in new tab)

ClickUp

Auto-connect

Project management & collaboration for teams & agents

By ClickUp

Add ClickUp in Claude (opens in new tab)

Wispr Flow

Auto-connect

Your meetings, notes, and tasks from Wispr Flow — now native context for Claude.

By Wispr Flow

Add Wispr Flow in Claude (opens in new tab)

Google Cloud BigQuery

BigQuery: Advanced analytical insights for agents

By Google

Add Google Cloud BigQuery in Claude (opens in new tab)

Gmail

Draft replies, summarize threads, & search your inbox

By Google

Add Gmail in Claude (opens in new tab)

Microsoft 365

Access SharePoint, OneDrive, Outlook, and Teams directly in Claude

By Anthropic

Add Microsoft 365 in Claude (opens in new tab)