Rill

Skills for developing and querying projects in the Rill business intelligence platform

  • Install in
  • Plugin source View source
  • Installs 210

Provides skills for developing and querying projects in the Rill business intelligence platform. Rill is a code-first BI tool where projects are built from YAML and SQL resources organized as a declarative DAG. This plugin gives your agent deep knowledge of Rill's resource types — models, metrics views, canvas dashboards, explore dashboards, connectors, and themes — so it can build and iterate on Rill projects from scratch or modify existing ones.

The plugin includes eight specialized skills covering the full Rill development workflow: project structure and development patterns (rill-development), data models with incremental and partitioned loading (rill-model), semantic-layer metrics views with dimensions, measures, and security policies (rill-metrics-view), interactive explore dashboards (rill-explore), free-form canvas dashboards with charts, KPIs, and custom Vega-Lite visualizations (rill-canvas), connector configuration (rill-connector), project-level settings (rill-rillyaml), and theming (rill-theme). It also connects to a local Rill Developer server via MCP for live project status, SQL queries, and data profiling.

How to use: Skills load automatically when you work on Rill project files. You can also invoke them directly — try prompts like "Create a metrics view for my orders table with revenue and customer count measures", "Build a canvas dashboard summarizing sales by region", "Add an incremental model that ingests data from S3", or "Profile the columns in my events model and suggest dimensions". The MCP integration requires a running Rill Developer server on localhost:9009.

Other plugins

Frontend Design

Frontend design skill for UI/UX implementation

Superpowers

Core skills library for Claude Code: TDD, debugging, collaboration patterns, and proven techniques

Code Review

Automated code review for pull requests using multiple specialized agents with confidence-based scoring

Context7

Upstash Context7 MCP server for up-to-date documentation lookup. Connects to Context7's hosted remote MCP server (https://mcp.context7.com/mcp) — no local Node.js or npx required — to pull version-specific documentation and code examples directly from source repositories into your LLM context. Authenticate with Context7 when prompted.

Code Simplifier

Agent that simplifies and refines code for clarity, consistency, and maintainability while preserving functionality

Playwright

Browser automation and end-to-end testing MCP server by Microsoft. Enables Claude to interact with web pages, take screenshots, fill forms, click elements, and perform automated browser testing workflows.