Rillet

Search, analyze, and act on your Rillet ERP data

Add to Claude
(opens in new tab)

Connect Claude to your Rillet general ledger to query financials, analyze revenue and SaaS metrics, manage AR/AP, and create journal entries in plain English. Read and write access lets Claude take action directly in your books, and any entry it creates can route through Rillet for you to approve before it posts, with a full audit trail. Rillet runs on live data, not synced snapshots, so you get a real-time view of your books

Tools

  • amend_a_contract
  • apply_vendor_credit
  • create_a_bill
  • create_a_bill_payment
  • create_a_contract
  • create_a_credit_memo
  • create_a_customer
  • create_a_product
  • create_a_vendor
  • create_a_vendor_credit
  • create_an_invoice
  • create_an_invoice_payment
  • create_field
  • create_field_value
  • delete_a_bill
  • delete_a_bill_payment
  • delete_a_charge
  • delete_a_contract
  • delete_a_credit_memo
  • delete_a_customer
  • delete_a_product
  • delete_a_reimbursement
  • delete_a_usage_record
  • delete_a_vendor

Only use plugins from developers you trust. Anthropic does not control which tools developers make available and cannot verify that they will work as intended or that they won’t change.

View all plugins

Stripe

Payment processing and financial infrastructure tools

By Stripe

Add Stripe in Claude (opens in new tab)

Retiring January 2027. Send QuickBooks invoices, estimates, payment links; get reports, bills, customers, leads, payroll, benchmarks and loans. Move to Intuit QuickBooks to keep working in Claude.

By Intuit QuickBooks

Add [Retiring] Intuit QuickBooks in Claude (opens in new tab)

Xero

Access your Xero financials from any conversation

By Xero Limited

Add Xero in Claude (opens in new tab)

NetSuite

Connect Claude to NetSuite data for analysis & insights

By Oracle NetSuite

Add NetSuite in Claude (opens in new tab)

freee

freeeの各種プロダクトへのデータ下書作成、自動登録、登録済みデータの分析 / Draft, register, and analyze data across freee products

By freee K.K.

Add freee in Claude (opens in new tab)

Ramp

Auto-connect

Analyze spend and handle expenses, bills and approvals in Ramp

By Ramp

Add Ramp in Claude (opens in new tab)