RingCentral

Work with RingCentral phone and Team Chat: review calls, voicemail, SMS, and faxes; find colleagues; and manage messages, tasks, notes, events, teams, webhooks, and Adaptive Cards.

Add to Claude
(opens in new tab)

What’s included

  • call-followup-emailTurns a recent RingEX phone call into a drafted (and optionally sent) follow-up email. Pulls the call from the user's RingEX call history, resolves who was on the other end and their email address, dr…
  • call-recapFinds a specific recent call in the authenticated RingEX Phone user's own call history and recaps it with AI notes, transcript excerpts, and whether it was recorded. Use when the user asks to recap a…
  • colleague-lookupLooks up a colleague by name, department, job title, or phone number across the company directory and the authenticated RingEX Phone user's personal contacts, disambiguating when more than one match i…
  • communications-briefProduces a RingEX Phone communications brief from recent calls, SMS, voicemail, contacts, presence, and message-store data, over a time window the user chooses (last 24 hours, last 3 days, last week,…
  • fax-inboxPresents the authenticated RingEX Phone user's fax inbox as a clickable list of recent faxes, then reads back the selected fax's sender, time, and cover-page text when available. Excludes SMS and voic…
  • manage-adaptive-cardsComposes, posts, updates, and deletes RingCentral Team Chat Adaptive Cards for the authenticated user within the supported contract (version 1.3, Action.OpenUrl and Action.Submit only), refusing anyth…
View all plugins

Small Business

Pre-built small business workflows to help you run and grow your business. Supports a majority of the tools you already use. You approve every step that touches money or customers. Install and then ask Claude to help you get onboarded.

Add Small Business in Claude (opens in new tab)

Wispr Flow

Auto-connect

Your meetings, notes, and tasks from Wispr Flow — now native context for Claude.

Add Wispr Flow in Claude (opens in new tab)

Microsoft 365

Access SharePoint, OneDrive, Outlook, and Teams directly in Claude

Add Microsoft 365 in Claude (opens in new tab)

HubSpot

Auto-connect

CRM context for every answer, insight, and action

Add HubSpot in Claude (opens in new tab)

ClickUp

Auto-connect

Project management & collaboration for teams & agents

Add ClickUp in Claude (opens in new tab)

monday.com

Auto-connect

monday.com project management & CRM for projects, tasks, portfolios, boards, workflows, milestones, dependencies, forms, dashboards, cross-project portfolio status, and critical paths.

Add monday.com in Claude (opens in new tab)