RingCentral Chat

Stay on top of team communications and collaborate in RingCentral Team Chat directly within Claude.

Add to Claude
(opens in new tab)

Connect Claude to RingCentral Team Chat to streamline your daily workplace communication, team management, and workspace organization without switching tabs. This integration is currently in Beta as we actively refine features and gather user feedback.

Key Features:

Messaging & Conversations: Draft, send, and reply to messages in teams or direct conversations directly from Claude.

Smart Team Discovery & Management: Search for relevant teams, join or leave teams, and manage team members (subject to user permissions).

Rich Content & Adaptive Cards: Send Adaptive Cards for rich, interactive, and structured message presentations in team chats.

Event & Task Management: Create, retrieve, and update shared artifacts, including team tasks, notes, calendar events, and code snippets to keep team workflows organized.

Designed for individuals and teams who want to leverage AI to automate administrative chat tasks, catch up on fast-moving discussions, and collaborate efficiently inside RingCentral Team Chat.

Note: As a Beta connector, functionality and server features may evolve based on community and user feedback.

Tools

  • about_ringcentral_mcp_tools
  • find_person
  • manage_adaptive_card
  • manage_chat_item
  • manage_incoming_webhook
  • manage_post
  • manage_team
  • read_team_chat
  • send_post

Only use plugins from developers you trust. Anthropic does not control which tools developers make available and cannot verify that they will work as intended or that they won’t change.

View all plugins

Wispr Flow

Auto-connect

Your meetings, notes, and tasks from Wispr Flow — now native context for Claude.

By Wispr Flow

Add Wispr Flow in Claude (opens in new tab)

Microsoft 365

Access SharePoint, OneDrive, Outlook, and Teams directly in Claude

By Anthropic

Add Microsoft 365 in Claude (opens in new tab)

ClickUp

Auto-connect

Project management & collaboration for teams & agents

By ClickUp

Add ClickUp in Claude (opens in new tab)

Gmail

Draft replies, summarize threads, & search your inbox

By Google

Add Gmail in Claude (opens in new tab)

Google Calendar

Manage your schedule and coordinate meetings effortlessly

By Google

Add Google Calendar in Claude (opens in new tab)

Slack

Auto-connect

Send messages, create canvases, and fetch Slack data

By Slack

Add Slack in Claude (opens in new tab)