RingCentral Phone

Calls, SMS, and voicemail

Add to Claude
(opens in new tab)

RingCentral Phone helps you manage your personal RingCentral communications directly from Claude. Catch up on missed calls, search SMS conversations, review voicemail and message details, check call recordings or AI notes, look up contacts, and see user presence without jumping between tools. It is designed for individual users who want a faster way to stay on top of day-to-day communications. Ask natural questions like “Who called me yesterday?”, “Find my texts with Alex,” or “Do I have any unread voicemails?” and RingCentral Phone can retrieve the relevant information from your RingCentral account. When you are ready to follow up, it can also help send SMS messages through RingCentral. RingCentral Phone is focused on personal communication workflows, not account administration, provisioning, or team-wide system management. This beta is an early step toward bringing RingCentral communications into the AI tools people use every day, and the experience will continue to improve with feedback.

Tools

  • about_ringcentral_mcp_tools
  • get_my_call_activity
  • get_my_call_insight
  • get_my_call_recording_metadata
  • get_my_communication_inbox
  • get_my_message_detail
  • get_my_phone
  • get_my_sms_thread
  • list_message_store_records
  • list_user_call_log
  • message_store_create_smsmessage
  • platform_get_account_info_v2
  • platform_list_administered_sites
  • platform_list_answering_rules
  • platform_list_contacts
  • platform_list_directory_entries
  • platform_list_extension_phone_numbers
  • platform_list_favorite_contacts
  • platform_read_account_info
  • platform_read_call_recording
  • platform_read_call_recording_content
  • platform_read_contact
  • platform_read_directory_entry
  • platform_read_user_call_record

Only use plugins from developers you trust. Anthropic does not control which tools developers make available and cannot verify that they will work as intended or that they won’t change.

View all plugins

ClickUp

Auto-connect

Project management & collaboration for teams & agents

By ClickUp

Add ClickUp in Claude (opens in new tab)

Wispr Flow

Auto-connect

Your meetings, notes, and tasks from Wispr Flow — now native context for Claude.

By Wispr Flow

Add Wispr Flow in Claude (opens in new tab)

Gmail

Draft replies, summarize threads, & search your inbox

By Google

Add Gmail in Claude (opens in new tab)

Microsoft 365

Access SharePoint, OneDrive, Outlook, and Teams directly in Claude

By Anthropic

Add Microsoft 365 in Claude (opens in new tab)

Slack

Auto-connect

Send messages, create canvases, and fetch Slack data

By Slack

Add Slack in Claude (opens in new tab)

Notion

Auto-connect

Connect your Notion workspace to search, update, and power workflows across tools

By Notion

Add Notion in Claude (opens in new tab)