Riskified Beacon Integration

Riskified developer tools for Claude Code — automates beacon fraud-detection integration into merchant storefronts

Add to Claude
(opens in new tab)

What’s included

/beacon-integrateCommand
View all plugins

Playwright

Browser automation and end-to-end testing MCP server by Microsoft. Enables Claude to interact with web pages, take screenshots, fill forms, click elements, and perform automated browser testing workflows.

Add Playwright in Claude (opens in new tab)

Superpowers

Core skills library for Claude Code: TDD, debugging, collaboration patterns, and proven techniques

Add Superpowers in Claude (opens in new tab)

Supabase

Auto-connect

Manage databases, authentication, and storage

Add Supabase in Claude (opens in new tab)

Shopify

Build, manage, and analyze your Shopify store

Add Shopify in Claude (opens in new tab)

Cloudflare

Build websites and applications, and manage your Cloudflare account

Add Cloudflare in Claude (opens in new tab)

Netlify

Create, deploy, manage, and secure websites on Netlify.

Add Netlify in Claude (opens in new tab)