Risotto

Run Risotto tools and search tickets and knowledge

Add to Claude
(opens in new tab)

Browse tickets, search your knowledge base, look up users, and run runbooks and automation tools directly from your AI workflow. Resolve, escalate, and comment on requests without leaving your client — making Risotto a native part of how your agents triage and act on requests, with scoped permissions and full audit logging built in.

Tools

  • list_tickets
  • get_ticket
  • create_ticket
  • update_ticket
  • resolve_ticket
  • escalate_ticket
  • list_ticket_comments
  • add_comment
  • search_knowledge
  • list_departments
  • find_users
  • get_user_profile
  • list_tools
  • execute_tool
  • list_runbooks
  • get_runbook
  • list_runbook_revisions
  • create_runbook
  • update_runbook
  • delete_runbook
  • duplicate_runbook
  • list_ticket_runbook_history

Only use plugins from developers you trust. Anthropic does not control which tools developers make available and cannot verify that they will work as intended or that they won’t change.

View all plugins

Wispr Flow

Auto-connect

Your meetings, notes, and tasks from Wispr Flow — now native context for Claude.

By Wispr Flow

Add Wispr Flow in Claude (opens in new tab)

Notion

Auto-connect

Connect your Notion workspace to search, update, and power workflows across tools

By Notion

Add Notion in Claude (opens in new tab)

Atlassian

Auto-connect

Search, read and update Jira, Confluence, Bitbucket, Loom and other Atlassian apps with your existing Atlassian permissions.

By Atlassian

Add Atlassian in Claude (opens in new tab)

HubSpot

Auto-connect

CRM context for every answer, insight, and action

By HubSpot

Add HubSpot in Claude (opens in new tab)

Linear

Auto-connect

Manage issues, projects & team workflows in Linear

By Linear (Linear Orbit, Inc.)

Add Linear in Claude (opens in new tab)

Granola

Auto-connect

The AI notepad for meetings, now in Claude. Ask about your notes, transcripts and meeting context.

By Granola

Add Granola in Claude (opens in new tab)