Riverside
Anthropic verifiedRiverside podcast and recording platform. Browse recordings, search transcripts, manage content, and publish clips to YouTube, TikTok, and Instagram.
Other plugins
Frontend Design
Anthropic verifiedFrontend design skill for UI/UX implementation
Superpowers
Anthropic verifiedCore skills library for Claude Code: TDD, debugging, collaboration patterns, and proven techniques
Code Review
Anthropic verifiedAutomated code review for pull requests using multiple specialized agents with confidence-based scoring
Context7
Anthropic verifiedUpstash Context7 MCP server for up-to-date documentation lookup. Connects to Context7's hosted remote MCP server (https://mcp.context7.com/mcp) — no local Node.js or npx required — to pull version-specific documentation and code examples directly from source repositories into your LLM context. Authenticate with Context7 when prompted.
Code Simplifier
Anthropic verifiedAgent that simplifies and refines code for clarity, consistency, and maintainability while preserving functionality
Playwright
Anthropic verifiedBrowser automation and end-to-end testing MCP server by Microsoft. Enables Claude to interact with web pages, take screenshots, fill forms, click elements, and perform automated browser testing workflows.