Riverside

Prep, edit, clip, and publish your videos and podcasts

Add to Claude
(opens in new tab)

Riverside is an end-to-end platform for creating videos and podcasts. Once connected, Claude can read your transcripts and understand what's in your recordings. Then it can work on your content for you: find any moment across your episodes, cut clips, make edits, clean up the audio, add captions and branding, draft show notes and social posts, and publish to your channels.

Tools

  • editing_add_lower_third
  • editing_add_text_overlay
  • editing_apply_brand
  • editing_apply_smart_layout
  • editing_apply_smart_mutes
  • editing_apply_verified_edit_plan
  • editing_batch
  • editing_clone_edit
  • editing_compare_revisions
  • editing_create_edit_from_recording
  • editing_cut_time_ranges
  • editing_get_asset_metadata
  • editing_get_brand
  • editing_get_captions_presets
  • editing_get_editing_guide
  • editing_get_export_publish_data
  • editing_get_layout
  • editing_get_revision
  • editing_get_stock_media
  • editing_get_stock_music
  • editing_insert_audio
  • editing_insert_media_as_scene
  • editing_insert_overlay
  • editing_insert_stock_media

Only use plugins from developers you trust. Anthropic does not control which tools developers make available and cannot verify that they will work as intended or that they won’t change.

View all plugins

Canva

Auto-connect

Search, create, autofill, and export Canva designs

By Canva

Add Canva in Claude (opens in new tab)

Figma

Auto-connect

Generate diagrams and better code from Figma context

By Figma

Add Figma in Claude (opens in new tab)

Frontend Design

Frontend design skill for UI/UX implementation

Skills · anthropics/claude-plugins-official

Add Frontend Design in Claude (opens in new tab)

vidIQ

Research and create for YouTube, Instagram & TikTok

By vidIQ

Add vidIQ in Claude (opens in new tab)

Adobe

Design, combine, and edit with Adobe pro tools

By Adobe Inc.

Add Adobe in Claude (opens in new tab)

Spotify

Music and podcast recommendations, just for you.

By Spotify

Add Spotify in Claude (opens in new tab)