Roam Research

Let Claude read, search, and write in your Roam graphs

Add to Claude
(opens in new tab)

Roam Research is an outliner-based, networked note-taking tool. This connector lets Claude work directly with your selected Roam graphs.

Claude can:

- Read and search your pages, blocks, daily notes, comments, and backlinks

- Run structured and Datalog queries across your graph

- Create and edit pages, blocks, and daily-note entries, add comments, and reorganize blocks

- Append or capture information to your encrypted graphs

At the start of work in a graph, Claude loads that graph's guidelines, including your naming conventions, page structure, and recorded preferences, so its reads and writes match how you actually use Roam instead of imposing a generic format.

You stay in control:

- Choose which graphs to connect and what access level each graph gets

- Every change Claude makes is attributed to a distinct "(AI)" author in your graph, so AI edits are always easy to find and review

- Adjust a graph's access or disconnect it at any time

To get started, add the connector, sign in to Roam, and pick which graph(s) Claude should use.

Tools

  • add_comment
  • append_to_daily_note
  • create_block
  • create_page
  • datalog_query
  • delete_block
  • delete_page
  • get_backlinks
  • get_block
  • get_comments
  • get_graph_guidelines
  • get_page
  • list_graphs
  • move_block
  • roam_query
  • search
  • search_templates
  • setup_new_graph
  • update_block
  • update_page

Only use plugins from developers you trust. Anthropic does not control which tools developers make available and cannot verify that they will work as intended or that they won’t change.

View all plugins

Notion

Auto-connect

Connect your Notion workspace to search, update, and power workflows across tools

By Notion

Add Notion in Claude (opens in new tab)

Granola

Auto-connect

The AI notepad for meetings, now in Claude. Ask about your notes, transcripts and meeting context.

By Granola

Add Granola in Claude (opens in new tab)

Zoom for Claude

Auto-connect

Search, recap, and act on your Zoom meetings

By Zoom

Add Zoom for Claude in Claude (opens in new tab)

Wispr Flow

Auto-connect

Your meetings, notes, and tasks from Wispr Flow — now native context for Claude.

By Wispr Flow

Add Wispr Flow in Claude (opens in new tab)

Your meeting notes, transcripts, and context – now part of every Claude conversation

By Fathom

Add Fathom – Your Meeting Intelligence Layer in Claude (opens in new tab)

Plaud

Search and extract insights from your Plaud recordings.

By Plaud

Add Plaud in Claude (opens in new tab)