Robin (Workplace)

Robin is the workplace platform teams use to manage desks, rooms, and hybrid office schedules, and optimize how their workplace is planned and used.

Add to Claude
(opens in new tab)

Robin connects Claude to your workplace, so you can book desks and plan how your office is used, in plain language.

Desk booking:

- Find a free desk on any floor for a day or time window, filtered by amenities if you like.

- Check whether specific desks can be booked, with the policy reason when one can't.

- Book a desk for yourself, or for a colleague if you have delegate permission. Then extend, shorten, move or cancel it.

- See your upcoming bookings, plus patterns like your usual desk and the days you're normally in.

- Look up office locations, floors, building hours and closed days, and find people, desks or spaces by name.

Workplace planning, for workplace teams with Robin's planning permissions:

- Stack planning: see how a building's desks divide across floors and departments. Save stack plans with alternative options, and compare proposed allocations against floor capacity. Includes a visual stack-plan panel.

- Scenario planning: draft seat assignments on a building's floor plan without touching the live plan. Review exactly what would change, including any bookings it would cancel. Invite collaborators to review, then publish when you're ready.

Claude acts as the signed-in user, within their Robin permissions and your organization's booking policies. It confirms before booking, changing or cancelling anything, and always shows a draft's changes before publishing to the live floor plan.

Tools

  • graphql-mcp-server-add-stack-plan-variation
  • graphql-mcp-server-add-users-to-draft-queue
  • graphql-mcp-server-assign-people
  • graphql-mcp-server-book-desk
  • graphql-mcp-server-check-desk-availability
  • graphql-mcp-server-create-allocation
  • graphql-mcp-server-create-building-draft
  • graphql-mcp-server-create-stack-plan
  • graphql-mcp-server-discard-stack-plan
  • graphql-mcp-server-end-or-cancel-desk-reservation
  • graphql-mcp-server-find-available-desks
  • graphql-mcp-server-find-desks
  • graphql-mcp-server-find-people
  • graphql-mcp-server-find-people-for-draft
  • graphql-mcp-server-find-reports
  • graphql-mcp-server-get-building-hours
  • graphql-mcp-server-get-building-live-state
  • graphql-mcp-server-get-building-overview
  • graphql-mcp-server-get-current-user-info
  • graphql-mcp-server-get-department-overview
  • graphql-mcp-server-get-departments
  • graphql-mcp-server-get-draft-assignments
  • graphql-mcp-server-get-draft-collaborators
  • graphql-mcp-server-get-draft-data

Only use plugins from developers you trust. Anthropic does not control which tools developers make available and cannot verify that they will work as intended or that they won’t change.

View all plugins

Wispr Flow

Auto-connect

Your meetings, notes, and tasks from Wispr Flow — now native context for Claude.

Add Wispr Flow in Claude (opens in new tab)

Notion

Auto-connect

Connect your Notion workspace to search, update, and power workflows across tools

Add Notion in Claude (opens in new tab)

Atlassian

Auto-connect

Search, read and update Jira, Confluence, Bitbucket, Loom and other Atlassian apps with your existing Atlassian permissions.

Add Atlassian in Claude (opens in new tab)

HubSpot

Auto-connect

CRM context for every answer, insight, and action

Add HubSpot in Claude (opens in new tab)

Linear

Auto-connect

Manage issues, projects & team workflows in Linear

Add Linear in Claude (opens in new tab)

Granola

Auto-connect

The AI notepad for meetings, now in Claude. Ask about your notes, transcripts and meeting context.

Add Granola in Claude (opens in new tab)