Roboflow

Build, search, and run computer vision with Roboflow

Add to Claude
(opens in new tab)

Connect your AI agent to Roboflow and turn it into a computer vision expert. Once connected, your agent gains Roboflow tools and skills — it can manage datasets, train models, run inference, build workflows, and help build your computer vision pipeline with less friction.

Tools

  • agent_chat
  • agent_conversation_get
  • agent_conversations_list
  • agent_workflow_publish
  • annotation_batches_get
  • annotation_batches_list
  • annotation_jobs_create
  • annotations_save
  • async_tasks_get
  • autolabel_job_get
  • autolabel_start
  • devices_create
  • devices_get
  • devices_get_config
  • devices_get_config_history
  • devices_get_default_config
  • devices_get_events
  • devices_get_logs
  • devices_get_telemetry
  • devices_list
  • devices_streams_get
  • devices_streams_list
  • devices_update_config
  • image_upload

Only use plugins from developers you trust. Anthropic does not control which tools developers make available and cannot verify that they will work as intended or that they won’t change.

View all plugins

Supabase

Auto-connect

Manage databases, authentication, and storage

Add Supabase in Claude (opens in new tab)

Vercel

Auto-connect

Analyze, debug, and manage projects and deployments

Add Vercel in Claude (opens in new tab)

Superpowers

Core skills library for Claude Code: TDD, debugging, collaboration patterns, and proven techniques

Add Superpowers in Claude (opens in new tab)

Datadog

Auto-connect

Debug and resolve issues using Datadog telemetry

Add Datadog in Claude (opens in new tab)

Netlify

Create, deploy, manage, and secure websites on Netlify.

Add Netlify in Claude (opens in new tab)

Sentry

Search, query, and debug errors intelligently

Add Sentry in Claude (opens in new tab)