RocketReach

Find the right people and companies with rich search and buyer signals, access verified emails, phone numbers, and social profiles, and enrich accounts with the one-click RocketReach MCP server integration for Claude Code and Cowork.

Add to Claude
(opens in new tab)

What’s included

  • build-listBuild a list of people or companies by filtering on title, seniority, department, industry, company size, location, and more. Returns a structured table you can export
  • enrich-companyLook up a company profile by name, domain, LinkedIn URL, or ticker symbol, Returns a complete company profile that includes domain, employee size, location, revenue, industry, and other firmographic d…
  • enrich-personLook up a person's profile by name, email, phone, LinkedIn URL, NPI number, or name + employer. Returns their profile and verified contact info (emails, phones)
  • prospectDescribe your ideal customer in plain English and get a ranked table of decision-makers with verified contact data
  • verify-emailCheck whether an email address you already have is deliverable. Confirms format, checks the domain accepts mail, and probes the mailbox on the receiving mail server. Returns valid, invalid, catchall,…
View all plugins

HubSpot

Auto-connect

CRM context for every answer, insight, and action

Add HubSpot in Claude (opens in new tab)

Shopify

Build, manage, and analyze your Shopify store

Add Shopify in Claude (opens in new tab)

monday.com

Auto-connect

monday.com project management & CRM for projects, tasks, portfolios, boards, workflows, milestones, dependencies, forms, dashboards, cross-project portfolio status, and critical paths.

Add monday.com in Claude (opens in new tab)

Small Business

Pre-built small business workflows to help you run and grow your business. Supports a majority of the tools you already use. You approve every step that touches money or customers. Install and then ask Claude to help you get onboarded.

Add Small Business in Claude (opens in new tab)

Apollo.io

Auto-connect

Find leads by hiring and funding signals, enrich contacts, and manage outreach sequences

Add Apollo.io in Claude (opens in new tab)

Salesforce - Beta

Sell, serve, and operate at scale with Salesforce.

Add Salesforce - Beta in Claude (opens in new tab)