RocketReach

Verified work emails and phones from 700M+ contacts

Add to Claude
(opens in new tab)

Find verified work emails, phone numbers and company data without leaving the conversation. RocketReach searches 700M+ professional profiles and 60M companies powering sales prospecting, lead generation, recruiting, enrichment, and research.

Use it to:

- Find the right person at a company and get their email address and phone number

- Build prospect and lead lists by title, seniority, department, location, skills, years of experience, and company size, revenue and industry

- Find companies that match your ideal customer profile by industry, headcount, revenue, funding, growth, location and tech stack

- Prospect on signals: companies hiring for specific roles, company news such as funding, people who recently changed jobs or were promoted, and buyer intent (intent depth depends on your plan)

- Enrich an existing list from LinkedIn URLs, names and employers, email addresses or NPI numbers

- Source candidates for recruiting by title, skills, experience, education and location

- Get company profiles with description, industry, employee count, revenue, founded year, tech stack and social links

- Check whether an email address is verified and can receive mail

Try for free at rocketreach.co

Tools

  • account
  • check_person_status
  • company_lookup
  • company_search
  • person_lookup
  • person_search
  • ping
  • profile_company_lookup
  • email_verify

Only use plugins from developers you trust. Anthropic does not control which tools developers make available and cannot verify that they will work as intended or that they won’t change.

View all plugins

HubSpot

Auto-connect

CRM context for every answer, insight, and action

By HubSpot

Add HubSpot in Claude (opens in new tab)

Shopify

Build, manage, and analyze your Shopify store

By Shopify

Add Shopify in Claude (opens in new tab)

monday.com

Auto-connect

monday.com project management & CRM for projects, tasks, portfolios, boards, workflows, milestones, dependencies, forms, dashboards, cross-project portfolio status, and critical paths.

By monday.com

Add monday.com in Claude (opens in new tab)

Small Business

Pre-built small business workflows to help you run and grow your business. Supports a majority of the tools you already use. You approve every step that touches money or customers. Install and then ask Claude to help you get onboarded.

Skills · anthropics/knowledge-work-plugins

Add Small Business in Claude (opens in new tab)

Retiring January 2027. Send QuickBooks invoices, estimates, payment links; get reports, bills, customers, leads, payroll, benchmarks and loans. Move to Intuit QuickBooks to keep working in Claude.

By Intuit QuickBooks

Add [Retiring] Intuit QuickBooks in Claude (opens in new tab)

Apollo.io

Auto-connect

Find leads by hiring and funding signals, enrich contacts, and manage outreach sequences

By Apollo.io

Add Apollo.io in Claude (opens in new tab)