Rockhopper

The audit trail and governance layer for every file your team and your AI touch.

Add to Claude
(opens in new tab)

How it works

Rockhopper MCP connects your governed spreadsheets, presentations, and documents to your AI assistant, so it can pull the latest version, change history, and approval status of your critical files while you work.

Use MCP when you’re already working on something bigger:

- Preparing reports or board decks: Pull the latest approved version of a model or metric directly into your draft, so you’re never working from a stale copy.

- Reviewing changes before sign-off: See exactly what changed between versions, down to the cell, and whether each edit was made by a person or an AI agent.

- Managing approvals: Request, approve, or cancel a review on a specific version without leaving your workflow.

- Catching up on discussion: Read, reply to, and resolve comment threads on a file in one place, instead of hunting through email and chat.

How it works:

Your AI assistant can search your enrolled files by name, comment text, or version notes, then cite the specific version, change, or comment it’s drawing from. No more switching tabs to find “which version is final” or “who changed this number.”

The difference:

Instead of digging through folders and asking around to confirm what’s current, your AI pulls the right version and its full history automatically. You stay focused on the work, knowing exactly where every number came from.

Works on files enrolled in your Rockhopper workspace from Microsoft OneDrive, SharePoint, or Google Drive. Rockhopper does not edit cell data or formulas directly.

Tools

  • add_comment
  • approve_review
  • cancel_review
  • create_review_request
  • create_version
  • discard_changes
  • get_cell_history
  • get_file_comments
  • get_file_versions
  • get_reviews
  • get_unattributed_changes
  • list_files
  • search_files
  • search_drive_files
  • list_unenrolled_files
  • connect_microsoft
  • microsoft_link_status
  • disconnect_microsoft
  • connect_google
  • google_link_status
  • disconnect_google
  • reply_to_comment
  • resolve_comment
  • enroll_file

Only use plugins from developers you trust. Anthropic does not control which tools developers make available and cannot verify that they will work as intended or that they won’t change.

View all plugins

Google Drive

Search, read, and upload files instantly

By Google

Add Google Drive in Claude (opens in new tab)

Microsoft 365

Access SharePoint, OneDrive, Outlook, and Teams directly in Claude

By Anthropic

Add Microsoft 365 in Claude (opens in new tab)

Slack

Auto-connect

Send messages, create canvases, and fetch Slack data

By Slack

Add Slack in Claude (opens in new tab)

Notion

Auto-connect

Connect your Notion workspace to search, update, and power workflows across tools

By Notion

Add Notion in Claude (opens in new tab)

Atlassian

Auto-connect

Search, read and update Jira, Confluence, Bitbucket, Loom and other Atlassian apps with your existing Atlassian permissions.

By Atlassian

Add Atlassian in Claude (opens in new tab)

Linear

Auto-connect

Manage issues, projects & team workflows in Linear

By Linear (Linear Orbit, Inc.)

Add Linear in Claude (opens in new tab)