Rome2Rio

Discover how to get anywhere

Add to Claude
(opens in new tab)

Rome2Rio helps you figure out how to get anywhere in the world.

Ask for any trip—from local routes to global journeys—and instantly see ways to get there by train, bus, ferry, car, flight, and even combinations of each, all in one place. The map makes it easy to view and compare your travel options.

You’ll get clear, door-to-door route options with travel times, connections, and estimated prices. When available, Rome2Rio also shows schedules and ticket details so you can plan with confidence.

Whether you’re comparing transport modes, mapping a complex itinerary, or making on-the-go decisions, Rome2Rio makes it easy to understand your options and choose the best way to get there.

Tools

  • get-routes
  • get-schedules

Only use plugins from developers you trust. Anthropic does not control which tools developers make available and cannot verify that they will work as intended or that they won’t change.

View all plugins

PlaceCall

Make phone calls to US businesses with an AI caller: book a table, an appointment or a restaurant reservation, or ask a question. You confirm each call and get back what they said.

By VOYGR

Add PlaceCall in Claude (opens in new tab)

AccuWeather®

Hyper-local forecasts & alerts

By AccuWeather Inc.

Add AccuWeather® in Claude (opens in new tab)

SlickTrip

Search flights, hotels and seats, then get alerted the moment a price drops.

By SlickTrip

Add SlickTrip in Claude (opens in new tab)

eDreams

Find flights and hotels

By eDreams ODIGEO

Add eDreams in Claude (opens in new tab)

Mapbox

Location infrastructure for AI. Build maps, dashboards, and apps with live location data.

By Mapbox

Add Mapbox in Claude (opens in new tab)

Don't book before checking here: same hotels often 20% cheaper, every airline in the world, real trip costs. Then we book it for you.

By LetsFG

Add LetsFG | Book the best flights or hotels in Claude (opens in new tab)