Rootly

Full-lifecycle incident management from your IDE. Prevent incidents before deploy, respond in real-time, and learn from post-mortems -- powered by Rootly.

Add to Claude
(opens in new tab)

Full-lifecycle incident management: deploy safety, incident response, on-call management, and retrospectives.

What’s included

  • actionManage incident action items from the terminal. Subcommands - list (default - your open action items) or add <incident> "<summary>" (create one on an incident). Use to capture follow-ups during or aft…
  • alertTriage a Rootly alert by short ID. Pulls the alert record, its event timeline, related alerts in the same group, and any incident the alert is attached to. Use when a page comes in and you want contex…
  • announceDraft a stakeholder-facing status update for an active incident, then post it after explicit confirmation. Useful for incident commanders pushing public-status-page or internal updates without opening…
  • askAsk natural language questions about incidents, on-call, services, and reliability data. Translates your question into Rootly API calls and returns structured answers.
  • briefGenerate a concise stakeholder brief for an incident. Creates executive summary with key details, impact, timeline, and current status.
  • coverOffer to cover someone else's on-call shift. Lists upcoming shifts on a team or schedule and creates an override placing you on the chosen one after explicit confirmation. Write action - never execute…

  • deploy-guardianDeployment safety specialist for blast-radius analysis, downstream dependency checks, and cross-team coordination planning.
  • incident-investigatorDeep production-incident investigator for root-cause analysis, evidence gathering, and remediation planning beyond the initial response brief.
  • retro-analystReliability pattern analyst for retrospectives, recurring-incident clustering, and systemic improvement recommendations.

  • PreToolUseRuns before a tool call
  • SessionStartRuns when a session starts
View all plugins

Supabase

Auto-connect

Manage databases, authentication, and storage

Add Supabase in Claude (opens in new tab)

Vercel

Auto-connect

Analyze, debug, and manage projects and deployments

Add Vercel in Claude (opens in new tab)

Atlassian

Auto-connect

Search, read and update Jira, Confluence, Bitbucket, Loom and other Atlassian apps with your existing Atlassian permissions.

Add Atlassian in Claude (opens in new tab)

Superpowers

Core skills library for Claude Code: TDD, debugging, collaboration patterns, and proven techniques

Add Superpowers in Claude (opens in new tab)

Linear

Auto-connect

Manage issues, projects & team workflows in Linear

Add Linear in Claude (opens in new tab)

Playwright

Browser automation and end-to-end testing MCP server by Microsoft. Enables Claude to interact with web pages, take screenshots, fill forms, click elements, and perform automated browser testing workflows.

Add Playwright in Claude (opens in new tab)