Rootly

Connect AI agents to Rootly for incident management, on-call, and reliability data

Add to Claude
(opens in new tab)

The Rootly MCP server gives MCP clients (Claude, Cursor, Windsurf, Gemini, and others) access to the Rootly incident management platform.

Agents can query and manage incidents, alerts, on-call schedules and overrides, teams, services, workflows, retrospectives, and reliability

metrics through the Rootly API. It supports OAuth2 login or API token auth, full and slim tool profiles, and optional read-only mode for

analytics-focused teams.

Tools

  • attach_alert
  • check_responder_availability
  • collect_incidents
  • create_alert
  • create_alert_event
  • create_alert_group
  • create_alert_route
  • create_alert_routing_rule
  • create_alert_urgency
  • create_alerts_source
  • create_catalog
  • create_catalog_entity
  • create_cause
  • create_custom_field
  • create_custom_form
  • create_dashboard
  • create_environment
  • create_escalation_level
  • create_escalation_level_paths
  • create_escalation_path
  • create_escalation_policy
  • create_form_field
  • create_form_field_option
  • create_form_set

Only use plugins from developers you trust. Anthropic does not control which tools developers make available and cannot verify that they will work as intended or that they won’t change.

View all plugins

Atlassian

Auto-connect

Search, read and update Jira, Confluence, Bitbucket, Loom and other Atlassian apps with your existing Atlassian permissions.

By Atlassian

Add Atlassian in Claude (opens in new tab)

Linear

Auto-connect

Manage issues, projects & team workflows in Linear

By Linear (Linear Orbit, Inc.)

Add Linear in Claude (opens in new tab)

Wispr Flow

Auto-connect

Your meetings, notes, and tasks from Wispr Flow — now native context for Claude.

By Wispr Flow

Add Wispr Flow in Claude (opens in new tab)

Notion

Auto-connect

Connect your Notion workspace to search, update, and power workflows across tools

By Notion

Add Notion in Claude (opens in new tab)

Superpowers

Core skills library for Claude Code: TDD, debugging, collaboration patterns, and proven techniques

Skills and hooks · obra/superpowers

Add Superpowers in Claude (opens in new tab)

Supabase

Auto-connect

Manage databases, authentication, and storage

By Supabase

Add Supabase in Claude (opens in new tab)