Rootly

Incident response, alert triage, deploy checks, service health, on-call, communications, and retrospectives.

Add to Claude
(opens in new tab)

What’s included

  • alert-triageAssess a Rootly alert or alert group and recommend opening an incident, attaching it to one, waiting with a clear recheck condition, or dismissing verified noise. Use for pages and alerts before the i…
  • deploy-checkAssess a proposed deploy using its diff, review and test evidence, rollout safeguards, and Rootly incident context. Recommend GO, CAUTION, or NO-GO with reasons; use before deploying a branch, PR, rel…
  • incident-communicationsDraft responder, executive, customer, or incident commander handoff updates from Rootly incident evidence. Use for stakeholder briefs and status-update drafts; distinguish confirmed impact from intern…
  • incident-responseInvestigate outages and active incidents with Rootly context. Use when asked to investigate a failure, assess impact, compare simultaneous incidents, choose mitigation or responders, or decide whether…
  • on-callLook up Rootly on-call coverage and personal shifts, prepare shift handoffs, and recommend coverage changes using schedule, workload, expertise, and explicit availability. Use for shifts, handoffs, sw…
  • retrospectivePrepare a Rootly post-incident review with sourced metadata, timeline, impact evidence, facilitation questions, and action proposals. Use for retrospectives and incident action-item reviews; preserve…
  • service-healthAssess whether a service is down, healthy, or deteriorating from errors, latency, traffic, and their baselines. Use for zero-traffic questions, recurring spikes, health checks and trends, service or o…

  • /actionRootly action; alias for retrospective
  • /alertRootly alert; alias for alert-triage
  • /announceRootly announce; alias for incident-communications
  • /briefRootly brief; alias for incident-communications
  • /coverRootly cover; alias for on-call
  • /handoffPrepare a Rootly shift or incident commander handoff
View all plugins

Supabase

Auto-connect

Manage databases, authentication, and storage

Add Supabase in Claude (opens in new tab)

Vercel

Auto-connect

Analyze, debug, and manage projects and deployments

Add Vercel in Claude (opens in new tab)

Atlassian

Auto-connect

Search, read and update Jira, Confluence, Bitbucket, Loom and other Atlassian apps with your existing Atlassian permissions.

Add Atlassian in Claude (opens in new tab)

Linear

Auto-connect

Manage issues, projects & team workflows in Linear

Add Linear in Claude (opens in new tab)

Netlify

Create, deploy, manage, and secure websites on Netlify.

Add Netlify in Claude (opens in new tab)

Datadog

Auto-connect

Debug and resolve issues using Datadog telemetry

Add Datadog in Claude (opens in new tab)