RPG Maker Helper by oasis-b

Claude explains your RPG Maker MV or MZ project and finds its bugs: events, switches, items, maps and plugins, in the words of the editor. Read only.

Add to Claude
(opens in new tab)

What’s included

  • rpg-maker-helperUse when the user works on an RPG Maker MV or MZ game, asks how something in their project works, why an event, door, quest or switch does not do what they expect, wants bugs found, or wants a map, ev…

  • /bug-huntFind bugs in the RPG Maker project and explain how to fix each one in the editor
  • /explain-mapWalk through one RPG Maker map, its exits, events and what happens where
  • /plugin-auditCheck RPG Maker plugin order and conflicts and sum up what each plugin does
  • /traceTrace a switch, variable, item or quest through the whole RPG Maker game and find why something does not happen
  • /world-mapDraw every RPG Maker map and how the maps connect as a diagram
View all plugins

Google Drive

Search, read, and upload files instantly

Add Google Drive in Claude (opens in new tab)

Microsoft 365

Access SharePoint, OneDrive, Outlook, and Teams directly in Claude

Add Microsoft 365 in Claude (opens in new tab)

Slack

Auto-connect

Send messages, create canvases, and fetch Slack data

Add Slack in Claude (opens in new tab)

Notion

Auto-connect

Connect your Notion workspace to search, update, and power workflows across tools

Add Notion in Claude (opens in new tab)

Atlassian

Auto-connect

Search, read and update Jira, Confluence, Bitbucket, Loom and other Atlassian apps with your existing Atlassian permissions.

Add Atlassian in Claude (opens in new tab)

Figma

Auto-connect

Generate diagrams and better code from Figma context

Add Figma in Claude (opens in new tab)