RSVPify

Run your event operations in RSVPify, end-to-end

Add to Claude
(opens in new tab)

Run your event operations with RSVPify and Claude, end-to-end. This connector lets you build event websites, create registration forms, manage guests, seat guests, send campaigns, and generate reports without leaving the conversation.

You can use the RSVPify connector to:

• Build a branded event page: "Create a new event website for our Q1 leadership summit on March 12 in Chicago, brand-fetched from acme.com, with a two-question RSVP form."

• Manage the guest list: "Import the attached CSV of 972 guests into the Leadership Summit event. Tag anyone from Acme's exec team as VIP and seat them at the head table."

• Run a campaign to new registrants: "Draft a welcome email to everyone who registered in the last 48 hours and is traveling from the New York"

• Generate a custom report or wrap-up: "Give me a wrap-up for the Leadership Summit – attendance, top registration questions, dietary requirements, and revenue"

• Automate manual actions: "For every new registrant, tag them by company from their email domain, tag anyone whose title contains CEO, CFO, or Founder as C-Suite, tag dietary restrictions from the intake question, and flag anyone from our top 20 accounts as VIP."

Every action RSVPify's in-app Cue assistant can take is available here, so Claude can drive your event program end-to-end.

RSVPify is the event operations platform built for organizers who need simplicity, speed, and powerful automation across the entire event lifecycle. From online invitations and registration to ticketing and check-in, RSVPify handles everything from intimate gatherings to large-scale enterprise programs. Equipped with enterprise-grade security, robust branding controls, and bidirectional integrations, RSVPify is built to work the way modern event teams want to work. Headquartered in Chicago, Illinois and trusted by over half of the Fortune 500. Learn more at rsvpify.com.

Tools

  • add_guests_from_contacts
  • add_party_member
  • assign_guest_to_seat
  • assign_guests_to_table
  • build_agent
  • bulk_group_guests
  • bulk_tag_guests
  • bulk_ungroup_guests
  • bulk_untag_guests
  • bulk_update_import_contacts
  • bulk_update_plus_one_allowance
  • check_in_guest
  • clone_block
  • clone_campaign
  • clone_event
  • clone_form
  • clone_seating_chart
  • clone_section
  • complete_import
  • counts_by
  • create_agenda_item
  • create_block
  • create_campaign
  • create_contact

Only use plugins from developers you trust. Anthropic does not control which tools developers make available and cannot verify that they will work as intended or that they won’t change.

View all plugins

HubSpot

Auto-connect

CRM context for every answer, insight, and action

By HubSpot

Add HubSpot in Claude (opens in new tab)

ClickUp

Auto-connect

Project management & collaboration for teams & agents

By ClickUp

Add ClickUp in Claude (opens in new tab)

Wispr Flow

Auto-connect

Your meetings, notes, and tasks from Wispr Flow — now native context for Claude.

By Wispr Flow

Add Wispr Flow in Claude (opens in new tab)

Gmail

Draft replies, summarize threads, & search your inbox

By Google

Add Gmail in Claude (opens in new tab)

Microsoft 365

Access SharePoint, OneDrive, Outlook, and Teams directly in Claude

By Anthropic

Add Microsoft 365 in Claude (opens in new tab)

Slack

Auto-connect

Send messages, create canvases, and fetch Slack data

By Slack

Add Slack in Claude (opens in new tab)