RT (Request Tracker)

MCP server for RT (Request Tracker) — search tickets, manage queues, add comments and replies, and update ticket fields.

Add to Claude
(opens in new tab)

Connects Claude to a live RT (Request Tracker) instance via the REST2 API. Supports searching tickets with TicketSQL, reading ticket details and history, creating and updating tickets (including custom fields, custom roles, links, and date fields), adding comments and replies, and looking up queues and users.

Tools

  • search_tickets
  • get_ticket
  • get_ticket_history
  • get_transaction
  • get_queue
  • list_queues
  • get_queue_fields
  • lookup_user
  • get_current_user
  • get_ticketsql_grammar
  • create_ticket
  • update_ticket
  • add_comment
  • add_reply
  • get_ticket_attachments
  • get_attachment
  • save_attachment

Only use plugins from developers you trust. Anthropic does not control which tools developers make available and cannot verify that they will work as intended or that they won’t change.

View all plugins

Google Drive

Search, read, and upload files instantly

By Google

Add Google Drive in Claude (opens in new tab)

Gmail

Draft replies, summarize threads, & search your inbox

By Google

Add Gmail in Claude (opens in new tab)

Google Calendar

Manage your schedule and coordinate meetings effortlessly

By Google

Add Google Calendar in Claude (opens in new tab)

Microsoft 365

Access SharePoint, OneDrive, Outlook, and Teams directly in Claude

By Anthropic

Add Microsoft 365 in Claude (opens in new tab)

Canva

Auto-connect

Search, create, autofill, and export Canva designs

By Canva

Add Canva in Claude (opens in new tab)

Slack

Auto-connect

Send messages, create canvases, and fetch Slack data

By Slack

Add Slack in Claude (opens in new tab)