Rtl Chat Fixer

Fixes jumbled RTL text in Cowork/Claude Desktop chat by teaching Claude how to structure mixed-direction responses for Hebrew, Arabic, Persian, Urdu and other RTL languages.

Add to Claude
(opens in new tab)

What’s included

rtl-chatEnsures Claude's chat responses are properly formatted for RTL (right-to-left) text in Hebrew, Arabic, Persian (Farsi), Urdu, and other RTL languages — especially when mixing with English or other LTR…Skill
View all plugins

Productivity

Manage tasks, plan your day, and build up memory of important context about your work. Syncs with your calendar, email, and chat to keep everything organized and on track.

Add Productivity in Claude (opens in new tab)

Enterprise Search

Search across all of your company's tools in one place. Find anything across email, chat, documents, and wikis without switching between apps.

Add Enterprise Search in Claude (opens in new tab)

Lovable

Build, run and grow real apps from Claude with Lovable. Bundles the official Lovable MCP server (remote, OAuth 2.1) with 13 skills: launch pages, a CRM filled with lookalike customers, research and hiring trackers, plain-language answers from an app's live database, a workspace security review, root-cause fixes shipped live, and idea, spreadsheet or Claude Design to a working app. Every skill asks before spending credits and before publishing.

Add Lovable in Claude (opens in new tab)

Ralph Loop

Continuous self-referential AI loops for interactive iterative development, implementing the Ralph Wiggum technique. Run Claude in a while-true loop with the same prompt until task completion.

Add Ralph Loop in Claude (opens in new tab)

Session Report

Generate an explorable HTML report of Claude Code session usage — tokens, cache efficiency, subagents, skills, and the most expensive prompts — from local ~/.claude/projects transcripts.

Add Session Report in Claude (opens in new tab)

Cowork Memory

Persistent memory across Cowork sessions. Automatically recalls past decisions, file changes, insights, and errors so you never lose context between sessions. Inspired by claude-mem, rebuilt natively for Cowork.

Add Cowork Memory in Claude (opens in new tab)