Ruby LSP

Ruby language server for code intelligence and analysis

  • Install in
  • Plugin source View source
  • Installs 8,903

Integrates the Ruby Language Server into Claude Code, providing rich code intelligence and analysis for Ruby projects. Supports .rb, .rake, .gemspec, .ru, and .erb files with features like go-to-definition, hover documentation, code completion, signature help, and diagnostics. Built on Shopify's open-source Ruby LSP implementation, it brings a full-featured Ruby development experience directly into your workflow.

The plugin delivers comprehensive navigation and refactoring capabilities including find references, workspace-wide symbol search, rename symbol, extract-to-variable/method refactorings, and intelligent code actions for quick fixes. Semantic highlighting, inlay hints, and folding ranges help you read and understand Ruby code more effectively.

Analysis features surface syntax errors and linting violations inline, while formatting support keeps your code consistent on save or on demand — including range formatting and on-type completion of end tokens. The extensible add-on system supports Ruby LSP Rails, RSpec, and other community extensions.

How to use: Install the plugin and ensure Ruby 3.0+ is available in your environment (install via gem install ruby-lsp or add gem 'ruby-lsp' to your Gemfile). Once enabled, Claude Code automatically gains Ruby code intelligence — ask things like "go to the definition of this method," "what does this class do," "find all references to UserController," or "rename the Invoice module across the project."

Other plugins

Frontend Design

Frontend design skill for UI/UX implementation

Superpowers

Core skills library for Claude Code: TDD, debugging, collaboration patterns, and proven techniques

Code Review

Automated code review for pull requests using multiple specialized agents with confidence-based scoring

Context7

Upstash Context7 MCP server for up-to-date documentation lookup. Connects to Context7's hosted remote MCP server (https://mcp.context7.com/mcp) — no local Node.js or npx required — to pull version-specific documentation and code examples directly from source repositories into your LLM context. Authenticate with Context7 when prompted.

Code Simplifier

Agent that simplifies and refines code for clarity, consistency, and maintainability while preserving functionality

Playwright

Browser automation and end-to-end testing MCP server by Microsoft. Enables Claude to interact with web pages, take screenshots, fill forms, click elements, and perform automated browser testing workflows.