Rula

Find a mental health provider who gets you, and takes your insurance.

Add to Claude
(opens in new tab)

Find someone to talk to when you need it most. Search by specialty and insurance carrier and browse licensed mental healthcare providers who fit your needs and can see you as soon as tomorrow. Whether you are looking for therapy or mental health medication-management options, choose from 22,000+ providers with diverse backgrounds and specialties. 95% of patients report making progress on the issues that brought them to Rula. When you're ready, we make it easy to get started. Availability varies by location and insurance. Results may vary based on the patient, provider, and individual patient conditions.

The Rula Connector is not for use in emergencies. If you are experiencing emotional distress or a suicidal crisis, call or text 988. For a medical emergency, call 911.

Tools

  • get_provider
  • get_provider_slots
  • list_accepted_insurances
  • search_providers
  • start_booking

Only use plugins from developers you trust. Anthropic does not control which tools developers make available and cannot verify that they will work as intended or that they won’t change.

View all plugins

Strava

Analyze, summarize, and explore your Strava data

By Strava, Inc.

Add Strava in Claude (opens in new tab)

athletedata

Connect Garmin, WHOOP, Oura, Apple Health and 40+ apps so Claude can analyse your training, sleep and HRV and send workouts straight to your watch.

By HealthspanOS AG

Add athletedata in Claude (opens in new tab)

Hevy

Hevy is a mobile app for tracking gym workouts. Analyse your workouts, build programs and save them to Hevy.

By Hevy Studios S.L.

Add Hevy in Claude (opens in new tab)

Flexpa

All your health records, from your doctor's office to your health insurance, in one place

By Flexpa

Add Flexpa in Claude (opens in new tab)

Data from The Demographic and Health Surveys Program

By ICF

Add Demographic and Health Surveys in Claude (opens in new tab)

Zocdoc

Find in-network doctors, see ratings from real patients, and book instantly

By Zocdoc

Add Zocdoc in Claude (opens in new tab)