Runpod
Anthropic verifiedOfficial Runpod agent skills and MCP server — run Runpod tasks (pods, serverless, templates, volumes) with runpodctl and flash, plus conceptual guidance and worked golden paths.
Other plugins
Frontend Design
Anthropic verifiedFrontend design skill for UI/UX implementation
Superpowers
Anthropic verifiedCore skills library for Claude Code: TDD, debugging, collaboration patterns, and proven techniques
Code Review
Anthropic verifiedAutomated code review for pull requests using multiple specialized agents with confidence-based scoring
Context7
Anthropic verifiedUpstash Context7 MCP server for up-to-date documentation lookup. Connects to Context7's hosted remote MCP server (https://mcp.context7.com/mcp) — no local Node.js or npx required — to pull version-specific documentation and code examples directly from source repositories into your LLM context. Authenticate with Context7 when prompted.
Code Simplifier
Anthropic verifiedAgent that simplifies and refines code for clarity, consistency, and maintainability while preserving functionality
Playwright
Anthropic verifiedBrowser automation and end-to-end testing MCP server by Microsoft. Enables Claude to interact with web pages, take screenshots, fill forms, click elements, and perform automated browser testing workflows.