Runway Dev

Get guidance for integrating video, image and audio generation with the Runway API and official SDKs. Connect to your Runway Dev account to inspect available models and task errors, manage Model Routers and existing real-time avatars, and inspect recorded routing decisions.

Other plugins

frontend-design

Frontend design skill for UI/UX implementation

Superpowers

Core skills library for Claude Code: TDD, debugging, collaboration patterns, and proven techniques

code-review

Automated code review for pull requests using multiple specialized agents with confidence-based scoring

context7

Upstash Context7 MCP server for up-to-date documentation lookup. Connects to Context7's hosted remote MCP server (https://mcp.context7.com/mcp) — no local Node.js or npx required — to pull version-specific documentation and code examples directly from source repositories into your LLM context. Authenticate with Context7 when prompted.

code-simplifier

Agent that simplifies and refines code for clarity, consistency, and maintainability while preserving functionality

playwright

Browser automation and end-to-end testing MCP server by Microsoft. Enables Claude to interact with web pages, take screenshots, fill forms, click elements, and perform automated browser testing workflows.