Runway Dev

Runway Dev helps you integrate video, image and audio generation into your apps through Runway’s API, with models from Runway and other providers.

Add to Claude
(opens in new tab)

The Runway Dev MCP connects to your Runway Dev account so your coding agent can inspect the models your project can use, including their input limits and prices; manage Model Router configurations and live-avatar resources; inspect recorded task-routing decisions; and read available task error details.

Skills provide guidance for using the official SDKs and integrating models, Model Routers, Recipes, Workflows and live avatars.

Who it’s for: developers integrating generative media into apps, products, tools and pipelines.

Limitations: the plugin provides integration guidance and account-management tools. Media generation runs through the Runway API in your application. You need a Runway Dev account to access project resources.

Tools

  • create_avatar_knowledge_document
  • create_model_router
  • delete_avatar
  • delete_avatar_knowledge_document
  • delete_model_router
  • get_avatar
  • get_avatar_knowledge_document
  • get_credit_balance
  • get_model_router
  • get_task
  • get_task_routing
  • get_workflows_setup_guide
  • list_avatar_knowledge_documents
  • list_avatars
  • list_model_routers
  • list_models
  • list_projects
  • update_avatar
  • update_avatar_knowledge_document
  • update_model_router
  • whoami

Only use plugins from developers you trust. Anthropic does not control which tools developers make available and cannot verify that they will work as intended or that they won’t change.

View all plugins

Canva

Auto-connect

Search, create, autofill, and export Canva designs

By Canva

Add Canva in Claude (opens in new tab)

Figma

Auto-connect

Generate diagrams and better code from Figma context

By Figma

Add Figma in Claude (opens in new tab)

Frontend Design

Frontend design skill for UI/UX implementation

Skills · anthropics/claude-plugins-official

Add Frontend Design in Claude (opens in new tab)

Adobe

Design, combine, and edit with Adobe pro tools

By Adobe Inc.

Add Adobe in Claude (opens in new tab)

Design

Accelerate design workflows — critique, design system management, UX writing, accessibility audits, research synthesis, and dev handoff. From exploration to pixel-perfect specs.

Skills · anthropics/knowledge-work-plugins

Add Design in Claude (opens in new tab)

Atlassian

Auto-connect

Search, read and update Jira, Confluence, Bitbucket, Loom and other Atlassian apps with your existing Atlassian permissions.

By Atlassian

Add Atlassian in Claude (opens in new tab)