Runway (runway.team)

Automate, coordinate, and monitor your team's mobile app releases.

Add to Claude
(opens in new tab)

The Runway connector for Claude provides AI agents with access to your Runway instance. With this integration you can ask agents for information about your org, apps and releases, have agents take actions to move releases forward, interact with builds and buckets in Build Distro, and manage your team and organization in Runway.

Tools

  • approve_fix_request
  • create_approval
  • create_build_bucket
  • create_checklist_item
  • create_fix_request
  • create_regression_items
  • create_regression_step_checklist_item
  • create_release
  • create_triage_issue
  • create_user_group
  • delete_build
  • delete_group
  • delete_release
  • developer_reject_submission
  • get_app
  • get_bucket_build
  • get_build_bucket
  • get_checklist_item
  • get_custom_ci_build_additional_file_download
  • get_custom_ci_build_artifact_download
  • get_fix_request
  • get_fix_request_form_fields_settings
  • get_org
  • get_org_metrics

Only use plugins from developers you trust. Anthropic does not control which tools developers make available and cannot verify that they will work as intended or that they won’t change.

View all plugins

Supabase

Auto-connect

Manage databases, authentication, and storage

Add Supabase in Claude (opens in new tab)

Vercel

Auto-connect

Analyze, debug, and manage projects and deployments

Add Vercel in Claude (opens in new tab)

Netlify

Create, deploy, manage, and secure websites on Netlify.

Add Netlify in Claude (opens in new tab)

Atlassian

Auto-connect

Search, read and update Jira, Confluence, Bitbucket, Loom and other Atlassian apps with your existing Atlassian permissions.

Add Atlassian in Claude (opens in new tab)

Superpowers

Core skills library for Claude Code: TDD, debugging, collaboration patterns, and proven techniques

Add Superpowers in Claude (opens in new tab)

Linear

Auto-connect

Manage issues, projects & team workflows in Linear

Add Linear in Claude (opens in new tab)