Rust Analyzer LSP

Rust language server for code intelligence and analysis

  • Install in
  • Plugin source View source
  • Installs 35,933

Rust Analyzer LSP integrates the official Rust language server with Claude Code, providing powerful code intelligence and analysis for Rust projects. It delivers IDE-quality features including go-to-definition, find-all-references, intelligent code completion, and real-time diagnostics from rustc and clippy.

The plugin supports refactoring operations, integrated rustfmt formatting, and comprehensive code navigation for .rs files. It leverages the same rust-analyzer engine used by VS Code, Vim, Emacs, and other major editors.

How to use: Once installed (via rustup, Homebrew, or your package manager), the plugin automatically activates when working with Rust files. Ask Claude to "analyze this Rust code", "find all references to this function", "go to the definition of this struct", or "check for clippy warnings in my project".

Other plugins

Frontend Design

Frontend design skill for UI/UX implementation

Superpowers

Core skills library for Claude Code: TDD, debugging, collaboration patterns, and proven techniques

Code Review

Automated code review for pull requests using multiple specialized agents with confidence-based scoring

Context7

Upstash Context7 MCP server for up-to-date documentation lookup. Connects to Context7's hosted remote MCP server (https://mcp.context7.com/mcp) — no local Node.js or npx required — to pull version-specific documentation and code examples directly from source repositories into your LLM context. Authenticate with Context7 when prompted.

Code Simplifier

Agent that simplifies and refines code for clarity, consistency, and maintainability while preserving functionality

Playwright

Browser automation and end-to-end testing MCP server by Microsoft. Enables Claude to interact with web pages, take screenshots, fill forms, click elements, and perform automated browser testing workflows.