S&P - Deterministic Retrieval

Deterministic access to S&P Global data

Add to Claude
(opens in new tab)

Deterministic Retrieval provides structured, API-driven access to S&P Global data for LLMs and agent-based systems that know exactly what they need. Using defined parameters and structured queries, it returns fast, predictable, cited results, with full customer control over orchestration, tool selection, and execution. Built by Kensho, S&P Global's AI innovation engine, the solution is ideal for company-specific research, financial analysis, transcript intelligence, and multi-entity comparisons. Can be used alongside S&P Global - Adaptive Retrieval for teams that need both structured and flexible data access.

Tools

  • get_latest
  • get_n_quarters_ago
  • get_business_relationship_from_identifiers
  • get_capitalization_from_identifiers
  • get_info_from_identifiers
  • get_company_other_names_from_identifiers
  • get_company_summary_from_identifiers
  • get_company_description_from_identifiers
  • get_competitors_from_identifiers
  • get_next_earnings_from_identifiers
  • get_cusip_from_identifiers
  • get_isin_from_identifiers
  • get_earnings_from_identifiers
  • get_latest_earnings_from_identifiers
  • get_transcript_from_key_dev_id
  • get_financial_line_item_from_identifiers
  • get_prices_from_identifiers
  • get_segments_from_identifiers
  • get_financial_statement_from_identifiers
  • get_advisors_for_company_in_transactions
  • get_merger_info_from_transaction_id
  • get_mergers_from_identifiers

Only use plugins from developers you trust. Anthropic does not control which tools developers make available and cannot verify that they will work as intended or that they won’t change.

View all plugins

Small Business

Pre-built small business workflows to help you run and grow your business. Supports a majority of the tools you already use. You approve every step that touches money or customers. Install and then ask Claude to help you get onboarded.

Add Small Business in Claude (opens in new tab)

Stripe

Payment processing and financial infrastructure tools

Add Stripe in Claude (opens in new tab)

Retiring January 2027. Send QuickBooks invoices, estimates, payment links; get reports, bills, customers, leads, payroll, benchmarks and loans. Move to Intuit QuickBooks to keep working in Claude.

Add [Retiring] Intuit QuickBooks in Claude (opens in new tab)

Bigdata.com

Financial news, SEC filings, earnings call transcripts, fundamentals, sentiment, market data and stock research for AI, with every answer cited. The sources that move markets.

Add Bigdata.com in Claude (opens in new tab)

Intuit QuickBooks

Do your QuickBooks Online bookkeeping in Claude. New to QuickBooks? Create your company right in Claude and connect your bank to get started. Categorize and match transactions, reconcile accounts, and run reports like P&L, balance sheet, cash flow and A/R and A/P aging. Create and send invoices, estimates and payment links, and record bills, expenses and payments, always with a preview and your confirmation first. Switch between companies in one conversation.

Add Intuit QuickBooks in Claude (opens in new tab)

PitchBook Premium

PitchBook data, embedded in the way you work.

Add PitchBook Premium in Claude (opens in new tab)