S&P Global - Adaptive Retrieval

Flexible data access for complex workflows

Add to Claude
(opens in new tab)

Adaptive Retrieval is designed for open-ended, complex workflows where the data path isn't predefined. Submit a natural language query and the system dynamically routes across S&P Global data sources, from Market Intelligence to Energy data, generating queries and assembling cited results automatically. Built by Kensho, S&P Global's AI innovation engine, the solution is ideal for deep research, multi-step analysis, and autonomous agent workflows. Can be used alongside S&P Global - Deterministic Retrieval for teams that need both structured and flexible data access.

View all plugins

Small Business

Pre-built small business workflows to help you run and grow your business. Supports a majority of the tools you already use. You approve every step that touches money or customers. Install and then ask Claude to help you get onboarded.

Add Small Business in Claude (opens in new tab)

Stripe

Payment processing and financial infrastructure tools

Add Stripe in Claude (opens in new tab)

Retiring January 2027. Send QuickBooks invoices, estimates, payment links; get reports, bills, customers, leads, payroll, benchmarks and loans. Move to Intuit QuickBooks to keep working in Claude.

Add [Retiring] Intuit QuickBooks in Claude (opens in new tab)

Bigdata.com

Financial news, SEC filings, earnings call transcripts, fundamentals, sentiment, market data and stock research for AI, with every answer cited. The sources that move markets.

Add Bigdata.com in Claude (opens in new tab)

Intuit QuickBooks

Do your QuickBooks Online bookkeeping in Claude. New to QuickBooks? Create your company right in Claude and connect your bank to get started. Categorize and match transactions, reconcile accounts, and run reports like P&L, balance sheet, cash flow and A/R and A/P aging. Create and send invoices, estimates and payment links, and record bills, expenses and payments, always with a preview and your confirmation first. Switch between companies in one conversation.

Add Intuit QuickBooks in Claude (opens in new tab)

PitchBook Premium

PitchBook data, embedded in the way you work.

Add PitchBook Premium in Claude (opens in new tab)