Saga — Project Tracker for AI Agents

A Jira-like project tracker MCP server for AI agents. SQLite-backed, per-project scoped, with full hierarchy and activity logging — so LLMs never lose track.

Add to Claude
(opens in new tab)

Saga gives your AI assistant a structured SQLite database to track projects, epics, tasks, subtasks, notes, and decisions across sessions. No more scattered markdown files — one `tracker_dashboard` call gives full project context to resume work.

**Key features:**

- Full hierarchy: Projects > Epics > Tasks > Subtasks

- Task dependencies: Express sequencing with auto-block/unblock

- Comments: Threaded discussions on tasks for decision trails

- Templates: Reusable task sets with variable substitution

- Dashboard: One tool call gives full overview with natural language summary

- SQLite: Self-contained `.tracker.db` file per project — zero setup

- Activity log: Every mutation is automatically tracked

- Notes system: Decisions, context, meeting notes, blockers

- Batch operations: Create multiple subtasks or update multiple tasks in one call

- 31 focused tools with safety annotations

- Import/export: Full project backup and migration as JSON

Tools

  • tracker_init
  • tracker_dashboard
  • project_create
  • project_list
  • project_update
  • epic_create
  • epic_list
  • epic_update
  • task_create
  • task_list
  • task_get
  • task_update
  • task_batch_update
  • subtask_create
  • subtask_update
  • subtask_delete
  • comment_add
  • comment_list
  • template_create
  • template_list
  • template_apply
  • template_delete
  • note_save
  • note_list

Only use plugins from developers you trust. Anthropic does not control which tools developers make available and cannot verify that they will work as intended or that they won’t change.

View all plugins

Google Drive

Search, read, and upload files instantly

Add Google Drive in Claude (opens in new tab)

Gmail

Draft replies, summarize threads, & search your inbox

Add Gmail in Claude (opens in new tab)

Google Calendar

Manage your schedule and coordinate meetings effortlessly

Add Google Calendar in Claude (opens in new tab)

Microsoft 365

Access SharePoint, OneDrive, Outlook, and Teams directly in Claude

Add Microsoft 365 in Claude (opens in new tab)

Canva

Auto-connect

Search, create, autofill, and export Canva designs

Add Canva in Claude (opens in new tab)

Slack

Auto-connect

Send messages, create canvases, and fetch Slack data

Add Slack in Claude (opens in new tab)