SageMaker AI

Build, train, and deploy AI models with deep AWS AI/ML expertise brought directly into your coding assistants, covering the surface area of Amazon SageMaker AI.

  • Install in
  • Plugin source View source
  • Installs 1,469

Build, train, and deploy AI models with deep AWS AI/ML expertise brought directly into your coding assistants, covering the surface area of Amazon SageMaker AI.

Other plugins

Frontend Design

Frontend design skill for UI/UX implementation

Superpowers

Core skills library for Claude Code: TDD, debugging, collaboration patterns, and proven techniques

Code Review

Automated code review for pull requests using multiple specialized agents with confidence-based scoring

Context7

Upstash Context7 MCP server for up-to-date documentation lookup. Connects to Context7's hosted remote MCP server (https://mcp.context7.com/mcp) — no local Node.js or npx required — to pull version-specific documentation and code examples directly from source repositories into your LLM context. Authenticate with Context7 when prompted.

Code Simplifier

Agent that simplifies and refines code for clarity, consistency, and maintainability while preserving functionality

Playwright

Browser automation and end-to-end testing MCP server by Microsoft. Enables Claude to interact with web pages, take screenshots, fill forms, click elements, and perform automated browser testing workflows.