Saily

Browse and buy eSIM data plans for 190+ countries

Add to Claude
(opens in new tab)

Saily is an eSIM store offering mobile data plans for travel across 190+ countries. The Saily MCP server lets AI agents browse plans by country, compare prices and data allowances, and help users purchase eSIMs. Agents can search plans, create checkout sessions, and complete purchases using Shared Payment Tokens (SPT) via Stripe's agentic commerce infrastructure. Alternatively, users can be redirected to the Saily website to complete checkout directly. The server supports OAuth 2.1 with PKCE for authentication and the Machine Payment Protocol (MPP) for direct REST-based purchases.

Tools

  • browse_plans
  • complete_order
  • create_checkout
  • get_payment_providers
  • get_payment_status
  • purchase

Only use plugins from developers you trust. Anthropic does not control which tools developers make available and cannot verify that they will work as intended or that they won’t change.

View all plugins

ClickUp

Auto-connect

Project management & collaboration for teams & agents

By ClickUp

Add ClickUp in Claude (opens in new tab)

Wispr Flow

Auto-connect

Your meetings, notes, and tasks from Wispr Flow — now native context for Claude.

By Wispr Flow

Add Wispr Flow in Claude (opens in new tab)

Gmail

Draft replies, summarize threads, & search your inbox

By Google

Add Gmail in Claude (opens in new tab)

Microsoft 365

Access SharePoint, OneDrive, Outlook, and Teams directly in Claude

By Anthropic

Add Microsoft 365 in Claude (opens in new tab)

Slack

Auto-connect

Send messages, create canvases, and fetch Slack data

By Slack

Add Slack in Claude (opens in new tab)

Notion

Auto-connect

Connect your Notion workspace to search, update, and power workflows across tools

By Notion

Add Notion in Claude (opens in new tab)