Sale & Profit Check for Etsy

Check your profit before you run an Etsy sale. Enter a discount and see what each listing earns after Etsy fees and your costs, which ones would lose money, and how far you can go.

Add to Claude
(opens in new tab)

What’s included

  • MakeboxConnects to mcp.makebox.ai

  • check-sale-profitCheck what an Etsy sale or discount does to profit for one or many listings, after Etsy fees and costs. Use before a seller runs a sale, Black Friday or coupon, or asks if a percentage off still makes…
  • choose-sale-datesShow the next good moments for an Etsy sale, such as Black Friday or Mother's Day, and check the profit for a planned percentage. Use when a seller asks when to run a sale, wants a sale plan for the y…
  • find-discount-limitFind the biggest discount an Etsy listing can take while keeping a chosen profit or margin. Use when a seller asks how much they can discount, the lowest price they can accept, or break-even for a sal…
  • price-change-checkCheck what raising or lowering an Etsy price does to profit per sale, and how many fewer sales would still earn the same. Use when a seller asks whether to raise prices, what a price increase brings,…
  • profit-by-listingShow profit and margin for each Etsy listing at the current price, after Etsy fees and cost, lowest first. Use when a seller asks which listings make money, wants a margin report, or wants to save pro…
View all plugins

Shopify

Build, manage, and analyze your Shopify store

Add Shopify in Claude (opens in new tab)

HubSpot

Auto-connect

CRM context for every answer, insight, and action

Add HubSpot in Claude (opens in new tab)

Small Business

Pre-built small business workflows to help you run and grow your business. Supports a majority of the tools you already use. You approve every step that touches money or customers. Install and then ask Claude to help you get onboarded.

Add Small Business in Claude (opens in new tab)

Stripe

Payment processing and financial infrastructure tools

Add Stripe in Claude (opens in new tab)

Amazon Selling Partner

Connect your Amazon Seller Central account to Claude. Ask about sales, inventory, and listing performance and get recommendations grounded in your own data, not generic advice. Review and approve every action, without switching back to Seller Central. Currently in beta.

Add Amazon Selling Partner in Claude (opens in new tab)

MakeBox for Etsy

Etsy SEO, listing creation, keyword research and shop management for Etsy sellers. After installing, sign in to MakeBox once (in Codex: Settings, Plugins, MCPs, makebox, Authenticate); your Etsy shop is connected in MakeBox, never through this plugin.

Add MakeBox for Etsy in Claude (opens in new tab)