Sales

Prep calls, summarize and follow up, research accounts, review deals and pipeline, and write the forecast, using the CRM, email, calendar and chat tools your team already uses, or uploaded files. Updates records, drafts or sends email, posts to chat and books meetings when you ask.

Add to Claude
(opens in new tab)

Sales helps with prospecting, outreach, pipeline management, call preparation, and deal strategy. Every command works standalone with web search and your input, and gets supercharged when you connect your CRM, email, and other tools.

Use /call-summary to process call notes or transcripts into structured summaries with action items and draft follow-ups. Use /forecast to generate weighted sales forecasts with best/likely/worst scenarios from a CSV or pipeline description, and /pipeline-review to analyze pipeline health, flag risks like stale deals, and get a weekly action plan.

The plugin's skills activate automatically when relevant: account research for company intel and key contacts, call prep with suggested agendas and discovery questions, daily briefings with pipeline alerts, research-first outreach drafting, and competitive intelligence with differentiation matrices and sales talk tracks.

Connect your CRM, call transcription platform, enrichment tools, and chat via MCP for richer context — or work standalone by pasting notes, uploading CSVs, and describing your situation.

Other plugins

Slack

Slack AI tools for users and developers: interact with your workspace via the Slack MCP server and use skills to develop Slack apps.

Data

Write SQL, explore datasets, and generate insights faster. Build visualizations and dashboards, and turn raw data into clear stories for stakeholders.

Adobe

Brings together Adobe Creative Cloud tools for images, vectors, design, and video. Edit multiple assets at once, adapt for different platforms, and complete multi-step creative workflows for polished results.

ZoomInfo

Search companies and contacts, enrich leads, find lookalikes, and get AI-ranked contact recommendations. Pre-built skills chain multiple ZoomInfo tools into complete B2B sales workflows.

Apollo

Prospect, enrich leads, load outreach sequences, and query sales analytics with Apollo.io — one-click MCP server integration for Claude Code and Cowork.

BigQuery

Connect, query, and generate data insights for BigQuery datasets and data.