Sales Analytics Agent

Prepare for a Salesforce pipeline review. See what's open, what changed and which deal to discuss first. Connect with the included Salesforce server or the CLI, try a sample or use a redacted CSV. The skill only reads, but the Salesforce server can also create, update and delete records your account can edit. Block its write tools to enforce read-only.

Add to Claude
(opens in new tab)

What’s included

  • salesforce-askGuide Salesforce pipeline reviews. Use for Salesforce MCP or CLI setup, exports, deals, demos, slippage, bookings, renewals, win rates and activity. Load for record change requests to check limits. No…

  • PostToolUseRuns after a tool call
  • SessionEndRuns when a session ends
  • UserPromptExpansion
View all plugins

HubSpot

Auto-connect

CRM context for every answer, insight, and action

Add HubSpot in Claude (opens in new tab)

monday.com

Auto-connect

monday.com project management & CRM for projects, tasks, portfolios, boards, workflows, milestones, dependencies, forms, dashboards, cross-project portfolio status, and critical paths.

Add monday.com in Claude (opens in new tab)

Small Business

Pre-built small business workflows to help you run and grow your business. Supports a majority of the tools you already use. You approve every step that touches money or customers. Install and then ask Claude to help you get onboarded.

Add Small Business in Claude (opens in new tab)

Atlassian

Auto-connect

Search, read and update Jira, Confluence, Bitbucket, Loom and other Atlassian apps with your existing Atlassian permissions.

Add Atlassian in Claude (opens in new tab)

Shopify

Build, manage, and analyze your Shopify store

Add Shopify in Claude (opens in new tab)

Linear

Auto-connect

Manage issues, projects & team workflows in Linear

Add Linear in Claude (opens in new tab)