Sales Pipeline for GoHighLevel

See your GoHighLevel deals on a board, find the ones that are stuck, get the next step for each deal, and move, update or close deals after you approve the exact change. You get all MakeBox tools for GoHighLevel, not only deals: more than 700 actions for contacts, conversations, calendars, workflows, invoices, emails, social posts, AI agents and more. One MakeBox plan covers all the tools and all MakeBox plugins for GoHighLevel.

Add to Claude
(opens in new tab)

What’s included

  • Makebox GhlConnects to mcp.makebox.ai

  • find-stuck-dealsFind GoHighLevel deals that are stuck in one stage too long and explain what holds each of them. Use when someone asks what is stuck, stalled, old or forgotten in the pipeline, which deals need attent…
  • forecast-salesEstimate which GoHighLevel deals may close in a period and for how much, from the values, dates and chances in the CRM, and compare with what was won. Use when someone asks for a sales forecast, expec…
  • more-gohighlevel-toolsRead or change any other part of GoHighLevel than deals, and show everything MakeBox can do there. Use when no other installed skill fits, always before the first tool call, also for a short complete…
  • plan-next-stepRead everything about one GoHighLevel deal and say the next step to take, with a message or task ready. Use when someone asks what to do with a deal, how to move it forward, or for a deal summary.
  • show-pipeline-boardShow the GoHighLevel sales pipeline as a board with stages, deals, values and days in stage. Use when someone asks to see their pipeline, deals, opportunities, stages or what is open, or wants a summa…
  • update-dealsMove GoHighLevel deals to another stage, change value, owner or close date, mark them won or lost, or add a new deal, each after approval. Use when someone says move, update, close, reopen, win, lose…
View all plugins

HubSpot

Auto-connect

CRM context for every answer, insight, and action

Add HubSpot in Claude (opens in new tab)

Small Business

Pre-built small business workflows to help you run and grow your business. Supports a majority of the tools you already use. You approve every step that touches money or customers. Install and then ask Claude to help you get onboarded.

Add Small Business in Claude (opens in new tab)

ClickUp

Auto-connect

Project management & collaboration for teams & agents

Add ClickUp in Claude (opens in new tab)

monday.com

Auto-connect

monday.com project management & CRM for projects, tasks, portfolios, boards, workflows, milestones, dependencies, forms, dashboards, cross-project portfolio status, and critical paths.

Add monday.com in Claude (opens in new tab)

Gmail

Draft replies, summarize threads, & search your inbox

Add Gmail in Claude (opens in new tab)

Microsoft 365

Access SharePoint, OneDrive, Outlook, and Teams directly in Claude

Add Microsoft 365 in Claude (opens in new tab)