Salesflare

Manage and explore your CRM in Claude

Add to Claude
(opens in new tab)

Salesflare connects Claude to your Salesflare CRM, so you can find, summarize, and update sales data without switching tools.

Use it to look up accounts, contacts, opportunities, tasks, notes, meetings, and customer interactions; summarize relationship history; identify deals that need follow-up; create or update CRM records; and prepare better outreach based on real CRM context.

Salesflare is a simple yet powerful CRM for small and medium-sized B2B businesses. It helps teams track leads automatically, follow up consistently, manage visual sales pipelines, collaborate on customer relationships, and reduce manual CRM admin. The connector brings that CRM context into Claude so sales teams can work faster while staying grounded in their actual Salesflare data.

This connector can read and write CRM data according to the permissions of the connected Salesflare user.

Tools

  • create_account
  • create_contact
  • create_opportunity
  • create_task
  • get_account_feed
  • list_accounts
  • list_contacts
  • list_opportunities
  • list_pipelines
  • list_tags
  • list_tasks
  • list_users
  • update_account
  • update_contact
  • update_opportunity
  • update_task

Only use plugins from developers you trust. Anthropic does not control which tools developers make available and cannot verify that they will work as intended or that they won’t change.

View all plugins

HubSpot

Auto-connect

CRM context for every answer, insight, and action

By HubSpot

Add HubSpot in Claude (opens in new tab)

monday.com

Auto-connect

monday.com project management & CRM for projects, tasks, portfolios, boards, workflows, milestones, dependencies, forms, dashboards, cross-project portfolio status, and critical paths.

By monday.com

Add monday.com in Claude (opens in new tab)

Apollo.io

Auto-connect

Find leads by hiring and funding signals, enrich contacts, and manage outreach sequences

By Apollo.io

Add Apollo.io in Claude (opens in new tab)

Atlassian

Auto-connect

Search, read and update Jira, Confluence, Bitbucket, Loom and other Atlassian apps with your existing Atlassian permissions.

By Atlassian

Add Atlassian in Claude (opens in new tab)

Shopify

Build, manage, and analyze your Shopify store

By Shopify

Add Shopify in Claude (opens in new tab)

Linear

Auto-connect

Manage issues, projects & team workflows in Linear

By Linear (Linear Orbit, Inc.)

Add Linear in Claude (opens in new tab)