Salesforce in Claude

Sell, market, quote, and serve B2B buyers, all from Claude.

Salesforce in Claude is now generally available on Claude Team and Enterprise plans. The plugin pairs the Salesforce MCP Server with prebuilt skills for sales, marketing, revenue, and B2B commerce teams.

Prep for meetings, check pipeline, plan campaigns, manage quotes and orders, and update Salesforce without leaving the conversation. Builders can also configure and customize Salesforce.

Everything works within your existing Salesforce permissions. Available skills depend on your Salesforce licenses.

To get started, an owner of your Claude organization adds the Salesforce connector, then the plugin. Each user signs in with their own Salesforce account.

Other plugins

Frontend Design

Frontend design skill for UI/UX implementation

Superpowers

Core skills library for Claude Code: TDD, debugging, collaboration patterns, and proven techniques

Code Review

Automated code review for pull requests using multiple specialized agents with confidence-based scoring

Context7

Upstash Context7 MCP server for up-to-date documentation lookup. Connects to Context7's hosted remote MCP server (https://mcp.context7.com/mcp) — no local Node.js or npx required — to pull version-specific documentation and code examples directly from source repositories into your LLM context. Authenticate with Context7 when prompted.

Code Simplifier

Agent that simplifies and refines code for clarity, consistency, and maintainability while preserving functionality

Playwright

Browser automation and end-to-end testing MCP server by Microsoft. Enables Claude to interact with web pages, take screenshots, fill forms, click elements, and perform automated browser testing workflows.