Salesforce

Sell, serve, and operate at scale with Salesforce.

Add to Claude
(opens in new tab)

The Salesforce MCP Server lets your teams securely access Customer 360 data and Salesforce capabilities without leaving the chat — all while honoring Salesforce security, permissions, and governance. Knowledge workers ask about pipeline, summarize cases, create campaigns, draft updates, and reason across accounts, opportunities, and more — grounded in real Salesforce data. Builders can use the Salesforce MCP server to configure and customize Salesforce to move their teams faster than ever.

Tools

  • describe
  • discover
  • dispatch
  • dispatch_readonly
  • display_widget

Only use plugins from developers you trust. Anthropic does not control which tools developers make available and cannot verify that they will work as intended or that they won’t change.

View all plugins

Notion

Auto-connect

Connect your Notion workspace to search, update, and power workflows across tools

Add Notion in Claude (opens in new tab)

Supabase

Auto-connect

Manage databases, authentication, and storage

Add Supabase in Claude (opens in new tab)

Shopify

Build, manage, and analyze your Shopify store

Add Shopify in Claude (opens in new tab)

HubSpot

Auto-connect

CRM context for every answer, insight, and action

Add HubSpot in Claude (opens in new tab)

Schedule posts, analyze, and manage social media with AI

Add Metricool Social Media Management in Claude (opens in new tab)

Windsor.ai

Instagram, Meta Ads, Google Ads, Google Analytics, Google Search Console, Google Business Profile, YouTube, TikTok, LinkedIn & 350+ sources. Report on them and manage ads and posts.

Add Windsor.ai in Claude (opens in new tab)