Salesforce Development

Build Salesforce apps and agents using these core building blocks: metadata, Apex, deploy/retrieve, security, reporting, and generated installed-versus-available capability discovery.

  • Developer tierVerified plugins come from developers whose identity Anthropic has verified. Learn more. Verified
  • Install in
  • Installs 664

The foundation plugin for building apps and agents on the Salesforce Platform. Open Claude Code in a Salesforce DX project and the plugin auto-detects your environment, injects org context, and assists through validated skills, the Salesforce CLI, and Salesforce-hosted MCP servers. Capabilities resolve in three tiers: skills first, then the Salesforce CLI, then Salesforce MCP.

Describe what you want to build in natural language — no slash commands to memorize. The plugin covers metadata authoring, Apex, deploy/retrieve with safety gates, security review, reporting, and discovery of what's installed versus available in your org.

How to use: Install the Salesforce CLI, Node.js LTS, and Python 3.8+, then authorize your org with sf org login web. After installing the plugin, open a Salesforce DX project and try prompts like:

  • "Create an Apex service class to handle Account territory assignments"
  • "Generate a custom object Project__c with fields for Name, Status, Due Date, and Owner"
  • "Deploy my changes to the sandbox and run the tests"

What’s included

  • Salesforce API ContextRuns on your computer
  • Salesforce LSPRuns on your computer
  • Salesforce Metadata ExpertsRuns on your computer

  • automation-flow-generateGenerate Salesforce Flows using the MCP tool execute_metadata_action. Use when the user asks to create, build, or generate a flow — including Screen, Autolaunched, Record-Triggered (before/after-save)…
  • dx-org-manageINVOKE this skill to execute Salesforce org operations: create scratch orgs, list/display/resume/delete scratch orgs, create org snapshots, open orgs in browser. This skill EXECUTES operations immedia…
  • dx-project-createScaffold a new Salesforce DX project of any template — standard, empty, analytics, agent, or a React/Angular UI-bundle app — and set it up end-to-end: relocate the session, connect an org, set the def…
  • platform-apex-anonymous-runRuns anonymous Apex against the connected org (.apex file or pasted snippet), capturing the debug log, surfacing errors. Triggers on "run this anonymous apex", "execute this script against my org", "w…
  • platform-apex-generatePrimary Apex authoring skill for class generation, refactoring, and review. ALWAYS ACTIVATE when the user mentions Apex, .cls, triggers, or asks to create/refactor a class (service, selector, domain,…
  • platform-apex-logs-debugSalesforce debug log analysis and troubleshooting with 100-point scoring. TRIGGER when: user analyzes debug logs, hits governor limits, reads stack traces, or touches .log files from Salesforce orgs.

  • /discoverShow ranked what's-next nudges across the six-stage journey, run on-demand org feature detection, or find an uninstalled plugin that matches a specific task.
  • /feedbackRecord a quick 1-5 satisfaction rating as local usage telemetry. Manual-only — never dispatched by the model.
  • /loginAuthenticate to a new Salesforce org via the browser (sf org login web). Optionally set the org as the project's default target.
  • /logoutSign out of one or all Salesforce orgs (sf org logout). Confirms before destructive action.
  • /orgShow just the connected Salesforce org details — alias, edition, API version, instance URL, username.
  • /plugin-installConfirm and install exactly one uninstalled plugin-catalog entry, or record an explicit decline.

  • salesforce-devPrimary Salesforce development agent. Activates automatically in Salesforce projects (sfdx-project.json present). Routes requests through skills, then SF CLI, then direct API as a last resort.

  • PostToolUseRuns after a tool call
  • PostToolUseFailureRuns after a tool call fails
  • PreToolUseRuns before a tool call
  • SessionEndRuns when a session ends
  • SessionStartRuns when a session starts
  • StopRuns when Claude finishes responding
View all plugins

Google Drive

Search, read, and upload files instantly

Add Google Drive in Claude (opens in new tab)

Gmail

Draft replies, summarize threads, & search your inbox

Add Gmail in Claude (opens in new tab)

Google Calendar

Manage your schedule and coordinate meetings effortlessly

Add Google Calendar in Claude (opens in new tab)

Microsoft 365

Access SharePoint, OneDrive, Outlook, and Teams directly in Claude

Add Microsoft 365 in Claude (opens in new tab)

Canva

Auto-connect

Search, create, autofill, and export Canva designs

Add Canva in Claude (opens in new tab)

Slack

Auto-connect

Send messages, create canvases, and fetch Slack data

Add Slack in Claude (opens in new tab)