Salesforce - Beta

Sell, serve, and operate at scale with Salesforce.

Add to Claude
(opens in new tab)

The Salesforce MCP Server lets your teams securely access Customer 360 data and Salesforce capabilities without leaving the chat — all while honoring Salesforce security, permissions, and governance. Knowledge workers ask about pipeline, summarize cases, create campaigns, draft updates, and reason across accounts, opportunities, and more — grounded in real Salesforce data. Builders can use the Salesforce MCP server to configure and customize Salesforce to move their teams faster than ever.

The Salesforce Headless 360 MCP Server is a Beta Service. Read our Developer Documentation to learn more: https://developer.salesforce.com/docs/platform/hosted-mcp-servers/guide/headless-360-mcp.html

Tools

  • describe
  • discover
  • dispatch
  • dispatch_readonly

Only use plugins from developers you trust. Anthropic does not control which tools developers make available and cannot verify that they will work as intended or that they won’t change.

View all plugins

HubSpot

Auto-connect

CRM context for every answer, insight, and action

By HubSpot

Add HubSpot in Claude (opens in new tab)

monday.com

Auto-connect

monday.com project management & CRM for projects, tasks, portfolios, boards, workflows, milestones, dependencies, forms, dashboards, cross-project portfolio status, and critical paths.

By monday.com

Add monday.com in Claude (opens in new tab)

Apollo.io

Auto-connect

Find leads by hiring and funding signals, enrich contacts, and manage outreach sequences

By Apollo.io

Add Apollo.io in Claude (opens in new tab)

Atlassian

Auto-connect

Search, read and update Jira, Confluence, Bitbucket, Loom and other Atlassian apps with your existing Atlassian permissions.

By Atlassian

Add Atlassian in Claude (opens in new tab)

Shopify

Build, manage, and analyze your Shopify store

By Shopify

Add Shopify in Claude (opens in new tab)

Linear

Auto-connect

Manage issues, projects & team workflows in Linear

By Linear (Linear Orbit, Inc.)

Add Linear in Claude (opens in new tab)