Salesloft

Query live data about deals, engagement, and pipeline

Add to Claude
(opens in new tab)

Access your live Salesloft data directly inside Claude. Ask about deals, accounts, contacts, conversations, and pipeline status — and get answers grounded in real engagement data, call transcripts, and deal activity. Secured with OAuth 2.0 and role-scoped permissions so you only see your own data.

Tools

  • account_by_id
  • conversation_by_id
  • conversation_recording_by_id
  • conversation_transcript_by_id
  • current_team
  • current_user
  • opportunity_by_id
  • person_by_id
  • search_accounts
  • search_conversations
  • search_opportunities
  • search_people
  • search_users
  • user_by_id

Only use plugins from developers you trust. Anthropic does not control which tools developers make available and cannot verify that they will work as intended or that they won’t change.

View all plugins

HubSpot

Auto-connect

CRM context for every answer, insight, and action

By HubSpot

Add HubSpot in Claude (opens in new tab)

Apollo.io

Auto-connect

Find leads by hiring and funding signals, enrich contacts, and manage outreach sequences

By Apollo.io

Add Apollo.io in Claude (opens in new tab)

Shopify

Build, manage, and analyze your Shopify store

By Shopify

Add Shopify in Claude (opens in new tab)

monday.com

Auto-connect

monday.com project management & CRM for projects, tasks, portfolios, boards, workflows, milestones, dependencies, forms, dashboards, cross-project portfolio status, and critical paths.

By monday.com

Add monday.com in Claude (opens in new tab)

Retiring January 2027. Send QuickBooks invoices, estimates, payment links; get reports, bills, customers, leads, payroll, benchmarks and loans. Move to Intuit QuickBooks to keep working in Claude.

By Intuit QuickBooks

Add [Retiring] Intuit QuickBooks in Claude (opens in new tab)

Salesforce - Beta

Sell, serve, and operate at scale with Salesforce.

By Salesforce

Add Salesforce - Beta in Claude (opens in new tab)