Samsara

Ask Claude about your fleet and get answers from live Samsara data

Add to Claude
(opens in new tab)

Samsara MCP connects Claude to your Samsara account so you can run day-to-day fleet operations from one place, using live data instead of exports and spreadsheets.

What you can do

- Get weekly reports on safety, compliance, dispatch, maintenance and fuel, then ask follow-up questions on any number

- Schedule recurring work, such as a Monday safety review or a pre-dispatch check

- Set up alerts for what you need to catch early, such as hours of service violations, safety events and vehicle faults

- Look up vehicles, trailers, drivers and equipment, including trips, utilization, engine data and fault codes

- Follow dispatch and routes, nearby assets, travel time, shipments, detention and dwell

- Review safety events, scores and trends, hours of service status and logs, and driver vehicle inspection reports (DVIRs)

- Ask the Samsara Assistant a question in plain language and get a written answer

How it works

Claude uses Samsara's tools to find the queries available for your account, run them against your live data, and work through multi-step tasks like building a weekly report.

Access and privacy

You sign in with your Samsara account using OAuth. Access follows your Samsara role-based permissions, so Claude only sees what you can already see in the Samsara dashboard. An administrator in your organization must enable MCP access. Usage may count toward your organization's Samsara plan and AI credits.

Tools

  • describe_query
  • read_reference_card
  • report_agent_experience
  • run_query
  • samsara_assistant

Only use plugins from developers you trust. Anthropic does not control which tools developers make available and cannot verify that they will work as intended or that they won’t change.

View all plugins

Notion

Auto-connect

Connect your Notion workspace to search, update, and power workflows across tools

By Notion

Add Notion in Claude (opens in new tab)

Wispr Flow

Auto-connect

Your meetings, notes, and tasks from Wispr Flow — now native context for Claude.

By Wispr Flow

Add Wispr Flow in Claude (opens in new tab)

Google Cloud BigQuery

BigQuery: Advanced analytical insights for agents

By Google

Add Google Cloud BigQuery in Claude (opens in new tab)

Atlassian

Auto-connect

Search, read and update Jira, Confluence, Bitbucket, Loom and other Atlassian apps with your existing Atlassian permissions.

By Atlassian

Add Atlassian in Claude (opens in new tab)

Supabase

Auto-connect

Manage databases, authentication, and storage

By Supabase

Add Supabase in Claude (opens in new tab)

HubSpot

Auto-connect

CRM context for every answer, insight, and action

By HubSpot

Add HubSpot in Claude (opens in new tab)