Sana from Workday

Use Sana in Claude to get answers and take action in Workday without switching tools. Sana uses only the Workday information each person is allowed to see. The same permissions, approval chains, and business rules apply to every answer and action. Use is subject to your Workday Universal Main Subscription Agreement (UMSA) and the End-User License Agreement (https://www.workday.com/en-us/legal/end-user-agreement.html). Capabilities depend on your organization’s entitlements and configuration.

Add to Claude
(opens in new tab)

What’s included

  • using-workday-designThe shared look-and-feel for rendering Workday data as a page. Load this whenever a Sana skill produces a visual artifact — a snapshot page, card, or chart — so the result reads as Workday's own produ…
  • workdayWorkday HR assistant for any question about the user's employer, workforce, or HR. Before the first Workday call, read the live workday-agent-routing skill and the skill for that call when the host ca…
  • workday-agent-dialogueUse after Workday routing has already selected an agent, before you send the agent message. Batch related parts into one message and confirm an agent write with the user. Do not use for a catalog tool…
  • workday-onboardBuild the personal Workday onboard card. Invoke only when the user runs workday-onboard or asks for their Workday onboard card. One agent query for the signed-in worker's name, job title, and work loc…
  • workday-tools-onlyUse when a Workday session has tools but cannot read MCP resources (no ListMcpResourcesTool or ReadMcpResourceTool). Prefer list_workday_plugin_skills and get_workday_plugin_skill as the substitute fo…
View all plugins

monday.com

Auto-connect

monday.com project management & CRM for projects, tasks, portfolios, boards, workflows, milestones, dependencies, forms, dashboards, cross-project portfolio status, and critical paths.

Add monday.com in Claude (opens in new tab)

Small Business

Pre-built small business workflows to help you run and grow your business. Supports a majority of the tools you already use. You approve every step that touches money or customers. Install and then ask Claude to help you get onboarded.

Add Small Business in Claude (opens in new tab)

Atlassian

Auto-connect

Search, read and update Jira, Confluence, Bitbucket, Loom and other Atlassian apps with your existing Atlassian permissions.

Add Atlassian in Claude (opens in new tab)

HubSpot

Auto-connect

CRM context for every answer, insight, and action

Add HubSpot in Claude (opens in new tab)

Linear

Auto-connect

Manage issues, projects & team workflows in Linear

Add Linear in Claude (opens in new tab)

ClickUp

Auto-connect

Project management & collaboration for teams & agents

Add ClickUp in Claude (opens in new tab)