SandboxAQ

Large Quantitative Models for scientific discovery

Add to Claude
(opens in new tab)

SandboxAQ's Large Quantitative Models (LQMs) combine physics-based simulation with machine learning to accelerate drug discovery and materials innovation. Now, LQMs are accessible through large language models. Researchers can access frontier scientific AI in natural language, moving faster from hypothesis to breakthrough.

Tools

  • AQCat
  • AqpotencyPotency
  • AqpotencyScreen
  • AqpotencyScan
  • AqpotencySelectivity
  • Check Job Status
  • Check Job Results

Only use plugins from developers you trust. Anthropic does not control which tools developers make available and cannot verify that they will work as intended or that they won’t change.

View all plugins

PubMed

Search biomedical literature from PubMed

By Anthropic

Add PubMed in Claude (opens in new tab)

athletedata

Connect Garmin, WHOOP, Oura, Apple Health and 40+ apps so Claude can analyse your training, sleep and HRV and send workouts straight to your watch.

By HealthspanOS AG

Add athletedata in Claude (opens in new tab)

Clinical Trials

Access ClinicalTrials.gov data

By Anthropic

Add Clinical Trials in Claude (opens in new tab)

OpenAlex

Search 250M+ research papers, citations and authors

By OurResearch

Add OpenAlex in Claude (opens in new tab)

Hevy

Hevy is a mobile app for tracking gym workouts. Analyse your workouts, build programs and save them to Hevy.

By Hevy Studios S.L.

Add Hevy in Claude (opens in new tab)

bioRxiv

Access bioRxiv and medRxiv preprint data

By Anthropic

Add bioRxiv in Claude (opens in new tab)