Sandstone

Find and manage legal requests

Add to Claude
(opens in new tab)

Sandstone is the home for AI-native legal departments, built by legal experts and GCs. It connects every request, document, company, and person tied to legal work into one system. When a request comes in from Slack, Teams, email, or anywhere else the business works, your team starts with full context instead of from scratch.

The Sandstone connector brings that context to Claude. You can search past matters and agreements, pull up the history behind a request, and create or update work without leaving the conversation. Every piece of past work becomes precedent, not an archive.

What Claude can see and do: Claude only sees what you can already see in Sandstone. It can look up requests, tasks, documents, companies, people, and teams. If you allow it when you connect, it can also create and update requests, tasks, and comments for you. It can't change who has access to your workspace, touch billing, or delete records in bulk.

For IT teams: the connector works through the Sandstone API (GraphQL), limited to the signed-in user's workspace and permissions. Technical docs: https://docs.sandstone.com/mcp

Tools

  • execute
  • introspect
  • search

Only use plugins from developers you trust. Anthropic does not control which tools developers make available and cannot verify that they will work as intended or that they won’t change.

View all plugins

Wispr Flow

Auto-connect

Your meetings, notes, and tasks from Wispr Flow — now native context for Claude.

Add Wispr Flow in Claude (opens in new tab)

Notion

Auto-connect

Connect your Notion workspace to search, update, and power workflows across tools

Add Notion in Claude (opens in new tab)

Atlassian

Auto-connect

Search, read and update Jira, Confluence, Bitbucket, Loom and other Atlassian apps with your existing Atlassian permissions.

Add Atlassian in Claude (opens in new tab)

HubSpot

Auto-connect

CRM context for every answer, insight, and action

Add HubSpot in Claude (opens in new tab)

Linear

Auto-connect

Manage issues, projects & team workflows in Linear

Add Linear in Claude (opens in new tab)

Granola

Auto-connect

The AI notepad for meetings, now in Claude. Ask about your notes, transcripts and meeting context.

Add Granola in Claude (opens in new tab)