Sanity

Sanity content platform integration with MCP server, agent skills, and slash commands. Query and author content, build and optimize GROQ queries, design schemas, and set up Visual Editing.

  • Install in
  • Plugin source View source
  • Installs 2,165

Sanity content platform integration with MCP server, agent skills, and slash commands. Query and author content, build and optimize GROQ queries, design schemas, and set up Visual Editing.

Other plugins

Frontend Design

Frontend design skill for UI/UX implementation

Superpowers

Core skills library for Claude Code: TDD, debugging, collaboration patterns, and proven techniques

Code Review

Automated code review for pull requests using multiple specialized agents with confidence-based scoring

Context7

Upstash Context7 MCP server for up-to-date documentation lookup. Connects to Context7's hosted remote MCP server (https://mcp.context7.com/mcp) — no local Node.js or npx required — to pull version-specific documentation and code examples directly from source repositories into your LLM context. Authenticate with Context7 when prompted.

Code Simplifier

Agent that simplifies and refines code for clarity, consistency, and maintainability while preserving functionality

Playwright

Browser automation and end-to-end testing MCP server by Microsoft. Enables Claude to interact with web pages, take screenshots, fill forms, click elements, and perform automated browser testing workflows.