Sanity

Create, query, and manage structured content in Sanity

Add to Claude
(opens in new tab)

Create, query, and manage your structured content in Sanity directly from Claude. Run content audits, update documents, coordinate releases, and find anything across your projects. Or set up entirely new projects – schemas, content, and configuration – just by chatting with Claude.

Tools

  • add_cors_origin
  • create_dataset
  • create_documents_from_json
  • create_documents_from_markdown
  • create_project
  • create_version
  • deploy_schema
  • discard_drafts
  • get_document
  • get_project_studios
  • get_sanity_rules
  • get_schema
  • list_datasets
  • list_embeddings_indices
  • list_organizations
  • list_projects
  • list_sanity_rules
  • list_workspace_schemas
  • migration_guide
  • patch_document_from_json
  • patch_document_from_markdown
  • publish_documents
  • query_documents
  • read_docs

Only use plugins from developers you trust. Anthropic does not control which tools developers make available and cannot verify that they will work as intended or that they won’t change.

View all plugins

Google Drive

Search, read, and upload files instantly

By Google

Add Google Drive in Claude (opens in new tab)

Microsoft 365

Access SharePoint, OneDrive, Outlook, and Teams directly in Claude

By Anthropic

Add Microsoft 365 in Claude (opens in new tab)

Slack

Auto-connect

Send messages, create canvases, and fetch Slack data

By Slack

Add Slack in Claude (opens in new tab)

Notion

Auto-connect

Connect your Notion workspace to search, update, and power workflows across tools

By Notion

Add Notion in Claude (opens in new tab)

Atlassian

Auto-connect

Search, read and update Jira, Confluence, Bitbucket, Loom and other Atlassian apps with your existing Atlassian permissions.

By Atlassian

Add Atlassian in Claude (opens in new tab)

Linear

Auto-connect

Manage issues, projects & team workflows in Linear

By Linear (Linear Orbit, Inc.)

Add Linear in Claude (opens in new tab)