Sankey Diagram Maker

Show where something comes from and where it goes, with bands as wide as their amounts. Give Claude the numbers of a budget, a job search or your energy use, and get a Sankey diagram to print or to put in a presentation.

Add to Claude
(opens in new tab)
  • Developer tierVerified plugins come from developers whose identity Anthropic has verified. Learn more. Verified
  • Made by Pagespool

What’s included

  • Pagespool for D3Connects to api.pagespool.com

  • sankey-diagram-makerUse when someone wants to see where something comes from and where it goes, as a Sankey diagram or a flow chart of amounts, such as a household budget from income to spending, the income and expenses…
View all plugins

Canva

Auto-connect

Search, create, autofill, and export Canva designs

Add Canva in Claude (opens in new tab)

Figma

Auto-connect

Generate diagrams and better code from Figma context

Add Figma in Claude (opens in new tab)

Frontend Design

Frontend design skill for UI/UX implementation

Add Frontend Design in Claude (opens in new tab)

vidIQ

Research and create for YouTube, Instagram & TikTok

Add vidIQ in Claude (opens in new tab)

Adobe

Design, combine, and edit with Adobe pro tools

Add Adobe in Claude (opens in new tab)

Design

Accelerate design workflows — critique, design system management, UX writing, accessibility audits, research synthesis, and dev handoff. From exploration to pixel-perfect specs.

Add Design in Claude (opens in new tab)