SAP CAP MCP Server

AI-assisted development of SAP Cloud Application Programming Model (CAP) projects. Enables searching CDS models and CAP documentation.

Add to Claude
(opens in new tab)

AI-assisted development of SAP Cloud Application Programming Model (CAP) projects. Enables searching CDS models and CAP documentation.

Tools

  • search_model
  • search_docs

Only use plugins from developers you trust. Anthropic does not control which tools developers make available and cannot verify that they will work as intended or that they won’t change.

View all plugins

Google Drive

Search, read, and upload files instantly

By Google

Add Google Drive in Claude (opens in new tab)

Gmail

Draft replies, summarize threads, & search your inbox

By Google

Add Gmail in Claude (opens in new tab)

Google Calendar

Manage your schedule and coordinate meetings effortlessly

By Google

Add Google Calendar in Claude (opens in new tab)

Microsoft 365

Access SharePoint, OneDrive, Outlook, and Teams directly in Claude

By Anthropic

Add Microsoft 365 in Claude (opens in new tab)

Canva

Auto-connect

Search, create, autofill, and export Canva designs

By Canva

Add Canva in Claude (opens in new tab)

Slack

Auto-connect

Send messages, create canvases, and fetch Slack data

By Slack

Add Slack in Claude (opens in new tab)