SAP Fiori MCP Server

MCP server for SAP Fiori development tools for Claude Code. Build and modify SAP Fiori applications with AI assistance.

  • Install in
  • Plugin source View source
  • Installs 652

MCP server for SAP Fiori development tools for Claude Code. Build and modify SAP Fiori applications with AI assistance.

Other plugins

Frontend Design

Frontend design skill for UI/UX implementation

Superpowers

Core skills library for Claude Code: TDD, debugging, collaboration patterns, and proven techniques

Code Review

Automated code review for pull requests using multiple specialized agents with confidence-based scoring

Context7

Upstash Context7 MCP server for up-to-date documentation lookup. Connects to Context7's hosted remote MCP server (https://mcp.context7.com/mcp) — no local Node.js or npx required — to pull version-specific documentation and code examples directly from source repositories into your LLM context. Authenticate with Context7 when prompted.

Code Simplifier

Agent that simplifies and refines code for clarity, consistency, and maintainability while preserving functionality

Playwright

Browser automation and end-to-end testing MCP server by Microsoft. Enables Claude to interact with web pages, take screenshots, fill forms, click elements, and perform automated browser testing workflows.