SAP Fiori MCP Server

Generate and adapt SAP Fiori elements applications with AI coding assistants. Supports List Report, Object Page, and Flexible Column layouts.

Add to Claude
(opens in new tab)

Generate and adapt SAP Fiori elements applications with AI coding assistants. Supports List Report, Object Page, and Flexible Column layouts.

Tools

  • search_docs
  • list_fiori_apps
  • list_sap_systems
  • download_odata_service_metadata
  • generate_fiori_app_odata
  • generate_fiori_app_cap
  • list_functionality
  • get_functionality_details
  • execute_functionality

Only use plugins from developers you trust. Anthropic does not control which tools developers make available and cannot verify that they will work as intended or that they won’t change.

View all plugins

Google Drive

Search, read, and upload files instantly

Add Google Drive in Claude (opens in new tab)

Gmail

Draft replies, summarize threads, & search your inbox

Add Gmail in Claude (opens in new tab)

Google Calendar

Manage your schedule and coordinate meetings effortlessly

Add Google Calendar in Claude (opens in new tab)

Microsoft 365

Access SharePoint, OneDrive, Outlook, and Teams directly in Claude

Add Microsoft 365 in Claude (opens in new tab)

Canva

Auto-connect

Search, create, autofill, and export Canva designs

Add Canva in Claude (opens in new tab)

Slack

Auto-connect

Send messages, create canvases, and fetch Slack data

Add Slack in Claude (opens in new tab)