SAP HANA CLI

150+ SAP HANA database tools for AI: query, import/export, profile, compare, backup, monitor. Cloud/on-premise.

Integrates 150+ SAP HANA database tools directly into Claude Code via the Model Context Protocol (MCP). Covers schema exploration, data import/export, performance monitoring, security auditing, backup management, and developer tooling — for both SAP HANA Cloud and on-premise databases. The plugin wraps the open-source hana-cli project, giving your AI assistant full access to database administration and development commands without leaving the conversation.

Key capabilities span eight categories: schema exploration (list tables, views, procedures, functions, schemas), object inspection (examine columns, view definitions, procedure parameters), data tools (CSV/Excel/JSON import and export, data quality profiling, validation), performance monitoring (expensive statements, memory usage, blocking sessions, deadlocks), security (user and role management, privilege analysis, audit logs), backup & recovery, system administration (health checks, diagnostics, INI configuration), and developer tools (CDS generation, code templates, test data, HDI container management).

How to use: After installing, configure your SAP HANA connection credentials (the plugin checks default-env.json, .env, and other standard sources, or run npx hana-cli connect to set up interactively). Then ask Claude naturally:

What tables exist in my HANA database? · Show me the most expensive SQL statements · Export the PRODUCTS table to CSV · Profile data quality for the ORDERS table · Compare schemas between DEV and PROD · List all user privileges and run a security audit · Check system health and memory usage · Generate a CDS entity definition for my table

Other plugins

Frontend Design

Frontend design skill for UI/UX implementation

Superpowers

Core skills library for Claude Code: TDD, debugging, collaboration patterns, and proven techniques

Code Review

Automated code review for pull requests using multiple specialized agents with confidence-based scoring

Context7

Upstash Context7 MCP server for up-to-date documentation lookup. Connects to Context7's hosted remote MCP server (https://mcp.context7.com/mcp) — no local Node.js or npx required — to pull version-specific documentation and code examples directly from source repositories into your LLM context. Authenticate with Context7 when prompted.

Code Simplifier

Agent that simplifies and refines code for clarity, consistency, and maintainability while preserving functionality

Playwright

Browser automation and end-to-end testing MCP server by Microsoft. Enables Claude to interact with web pages, take screenshots, fill forms, click elements, and perform automated browser testing workflows.