SAP MDK MCP Server

AI-assisted development of SAP Mobile Development Kit (MDK) applications. Create, validate, migrate, and deploy cross-platform mobile apps.

Add to Claude
(opens in new tab)

AI-assisted development of SAP Mobile Development Kit (MDK) applications. Create, validate, migrate, and deploy cross-platform mobile apps.

Tools

  • mdk-create
  • mdk-gen
  • mdk-manage
  • mdk-docs

Only use plugins from developers you trust. Anthropic does not control which tools developers make available and cannot verify that they will work as intended or that they won’t change.

View all plugins

Google Drive

Search, read, and upload files instantly

By Google

Add Google Drive in Claude (opens in new tab)

Gmail

Draft replies, summarize threads, & search your inbox

By Google

Add Gmail in Claude (opens in new tab)

Google Calendar

Manage your schedule and coordinate meetings effortlessly

By Google

Add Google Calendar in Claude (opens in new tab)

Microsoft 365

Access SharePoint, OneDrive, Outlook, and Teams directly in Claude

By Anthropic

Add Microsoft 365 in Claude (opens in new tab)

Canva

Auto-connect

Search, create, autofill, and export Canva designs

By Canva

Add Canva in Claude (opens in new tab)

Slack

Auto-connect

Send messages, create canvases, and fetch Slack data

By Slack

Add Slack in Claude (opens in new tab)