SAP MDK Server

Model Context Protocol (MCP) server for AI-assisted development of MDK applications.

  • Install in
  • Plugin source View source
  • Installs 765

MCP server for SAP Mobile Development Kit (MDK). Build and modify MDK applications with AI assistance — schema lookups, action validation, rule editing, and project scaffolding.

Other plugins

Frontend Design

Frontend design skill for UI/UX implementation

Superpowers

Core skills library for Claude Code: TDD, debugging, collaboration patterns, and proven techniques

Code Review

Automated code review for pull requests using multiple specialized agents with confidence-based scoring

Context7

Upstash Context7 MCP server for up-to-date documentation lookup. Connects to Context7's hosted remote MCP server (https://mcp.context7.com/mcp) — no local Node.js or npx required — to pull version-specific documentation and code examples directly from source repositories into your LLM context. Authenticate with Context7 when prompted.

Code Simplifier

Agent that simplifies and refines code for clarity, consistency, and maintainability while preserving functionality

Playwright

Browser automation and end-to-end testing MCP server by Microsoft. Enables Claude to interact with web pages, take screenshots, fill forms, click elements, and perform automated browser testing workflows.