SAPUI5 MCP Server

MCP server for SAPUI5/OpenUI5 development. Create and validate apps, access API docs, and get development guidelines.

Add to Claude
(opens in new tab)

MCP server for SAPUI5/OpenUI5 development. Create and validate apps, access API docs, and get development guidelines.

Tools

  • get_guidelines
  • run_ui5_linter
  • get_api_reference
  • get_project_info
  • create_ui5_app
  • get_version_info
  • get_integration_cards_guidelines
  • create_integration_card
  • run_manifest_validation
  • get_typescript_conversion_guidelines

Only use plugins from developers you trust. Anthropic does not control which tools developers make available and cannot verify that they will work as intended or that they won’t change.

View all plugins

Google Drive

Search, read, and upload files instantly

By Google

Add Google Drive in Claude (opens in new tab)

Gmail

Draft replies, summarize threads, & search your inbox

By Google

Add Gmail in Claude (opens in new tab)

Google Calendar

Manage your schedule and coordinate meetings effortlessly

By Google

Add Google Calendar in Claude (opens in new tab)

Microsoft 365

Access SharePoint, OneDrive, Outlook, and Teams directly in Claude

By Anthropic

Add Microsoft 365 in Claude (opens in new tab)

Canva

Auto-connect

Search, create, autofill, and export Canva designs

By Canva

Add Canva in Claude (opens in new tab)

Slack

Auto-connect

Send messages, create canvases, and fetch Slack data

By Slack

Add Slack in Claude (opens in new tab)