Save to Spotify

Create polished audio episodes with TTS narration, rich timelines, cover images, and save them to Spotify via the save-to-spotify CLI.

  • Install in
  • Plugin source View source
  • Installs 602

Create polished audio episodes with TTS narration, rich timelines, cover images, and save them to Spotify via the save-to-spotify CLI.

Other plugins

Frontend Design

Frontend design skill for UI/UX implementation

Superpowers

Core skills library for Claude Code: TDD, debugging, collaboration patterns, and proven techniques

Code Review

Automated code review for pull requests using multiple specialized agents with confidence-based scoring

Context7

Upstash Context7 MCP server for up-to-date documentation lookup. Connects to Context7's hosted remote MCP server (https://mcp.context7.com/mcp) — no local Node.js or npx required — to pull version-specific documentation and code examples directly from source repositories into your LLM context. Authenticate with Context7 when prompted.

Code Simplifier

Agent that simplifies and refines code for clarity, consistency, and maintainability while preserving functionality

Playwright

Browser automation and end-to-end testing MCP server by Microsoft. Enables Claude to interact with web pages, take screenshots, fill forms, click elements, and perform automated browser testing workflows.