Savri

Privacy-friendly web analytics, ask in plain English.

Add to Claude
(opens in new tab)

Savri is a privacy-first web analytics platform - GDPR-compliant by default, no cookies, no IP storage, no PII. The Claude Connector exposes 15 tools to read your traffic data (visitors, pageviews, top pages, referrers, countries, goals, funnels) and to create or delete conversion goals and funnels directly from chat. Authentication is OAuth 2.0 with PKCE - no API keys to copy. Claude only accesses the sites you already have access to in Savri, with read and write scopes granted separately at consent time.

Tools

  • savri_list_sites
  • savri_get_stats
  • savri_get_pages
  • savri_get_referrers
  • savri_get_countries
  • savri_list_properties
  • savri_create_property
  • savri_delete_property
  • savri_list_goals
  • savri_create_goal
  • savri_delete_goal
  • savri_list_funnels
  • savri_create_funnel
  • savri_delete_funnel
  • savri_get_funnel_stats

Only use plugins from developers you trust. Anthropic does not control which tools developers make available and cannot verify that they will work as intended or that they won’t change.

View all plugins

Schedule posts, analyze, and manage social media with AI

By Metricool

Add Metricool Social Media Management in Claude (opens in new tab)

Windsor.ai

Instagram, Meta Ads, Google Ads, Google Analytics, Google Search Console, Google Business Profile, YouTube, TikTok, LinkedIn & 350+ sources. Report on them and manage ads and posts.

By Windsor.ai

Add Windsor.ai in Claude (opens in new tab)

Windsor.ai for Social Media

Analyze and post organic social content across Instagram, Facebook, TikTok, YouTube, LinkedIn, Threads and Google Business Profile. Reply to comments and reviews, update videos and listings.

By Windsor.ai

Add Windsor.ai for Social Media in Claude (opens in new tab)

Analyze & manage ad campaigns & social. PPC, SEO, ecommerce & social media analytics. Google Ads, Meta Ads, Facebook Ads, TikTok Ads, LinkedIn Ads, Instagram, Google Analytics, Search Console & more

By Supermetrics

Add Supermetrics Marketing Analytics in Claude (opens in new tab)

Buffer

Plan, schedule and analyze your social media posts

By Buffer

Add Buffer in Claude (opens in new tab)

Klaviyo

Report, strategize & create with real-time Klaviyo data

By Klaviyo

Add Klaviyo in Claude (opens in new tab)