Saypage

Build and host web pages (link in bio, menus, guides, recipe pages) on your own saypage.page address, send them by Instagram DM to followers who comment a keyword, manage your Instagram comments, posts and insights from the conversation, write Reels, captions, carousels and weekly content calendars, turn a Reel's views into customers with a page, a keyword DM and a review of each step, and get paid by brands with a media kit page built from your real numbers.

Add to Claude
(opens in new tab)

What’s included

  • SaypageConnects to api.saypage.ai

  • carousel-postPlan and build an Instagram carousel (a cover that makes people swipe, one point per slide, a summary worth saving, one ask), check each slide's crop with Saypage's post preview, and publish it with S…
  • comment-repliesAnswer the comments on the user's own Instagram posts with Saypage: fetch them, skip the ones already answered, sort the rest (keyword requests, buyers, questions, conversation, criticism, praise, spa…
  • content-calendarPlan the user's Instagram week: how many posts they can really make, the format and subject of each, the call to action and the Saypage page or automation behind it, daily stories and time for comment…
  • dm-writingWrite the messages and button labels of a Saypage comment-to-DM automation (opening message, link message, follow request, email request, public reply), and help answer someone who wrote first. Saypag…
  • funnel-reviewReview and optimize keyword funnels already running: follow each one from a Reel's views to comments, DM taps, links sent, page visits and the sales the user reports, compare funnels with each other,…
  • instagram-captionWrite an Instagram caption that works before the "… more" cut (first line, body, one call to action, search words, up to five hashtags), often with a "Comment KEYWORD" ask that a Saypage DM automation…
View all plugins

Microsoft 365

Access SharePoint, OneDrive, Outlook, and Teams directly in Claude

Add Microsoft 365 in Claude (opens in new tab)

Slack

Auto-connect

Send messages, create canvases, and fetch Slack data

Add Slack in Claude (opens in new tab)

Notion

Auto-connect

Connect your Notion workspace to search, update, and power workflows across tools

Add Notion in Claude (opens in new tab)

ClickUp

Auto-connect

Project management & collaboration for teams & agents

Add ClickUp in Claude (opens in new tab)

Zoom for Claude

Auto-connect

Search, recap, and act on your Zoom meetings

Add Zoom for Claude in Claude (opens in new tab)

Small Business

Pre-built small business workflows to help you run and grow your business. Supports a majority of the tools you already use. You approve every step that touches money or customers. Install and then ask Claude to help you get onboarded.

Add Small Business in Claude (opens in new tab)