Sazabi

AI-native observability and security: search production logs, investigate reliability and security issues, and get root causes without leaving Claude.

Add to Claude
(opens in new tab)

Sazabi is an AI-native observability and security platform. It ingests logs and traces from across your stack, detects bugs, outages and unusual activity automatically with no monitors to set up, and investigates them to find the root cause.

With the Sazabi connector, Claude can work directly with your production data:

- Ask questions about your logs in plain English ("why did checkout errors spike last night?")

- Look up open issues and incidents, with their root-cause analysis

- Pull production context into a coding session, so Claude can fix bugs with the real errors and stack traces in hand

- Explore your projects, dashboards and connected data sources

Sazabi connects to 80+ log sources, including Vercel, AWS, GCP, Cloudflare, Supabase and OpenTelemetry.

Tools

  • execute
  • search

Only use plugins from developers you trust. Anthropic does not control which tools developers make available and cannot verify that they will work as intended or that they won’t change.

View all plugins

Supabase

Auto-connect

Manage databases, authentication, and storage

Add Supabase in Claude (opens in new tab)

Cloudflare

Build websites and applications, and manage your Cloudflare account

Add Cloudflare in Claude (opens in new tab)

Notion

Auto-connect

Connect your Notion workspace to search, update, and power workflows across tools

Add Notion in Claude (opens in new tab)

Atlassian

Auto-connect

Search, read and update Jira, Confluence, Bitbucket, Loom and other Atlassian apps with your existing Atlassian permissions.

Add Atlassian in Claude (opens in new tab)

Superpowers

Core skills library for Claude Code: TDD, debugging, collaboration patterns, and proven techniques

Add Superpowers in Claude (opens in new tab)

Vercel

Auto-connect

Analyze, debug, and manage projects and deployments

Add Vercel in Claude (opens in new tab)