Scalable Capital

Explore your Scalable Capital portfolio, research securities and manage your investments.

Add to Claude
(opens in new tab)

Connect to Scalable Capital to review your Scalable portfolios, holdings, performance, cash, transactions, Overnight Savings, fixed-term accounts and market information. Manage watchlists, price alerts, portfolio groups and savings plans. Prepare supported buy and sell orders with a complete preview and the required acknowledgements. Confirm each order in chat and approve it in the Scalable App on your phone.

Agentic Investing connects your Scalable account to Claude once you have authorised it. Claude can then view account information and place orders. AI makes mistakes. Scalable Capital does not review or monitor Claude and does not provide investment advice. Claude’s responses and actions are subject exclusively to the terms of Anthropic. You bear the risks of investing.

Tools

  • add_portfolio_group_holdings
  • add_watchlist_item
  • cancel_order
  • create_portfolio_group
  • create_price_alert
  • get_account_profile
  • get_fixed_term_account
  • get_overnight_summary
  • get_portfolio_cash_breakdown
  • get_portfolio_group
  • get_portfolio_holdings
  • get_portfolio_overview
  • get_savings_plan_config
  • get_security_chart
  • get_security_news
  • get_security_quote
  • get_trade_request_status
  • get_transaction_details
  • get_wealth_overview
  • list_accessible_portfolios
  • list_fixed_term_accounts
  • list_order_venues
  • list_overnight_transactions
  • list_portfolio_groups

Only use plugins from developers you trust. Anthropic does not control which tools developers make available and cannot verify that they will work as intended or that they won’t change.

View all plugins

Intuit QuickBooks

Categorize bank transactions, reconcile accounts, send invoices, and run reports with QuickBooks in Claude.

By Intuit QuickBooks

Add Intuit QuickBooks in Claude (opens in new tab)

Intuit Accountant Suite

Beta

Categorize, reconcile, close and report on QuickBooks client books, built for accounting and bookkeeping firms.

By Intuit QuickBooks

Add Intuit Accountant Suite in Claude (opens in new tab)

Pennylane

Ask Claude about your Pennylane data: invoices, bank transactions, ledger, financial statements and VAT, read-only.

By Pennylane

Add Pennylane in Claude (opens in new tab)

AnythingMCP

Connect Claude to SAP, weclapp, DATEV, Odoo, Etsy, Shopware, Billbee, Sendcloud, Deutsche Bahn, Telegram, Bundesbank & 180+ business APIs — or turn any REST, SOAP, GraphQL or SQL API into MCP tools.

By helpcode.ai

Add AnythingMCP in Claude (opens in new tab)

Gemini

Connect AI assistants to live crypto markets, prediction markets, your trading accounts, all through our secure read-only plugin

By Gemini Space Station, LLC

Add Gemini in Claude (opens in new tab)

etoro

etoro. Where Our Collective Intelligence Meets Your Claude

By etoro

Add etoro in Claude (opens in new tab)