Scandit SDK

AI agent skills for integrating the Scandit Data Capture SDK — product selection, documentation, and implementation guides for barcode scanning, ID capture, and smart label capture.

Other plugins

Frontend Design

Frontend design skill for UI/UX implementation

Superpowers

Core skills library for Claude Code: TDD, debugging, collaboration patterns, and proven techniques

Code Review

Automated code review for pull requests using multiple specialized agents with confidence-based scoring

Context7

Upstash Context7 MCP server for up-to-date documentation lookup. Connects to Context7's hosted remote MCP server (https://mcp.context7.com/mcp) — no local Node.js or npx required — to pull version-specific documentation and code examples directly from source repositories into your LLM context. Authenticate with Context7 when prompted.

Code Simplifier

Agent that simplifies and refines code for clarity, consistency, and maintainability while preserving functionality

Playwright

Browser automation and end-to-end testing MCP server by Microsoft. Enables Claude to interact with web pages, take screenshots, fill forms, click elements, and perform automated browser testing workflows.