Scapegoat

Consistent code for Claude. Eight gates every task passes, hard lines such as test first and nothing silent, a guard that blocks commits, pushes, terraform apply and remote writes until you type yes, a guard that refuses edits that cross a line, a check that no change ends without a commit message and a tag, and an audit that says which tests are noise, so the same nitpick is never said twice.

Add to Claude
(opens in new tab)

What’s included

  • scapegoatHolds every change to the owner's standard, so the same nitpick is never said twice. Runs each task through eight gates in order (mandate, evidence, precedent, proof, substance, ripples, diff, handove…
  • test-auditAudits tests that already exist, in a diff, a file or a whole suite, and gives each one a verdict, keep, merge, rewrite or delete, with the reason, so a suite loses its noise without losing what it pr…

  • PreToolUseRuns before a tool call
  • SessionStartRuns when a session starts
  • StopRuns when Claude finishes responding
  • SubagentStartRuns when a subagent starts
View all plugins

Superpowers

Core skills library for Claude Code: TDD, debugging, collaboration patterns, and proven techniques

Add Superpowers in Claude (opens in new tab)

Supabase

Auto-connect

Manage databases, authentication, and storage

Add Supabase in Claude (opens in new tab)

Cloudflare

Build websites and applications, and manage your Cloudflare account

Add Cloudflare in Claude (opens in new tab)

Playwright

Browser automation and end-to-end testing MCP server by Microsoft. Enables Claude to interact with web pages, take screenshots, fill forms, click elements, and perform automated browser testing workflows.

Add Playwright in Claude (opens in new tab)

Atlassian

Auto-connect

Search, read and update Jira, Confluence, Bitbucket, Loom and other Atlassian apps with your existing Atlassian permissions.

Add Atlassian in Claude (opens in new tab)

Figma

Auto-connect

Generate diagrams and better code from Figma context

Add Figma in Claude (opens in new tab)