Wiley Scholar Gateway

Enhance responses with scholarly research and citations

Add to Claude
(opens in new tab)

Wiley Scholar Gateway enables Claude to generate responses grounded in peer-reviewed sources with verifiable citations and DOI links. The Wiley Scholar Gateway Connector searches current literature from Wiley journals to deliver evidence-backed answers with complete source metadata. This enables you to verify that claims are backed with sourced research — ensuring your Claude-assisted research meets professional research standards.

Tools

  • search_wiley_fulltext
  • getUsageLimit

Only use plugins from developers you trust. Anthropic does not control which tools developers make available and cannot verify that they will work as intended or that they won’t change.

View all plugins

Consensus

Explore scientific research

By Consensus

Add Consensus in Claude (opens in new tab)

PubMed

Search biomedical literature from PubMed

By Anthropic

Add PubMed in Claude (opens in new tab)

Firecrawl

Search and extract web data

By Firecrawl

Add Firecrawl in Claude (opens in new tab)

SciSpace

Search 280M+ research papers for literature reviews, then build evidence tables with AI columns for methods, results, limitations and datasets

By SciSpace

Add SciSpace in Claude (opens in new tab)

alphaXiv

Fast search and full-text access over arXiv pre-prints

By alphaXiv

Add alphaXiv in Claude (opens in new tab)

Scite

Evidence-based answers grounded in research

By Scite

Add Scite in Claude (opens in new tab)