Scholar Sidekick

Resolve any scholarly identifier (DOI, PMID, PMCID, ISBN, arXiv, ISSN, ADS, WHO IRIS) into 10,000+ CSL styles or nine export formats, single or batch, plus retraction, open-access, and citation-verification checks (Topaz et al. Lancet 2026 fabrication-pattern detection).

Add to Claude
(opens in new tab)

Scholar Sidekick MCP resolves any scholarly identifier (DOI, PMID, PMCID, ISBN, arXiv, ISSN, NASA ADS bibcodes, WHO IRIS URLs) into structured bibliographic metadata, formats citations in 10,000+ CSL styles (Vancouver, APA, AMA, IEEE, Chicago, Harvard, MLA, Nature, BMJ, Lancet, and many more), and exports references to BibTeX, RIS, CSL JSON, EndNote (XML/Refer), RefWorks, MEDLINE, Zotero RDF, and CSV. The format/export/resolve tools accept a single identifier or a comma/newline-separated batch, so an assistant can chain resolveIdentifier → formatCitation → exportCitation in one prompt for an end-to-end 'raw IDs → exportable bibliography' workflow. Three single-citation checks complete the picture: checkRetraction surfaces retractions, corrections, and expressions of concern from Crossref / Retraction Watch; checkOpenAccess returns OA status and the best legal landing or PDF URL from Unpaywall; verifyCitation cross-checks the cited title against the resolved record at the cited identifier to detect the AI-driven fabrication pattern documented by Topaz et al. (Lancet 2026 — 1 in 277 biomedical papers in early 2026 contains at least one fabricated reference; the dominant pattern is real DOI + invented title, which simple identifier resolution cannot catch). Each formatted response carries a provenance metadata block (formatter, styleUsed, requestId, warnings) so users can see exactly which engine produced each citation.

Tools

  • resolveIdentifier
  • formatCitation
  • exportCitation
  • checkRetraction
  • checkOpenAccess
  • verifyCitation

Only use plugins from developers you trust. Anthropic does not control which tools developers make available and cannot verify that they will work as intended or that they won’t change.

View all plugins

Google Drive

Search, read, and upload files instantly

By Google

Add Google Drive in Claude (opens in new tab)

Gmail

Draft replies, summarize threads, & search your inbox

By Google

Add Gmail in Claude (opens in new tab)

Google Calendar

Manage your schedule and coordinate meetings effortlessly

By Google

Add Google Calendar in Claude (opens in new tab)

Microsoft 365

Access SharePoint, OneDrive, Outlook, and Teams directly in Claude

By Anthropic

Add Microsoft 365 in Claude (opens in new tab)

Canva

Auto-connect

Search, create, autofill, and export Canva designs

By Canva

Add Canva in Claude (opens in new tab)

Slack

Auto-connect

Send messages, create canvases, and fetch Slack data

By Slack

Add Slack in Claude (opens in new tab)