Schwab Advisor Services

Less time searching. More time focused on your clients. For professional use only.

Add to Claude
(opens in new tab)

Whatever your practice needs, find it faster and with less complexity.

Advisors who custody with Schwab Advisor Services can connect Schwab Advisor Center® information to Claude, making it easier to find answers, prepare for client conversations, and stay on top of business activity.

Ask questions in plain language instead of navigating multiple screens or reviewing accounts one at a time. Spend less time searching and more time focused on advice, client relationships, and growing your practice.

This connector provides read-only access to information available through Schwab Advisor Center, including position details, transaction information, alerts, and more while respecting the user data access permissions established by your firm.

Contact Schwab at 1-800-647-5465 (option 4) to begin the activation process for your firm. Please note: A firm principal will be required to approve your firm’s activation.

AI-generated outputs may be inaccurate or incomplete. You are solely responsible for reviewing and verifying all responses and information.

The Advisor Services connector is not an AI model and does not itself generate advice, recommendations, or responses.

The Advisor Services connector is a connection layer that enables authorized users to retrieve authorized Schwab data for transmission to approved third-party tools and AI services.

Third-party providers and AI tools are independent from Schwab and are not operated, supervised, endorsed, or recommended by Schwab.

Please visit SchwabAdvisorCenter.com for additional disclosures, terms, and information.

Schwab Advisor Services™ provides custody, trading, and the support services of Charles Schwab & Co., Inc. ("Schwab"), member SIPC, to independent investment advisors and Charles Schwab Investment Management, Inc. ("CSIM").

(1026-H96V)

Tools

  • schwab-as-diagnostic-ping
  • schwab-as-get-account-holders
  • schwab-as-get-balances-detail
  • schwab-as-get-move-money-activities
  • schwab-as-get-object-status-events
  • schwab-as-get-positions-detail
  • schwab-as-get-standing-authorization-detail
  • schwab-as-get-statuses
  • schwab-as-get-tax-withholding-elections
  • schwab-as-get-transaction-detail
  • schwab-as-list-account-owners
  • schwab-as-list-accounts
  • schwab-as-list-alert-details
  • schwab-as-list-alerts
  • schwab-as-list-balances
  • schwab-as-list-client-inquiries
  • schwab-as-list-costbasis-preferences
  • schwab-as-list-document-preferences
  • schwab-as-list-master-accounts
  • schwab-as-list-positions
  • schwab-as-list-preferences-and-authorizations
  • schwab-as-list-profiles
  • schwab-as-list-rgl-transactions
  • schwab-as-list-standing-authorizations

Only use plugins from developers you trust. Anthropic does not control which tools developers make available and cannot verify that they will work as intended or that they won’t change.

View all plugins

Intuit QuickBooks

Categorize bank transactions, reconcile accounts, send invoices, and run reports with QuickBooks in Claude.

By Intuit QuickBooks

Add Intuit QuickBooks in Claude (opens in new tab)

Intuit Accountant Suite

Beta

Categorize, reconcile, close and report on QuickBooks client books, built for accounting and bookkeeping firms.

By Intuit QuickBooks

Add Intuit Accountant Suite in Claude (opens in new tab)

Polywhaler

Whale trades, trade scores and Smart Money rankings for Polymarket and Kalshi, so Claude can research prediction market flow for you.

By Polywhaler

Add Polywhaler in Claude (opens in new tab)

Pennylane

Ask Claude about your Pennylane data: invoices, bank transactions, ledger, financial statements and VAT, read-only.

By Pennylane

Add Pennylane in Claude (opens in new tab)

AnythingMCP

Connect Claude to SAP, weclapp, DATEV, Odoo, Etsy, Shopware, Billbee, Sendcloud, Deutsche Bahn, Telegram, Bundesbank & 180+ business APIs — or turn any REST, SOAP, GraphQL or SQL API into MCP tools.

By helpcode.ai

Add AnythingMCP in Claude (opens in new tab)

Gemini

Connect AI assistants to live crypto markets, prediction markets, your trading accounts, all through our secure read-only plugin

By Gemini Space Station, LLC

Add Gemini in Claude (opens in new tab)