SciSpace

Search 280M+ research papers for literature reviews, then build evidence tables with AI columns for methods, results, limitations and datasets

Add to Claude
(opens in new tab)

SciSpace gives Claude access to more than 280 million scholarly papers: peer-reviewed journal articles, conference papers and preprints across medicine, biology, chemistry, engineering, computer science, physics, social sciences and the humanities. Use it when you need academic sources and citations rather than web pages.

Search research papers by topic or research question. Question-aware semantic search returns relevant studies with title, authors, year, citation count, abstract and a link to the original paper, shown in an interactive table in Claude.

Build an evidence table. Add AI-generated columns to your results, such as methods used, population and sample, results, findings, limitations, datasets, research gaps and future research, and compare studies side by side.

Built for literature reviews, systematic reviews and meta-analyses, background research for a thesis, dissertation or grant proposal, and checking what the evidence says on a clinical or scientific question. Useful for students, academics, clinicians and R&D teams.

Every result links back to the original paper so you can verify it. Read-only: SciSpace searches its public index of papers and does not access your files or accounts. No sign-in needed.

Try:

"Find recent studies on intermittent fasting and cardiovascular health."

"Add columns for methods, population sample and findings."

"Search papers on retrieval-augmented generation and summarize the top 5."

Tools

  • search-papers
  • add-column

Only use plugins from developers you trust. Anthropic does not control which tools developers make available and cannot verify that they will work as intended or that they won’t change.

View all plugins

Consensus

Explore scientific research

By Consensus

Add Consensus in Claude (opens in new tab)

PubMed

Search biomedical literature from PubMed

By Anthropic

Add PubMed in Claude (opens in new tab)

Firecrawl

Search and extract web data

By Firecrawl

Add Firecrawl in Claude (opens in new tab)

Scite

Evidence-based answers grounded in research

By Scite

Add Scite in Claude (opens in new tab)

bioRxiv

Access bioRxiv and medRxiv preprint data

By Anthropic

Add bioRxiv in Claude (opens in new tab)

Elicit

Search and analyze scientific papers

By Elicit, inc.

Add Elicit in Claude (opens in new tab)