Scite

Evidence-based answers grounded in research

Add to Claude
(opens in new tab)

Scite delivers answers grounded in peer-reviewed research you can verify. Each response is backed by real scientific sources, with citations that show how studies have been supported, disputed, or contextualized by other researchers. Behind the scenes, Scite’s proprietary citation-based ranking model prioritizes trustworthy, validated research, helping users move beyond claims to evidence.

Tools

  • search_literature

Only use plugins from developers you trust. Anthropic does not control which tools developers make available and cannot verify that they will work as intended or that they won’t change.

View all plugins

Consensus

Explore scientific research

By Consensus

Add Consensus in Claude (opens in new tab)

PubMed

Search biomedical literature from PubMed

By Anthropic

Add PubMed in Claude (opens in new tab)

Firecrawl

Search and extract web data

By Firecrawl

Add Firecrawl in Claude (opens in new tab)

SciSpace

Search 280M+ research papers for literature reviews, then build evidence tables with AI columns for methods, results, limitations and datasets

By SciSpace

Add SciSpace in Claude (opens in new tab)

bioRxiv

Access bioRxiv and medRxiv preprint data

By Anthropic

Add bioRxiv in Claude (opens in new tab)

Elicit

Search and analyze scientific papers

By Elicit, inc.

Add Elicit in Claude (opens in new tab)