Screen Browser

Record demo, tutorial and promo videos of your web app, with AI voiceover. Give your AI the app's address, or let it read your code: it writes the script, Screen Browser records the video and hands it back.

Add to Claude
(opens in new tab)

What’s included

  • ScreenbrowserConnects to mcp.screenbrowser.com

  • screenbrowserRecord a video of a web app with Screen Browser: a demo, tutorial, walkthrough, promo, onboarding or launch video, or a video for a pitch deck. Use when someone asks to "make a video of my app / websi…
View all plugins

Figma

Auto-connect

Generate diagrams and better code from Figma context

Add Figma in Claude (opens in new tab)

Design

Accelerate design workflows — critique, design system management, UX writing, accessibility audits, research synthesis, and dev handoff. From exploration to pixel-perfect specs.

Add Design in Claude (opens in new tab)

Playwright

Browser automation and end-to-end testing MCP server by Microsoft. Enables Claude to interact with web pages, take screenshots, fill forms, click elements, and perform automated browser testing workflows.

Add Playwright in Claude (opens in new tab)

Lovable

Auto-connect

Build, iterate, inspect, and deploy Lovable apps

Add Lovable in Claude (opens in new tab)

Canva

Auto-connect

Search, create, autofill, and export Canva designs

Add Canva in Claude (opens in new tab)

Superpowers

Core skills library for Claude Code: TDD, debugging, collaboration patterns, and proven techniques

Add Superpowers in Claude (opens in new tab)