Scribe MCP

Connect work optimization insights, mapped workflows, and Scribe guides

Add to Claude
(opens in new tab)

Connect Scribe to securely give Claude the info your AI programs are missing: a structured record of how your team’s work actually gets done, built from real work rather than documentation. Claude can search guides and documents, explore mapped workflows, and review ranked automation opportunities to help you decide what to automate next or give agents grounded context. Authentication uses OAuth and respects your existing Scribe permissions: Claude only sees the teams, documents, and workflows visible to you. Available to Scribe customers on Optimize, or Capture (Enterprise Grid / Global).

Tools

  • search_documents
  • list_all_documents
  • read_document
  • list_team_folders
  • list_teams
  • send_feedback_to_scribe
  • show_document
  • search_my_activity
  • read_activity_steps
  • create_scribe_from_activity
  • update_document_sharing

Only use plugins from developers you trust. Anthropic does not control which tools developers make available and cannot verify that they will work as intended or that they won’t change.

View all plugins

Wispr Flow

Auto-connect

Your meetings, notes, and tasks from Wispr Flow — now native context for Claude.

By Wispr Flow

Add Wispr Flow in Claude (opens in new tab)

Notion

Auto-connect

Connect your Notion workspace to search, update, and power workflows across tools

By Notion

Add Notion in Claude (opens in new tab)

Atlassian

Auto-connect

Search, read and update Jira, Confluence, Bitbucket, Loom and other Atlassian apps with your existing Atlassian permissions.

By Atlassian

Add Atlassian in Claude (opens in new tab)

HubSpot

Auto-connect

CRM context for every answer, insight, and action

By HubSpot

Add HubSpot in Claude (opens in new tab)

Linear

Auto-connect

Manage issues, projects & team workflows in Linear

By Linear (Linear Orbit, Inc.)

Add Linear in Claude (opens in new tab)

Granola

Auto-connect

The AI notepad for meetings, now in Claude. Ask about your notes, transcripts and meeting context.

By Granola

Add Granola in Claude (opens in new tab)