Explain by Scrimba

Explain by Scrimba — ask your agent to explain anything as an instant narrated slideshow: a concept, a document, an architecture, a codebase, a git branch or PR. Built live with animations, diagrams, maths, and code, at a shareable scrimba.com link.

Add to Claude
(opens in new tab)

What’s included

  • Scrimba ExplainConnects to scrimba.com

  • explainCreate a Scrimba video explainer — an instantly generated video with narration, animations, mermaid diagrams, LaTeX maths, and precisely composed code walkthroughs, rendered live on scrimba.com. Use w…
View all plugins

Google Drive

Search, read, and upload files instantly

Add Google Drive in Claude (opens in new tab)

Microsoft 365

Access SharePoint, OneDrive, Outlook, and Teams directly in Claude

Add Microsoft 365 in Claude (opens in new tab)

Slack

Auto-connect

Send messages, create canvases, and fetch Slack data

Add Slack in Claude (opens in new tab)

Notion

Auto-connect

Connect your Notion workspace to search, update, and power workflows across tools

Add Notion in Claude (opens in new tab)

Atlassian

Auto-connect

Search, read and update Jira, Confluence, Bitbucket, Loom and other Atlassian apps with your existing Atlassian permissions.

Add Atlassian in Claude (opens in new tab)

Figma

Auto-connect

Generate diagrams and better code from Figma context

Add Figma in Claude (opens in new tab)