Scriptivox

Transcribe meetings, interviews, podcasts and videos into accurate text with speaker labels, then turn them into minutes, show notes or subtitles.

Add to Claude
(opens in new tab)

Scriptivox turns recorded audio and video into accurate text in 119 languages, with speaker labels and timestamps.

Ask Claude to transcribe a Google Drive or Dropbox link, drop a file into the upload box in the chat, or send a bot to record a Zoom, Google Meet, Teams or Webex call. Claude can then read the transcript and write minutes with owners and due dates, show notes with chapters, or captions.

In the chat you get a transcript with its audio (click a line to play from there), progress while a file transcribes, your library of past transcripts, and a subtitle editor that downloads SRT or WebVTT.

Scriptivox uses your own account. When you connect, you choose your Scriptivox plan (the same minutes and limits as the website) or your API credits, and how much Claude may do. Claude never pays for anything: on API credits it can hand you a checkout link, and you pay on that page yourself. Every connected app is listed on your Scriptivox Connected apps page, where you can see when it was last used, switch AI access off, or disconnect it.

Tools

  • cancel_scheduled_bot
  • create_automation
  • edit_subtitles
  • edit_transcript
  • export_transcript
  • find_in_transcripts
  • get_account
  • get_automation_run
  • get_billing_history
  • get_credits
  • get_meeting_participants
  • get_pricing
  • get_product_info
  • get_supported_languages
  • get_transcript
  • list_automations
  • list_folders
  • list_scheduled_meetings
  • list_tags
  • list_workspaces
  • move_to_folder
  • move_to_workspace
  • open_library
  • open_meeting_bot

Only use plugins from developers you trust. Anthropic does not control which tools developers make available and cannot verify that they will work as intended or that they won’t change.

View all plugins

ClickUp

Auto-connect

Project management & collaboration for teams & agents

By ClickUp

Add ClickUp in Claude (opens in new tab)

Wispr Flow

Auto-connect

Your meetings, notes, and tasks from Wispr Flow — now native context for Claude.

By Wispr Flow

Add Wispr Flow in Claude (opens in new tab)

Gmail

Draft replies, summarize threads, & search your inbox

By Google

Add Gmail in Claude (opens in new tab)

Microsoft 365

Access SharePoint, OneDrive, Outlook, and Teams directly in Claude

By Anthropic

Add Microsoft 365 in Claude (opens in new tab)

Slack

Auto-connect

Send messages, create canvases, and fetch Slack data

By Slack

Add Slack in Claude (opens in new tab)

Notion

Auto-connect

Connect your Notion workspace to search, update, and power workflows across tools

By Notion

Add Notion in Claude (opens in new tab)