Seametric Mobile Analytics

Ask Claude about your mobile apps and games: Firebase/GA4 users and revenue, AdMob ad earnings, RevenueCat subscriptions, Google Play crash rates, and Google Ads, Meta, TikTok and Snapchat ad spend. Read-only: Seametric never changes campaigns, budgets, apps or store listings.

Other plugins

Frontend Design

Frontend design skill for UI/UX implementation

Superpowers

Core skills library for Claude Code: TDD, debugging, collaboration patterns, and proven techniques

Code Review

Automated code review for pull requests using multiple specialized agents with confidence-based scoring

Context7

Upstash Context7 MCP server for up-to-date documentation lookup. Connects to Context7's hosted remote MCP server (https://mcp.context7.com/mcp) — no local Node.js or npx required — to pull version-specific documentation and code examples directly from source repositories into your LLM context. Authenticate with Context7 when prompted.

Code Simplifier

Agent that simplifies and refines code for clarity, consistency, and maintainability while preserving functionality

Playwright

Browser automation and end-to-end testing MCP server by Microsoft. Enables Claude to interact with web pages, take screenshots, fill forms, click elements, and perform automated browser testing workflows.