Search Console Skills - Automations.app

12 advanced Search Console SEO operations skills for content decay, search demand, CTR experiments, competing URLs, localization, brand strategy, migrations, structured data and decision logs.

Add to Claude
(opens in new tab)
  • Developer tierVerified plugins come from developers whose identity Anthropic has verified. Learn more. Verified
  • Made by Automations.app
  • Categories Marketing, Websites

What’s included

  • sc-brand-portfolio-strategyAssess brand, non-brand and ambiguous query cohorts to choose an organic-search growth strategy without claiming hidden queries or incremental lift.
  • sc-click-session-reconciliationExplain differences between authorized Search Console clicks, analytics sessions and business conversion events before creating an SEO outcome report.
  • sc-competing-url-treatmentEvaluate overlapping URL evidence and design a reversible editorial treatment decision without assuming cannibalization or automatically consolidating pages.
  • sc-content-decay-portfolioBuild a refresh, maintain or investigate queue for previously strong content using longitudinal Search Console evidence and editorial context.
  • sc-content-investment-briefBuild an editorial investment queue using Search Console opportunity evidence, business relevance, effort and measurable acceptance criteria.
  • sc-localization-rolloutPrepare a country, language and page-locale opportunity matrix for multilingual SEO investment using Search Console and approved business context.
View all plugins

Shopify

Build, manage, and analyze your Shopify store

Add Shopify in Claude (opens in new tab)

HubSpot

Auto-connect

CRM context for every answer, insight, and action

Add HubSpot in Claude (opens in new tab)

Firecrawl

Search and extract web data

Add Firecrawl in Claude (opens in new tab)

Schedule posts, analyze, and manage social media with AI

Add Metricool Social Media Management in Claude (opens in new tab)

Windsor.ai

Instagram, Meta Ads, Google Ads, Google Analytics, Google Search Console, Google Business Profile, YouTube, TikTok, LinkedIn & 350+ sources. Report on them and manage ads and posts.

Add Windsor.ai in Claude (opens in new tab)

Playwright

Browser automation and end-to-end testing MCP server by Microsoft. Enables Claude to interact with web pages, take screenshots, fill forms, click elements, and perform automated browser testing workflows.

Add Playwright in Claude (opens in new tab)