Search Quality Rater
Anthropic verifiedEvaluate content against Google's Search Quality Rater Guidelines: E-E-A-T, Page Quality, and Needs Met ratings, with structured scoring and cited rationale.
- Made by Devkind
Other plugins
Frontend Design
Anthropic verifiedFrontend design skill for UI/UX implementation
Superpowers
Anthropic verifiedCore skills library for Claude Code: TDD, debugging, collaboration patterns, and proven techniques
Code Review
Anthropic verifiedAutomated code review for pull requests using multiple specialized agents with confidence-based scoring
Context7
Anthropic verifiedUpstash Context7 MCP server for up-to-date documentation lookup. Connects to Context7's hosted remote MCP server (https://mcp.context7.com/mcp) — no local Node.js or npx required — to pull version-specific documentation and code examples directly from source repositories into your LLM context. Authenticate with Context7 when prompted.
Code Simplifier
Anthropic verifiedAgent that simplifies and refines code for clarity, consistency, and maintainability while preserving functionality
Playwright
Anthropic verifiedBrowser automation and end-to-end testing MCP server by Microsoft. Enables Claude to interact with web pages, take screenshots, fill forms, click elements, and perform automated browser testing workflows.