SearchAtlas Toolkit

Official SearchAtlas command-line toolkit — SEO, GBP, PPC, content, and AI visibility workflows powered by the SearchAtlas MCP.

Add to Claude
(opens in new tab)

What’s included

  • SearchatlasConnects to mcp.searchatlas.com

  • using-searchatlasFoundational routing rules, golden rules, and parameter reference for the SearchAtlas toolkit. Use whenever the user works on SEO, Google Business Profile (GBP), PPC / Google Ads, content generation,…

  • /build-websiteGenerate a brand new marketing website from brand vault data via SearchAtlas Website Studio — guided end-to-end from brand intake through market research, design selection, content generation, and liv…
  • /business-reportSingle-business deep dive — pulls OTTO project data, brand vault, Site Explorer, GBP, PPC, and LLM visibility from SearchAtlas, then presents a structured report with actionable recommendations and sa…
  • /helpCommand reference — list of all /searchatlas:* commands with descriptions of which SearchAtlas capabilities each one uses.
  • /launch-websitePlan a complete new-site launch — site architecture, per-page SEO briefs with keywords/metadata/schemas/FAQs, and tracking setup — grounded in live SearchAtlas MCP data. Opinionated toward local servi…
  • /my-accountAccount overview — lists all OTTO projects, brand vaults, GBP locations, PPC campaigns, content artifacts, and AI visibility projects across the user's SearchAtlas account, with quota summary.
  • /onboard-clientGuided wizard to onboard a new client into SearchAtlas. Supports two paths — pulling full brand data automatically from an existing SearchAtlas brand vault, or building one from manual input. Sets up…

  • SessionStartRuns when a session starts
View all plugins

Shopify

Build, manage, and analyze your Shopify store

Add Shopify in Claude (opens in new tab)

Vercel

Auto-connect

Analyze, debug, and manage projects and deployments

Add Vercel in Claude (opens in new tab)

HubSpot

Auto-connect

CRM context for every answer, insight, and action

Add HubSpot in Claude (opens in new tab)

Firecrawl

Search and extract web data

Add Firecrawl in Claude (opens in new tab)

Schedule posts, analyze, and manage social media with AI

Add Metricool Social Media Management in Claude (opens in new tab)

Context7

Up-to-date docs for LLMs and AI code editors

Add Context7 in Claude (opens in new tab)