SearchFit SEO

Free AI SEO toolkit: audit, strategy, optimize, markup, keywords, visibility. Works everywhere.

A comprehensive, free AI-powered SEO toolkit that brings professional-grade search optimization directly into Claude Code. Audit any website for technical and on-page SEO issues, plan content strategy, generate JSON-LD schema markup, cluster keywords by intent, detect broken links, optimize internal linking, and track AI visibility — all without leaving your editor.

The plugin includes 11 auto-activating skills (SEO audit, technical SEO, on-page optimization, broken link detection, internal linking, schema markup, content strategy, content briefs, keyword clustering, AI visibility tracking, and content translation) plus 3 autonomous agents: an SEO Auditor that produces scored audit reports, a Content Strategist that builds full content plans, and a Competitor Analyzer that identifies market opportunities.

How to use: Run /seo-check for a quick scored SEO evaluation of any HTML page. Use /generate-schema to produce ready-to-paste JSON-LD structured data (supports Article, Product, FAQ, HowTo, and more). Try /keyword-cluster with a comma-separated keyword list to group them by intent and map to content types. Use /create-topic and /create-content to research topics and generate SEO-optimized articles, or /translate-content for multilingual localization. You can also ask naturally — e.g., "audit example.com for SEO issues" or "create a content strategy for my blog" — and the relevant skills will activate automatically.

Other plugins

Frontend Design

Frontend design skill for UI/UX implementation

Superpowers

Core skills library for Claude Code: TDD, debugging, collaboration patterns, and proven techniques

Code Review

Automated code review for pull requests using multiple specialized agents with confidence-based scoring

Context7

Upstash Context7 MCP server for up-to-date documentation lookup. Connects to Context7's hosted remote MCP server (https://mcp.context7.com/mcp) — no local Node.js or npx required — to pull version-specific documentation and code examples directly from source repositories into your LLM context. Authenticate with Context7 when prompted.

Code Simplifier

Agent that simplifies and refines code for clarity, consistency, and maintainability while preserving functionality

Playwright

Browser automation and end-to-end testing MCP server by Microsoft. Enables Claude to interact with web pages, take screenshots, fill forms, click elements, and perform automated browser testing workflows.