Seasonal Planner for Etsy

Plan seasonal Etsy listings: see when to prepare for Christmas, Valentine's Day, Mother's Day, Halloween and other US holidays, which of your listings fit, and which tags to change before and after.

Add to Claude
(opens in new tab)

What’s included

  • MakeboxConnects to mcp.makebox.ai

  • after-season-cleanupFind Etsy listings that still have holiday tags after the holiday and swap the tags back. Use when a holiday is over and a seller asks to remove Christmas, Valentine or other seasonal tags, or wants t…
  • schedule-season-changeSchedule seasonal tag changes so they go to Etsy listings on a chosen day, or show and cancel what is scheduled. Use when a seller wants holiday tags to go live later, on a date, or asks what is plann…
  • season-keywordsFind Etsy keywords for a holiday or season that fit a product, with estimated searches when signed in. Use when a seller asks for Christmas, Valentine's Day, Mother's Day, Halloween or other seasonal…
  • season-tag-planPlan and apply seasonal tags for Etsy listings for one holiday, with tags before and after. Use when a seller asks which listings fit Christmas, Valentine's Day, Mother's Day, Father's Day, Easter, gr…
  • seasonal-calendarShow which holidays and seasons an Etsy seller should prepare for now and next, with dates to start, the holiday and the clean-up week. Use when a seller asks what season to prepare for, when to list…
View all plugins

HubSpot

Auto-connect

CRM context for every answer, insight, and action

Add HubSpot in Claude (opens in new tab)

Small Business

Pre-built small business workflows to help you run and grow your business. Supports a majority of the tools you already use. You approve every step that touches money or customers. Install and then ask Claude to help you get onboarded.

Add Small Business in Claude (opens in new tab)

Canva

Auto-connect

Search, create, autofill, and export Canva designs

Add Canva in Claude (opens in new tab)

Atlassian

Auto-connect

Search, read and update Jira, Confluence, Bitbucket, Loom and other Atlassian apps with your existing Atlassian permissions.

Add Atlassian in Claude (opens in new tab)

Figma

Auto-connect

Generate diagrams and better code from Figma context

Add Figma in Claude (opens in new tab)

Frontend Design

Frontend design skill for UI/UX implementation

Add Frontend Design in Claude (opens in new tab)