Security Guidance

Security review for Claude-generated code. Pattern-based warnings on edits, LLM-powered diff review on Stop, and an agentic commit reviewer that catches injection, XSS, SSRF, hardcoded secrets, and 25+ other vulnerability classes.

  • Install in
  • Plugin source View source
  • Installs 241,800

A security reminder hook that automatically warns about potential security vulnerabilities when Claude edits files. The plugin intercepts Write, Edit, and MultiEdit operations and scans code for dangerous patterns before changes are applied.

The plugin detects eight major vulnerability categories including command injection in GitHub Actions workflows, unsafe child_process.exec() calls, eval() and new Function() usage, XSS vectors like dangerouslySetInnerHTML and innerHTML, Python pickle deserialization risks, and os.system() command injection.

How it works: The plugin runs automatically as a pre-tool hook - no commands needed. When Claude attempts to write code containing potentially unsafe patterns, you'll see a warning with specific remediation advice before the edit proceeds. Warnings are session-scoped so you only see each one once.

Example warnings you might see:

  • Suggestions to use execFileNoThrow() instead of child_process.exec() to prevent shell injection
  • Alerts about XSS risks when using innerHTML or dangerouslySetInnerHTML
  • Warnings about GitHub Actions injection when editing workflow files

Other plugins

Frontend Design

Frontend design skill for UI/UX implementation

Superpowers

Core skills library for Claude Code: TDD, debugging, collaboration patterns, and proven techniques

Code Review

Automated code review for pull requests using multiple specialized agents with confidence-based scoring

Context7

Upstash Context7 MCP server for up-to-date documentation lookup. Connects to Context7's hosted remote MCP server (https://mcp.context7.com/mcp) — no local Node.js or npx required — to pull version-specific documentation and code examples directly from source repositories into your LLM context. Authenticate with Context7 when prompted.

Code Simplifier

Agent that simplifies and refines code for clarity, consistency, and maintainability while preserving functionality

Playwright

Browser automation and end-to-end testing MCP server by Microsoft. Enables Claude to interact with web pages, take screenshots, fill forms, click elements, and perform automated browser testing workflows.