Seismic

Connect Claude to Seismic MCP for generative search

Add to Claude
(opens in new tab)

Seismic MCP Connector for Claude provides secure authentication and scoped access to Seismic, enabling Claude to generate accurate, context-aware responses grounded in approved content and tools.

Tools

  • generative_search_for_retrieving_contents
  • generative_search_for_answer_or_summary
  • generate_livesend_link

Only use plugins from developers you trust. Anthropic does not control which tools developers make available and cannot verify that they will work as intended or that they won’t change.

View all plugins

Google Drive

Search, read, and upload files instantly

By Google

Add Google Drive in Claude (opens in new tab)

Microsoft 365

Access SharePoint, OneDrive, Outlook, and Teams directly in Claude

By Anthropic

Add Microsoft 365 in Claude (opens in new tab)

Slack

Auto-connect

Send messages, create canvases, and fetch Slack data

By Slack

Add Slack in Claude (opens in new tab)

Notion

Auto-connect

Connect your Notion workspace to search, update, and power workflows across tools

By Notion

Add Notion in Claude (opens in new tab)

Atlassian

Auto-connect

Search, read and update Jira, Confluence, Bitbucket, Loom and other Atlassian apps with your existing Atlassian permissions.

By Atlassian

Add Atlassian in Claude (opens in new tab)

HubSpot

Auto-connect

CRM context for every answer, insight, and action

By HubSpot

Add HubSpot in Claude (opens in new tab)