Semgrep

Semgrep catches security vulnerabilities in real-time and guides Claude to write secure code from the start.

Semgrep catches security vulnerabilities in real-time as Claude writes code. The plugin integrates Semgrep's static analysis engine directly into your Claude Code workflow, automatically scanning files after every edit for issues like injection flaws, hardcoded secrets, and insecure patterns — then guiding Claude to produce secure code from the start.

At session start and with each prompt, Semgrep injects secure coding defaults so Claude follows security best practices by default. After every file write or edit, a post-tool hook automatically runs a Semgrep scan on the changed code, catching vulnerabilities before they make it into your codebase. This provides a continuous security feedback loop without any manual intervention.

The plugin connects to Semgrep's MCP server, giving Claude access to Semgrep's full analysis capabilities including SAST (static application security testing), SCA (software composition analysis), and secrets detection — all powered by Semgrep's extensive rule library with minimal false positives.

How to use: After installing, run /semgrep-plugin:setup_semgrep_plugin to configure Semgrep and authenticate your account. Once set up, the plugin works automatically — security scans run in the background on every code change, and Claude receives secure coding guidance with each prompt. No additional commands needed for day-to-day use.

Other plugins

Frontend Design

Frontend design skill for UI/UX implementation

Superpowers

Core skills library for Claude Code: TDD, debugging, collaboration patterns, and proven techniques

Code Review

Automated code review for pull requests using multiple specialized agents with confidence-based scoring

Context7

Upstash Context7 MCP server for up-to-date documentation lookup. Connects to Context7's hosted remote MCP server (https://mcp.context7.com/mcp) — no local Node.js or npx required — to pull version-specific documentation and code examples directly from source repositories into your LLM context. Authenticate with Context7 when prompted.

Code Simplifier

Agent that simplifies and refines code for clarity, consistency, and maintainability while preserving functionality

Playwright

Browser automation and end-to-end testing MCP server by Microsoft. Enables Claude to interact with web pages, take screenshots, fill forms, click elements, and perform automated browser testing workflows.