Semgrep Guardian
Anthropic verifiedSemgrep Guardian: Scans agent-generated code for security vulnerabilities.
Other plugins
Frontend Design
Anthropic verifiedFrontend design skill for UI/UX implementation
Superpowers
Anthropic verifiedCore skills library for Claude Code: TDD, debugging, collaboration patterns, and proven techniques
Code Review
Anthropic verifiedAutomated code review for pull requests using multiple specialized agents with confidence-based scoring
Context7
Anthropic verifiedUpstash Context7 MCP server for up-to-date documentation lookup. Connects to Context7's hosted remote MCP server (https://mcp.context7.com/mcp) — no local Node.js or npx required — to pull version-specific documentation and code examples directly from source repositories into your LLM context. Authenticate with Context7 when prompted.
Code Simplifier
Anthropic verifiedAgent that simplifies and refines code for clarity, consistency, and maintainability while preserving functionality
Playwright
Anthropic verifiedBrowser automation and end-to-end testing MCP server by Microsoft. Enables Claude to interact with web pages, take screenshots, fill forms, click elements, and perform automated browser testing workflows.