Semrush

SEO, keyword research, competitor analysis, traffic and market analytics, backlink analysis, domain analysis, and PPC

Add to Claude
(opens in new tab)

Semrush gives you access to 28.6B keywords, 808M domain profiles, 142 geo databases, and 43T backlinks: the data behind every SEO, competitor, and market decision worth making. Target the right keywords, audit domains, track competitor performance, close backlink gaps, and fix technical issues. Track paid search moves and catch market shifts early. All in natural language: ask a question, get a structured answer built on real data. Built for SEO analysts, content strategists, marketers, and growth teams.

Tools

  • execute_report
  • get_report_schema
  • audience_research
  • backlinks_research
  • competitors_research
  • domain_overview
  • keyword_research
  • organic_research
  • paid_search_research
  • position_tracking
  • projects
  • shopping_research
  • site_audit
  • traffic_overview

Only use plugins from developers you trust. Anthropic does not control which tools developers make available and cannot verify that they will work as intended or that they won’t change.

View all plugins

Shopify

Build, manage, and analyze your Shopify store

By Shopify

Add Shopify in Claude (opens in new tab)

HubSpot

Auto-connect

CRM context for every answer, insight, and action

By HubSpot

Add HubSpot in Claude (opens in new tab)

Firecrawl

Search and extract web data

By Firecrawl

Add Firecrawl in Claude (opens in new tab)

Schedule posts, analyze, and manage social media with AI

By Metricool

Add Metricool Social Media Management in Claude (opens in new tab)

Windsor.ai

Instagram, Meta Ads, Google Ads, Google Analytics, Google Search Console, Google Business Profile, YouTube, TikTok, LinkedIn & 350+ sources. Report on them and manage ads and posts.

By Windsor.ai

Add Windsor.ai in Claude (opens in new tab)

Netlify

Create, deploy, manage, and secure websites on Netlify.

By Netlify

Add Netlify in Claude (opens in new tab)