Semrush Skills - Automations.app

Plan Semrush SEO workflows for keyword research, competitor analysis, technical audits, rank tracking, backlinks, content optimization, reporting, and API cost review.

Add to Claude
(opens in new tab)

What’s included

  • semrush-api-budget-reviewPlan a Semrush API quota, entitlement, licensing, and read-only query review without executing requests.
  • semrush-backlink-auditReview Semrush Backlink Audit findings and distinguish suspicious signals from evidence requiring expert escalation.
  • semrush-backlink-gapPlan Semrush Backlink Gap analysis and manually qualify relevant referring domains outside automated outreach.
  • semrush-keyword-gapPlan Semrush Keyword Gap comparisons and prioritize missing or weak terms against relevant organic competitors.
  • semrush-keyword-researchPlan Semrush Keyword Magic Tool research, filter keywords by intent and relevance, and turn seed topics into prioritized page opportunities.
  • semrush-on-page-opportunitiesPrioritize Semrush On Page SEO Checker ideas by intent, user utility, competitor evidence, and first-party performance.
View all plugins

Shopify

Build, manage, and analyze your Shopify store

Add Shopify in Claude (opens in new tab)

Vercel

Auto-connect

Analyze, debug, and manage projects and deployments

Add Vercel in Claude (opens in new tab)

HubSpot

Auto-connect

CRM context for every answer, insight, and action

Add HubSpot in Claude (opens in new tab)

Firecrawl

Search and extract web data

Add Firecrawl in Claude (opens in new tab)

Schedule posts, analyze, and manage social media with AI

Add Metricool Social Media Management in Claude (opens in new tab)

Context7

Up-to-date docs for LLMs and AI code editors

Add Context7 in Claude (opens in new tab)