Send

Create HTML in Claude. Share it with Send.

Add to Claude
(opens in new tab)

Create any HTML in Claude and Send publishes it as a sharable link. Get direct upload hosting on your domain, custom HTML templates, and create from mobile. Get notified in Gmail when your web site is opened.

Craft docs, slides, proposals, presentations, visuals, explainers, diagrams. Bring PowerPoint (PPT) and PDF artifacts to life, without managing hosting on Netlify/Vercel/S3. Build sales pitch decks, prototypes and widgets (Lovable/Bolt/v0 alternative); develop websites; write supporting code for Web applications. It's an Artifacts & Gamma alternative with zero Claude branding.

Sales & sales engineers: deliver technical presentations that explain products or services to customers; request for proposal (RFP) responses; write technical documentation for products; quote prices, credit terms, bid specifications.

Founders: develop communications materials, advertisements, presentations, and public relations initiatives; offering documents; marketing materials.

Consultants: document findings and prepare recommendations; create client presentations of plan details; draw charts and graphs to illustrate technical reports.

Agencies: develop graphics and layouts for product illustrations, company logos; write slogans on packaging, brochures, promotional material; develop advertising campaigns; write press releases.

Educators: develop teaching or training materials (handouts, study materials, quizzes); develop instructional materials (lesson plans); develop curricula.

Real estate: prepare representation contracts, purchase agreements, closing statements, deeds, leases; advise on market conditions, prices, mortgages.

Creators: write stories, articles, editorials, newsletters; edit copy for clients; develop story or content ideas; maintain online help documentation; write online blog entries.

Capture leads, export via webhook to Slack, HubSpot, Clay, Apollo, Salesforce, Attio, CRM, and password protect. Get analytics and use with with Notion, Dropbox, Figma, Drive.

Tools

  • CreateDocument
  • EditDocument

Only use plugins from developers you trust. Anthropic does not control which tools developers make available and cannot verify that they will work as intended or that they won’t change.

View all plugins

Google Drive

Search, read, and upload files instantly

By Google

Add Google Drive in Claude (opens in new tab)

Microsoft 365

Access SharePoint, OneDrive, Outlook, and Teams directly in Claude

By Anthropic

Add Microsoft 365 in Claude (opens in new tab)

Slack

Auto-connect

Send messages, create canvases, and fetch Slack data

By Slack

Add Slack in Claude (opens in new tab)

Notion

Auto-connect

Connect your Notion workspace to search, update, and power workflows across tools

By Notion

Add Notion in Claude (opens in new tab)

Atlassian

Auto-connect

Search, read and update Jira, Confluence, Bitbucket, Loom and other Atlassian apps with your existing Atlassian permissions.

By Atlassian

Add Atlassian in Claude (opens in new tab)

Shopify

Build, manage, and analyze your Shopify store

By Shopify

Add Shopify in Claude (opens in new tab)