Sendcloud

Manage your shipping without leaving the chat.

Add to Claude
(opens in new tab)

Sendcloud is Europe's leading shipping platform, trusted by 30,000+ merchants. Connect your account to Claude and manage the whole delivery journey - orders, labels, tracking, returns, service points, checkout - just by asking. Access follows your existing Sendcloud permissions.

Tools

  • analytics_analytics_get_carrier_transit_times
  • analytics_analytics_get_shipping_option_transit_times
  • auth_OAuth2TokenExchange
  • brands_brands_get_all_brands
  • brands_brands_get_brand_by_id
  • carriers-dp_scp_post_dp_carrier_finalize_order
  • compat_scp_post_compat_shipping_options
  • contracts_scp_delete_contract
  • contracts_scp_get_all_contracts
  • contracts_scp_get_all_contracts_schemas
  • contracts_scp_get_specific_contract
  • contracts_scp_patch_contract
  • contracts_scp_post_create_contract
  • duties-and-taxes_Create_a_duties_and_taxes_calculation
  • dynamic-checkout_checkout_api_get_delivery_options
  • dynamic-checkout_checkout_api_post_delivery_options
  • event-subscriptions_scp_delete_connection
  • event-subscriptions_scp_delete_subscription
  • event-subscriptions_scp_get_connection
  • event-subscriptions_scp_get_list_connections
  • event-subscriptions_scp_get_list_subscriptions
  • event-subscriptions_scp_get_subscription
  • event-subscriptions_scp_patch_connection
  • event-subscriptions_scp_patch_subscription

Only use plugins from developers you trust. Anthropic does not control which tools developers make available and cannot verify that they will work as intended or that they won’t change.

View all plugins

Wispr Flow

Auto-connect

Your meetings, notes, and tasks from Wispr Flow — now native context for Claude.

By Wispr Flow

Add Wispr Flow in Claude (opens in new tab)

Notion

Auto-connect

Connect your Notion workspace to search, update, and power workflows across tools

By Notion

Add Notion in Claude (opens in new tab)

Atlassian

Auto-connect

Search, read and update Jira, Confluence, Bitbucket, Loom and other Atlassian apps with your existing Atlassian permissions.

By Atlassian

Add Atlassian in Claude (opens in new tab)

Shopify

Build, manage, and analyze your Shopify store

By Shopify

Add Shopify in Claude (opens in new tab)

HubSpot

Auto-connect

CRM context for every answer, insight, and action

By HubSpot

Add HubSpot in Claude (opens in new tab)

Linear

Auto-connect

Manage issues, projects & team workflows in Linear

By Linear (Linear Orbit, Inc.)

Add Linear in Claude (opens in new tab)