Senior Digital Skills Class

Plan, fund, run and measure a hands-on digital-skills class for older adults: phone basics, QR menus, parking and transit apps, wallet passes, store app deals, video calls, photos and scam safety, with learner-safety boundaries, honest funding leads, a cost sheet and pre/post outcomes. By Lex from SigmaStudioz.

Add to Claude
(opens in new tab)

What’s included

senior-digital-skillsPlan, fund, run and measure a hands-on digital-skills class for older adults - phone basics, QR-code menus, parking and transit apps, wallet passes and tickets, store and restaurant apps, video calls…Skill
View all plugins

Google Drive

Search, read, and upload files instantly

Add Google Drive in Claude (opens in new tab)

Microsoft 365

Access SharePoint, OneDrive, Outlook, and Teams directly in Claude

Add Microsoft 365 in Claude (opens in new tab)

Slack

Auto-connect

Send messages, create canvases, and fetch Slack data

Add Slack in Claude (opens in new tab)

Notion

Auto-connect

Connect your Notion workspace to search, update, and power workflows across tools

Add Notion in Claude (opens in new tab)

Atlassian

Auto-connect

Search, read and update Jira, Confluence, Bitbucket, Loom and other Atlassian apps with your existing Atlassian permissions.

Add Atlassian in Claude (opens in new tab)

Linear

Auto-connect

Manage issues, projects & team workflows in Linear

Add Linear in Claude (opens in new tab)