Sent

Send and manage SMS, WhatsApp, and RCS messages with Sent. Register US A2P 10DLC brands and campaigns, author WhatsApp templates, launch RCS agents, build webhooks, analyze deliverability, and migrate from other messaging providers.

Other plugins

Frontend Design

Frontend design skill for UI/UX implementation

Superpowers

Core skills library for Claude Code: TDD, debugging, collaboration patterns, and proven techniques

Code Review

Automated code review for pull requests using multiple specialized agents with confidence-based scoring

Context7

Upstash Context7 MCP server for up-to-date documentation lookup. Connects to Context7's hosted remote MCP server (https://mcp.context7.com/mcp) — no local Node.js or npx required — to pull version-specific documentation and code examples directly from source repositories into your LLM context. Authenticate with Context7 when prompted.

Code Simplifier

Agent that simplifies and refines code for clarity, consistency, and maintainability while preserving functionality

Playwright

Browser automation and end-to-end testing MCP server by Microsoft. Enables Claude to interact with web pages, take screenshots, fill forms, click elements, and perform automated browser testing workflows.