Sent

Send and manage customer messages across SMS, WhatsApp, and RCS. Build and manage production messaging agents and workflows.

Add to Claude
(opens in new tab)

Connect Claude to Sent to send text messages on SMS, WhatsApp, and RCS for messaging agents, notifications, reminders, alerts, one-time passcodes (OTP).

- Messages: Send [template messages](https://docs.sent.dm/start/quickstart/first-template) to one or many recipients. Choose a channel or let smart routing choose it. Schedule sends up to 30 days ahead. View message content, channel, status, and delivery events: queued, sent, delivered, read, or failed. Opted-out recipients are blocked automatically.

- Templates: Search by name, status, or category. Get templates and their variables by ID or name. Delete unused templates.

- Contacts: Create contacts from phone numbers, up to 10 per call. List, view, and delete contacts. Check message counts and success rates by channel.

- Compliance: Check SMS sender requirements by country and number type: 10DLC, toll-free, short code, local, mobile, or alphanumeric sender ID. Get a setup plan with the required fields.

- Sender Profiles: Create, list, view, update, and delete profiles for your organization. Check channel readiness for each profile. Submit required documents in the Sent dashboard.

- Phone number lookup: Check validity, carrier, line type, country, VoIP status, and porting details. Each lookup is paid.

- Analytics: View the deliverability rate, message volume over time, and total contacts.

- Account: Check account details, balance, onboarding, and KYC status.

- Feedback: Send connector feedback to the Sent team.

Try asking:

- "Send the `order_shipped` template to +14155550123 on WhatsApp, then check if it was delivered."

- "What do I need to set up a 10DLC sender in the US?"

Claude can access only the Sent organization and Sender Profile you authorize. Messages go to real recipients. Creating a Sender Profile can claim a phone number and incur registration fees. Deleting one can disconnect WhatsApp and release its numbers.

Tools

  • account.get
  • balance.get
  • contacts.create_many
  • contacts.delete
  • contacts.get
  • contacts.list
  • contacts.message_summary
  • dashboard.contacts
  • dashboard.deliverability
  • dashboard.messages_sent
  • messages.activities.list
  • messages.get
  • messages.send
  • numbers.lookup
  • onboarding.status
  • templates.delete
  • templates.get
  • templates.get_by_name
  • templates.list
  • compliance.requirements
  • compliance.setup_plan
  • feedback.send
  • sender_profiles.list
  • sender_profiles.get

Only use plugins from developers you trust. Anthropic does not control which tools developers make available and cannot verify that they will work as intended or that they won’t change.

View all plugins

Small Business

Pre-built small business workflows to help you run and grow your business. Supports a majority of the tools you already use. You approve every step that touches money or customers. Install and then ask Claude to help you get onboarded.

Skills · anthropics/knowledge-work-plugins

Add Small Business in Claude (opens in new tab)

Gmail

Draft replies, summarize threads, & search your inbox

By Google

Add Gmail in Claude (opens in new tab)

Microsoft 365

Access SharePoint, OneDrive, Outlook, and Teams directly in Claude

By Anthropic

Add Microsoft 365 in Claude (opens in new tab)

Slack

Auto-connect

Send messages, create canvases, and fetch Slack data

By Slack

Add Slack in Claude (opens in new tab)

Shopify

Build, manage, and analyze your Shopify store

By Shopify

Add Shopify in Claude (opens in new tab)

HubSpot

Auto-connect

CRM context for every answer, insight, and action

By HubSpot

Add HubSpot in Claude (opens in new tab)