Sentry

Sentry Plugin for Claude Code to help with debugging including MCP and skill capabilities.

  • Install in
  • Plugin source View source
  • Installs 38,810

The Sentry plugin brings powerful error monitoring and debugging capabilities directly into Claude Code. Connect to your Sentry environment to analyze production errors, investigate stack traces, and identify patterns across issues—all through natural language queries. The plugin provides real-time access to your error data with severity indicators, user impact metrics, and direct links to Sentry issues.

Key features include the issue-summarizer agent for parallel analysis of multiple issues, automatic pattern detection across error types, and root cause investigation with actionable fix suggestions. The plugin quantifies user impact and prioritizes issues by severity, helping you focus on what matters most.

How to use:

Use /seer followed by natural language queries like "What are the top errors in the last 24 hours?" or "Show me unresolved issues assigned to me." Run /getIssues [projectName] to retrieve recent issues from a specific project. The sentry-code-review skill automatically analyzes and fixes detected bugs in GitHub Pull Requests.

Other plugins

Frontend Design

Frontend design skill for UI/UX implementation

Superpowers

Core skills library for Claude Code: TDD, debugging, collaboration patterns, and proven techniques

Code Review

Automated code review for pull requests using multiple specialized agents with confidence-based scoring

Context7

Upstash Context7 MCP server for up-to-date documentation lookup. Connects to Context7's hosted remote MCP server (https://mcp.context7.com/mcp) — no local Node.js or npx required — to pull version-specific documentation and code examples directly from source repositories into your LLM context. Authenticate with Context7 when prompted.

Code Simplifier

Agent that simplifies and refines code for clarity, consistency, and maintainability while preserving functionality

Playwright

Browser automation and end-to-end testing MCP server by Microsoft. Enables Claude to interact with web pages, take screenshots, fill forms, click elements, and perform automated browser testing workflows.