Sentry CLI

Skills for using the Sentry CLI to interact with Sentry from the command line

Add to Claude
(opens in new tab)
  • Developer tierVerified plugins come from developers whose identity Anthropic has verified. Learn more. Verified
  • Install in
  • Installs 1,970

Skills for using the Sentry CLI to interact with Sentry from the command line

What’s included

sentry-cliGuide for using the Sentry CLI to interact with Sentry from the command line. Use when the user asks about viewing issues, events, projects, organizations, making API calls, or authenticating with Sen…Skill
View all plugins

Supabase

Auto-connect

Manage databases, authentication, and storage

Add Supabase in Claude (opens in new tab)

Vercel

Auto-connect

Analyze, debug, and manage projects and deployments

Add Vercel in Claude (opens in new tab)

Datadog

Auto-connect

Debug and resolve issues using Datadog telemetry

Add Datadog in Claude (opens in new tab)

Sentry

Search, query, and debug errors intelligently

Add Sentry in Claude (opens in new tab)

Atlassian

Auto-connect

Search, read and update Jira, Confluence, Bitbucket, Loom and other Atlassian apps with your existing Atlassian permissions.

Add Atlassian in Claude (opens in new tab)

Superpowers

Core skills library for Claude Code: TDD, debugging, collaboration patterns, and proven techniques

Add Superpowers in Claude (opens in new tab)