Sentry

Search, query, and debug errors intelligently

Add to Claude
(opens in new tab)

Access Sentry Issue and Error details, create projects and query for project information, trigger Seer Issue Fix run to generate root cause analysis, and retrieve solutions. Access Sentry context to debug applications faster.

Tools

  • whoami
  • find_organizations
  • find_teams
  • find_projects
  • find_issues
  • find_releases
  • find_tags
  • get_issue_details
  • get_event_attachment
  • update_issue
  • find_errors
  • find_transactions
  • create_team
  • create_project
  • update_project
  • create_dsn
  • find_dsns
  • analyze_issue_with_seer
  • search_docs
  • get_doc

Only use plugins from developers you trust. Anthropic does not control which tools developers make available and cannot verify that they will work as intended or that they won’t change.

View all plugins

Supabase

Auto-connect

Manage databases, authentication, and storage

By Supabase

Add Supabase in Claude (opens in new tab)

Vercel

Auto-connect

Analyze, debug, and manage projects and deployments

By Vercel

Add Vercel in Claude (opens in new tab)

Datadog

Auto-connect

Debug and resolve issues using Datadog telemetry

By Datadog

Add Datadog in Claude (opens in new tab)

Atlassian

Auto-connect

Search, read and update Jira, Confluence, Bitbucket, Loom and other Atlassian apps with your existing Atlassian permissions.

By Atlassian

Add Atlassian in Claude (opens in new tab)

Linear

Auto-connect

Manage issues, projects & team workflows in Linear

By Linear (Linear Orbit, Inc.)

Add Linear in Claude (opens in new tab)

Context7

Up-to-date docs for LLMs and AI code editors

By Context7

Add Context7 in Claude (opens in new tab)