SEO by Markifact

Track rankings, traffic and indexing in Claude. Markifact's SEO MCP pulls Google Search Console and Bing Webmaster reports, inspects indexing, submits sitemaps and URLs, and researches keywords, backlinks and competitors with Semrush, Ahrefs or DataForSEO. Every change waits for your approval.

Other plugins

Frontend Design

Frontend design skill for UI/UX implementation

Superpowers

Core skills library for Claude Code: TDD, debugging, collaboration patterns, and proven techniques

Code Review

Automated code review for pull requests using multiple specialized agents with confidence-based scoring

Context7

Upstash Context7 MCP server for up-to-date documentation lookup. Connects to Context7's hosted remote MCP server (https://mcp.context7.com/mcp) — no local Node.js or npx required — to pull version-specific documentation and code examples directly from source repositories into your LLM context. Authenticate with Context7 when prompted.

Code Simplifier

Agent that simplifies and refines code for clarity, consistency, and maintainability while preserving functionality

Playwright

Browser automation and end-to-end testing MCP server by Microsoft. Enables Claude to interact with web pages, take screenshots, fill forms, click elements, and perform automated browser testing workflows.