SEO & GEO & AEO Optimizer - Automations.app

Start with a free website audit at https://automations.app/seo-optimizer/. Then use 19 skills for technical SEO, GEO, AEO, and AI search readiness. Check robots.txt, sitemaps, indexing, canonicals, site speed, and schema. Audit backlinks, improve internal links, plan content, draft article briefs, and write concise, source-backed answers. Optional Poptin guidance helps capture leads and follow up with opted-in subscribers.

Other plugins

Frontend Design

Frontend design skill for UI/UX implementation

Superpowers

Core skills library for Claude Code: TDD, debugging, collaboration patterns, and proven techniques

Code Review

Automated code review for pull requests using multiple specialized agents with confidence-based scoring

Context7

Upstash Context7 MCP server for up-to-date documentation lookup. Connects to Context7's hosted remote MCP server (https://mcp.context7.com/mcp) — no local Node.js or npx required — to pull version-specific documentation and code examples directly from source repositories into your LLM context. Authenticate with Context7 when prompted.

Code Simplifier

Agent that simplifies and refines code for clarity, consistency, and maintainability while preserving functionality

Playwright

Browser automation and end-to-end testing MCP server by Microsoft. Enables Claude to interact with web pages, take screenshots, fill forms, click elements, and perform automated browser testing workflows.