SEO Optimize Listing for Etsy

Optimize an Etsy listing for search: check its SEO, write a clear title and 13 tags from keyword data, improve the description, and set the right category and attributes. Do one listing or a whole group. You approve every change.

Add to Claude
(opens in new tab)

What’s included

  • MakeboxConnects to mcp.makebox.ai

  • category-and-attributesCheck whether an Etsy listing is in the right category and fill in its attributes such as colour, occasion or size. Use when a seller asks about categories, attributes, item details, or why a listing…
  • check-listing-seoCheck the SEO of one Etsy listing and say what to fix first and why, without rewriting it. Use when a seller asks to check, audit, score or review a listing, asks why it is not found, or pastes a list…
  • improve-descriptionRewrite an Etsy listing description so buyers and Etsy search understand it, keeping every size, material, care, licence and delivery detail. Use when a seller asks to improve, rewrite, shorten or str…
  • optimize-many-listingsImprove the titles, tags and descriptions of many Etsy listings in one go, with a preview and approval before Etsy. Use when a seller wants to optimize several listings, a section or the whole shop, o…
  • write-title-and-tagsWrite or improve an Etsy listing title and its 13 tags, using MakeBox keyword data when signed in and showing the source of each keyword. Use when a seller asks for a better title, new tags, keywords…
View all plugins

Shopify

Build, manage, and analyze your Shopify store

Add Shopify in Claude (opens in new tab)

HubSpot

Auto-connect

CRM context for every answer, insight, and action

Add HubSpot in Claude (opens in new tab)

Firecrawl

Search and extract web data

Add Firecrawl in Claude (opens in new tab)

Playwright

Browser automation and end-to-end testing MCP server by Microsoft. Enables Claude to interact with web pages, take screenshots, fill forms, click elements, and perform automated browser testing workflows.

Add Playwright in Claude (opens in new tab)

Netlify

Create, deploy, manage, and secure websites on Netlify.

Add Netlify in Claude (opens in new tab)

Lovable

Auto-connect

Build, iterate, inspect, and deploy Lovable apps

Add Lovable in Claude (opens in new tab)