Seo Pop

SEO and AI search for one site or many: site audits, keywords, backlinks, competitors, rank tracking, content briefs, ChatGPT, Gemini and Perplexity mentions, Business Profile and Maps rank grids.

Add to Claude
(opens in new tab)

What’s included

  • Seo PopConnects to seopop.io

  • seo-popUse when the user asks about a website's SEO or AI search presence: site audits, keywords, backlinks, competitors, Google rankings, content briefs, brand mentions in ChatGPT, Gemini, Perplexity and Go…
View all plugins

Shopify

Build, manage, and analyze your Shopify store

Add Shopify in Claude (opens in new tab)

Vercel

Auto-connect

Analyze, debug, and manage projects and deployments

Add Vercel in Claude (opens in new tab)

HubSpot

Auto-connect

CRM context for every answer, insight, and action

Add HubSpot in Claude (opens in new tab)

Firecrawl

Search and extract web data

Add Firecrawl in Claude (opens in new tab)

Schedule posts, analyze, and manage social media with AI

Add Metricool Social Media Management in Claude (opens in new tab)

Context7

Up-to-date docs for LLMs and AI code editors

Add Context7 in Claude (opens in new tab)