SEO Skills
Anthropic verified9 SEO & Search Console skills for AI agents: settled-window comparisons, striking-distance wins, CTR bleed audits, branded splits, cannibalization, 301 migrations, and H1 alignment.
- Made by Surendran B
Other plugins
Frontend Design
Anthropic verifiedFrontend design skill for UI/UX implementation
Superpowers
Anthropic verifiedCore skills library for Claude Code: TDD, debugging, collaboration patterns, and proven techniques
Code Review
Anthropic verifiedAutomated code review for pull requests using multiple specialized agents with confidence-based scoring
Context7
Anthropic verifiedUpstash Context7 MCP server for up-to-date documentation lookup. Connects to Context7's hosted remote MCP server (https://mcp.context7.com/mcp) — no local Node.js or npx required — to pull version-specific documentation and code examples directly from source repositories into your LLM context. Authenticate with Context7 when prompted.
Code Simplifier
Anthropic verifiedAgent that simplifies and refines code for clarity, consistency, and maintainability while preserving functionality
Playwright
Anthropic verifiedBrowser automation and end-to-end testing MCP server by Microsoft. Enables Claude to interact with web pages, take screenshots, fill forms, click elements, and perform automated browser testing workflows.