SEO Toolkit & AI Visibility - Automations.app

120 SEO, AEO and GEO skills for search measurement, technical SEO, content and AI visibility. Instruction-only, no built-in network client or telemetry. Your AI host may process inputs remotely; optional authorized tools may send queries, URLs or report parameters to selected providers.

Add to Claude
(opens in new tab)

What’s included

  • agency-data-scope-registerPlan client search analysis with verified owner permissions and separate datasets. Inputs: Client-approved sources, exact properties, user roles, use purpose and retention rules.
  • ai-answer-fact-drift-reviewIdentify material outdated statements in observed AI-generated answers about a business. Inputs: Actual dated example answers, current primary facts and proof of change.
  • ai-citation-evidence-scoringEvaluate whether observed AI answer citations support actual claims. Inputs: Dated answer screenshots/transcripts and referenced public sources.
  • ai-content-evidence-worthinessEvaluate whether a page adds unique, verifiable information helpful to AI and human search. Inputs: Page draft, primary sources, original data and audience task.
  • ai-crawler-policy-matrixReview independent search, training and user-triggered access preferences. Inputs: Owner's published-content policy, robots.txt, provider crawler docs and verified public access.
  • ai-entity-fact-reconciliationReconcile verified business facts across owned pages used by AI systems. Inputs: Approved business identity, URLs, policies, product facts and page snapshots.
View all plugins

Shopify

Build, manage, and analyze your Shopify store

Add Shopify in Claude (opens in new tab)

Google Drive

Search, read, and upload files instantly

Add Google Drive in Claude (opens in new tab)

Microsoft 365

Access SharePoint, OneDrive, Outlook, and Teams directly in Claude

Add Microsoft 365 in Claude (opens in new tab)

Slack

Auto-connect

Send messages, create canvases, and fetch Slack data

Add Slack in Claude (opens in new tab)

Notion

Auto-connect

Connect your Notion workspace to search, update, and power workflows across tools

Add Notion in Claude (opens in new tab)

Atlassian

Auto-connect

Search, read and update Jira, Confluence, Bitbucket, Loom and other Atlassian apps with your existing Atlassian permissions.

Add Atlassian in Claude (opens in new tab)