Sequence

Billing, invoicing, and revenue data tools for Sequence

Add to Claude
(opens in new tab)

The Sequence connector lets Claude work with your billing and revenue data, so you can answer revenue and billing questions in plain language instead of navigating dashboards and exports.

Key features:

• Look up customers — Find customers and their aliases and pull account details for context.

• Track invoices — Review invoices to find outstanding and overdue revenue.

• Inspect billing setup — Explore billing schedules, products, and price lists to see how customers are billed.

• Review credit notes — Check credit notes and adjustments alongside their related invoices.

• Report on revenue — Pull invoiced revenue to support reporting and analysis.

Note: more tools are coming soon.

Tools

  • getBillingSchedule
  • getCreditNote
  • getCustomer
  • getInvoice
  • getInvoicedRevenue
  • getOutstandingInvoices
  • getProduct
  • getRevenueJournal
  • getRevenueWaterfall
  • listCreditNotes
  • listCustomerAliases
  • listCustomers
  • listInvoices
  • listPrices
  • listProducts
  • listRevenueJournals
  • whoami
  • listBillingSchedules

Only use plugins from developers you trust. Anthropic does not control which tools developers make available and cannot verify that they will work as intended or that they won’t change.

View all plugins

Retiring January 2027. Send QuickBooks invoices, estimates, payment links; get reports, bills, customers, leads, payroll, benchmarks and loans. Move to Intuit QuickBooks to keep working in Claude.

Add [Retiring] Intuit QuickBooks in Claude (opens in new tab)

Small Business

Pre-built small business workflows to help you run and grow your business. Supports a majority of the tools you already use. You approve every step that touches money or customers. Install and then ask Claude to help you get onboarded.

Add Small Business in Claude (opens in new tab)

Stripe

Payment processing and financial infrastructure tools

Add Stripe in Claude (opens in new tab)

Shopify

Build, manage, and analyze your Shopify store

Add Shopify in Claude (opens in new tab)

HubSpot

Auto-connect

CRM context for every answer, insight, and action

Add HubSpot in Claude (opens in new tab)

monday.com

Auto-connect

monday.com project management & CRM for projects, tasks, portfolios, boards, workflows, milestones, dependencies, forms, dashboards, cross-project portfolio status, and critical paths.

Add monday.com in Claude (opens in new tab)