Sequenzy
Anthropic verifiedRun Sequenzy email marketing from Claude: subscribers, segments, campaigns, sequences, templates, transactional email and delivery stats.
- Made by Sequenzy
Other plugins
Frontend Design
Anthropic verifiedFrontend design skill for UI/UX implementation
Superpowers
Anthropic verifiedCore skills library for Claude Code: TDD, debugging, collaboration patterns, and proven techniques
Code Review
Anthropic verifiedAutomated code review for pull requests using multiple specialized agents with confidence-based scoring
Context7
Anthropic verifiedUpstash Context7 MCP server for up-to-date documentation lookup. Connects to Context7's hosted remote MCP server (https://mcp.context7.com/mcp) — no local Node.js or npx required — to pull version-specific documentation and code examples directly from source repositories into your LLM context. Authenticate with Context7 when prompted.
Code Simplifier
Anthropic verifiedAgent that simplifies and refines code for clarity, consistency, and maintainability while preserving functionality
Playwright
Anthropic verifiedBrowser automation and end-to-end testing MCP server by Microsoft. Enables Claude to interact with web pages, take screenshots, fill forms, click elements, and perform automated browser testing workflows.