Serena

Semantic code analysis MCP server providing intelligent code understanding, refactoring suggestions, and codebase navigation through language server protocol integration.

  • Install in
  • Plugin source View source
  • Installs 89,147

Serena transforms Claude into a powerful coding agent with IDE-like capabilities. This MCP server provides semantic code retrieval and editing tools that work at the symbol level, enabling intelligent navigation of large codebases without reading entire files. Supporting over 30 programming languages including Python, JavaScript, TypeScript, Java, Rust, Go, and C++, Serena leverages Language Server Protocol integration to deliver precise code understanding.

Key features include symbol-level code extraction with tools like find_symbol and find_referencing_symbols, precision editing operations such as insert_after_symbol, and token-efficient codebase interaction. The toolkit exploits the relational structure of code to help Claude work effectively on complex projects.

How to use: Once installed, Claude gains semantic code tools automatically. Ask Claude to find symbol definitions, locate references across your codebase, or make targeted edits. Example prompts: "Find all references to the UserService class", "Show me where the authenticate function is defined", "Insert a logging statement after the validateInput method".

Other plugins

Frontend Design

Frontend design skill for UI/UX implementation

Superpowers

Core skills library for Claude Code: TDD, debugging, collaboration patterns, and proven techniques

Code Review

Automated code review for pull requests using multiple specialized agents with confidence-based scoring

Context7

Upstash Context7 MCP server for up-to-date documentation lookup. Connects to Context7's hosted remote MCP server (https://mcp.context7.com/mcp) — no local Node.js or npx required — to pull version-specific documentation and code examples directly from source repositories into your LLM context. Authenticate with Context7 when prompted.

Code Simplifier

Agent that simplifies and refines code for clarity, consistency, and maintainability while preserving functionality

Playwright

Browser automation and end-to-end testing MCP server by Microsoft. Enables Claude to interact with web pages, take screenshots, fill forms, click elements, and perform automated browser testing workflows.