ServiceNow

Trigger, automate, and orchestrate enterprise workflows

Add to Claude
(opens in new tab)

Connect to ServiceNow directly in Claude via ServiceNow Action Fabric. Run governed cross-departmental workflows and actions across IT, HR, Customer Service, Security, Risk, and more, all while respecting your existing ServiceNow permissions and security controls.

Use out-of-the-box, domain specific MCP Servers built by ServiceNow App teams. Build your own custom ServiceNow MCP Servers using platform capabilities your teams use today.

If your ServiceNow admin provisioned this connector for your organization, your available tools reflect their configuration.

View all plugins

Atlassian

Auto-connect

Search, read and update Jira, Confluence, Bitbucket, Loom and other Atlassian apps with your existing Atlassian permissions.

By Atlassian

Add Atlassian in Claude (opens in new tab)

HubSpot

Auto-connect

CRM context for every answer, insight, and action

By HubSpot

Add HubSpot in Claude (opens in new tab)

Linear

Auto-connect

Manage issues, projects & team workflows in Linear

By Linear (Linear Orbit, Inc.)

Add Linear in Claude (opens in new tab)

Asana

Auto-connect

Connect to Asana to coordinate tasks, projects, and goals

By Asana

Add Asana in Claude (opens in new tab)

ClickUp

Auto-connect

Project management & collaboration for teams & agents

By ClickUp

Add ClickUp in Claude (opens in new tab)

monday.com

Auto-connect

monday.com project management & CRM for projects, tasks, portfolios, boards, workflows, milestones, dependencies, forms, dashboards, cross-project portfolio status, and critical paths.

By monday.com

Add monday.com in Claude (opens in new tab)