ServiceNow SDK

Create, edit, and deploy ServiceNow applications with the Fluent SDK effortlessly through Claude. Helps developers build, extend, and manage ServiceNow applications, workflows, and agents using the ServiceNow SDK.

Add to Claude
(opens in new tab)

Create, edit, and deploy ServiceNow applications with the Fluent SDK effortlessly through Claude AI.

What’s included

now-sdkUse whenever the user mentions fluent, ServiceNow, or the now-sdk, OR when the user prompts for edits within a fluent application (identified by a now.config.json at the project root). Also use when t…Skill
View all plugins

Supabase

Auto-connect

Manage databases, authentication, and storage

Add Supabase in Claude (opens in new tab)

Vercel

Auto-connect

Analyze, debug, and manage projects and deployments

Add Vercel in Claude (opens in new tab)

Cloudflare

Build websites and applications, and manage your Cloudflare account

Add Cloudflare in Claude (opens in new tab)

Netlify

Create, deploy, manage, and secure websites on Netlify.

Add Netlify in Claude (opens in new tab)

Superpowers

Core skills library for Claude Code: TDD, debugging, collaboration patterns, and proven techniques

Add Superpowers in Claude (opens in new tab)

Playwright

Browser automation and end-to-end testing MCP server by Microsoft. Enables Claude to interact with web pages, take screenshots, fill forms, click elements, and perform automated browser testing workflows.

Add Playwright in Claude (opens in new tab)