Session Notes

A private notepad for each Claude Code session (/notes), saved as a plain file on your computer and never sent to Claude

Add to Claude
(opens in new tab)

What’s included

register.tsxHook
View all plugins

Notion

Auto-connect

Connect your Notion workspace to search, update, and power workflows across tools

Add Notion in Claude (opens in new tab)

Zoom for Claude

Auto-connect

Search, recap, and act on your Zoom meetings

Add Zoom for Claude in Claude (opens in new tab)

Google Drive

Search, read, and upload files instantly

Add Google Drive in Claude (opens in new tab)

Microsoft 365

Access SharePoint, OneDrive, Outlook, and Teams directly in Claude

Add Microsoft 365 in Claude (opens in new tab)

Slack

Auto-connect

Send messages, create canvases, and fetch Slack data

Add Slack in Claude (opens in new tab)

Atlassian

Auto-connect

Search, read and update Jira, Confluence, Bitbucket, Loom and other Atlassian apps with your existing Atlassian permissions.

Add Atlassian in Claude (opens in new tab)