Session Report

Generate an explorable HTML report of Claude Code session usage — tokens, cache efficiency, subagents, skills, and the most expensive prompts — from local ~/.claude/projects transcripts.

  • Install in
  • Plugin source View source
  • Installs 11,694

Generate an explorable HTML report of Claude Code session usage — tokens, cache efficiency, subagents, skills, and the most expensive prompts — from local ~/.claude/projects transcripts.

Other plugins

Frontend Design

Frontend design skill for UI/UX implementation

Superpowers

Core skills library for Claude Code: TDD, debugging, collaboration patterns, and proven techniques

Code Review

Automated code review for pull requests using multiple specialized agents with confidence-based scoring

Context7

Upstash Context7 MCP server for up-to-date documentation lookup. Connects to Context7's hosted remote MCP server (https://mcp.context7.com/mcp) — no local Node.js or npx required — to pull version-specific documentation and code examples directly from source repositories into your LLM context. Authenticate with Context7 when prompted.

Code Simplifier

Agent that simplifies and refines code for clarity, consistency, and maintainability while preserving functionality

Playwright

Browser automation and end-to-end testing MCP server by Microsoft. Enables Claude to interact with web pages, take screenshots, fill forms, click elements, and perform automated browser testing workflows.