Shadcn UI

A Model Context Protocol (MCP) server for shadcn/ui components, providing AI assistants with access to component source code, demos, blocks, and metadata.

Add to Claude
(opens in new tab)
  • Developer tierVerified plugins come from developers whose identity Anthropic has verified. Learn more. Verified
  • Made by Janardhan Pollle

A Model Context Protocol (MCP) server for shadcn/ui components, providing AI assistants with access to component source code, demos, blocks, and metadata.

View all plugins

Google Drive

Search, read, and upload files instantly

By Google

Add Google Drive in Claude (opens in new tab)

Gmail

Draft replies, summarize threads, & search your inbox

By Google

Add Gmail in Claude (opens in new tab)

Google Calendar

Manage your schedule and coordinate meetings effortlessly

By Google

Add Google Calendar in Claude (opens in new tab)

Microsoft 365

Access SharePoint, OneDrive, Outlook, and Teams directly in Claude

By Anthropic

Add Microsoft 365 in Claude (opens in new tab)

Canva

Auto-connect

Search, create, autofill, and export Canva designs

By Canva

Add Canva in Claude (opens in new tab)

Slack

Auto-connect

Send messages, create canvases, and fetch Slack data

By Slack

Add Slack in Claude (opens in new tab)