Shapes

Analyse your live people data, right in Claude

Add to Claude
(opens in new tab)

Shapes MCP connects Claude directly to your live HR data. Ask about headcount, attrition risk, comp gaps, time off and more. Now get instant answers without switching tools. Your existing Shapes permissions carry through to every conversation, so everyone only sees what they're already allowed to. Connect in minutes, no engineering required.

Tools

  • get_employees
  • get_employee
  • get_current_user
  • get_employee_field_types
  • get_employee_field_values
  • get_entities
  • get_profile_picture
  • employee_insights
  • get_reporting_chain
  • search_in_hierarchy
  • get_performance_review_cycles
  • get_performance_review_participants
  • get_performance_review_reviewers
  • performance_review_cycle_insights
  • performance_review_participation_insights
  • get_time_away_bookings
  • get_time_away_reasons
  • time_away_insights
  • get_time_away_reason_policies
  • get_time_away_policy_assignments
  • get_time_away_balance
  • get_time_away_days_grants
  • get_time_away_holidays
  • get_attendances

Only use plugins from developers you trust. Anthropic does not control which tools developers make available and cannot verify that they will work as intended or that they won’t change.

View all plugins

Gusto

Query and analyze your Gusto data

By Gusto

Add Gusto in Claude (opens in new tab)

Ashby

Search, analyze, and act on your recruiting data

By Ashby

Add Ashby in Claude (opens in new tab)

Lattice

Lattice, wherever you work.

By Lattice

Add Lattice in Claude (opens in new tab)

BambooHR

Look up employees, check time off, run reports, and manage goals and hiring

By BambooHR LLC

Add BambooHR in Claude (opens in new tab)

Deel

Manage your global workforce, right in Claude.

By Deel

Add Deel in Claude (opens in new tab)

Metaview

The AI platform for recruiting.

By Metaview

Add Metaview in Claude (opens in new tab)