ShipBob

Your orders, inventory, and shipments from any prompt

Add to Claude
(opens in new tab)

Manage and get answers about your fulfillment operations in seconds, without opening a dashboard. The ShipBob connector gives Claude live access to orders, inventory, products, and shipments across every channel and fulfillment center on your account. Ask questions and get back the data you'd otherwise build a report for. Manage orders and inventory without switching tools. Spot SKUs about to stock out. Investigate orders in exception. Pull transit breakdowns of last week's shipments. Built and maintained by ShipBob. Included for every ShipBob merchant. Uses OAuth, so your data stays secure and scoped to your account.

Tools

  • channels-get-channel
  • inventory-get-inventory
  • inventory-get-inventory-by-inventoryid
  • inventory-get-inventory-level
  • inventory-get-inventory-level-by-inventoryid
  • inventory-get-locations
  • inventory-get-locations-by-inventoryid
  • inventory-get-lots
  • inventory-get-lots-by-inventoryid
  • orders-get-shipping-method
  • orders-get-store-order-json-by-orderid
  • orders-get-logs-by-orderid-shipmentid
  • orders-get-logs-by-shipmentid
  • orders-get-timeline-by-orderid-shipmentid
  • orders-get-timeline-by-shipmentid
  • products-get-product
  • products-get-product-by-productid
  • products-get-variants-by-productid
  • products-get-taxonomy
  • products-get-packaging-requirement
  • products-get-parent-by-id
  • products-get-taxonomy-by-id
  • ask-analytics
  • billing-get-invoices

Only use plugins from developers you trust. Anthropic does not control which tools developers make available and cannot verify that they will work as intended or that they won’t change.

View all plugins

Shopify

Build, manage, and analyze your Shopify store

By Shopify

Add Shopify in Claude (opens in new tab)

Shippo

Multi-carrier shipping, from a single package to high volume: compare live rates across USPS, UPS, FedEx, DHL, and 40+ carriers, then buy labels, validate addresses, and track packages.

By Shippo

Add Shippo in Claude (opens in new tab)

AfterShip Post-Purchase

Track shipments and returns with AfterShip context

By AfterShip

Add AfterShip Post-Purchase in Claude (opens in new tab)

Zillow

Search homes, rentals, neighborhoods, and affordability

By Zillow Inc.

Add Zillow in Claude (opens in new tab)

Squarespace

Find a domain name for your next idea, and run your Squarespace store's orders, products and customers, all from Claude.

By Squarespace

Add Squarespace in Claude (opens in new tab)

SlickTrip

Search flights, hotels and seats, then get alerted the moment a price drops.

By SlickTrip

Add SlickTrip in Claude (opens in new tab)