ShipHero MCP

Manage your ShipHero operations from Claude.

Add to Claude
(opens in new tab)

Connect Claude to your ShipHero account to check warehouse activity and take action.

Look up inventory by SKU, review unfulfilled orders, investigate holds, track shipments, and check purchase orders and returns.

With optional write access, you can create and update orders, manage holds and tags, adjust inventory, move stock, build kits, create purchase orders, process returns, record shipments, and add 3PL charges.

ShipHero MCP connects to the ShipHero Public API. Sign in with your ShipHero credentials and choose read-only or read-write access during authorization.

Requires a ShipHero account with API access enabled.

Tools

  • shiphero_mcp_instructions
  • shiphero_mutation_execute
  • shiphero_query_execute
  • shiphero_schema_describe
  • shiphero_schema_search
  • shiphero_schema_validate

Only use plugins from developers you trust. Anthropic does not control which tools developers make available and cannot verify that they will work as intended or that they won’t change.

View all plugins

Wispr Flow

Auto-connect

Your meetings, notes, and tasks from Wispr Flow — now native context for Claude.

By Wispr Flow

Add Wispr Flow in Claude (opens in new tab)

Notion

Auto-connect

Connect your Notion workspace to search, update, and power workflows across tools

By Notion

Add Notion in Claude (opens in new tab)

Atlassian

Auto-connect

Search, read and update Jira, Confluence, Bitbucket, Loom and other Atlassian apps with your existing Atlassian permissions.

By Atlassian

Add Atlassian in Claude (opens in new tab)

HubSpot

Auto-connect

CRM context for every answer, insight, and action

By HubSpot

Add HubSpot in Claude (opens in new tab)

Linear

Auto-connect

Manage issues, projects & team workflows in Linear

By Linear (Linear Orbit, Inc.)

Add Linear in Claude (opens in new tab)

Granola

Auto-connect

The AI notepad for meetings, now in Claude. Ask about your notes, transcripts and meeting context.

By Granola

Add Granola in Claude (opens in new tab)