Shippo

Ship packages with Shippo. Multi-carrier rate shopping, label generation, package tracking, address validation, customs declarations, and batch processing from CSV files.

  • Install in
  • Plugin source View source
  • Installs 6

Shippo connects you to USPS, UPS, FedEx, DHL, and 40+ carriers, so you can handle a shipment end to end right inside Claude. Compare live rates and pick the cheapest or best option, buy and print labels (domestic and international, with customs declarations), validate and standardize addresses, and track packages across carriers. Just ask in plain language: rate-shop a parcel, buy the right label, check a delivery status, or confirm an address before you ship. Whether you run a store or just need to send a package, Shippo turns a pile of carrier accounts into one simple conversation.

Other plugins

Frontend Design

Frontend design skill for UI/UX implementation

Superpowers

Core skills library for Claude Code: TDD, debugging, collaboration patterns, and proven techniques

Code Review

Automated code review for pull requests using multiple specialized agents with confidence-based scoring

Context7

Upstash Context7 MCP server for up-to-date documentation lookup. Connects to Context7's hosted remote MCP server (https://mcp.context7.com/mcp) — no local Node.js or npx required — to pull version-specific documentation and code examples directly from source repositories into your LLM context. Authenticate with Context7 when prompted.

Code Simplifier

Agent that simplifies and refines code for clarity, consistency, and maintainability while preserving functionality

Playwright

Browser automation and end-to-end testing MCP server by Microsoft. Enables Claude to interact with web pages, take screenshots, fill forms, click elements, and perform automated browser testing workflows.