Shippo

Multi-carrier shipping, from a single package to high volume: compare live rates across USPS, UPS, FedEx, DHL, and 40+ carriers, then buy labels, validate addresses, and track packages.

Add to Claude
(opens in new tab)

Shippo is multi-carrier shipping software that lets e-commerce businesses, marketplaces, and platforms connect to shipping carriers around the world (USPS, UPS, FedEx, DHL, and 40+ more) from one API.

This connector brings that to Claude: compare real-time rates, create shipments and buy or refund labels, validate and standardize addresses, track packages, handle customs for international orders, schedule pickups, generate manifests, and run batch shipments, all against your Shippo account.

Read and write are separate tools, so state-changing actions can require approval. Sign in once with Shippo over OAuth.

Tools

  • shippo_list_tools
  • shippo_describe_tool
  • shippo_read_execute_tool
  • shippo_write_execute_tool

Only use plugins from developers you trust. Anthropic does not control which tools developers make available and cannot verify that they will work as intended or that they won’t change.

View all plugins

Shopify

Build, manage, and analyze your Shopify store

By Shopify

Add Shopify in Claude (opens in new tab)

ShipBob

Your orders, inventory, and shipments from any prompt

By ShipBob

Add ShipBob in Claude (opens in new tab)

AfterShip Post-Purchase

Track shipments and returns with AfterShip context

By AfterShip

Add AfterShip Post-Purchase in Claude (opens in new tab)

Zillow

Search homes, rentals, neighborhoods, and affordability

By Zillow Inc.

Add Zillow in Claude (opens in new tab)

Squarespace

Find a domain name for your next idea, and run your Squarespace store's orders, products and customers, all from Claude.

By Squarespace

Add Squarespace in Claude (opens in new tab)

SlickTrip

Search flights, hotels and seats, then get alerted the moment a price drops.

By SlickTrip

Add SlickTrip in Claude (opens in new tab)