ShipStatic
Anthropic verifiedUpload your HTML and get a link to share.
- Made by ShipStatic
Other plugins
Frontend Design
Anthropic verifiedFrontend design skill for UI/UX implementation
Superpowers
Anthropic verifiedCore skills library for Claude Code: TDD, debugging, collaboration patterns, and proven techniques
Code Review
Anthropic verifiedAutomated code review for pull requests using multiple specialized agents with confidence-based scoring
Context7
Anthropic verifiedUpstash Context7 MCP server for up-to-date documentation lookup. Connects to Context7's hosted remote MCP server (https://mcp.context7.com/mcp) — no local Node.js or npx required — to pull version-specific documentation and code examples directly from source repositories into your LLM context. Authenticate with Context7 when prompted.
Code Simplifier
Anthropic verifiedAgent that simplifies and refines code for clarity, consistency, and maintainability while preserving functionality
Playwright
Anthropic verifiedBrowser automation and end-to-end testing MCP server by Microsoft. Enables Claude to interact with web pages, take screenshots, fill forms, click elements, and perform automated browser testing workflows.