Shipt

Groceries and more, delivered same-day from your favorite local stores.

Add to Claude
(opens in new tab)

Shipt helps users find available grocery retailers, browse products, build and edit a private cart, and continue checkout in the Shipt shopping experience through Claude.

Tools

  • Browse
  • Shop

Only use plugins from developers you trust. Anthropic does not control which tools developers make available and cannot verify that they will work as intended or that they won’t change.

View all plugins

Zillow

Search homes, rentals, neighborhoods, and affordability

By Zillow Inc.

Add Zillow in Claude (opens in new tab)

Squarespace

Find a domain name for your next idea, and run your Squarespace store's orders, products and customers, all from Claude.

By Squarespace

Add Squarespace in Claude (opens in new tab)

SlickTrip

Search flights, hotels and seats, then get alerted the moment a price drops.

By SlickTrip

Add SlickTrip in Claude (opens in new tab)

Kajabi

Build and grow your Kajabi business with Claude

By Kajabi

Add Kajabi in Claude (opens in new tab)

Bling MCP

Access and manage your Bling directly in Claude.

By Bling

Add Bling MCP in Claude (opens in new tab)

Adspirer Search Ads

PPC and paid search agent for Google Ads and Microsoft Advertising (Bing Ads) — does competitor ads research, plans, launches, and autonomously runs your search advertising campaigns.

By Adspirer

Add Adspirer Search Ads in Claude (opens in new tab)