Shop

All your favorite brands

Add to Claude
(opens in new tab)

Find exactly what you're shopping for with Shop for Claude. Just enter your search (Gift ideas? Snowproof boots?) and get recommended products - from local stores to the world's biggest brands. When you're ready to buy, check out instantly with Shop.app. Best of all? Each purchase directly supports brands you love.

Tools

  • create_checkout
  • get_checkout
  • update_checkout
  • complete_checkout
  • create_cart
  • get_cart
  • update_cart
  • search_catalog
  • lookup_catalog
  • get_product
  • search_orders
  • get_account
  • create_spend_request
  • get_spend_request
  • update_spend_request
  • cancel_spend_request
  • complete_spend_request

Only use plugins from developers you trust. Anthropic does not control which tools developers make available and cannot verify that they will work as intended or that they won’t change.

View all plugins

Zillow

Search homes, rentals, neighborhoods, and affordability

By Zillow Inc.

Add Zillow in Claude (opens in new tab)

Squarespace

Find a domain name for your next idea, and run your Squarespace store's orders, products and customers, all from Claude.

By Squarespace

Add Squarespace in Claude (opens in new tab)

SlickTrip

Search flights, hotels and seats, then get alerted the moment a price drops.

By SlickTrip

Add SlickTrip in Claude (opens in new tab)

Kajabi

Build and grow your Kajabi business with Claude

By Kajabi

Add Kajabi in Claude (opens in new tab)

Bling MCP

Access and manage your Bling directly in Claude.

By Bling

Add Bling MCP in Claude (opens in new tab)

Adspirer Search Ads

PPC and paid search agent for Google Ads and Microsoft Advertising (Bing Ads) — does competitor ads research, plans, launches, and autonomously runs your search advertising campaigns.

By Adspirer

Add Adspirer Search Ads in Claude (opens in new tab)