Shopify

Build, manage, and analyze your Shopify store

Add to Claude
(opens in new tab)

Shopify for Claude makes starting, running, and growing an online store as easy as having a conversation. Turn a small business idea into an ecommerce website with Shopify’s AI store builder: describe what you sell, create your store, add products, and sell online. Already have a Shopify store? Connect it to manage inventory across locations, create discount codes, review orders and customer details, and pull analytics on your store’s performance. Shopify supports selling online, in person, B2B, on marketplaces, and selling internationally. Whether you run a print on demand business, sell digital products, operate an online boutique, dropship, or serve wholesale buyers, Shopify gives you the foundation to build, sell, and grow.

Tools

  • search_products
  • get-shop-info
  • get-product
  • create-product
  • update-product
  • list-orders
  • get-order
  • list-customers
  • get-inventory-levels
  • set-inventory
  • create-discount
  • add-to-collection
  • run-analytics-query
  • bulk-update-product-status
  • search_collections
  • get-collection
  • create-collection
  • update-collection
  • upload-image
  • switch-shop
  • graphql_schema
  • graphql_query
  • graphql_mutation
  • validate_graphql_codeblocks

Only use plugins from developers you trust. Anthropic does not control which tools developers make available and cannot verify that they will work as intended or that they won’t change.

View all plugins

HubSpot

Auto-connect

CRM context for every answer, insight, and action

By HubSpot

Add HubSpot in Claude (opens in new tab)

Firecrawl

Search and extract web data

By Firecrawl

Add Firecrawl in Claude (opens in new tab)

monday.com

Auto-connect

monday.com project management & CRM for projects, tasks, portfolios, boards, workflows, milestones, dependencies, forms, dashboards, cross-project portfolio status, and critical paths.

By monday.com

Add monday.com in Claude (opens in new tab)

Netlify

Create, deploy, manage, and secure websites on Netlify.

By Netlify

Add Netlify in Claude (opens in new tab)

Lovable

Auto-connect

Build, iterate, inspect, and deploy Lovable apps

By Lovable

Add Lovable in Claude (opens in new tab)

Retiring January 2027. Send QuickBooks invoices, estimates, payment links; get reports, bills, customers, leads, payroll, benchmarks and loans. Move to Intuit QuickBooks to keep working in Claude.

By Intuit QuickBooks

Add [Retiring] Intuit QuickBooks in Claude (opens in new tab)