Shopify AI Toolkit

  • Install in
  • Plugin source View source
  • Installs 5,358

Shopify's AI Toolkit provides 18 development skills for building on the Shopify platform, covering documentation search, API schema access, GraphQL and Liquid code validation, Hydrogen storefronts, Polaris UI extensions, store management via CLI, and onboarding guidance for both developers and merchants.

Other plugins

Frontend Design

Frontend design skill for UI/UX implementation

Superpowers

Core skills library for Claude Code: TDD, debugging, collaboration patterns, and proven techniques

Code Review

Automated code review for pull requests using multiple specialized agents with confidence-based scoring

Context7

Upstash Context7 MCP server for up-to-date documentation lookup. Connects to Context7's hosted remote MCP server (https://mcp.context7.com/mcp) — no local Node.js or npx required — to pull version-specific documentation and code examples directly from source repositories into your LLM context. Authenticate with Context7 when prompted.

Code Simplifier

Agent that simplifies and refines code for clarity, consistency, and maintainability while preserving functionality

Playwright

Browser automation and end-to-end testing MCP server by Microsoft. Enables Claude to interact with web pages, take screenshots, fill forms, click elements, and perform automated browser testing workflows.