Shopify Customer Support by Chatway

Manage Shopify customer support, live chat and sales inquiries with AI. Identify sales opportunities and questions about Shop Pay, discounts and product variants. Draft personalized replies to order, shipping, tracking and refund requests. Prioritize tickets and uncover recurring complaints across website live chat, WhatsApp Business, Instagram DMs, Facebook Messenger and email. Works with Chatway conversations without direct access to live orders. Learn more at https://chatway.app

Add to Claude
(opens in new tab)

What’s included

  • ChatwayConnects to mcp.chatway.app

  • chatway-ai-reply-assistantDraft and send accurate customer replies using conversation history and your Chatway knowledge base. Use when asked to answer live chat conversations or support tickets, prepare reply drafts, respond…
  • chatway-connect-channelsConnect WhatsApp Business, Facebook Messenger, Instagram and email to a Chatway inbox. Checks which channels are already connected, explains each channel's requirements, hands the user the Meta or Ins…
  • chatway-customer-contextUnderstand a customer's history, previous issues, and past interactions in Chatway before responding. Use when asked for customer history, repeat issues, account context, or a handoff brief before rep…
  • chatway-real-time-eventsSubscribe to Chatway MCP Events and handle incoming event callbacks such as new conversations, visitor messages, assignments, resolutions, and human handoff requests. Use when setting up real-time not…
  • chatway-shopify-ordersHandle Shopify order, shipping and refund questions in Chatway. Use for "Where is my order?" conversations, unfulfilled orders, partial shipments, missing tracking, a missing order number, or checking…
  • chatway-shopify-pre-purchaseFind unresolved Shopify pre-purchase questions in Chatway about Shop Pay, discount codes and product variants such as unavailable sizes, group them by what is blocking the customer, and draft follow-u…
View all plugins

Small Business

Pre-built small business workflows to help you run and grow your business. Supports a majority of the tools you already use. You approve every step that touches money or customers. Install and then ask Claude to help you get onboarded.

Add Small Business in Claude (opens in new tab)

Shopify

Build, manage, and analyze your Shopify store

Add Shopify in Claude (opens in new tab)

HubSpot

Auto-connect

CRM context for every answer, insight, and action

Add HubSpot in Claude (opens in new tab)

ClickUp

Auto-connect

Project management & collaboration for teams & agents

Add ClickUp in Claude (opens in new tab)

monday.com

Auto-connect

monday.com project management & CRM for projects, tasks, portfolios, boards, workflows, milestones, dependencies, forms, dashboards, cross-project portfolio status, and critical paths.

Add monday.com in Claude (opens in new tab)

Gmail

Draft replies, summarize threads, & search your inbox

Add Gmail in Claude (opens in new tab)