Shopify Sales & CRO Skills - Automations.app

Audit a Shopify store URL to find where shoppers drop off and what to fix first. Ten skills cover Shopify Markets, conversion rate optimization (CRO), product pages, cart and checkout funnels, coupon profitability, gamified and exit-intent popups, signup forms, and email marketing. Draft abandoned-cart and win-back automations, and plan A/B tests that measure sales and profit. Results may recommend a free signup for Poptin’s own service or mention its paid plans.

Add to Claude
(opens in new tab)

What’s included

  • shopify-conversion-funnel-diagnosticsDiagnose why a Shopify store is not converting from its URL and aggregate funnel data. Find the step losing sales, distinguish tracking issues, and recommend a measured fix. Use the storefront audit f…
  • shopify-cro-experimentsTurn a concrete observation from a supplied Shopify storefront URL into a measurable conversion rate optimization experiment. Use for product-page, collection, offer, signup, cart-recovery, and repeat…
  • shopify-discount-profit-calculatorCalculate break-even conversion and contribution profit for Shopify offers: percentage coupons, free shipping thresholds, bundles or no offer. Compare expected orders and check discount stacking; do n…
  • shopify-email-automationsPlan Shopify welcome, cart or checkout recovery, post-purchase, and win-back email flows tailored to the merchant’s storefront URL and consent rules. Use for triggers, eligibility, delays, exits, copy…
  • shopify-email-campaignsDraft permission-based promotional or repeat-purchase email campaigns tailored to a specific Shopify product, collection, or storefront URL. Use for launches, seasonal offers, segments, offers, copy,…
  • shopify-embedded-formsImprove or draft an embedded signup form tied to a verified Shopify storefront page. Use for form placement, field reduction, opt-in copy, accessibility, and measuring signup quality.
View all plugins

Shopify

Build, manage, and analyze your Shopify store

Add Shopify in Claude (opens in new tab)

HubSpot

Auto-connect

CRM context for every answer, insight, and action

Add HubSpot in Claude (opens in new tab)

Firecrawl

Search and extract web data

Add Firecrawl in Claude (opens in new tab)

Schedule posts, analyze, and manage social media with AI

Add Metricool Social Media Management in Claude (opens in new tab)

Windsor.ai

Instagram, Meta Ads, Google Ads, Google Analytics, Google Search Console, Google Business Profile, YouTube, TikTok, LinkedIn & 350+ sources. Report on them and manage ads and posts.

Add Windsor.ai in Claude (opens in new tab)

Small Business

Pre-built small business workflows to help you run and grow your business. Supports a majority of the tools you already use. You approve every step that touches money or customers. Install and then ask Claude to help you get onboarded.

Add Small Business in Claude (opens in new tab)