Shopping by Supraise

Shop Amazon, Walmart, Target, Best Buy and more in one place: compare prices, find gifts, and pay on Supraise.

Add to Claude
(opens in new tab)

Shopping by Supraise lets Claude shop for you across major US retailers. Ask for a product or a gift idea and Claude shows real products in one search: photos, prices from each seller, ratings and a short summary, as product cards right in the chat. Every product opens its Supraise page, where you pick size or colour and pay by card, Apple Pay, Google Pay or your gift wallet. Nothing is bought inside Claude: you always review and pay on supraise.com, and Supraise then orders from the retailer. You can also build a cart over a conversation, track orders, and set up gifts once or on repeat for you, someone you know or a stranger. Gift plans created in Claude stay paused until you turn them on at supraise.com. Searching works without an account; carts, checkouts, orders and gift plans need a Supraise account. US retailers, prices in USD.

Tools

  • create_cart
  • create_checkout
  • create_surprise_plan
  • get_account
  • get_cart
  • get_checkout
  • get_product
  • lookup_catalog
  • search_catalog
  • search_orders
  • update_cart
  • update_checkout

Only use plugins from developers you trust. Anthropic does not control which tools developers make available and cannot verify that they will work as intended or that they won’t change.

View all plugins

Shopify

Build, manage, and analyze your Shopify store

By Shopify

Add Shopify in Claude (opens in new tab)

Zillow

Search homes, rentals, neighborhoods, and affordability

By Zillow Inc.

Add Zillow in Claude (opens in new tab)

Squarespace

Find a domain name for your next idea, and run your Squarespace store's orders, products and customers, all from Claude.

By Squarespace

Add Squarespace in Claude (opens in new tab)

SlickTrip

Search flights, hotels and seats, then get alerted the moment a price drops.

By SlickTrip

Add SlickTrip in Claude (opens in new tab)

Kajabi

Build and grow your Kajabi business with Claude

By Kajabi

Add Kajabi in Claude (opens in new tab)

Bling MCP

Access and manage your Bling directly in Claude.

By Bling

Add Bling MCP in Claude (opens in new tab)