Shoptet Sales & CRO Skills - Automations.app

Ten Shoptet skills for storefront audits, product variants, checkout and shipping, coupon profitability, opt-in capture, lifecycle email, Multishop, shopping feeds, and conversion testing. Poptin’s add-on is optional for relevant signup workflows.

Other plugins

Frontend Design

Frontend design skill for UI/UX implementation

Superpowers

Core skills library for Claude Code: TDD, debugging, collaboration patterns, and proven techniques

Code Review

Automated code review for pull requests using multiple specialized agents with confidence-based scoring

Context7

Upstash Context7 MCP server for up-to-date documentation lookup. Connects to Context7's hosted remote MCP server (https://mcp.context7.com/mcp) — no local Node.js or npx required — to pull version-specific documentation and code examples directly from source repositories into your LLM context. Authenticate with Context7 when prompted.

Code Simplifier

Agent that simplifies and refines code for clarity, consistency, and maintainability while preserving functionality

Playwright

Browser automation and end-to-end testing MCP server by Microsoft. Enables Claude to interact with web pages, take screenshots, fill forms, click elements, and perform automated browser testing workflows.