Shortcut

Manage Stories, Epics, Docs, and Workflows in Shortcut

Add to Claude
(opens in new tab)

Manage stories, epics, iterations, and docs in Shortcut with natural language. Create and update stories, write and edit docs, plan iterations, track progress toward objectives, and search across your workspace to keep planning and documentation in step with the work your team is shipping.

Ask Claude what's left in your current sprint, find the open bugs assigned to you, file a story from a bug report and add it to this sprint, summarize the discussion on a story, or draft release notes from everything your team finished this week. In Claude Code, pull up the story you're working on, get its suggested branch name, and move it to Done when you ship.

Claude works with your own Shortcut account and permissions, so it sees and changes only what you can.

Tools

  • create_doc
  • create_epic
  • create_epic_comment
  • create_iteration
  • create_label
  • create_story
  • create_story_checklist_item
  • create_story_comment
  • create_story_link
  • delete_epic
  • delete_iteration
  • delete_workspace_token
  • get_current_iterations
  • get_doc
  • get_epic
  • get_file
  • get_iteration
  • get_member
  • get_objective
  • get_project
  • get_story
  • get_story_history
  • get_team
  • get_upcoming_iterations

Only use plugins from developers you trust. Anthropic does not control which tools developers make available and cannot verify that they will work as intended or that they won’t change.

View all plugins

Atlassian

Auto-connect

Search, read and update Jira, Confluence, Bitbucket, Loom and other Atlassian apps with your existing Atlassian permissions.

By Atlassian

Add Atlassian in Claude (opens in new tab)

Linear

Auto-connect

Manage issues, projects & team workflows in Linear

By Linear (Linear Orbit, Inc.)

Add Linear in Claude (opens in new tab)

Wispr Flow

Auto-connect

Your meetings, notes, and tasks from Wispr Flow — now native context for Claude.

By Wispr Flow

Add Wispr Flow in Claude (opens in new tab)

Notion

Auto-connect

Connect your Notion workspace to search, update, and power workflows across tools

By Notion

Add Notion in Claude (opens in new tab)

Supabase

Auto-connect

Manage databases, authentication, and storage

By Supabase

Add Supabase in Claude (opens in new tab)

Vercel

Auto-connect

Analyze, debug, and manage projects and deployments

By Vercel

Add Vercel in Claude (opens in new tab)