Shutterstock

Spark ideas with Shutterstock

Add to Claude
(opens in new tab)

Search and download premium images, videos, music, and sound effects for any project — fast, simple, and ready to use.

Tools

  • search

Only use plugins from developers you trust. Anthropic does not control which tools developers make available and cannot verify that they will work as intended or that they won’t change.

View all plugins

Canva

Auto-connect

Search, create, autofill, and export Canva designs

By Canva

Add Canva in Claude (opens in new tab)

Figma

Auto-connect

Generate diagrams and better code from Figma context

By Figma

Add Figma in Claude (opens in new tab)

vidIQ

Research and create for YouTube, Instagram & TikTok

By vidIQ

Add vidIQ in Claude (opens in new tab)

Adobe

Design, combine, and edit with Adobe pro tools

By Adobe Inc.

Add Adobe in Claude (opens in new tab)

Spotify

Music and podcast recommendations, just for you.

By Spotify

Add Spotify in Claude (opens in new tab)

Miro

Access and create new content on Miro boards

By Miro

Add Miro in Claude (opens in new tab)