Sight Reading

New piano sight-reading exercises on demand, at six levels from first lessons to intermediate: engraved, as a PDF to print, with playback. And lesson plans for any piece. The PDFs and pages carry a SightTune credit and a mention of its iPad app.

Add to Claude
(opens in new tab)

What’s included

  • piano-exercisesWrite new piano sight-reading exercises at a chosen level (1 to 6, from first lessons to about four years of playing) and make a PDF to print and a page to play them aloud. Use when a piano teacher, s…
  • piano-lesson-planPlan a piano lesson and the week's practice for a student, for any piece, from what the teacher says about the student and the problems, an attached score (MusicXML or PDF), or a SightTune practice su…
View all plugins

Adobe

Design, combine, and edit with Adobe pro tools

Add Adobe in Claude (opens in new tab)

Small Business

Pre-built small business workflows to help you run and grow your business. Supports a majority of the tools you already use. You approve every step that touches money or customers. Install and then ask Claude to help you get onboarded.

Add Small Business in Claude (opens in new tab)

Miro

Access and create new content on Miro boards

Add Miro in Claude (opens in new tab)

Google Drive

Search, read, and upload files instantly

Add Google Drive in Claude (opens in new tab)

Microsoft 365

Access SharePoint, OneDrive, Outlook, and Teams directly in Claude

Add Microsoft 365 in Claude (opens in new tab)

Canva

Auto-connect

Search, create, autofill, and export Canva designs

Add Canva in Claude (opens in new tab)