Sigma
Anthropic verifiedBuild finished Sigma dashboards and data apps from a conversation, connected to your Sigma organization.
- Made by Sigma Computing
Other plugins
Frontend Design
Anthropic verifiedFrontend design skill for UI/UX implementation
Superpowers
Anthropic verifiedCore skills library for Claude Code: TDD, debugging, collaboration patterns, and proven techniques
Code Review
Anthropic verifiedAutomated code review for pull requests using multiple specialized agents with confidence-based scoring
Context7
Anthropic verifiedUpstash Context7 MCP server for up-to-date documentation lookup. Connects to Context7's hosted remote MCP server (https://mcp.context7.com/mcp) — no local Node.js or npx required — to pull version-specific documentation and code examples directly from source repositories into your LLM context. Authenticate with Context7 when prompted.
Code Simplifier
Anthropic verifiedAgent that simplifies and refines code for clarity, consistency, and maintainability while preserving functionality
Playwright
Anthropic verifiedBrowser automation and end-to-end testing MCP server by Microsoft. Enables Claude to interact with web pages, take screenshots, fill forms, click elements, and perform automated browser testing workflows.