Sigma

Query, search, and explore your data with Sigma

Add to Claude
(opens in new tab)

Explore, search, and query your data in Sigma directly from the Claude interface. Then, have Claude build a Sigma workbook to save your analysis in a dashboard and share it with others. You can search across your organization for relevant data, iterate on complex questions, or kick off agentic workflows by calling a Sigma agent. Perform detailed analysis using natural language, and seamlessly uncover insights without writing SQL. Ask, build, and share so you can act faster on your data.

Tools

  • begin_session
  • describe
  • list_documents
  • query
  • search
  • screenshot
  • list_resources
  • read_resource
  • call_agent
  • build_workbook

Only use plugins from developers you trust. Anthropic does not control which tools developers make available and cannot verify that they will work as intended or that they won’t change.

View all plugins

Notion

Auto-connect

Connect your Notion workspace to search, update, and power workflows across tools

By Notion

Add Notion in Claude (opens in new tab)

Small Business

Pre-built small business workflows to help you run and grow your business. Supports a majority of the tools you already use. You approve every step that touches money or customers. Install and then ask Claude to help you get onboarded.

Skills · anthropics/knowledge-work-plugins

Add Small Business in Claude (opens in new tab)

Google Drive

Search, read, and upload files instantly

By Google

Add Google Drive in Claude (opens in new tab)

Microsoft 365

Access SharePoint, OneDrive, Outlook, and Teams directly in Claude

By Anthropic

Add Microsoft 365 in Claude (opens in new tab)

Slack

Auto-connect

Send messages, create canvases, and fetch Slack data

By Slack

Add Slack in Claude (opens in new tab)

Atlassian

Auto-connect

Search, read and update Jira, Confluence, Bitbucket, Loom and other Atlassian apps with your existing Atlassian permissions.

By Atlassian

Add Atlassian in Claude (opens in new tab)