SignalWire

Build SignalWire voice, messaging, video, and AI agent applications: SWML call flows, REST APIs, the Server and Browser SDKs, SWAIG functions, and debugging, with production patterns and the traps to avoid.

Other plugins

Frontend Design

Frontend design skill for UI/UX implementation

Superpowers

Core skills library for Claude Code: TDD, debugging, collaboration patterns, and proven techniques

Code Review

Automated code review for pull requests using multiple specialized agents with confidence-based scoring

Context7

Upstash Context7 MCP server for up-to-date documentation lookup. Connects to Context7's hosted remote MCP server (https://mcp.context7.com/mcp) — no local Node.js or npx required — to pull version-specific documentation and code examples directly from source repositories into your LLM context. Authenticate with Context7 when prompted.

Code Simplifier

Agent that simplifies and refines code for clarity, consistency, and maintainability while preserving functionality

Playwright

Browser automation and end-to-end testing MCP server by Microsoft. Enables Claude to interact with web pages, take screenshots, fill forms, click elements, and perform automated browser testing workflows.