Signeasy

Track contract status, activity, and signers

Add to Claude
(opens in new tab)

Check contract status, recent activity, and signer progress using natural language. See which contract need your action, are waiting on others, or have been completed. Get quick visibility into who has signed and who is still pending, so you can stay on top of contract workflows without switching tools.

Tools

  • signeasy_aggregate_contracts
  • signeasy_cancel_request
  • signeasy_count_contracts
  • signeasy_create_signature_request
  • signeasy_create_signature_request_preview
  • signeasy_get_account_info
  • signeasy_get_account_summary
  • signeasy_get_contract_details
  • signeasy_get_contract_field_values
  • signeasy_get_document_download_url
  • signeasy_get_document_signers
  • signeasy_get_pending_details
  • signeasy_get_repository_filters
  • signeasy_get_template_details
  • signeasy_list_document_sources
  • signeasy_list_documents
  • signeasy_list_expired
  • signeasy_list_pending
  • signeasy_list_signed
  • signeasy_list_templates
  • signeasy_list_workspaces
  • signeasy_pending_for_me
  • signeasy_pending_for_others
  • signeasy_query_contracts

Only use plugins from developers you trust. Anthropic does not control which tools developers make available and cannot verify that they will work as intended or that they won’t change.

View all plugins

Google Drive

Search, read, and upload files instantly

By Google

Add Google Drive in Claude (opens in new tab)

Microsoft 365

Access SharePoint, OneDrive, Outlook, and Teams directly in Claude

By Anthropic

Add Microsoft 365 in Claude (opens in new tab)

Slack

Auto-connect

Send messages, create canvases, and fetch Slack data

By Slack

Add Slack in Claude (opens in new tab)

Notion

Auto-connect

Connect your Notion workspace to search, update, and power workflows across tools

By Notion

Add Notion in Claude (opens in new tab)

Atlassian

Auto-connect

Search, read and update Jira, Confluence, Bitbucket, Loom and other Atlassian apps with your existing Atlassian permissions.

By Atlassian

Add Atlassian in Claude (opens in new tab)

Linear

Auto-connect

Manage issues, projects & team workflows in Linear

By Linear (Linear Orbit, Inc.)

Add Linear in Claude (opens in new tab)