SignNow

Automate eSignature workflows directly from Claude

Add to Claude
(opens in new tab)

Get documents signed faster without switching between tools. The SignNow MCP server connects Claude directly to your SignNow account, letting you manage the entire eSignature workflow through conversation. Send signature requests, create documents from templates and pre-fill them, track invite statuses, and retrieve signed files — all by describing what you need in plain language. Whether you're handling contracts, agreements, or approvals, Claude handles the SignNow actions so you can focus on your work instead of chasing signatures.

Tools

  • list_all_templates
  • list_documents
  • send_invite
  • create_embedded_invite
  • create_embedded_sending
  • create_embedded_editor
  • create_from_template
  • send_invite_from_template
  • create_embedded_sending_from_template
  • create_embedded_editor_from_template
  • create_embedded_invite_from_template
  • get_invite_status
  • get_document_download_link
  • get_signing_link
  • get_document
  • update_document_fields

Only use plugins from developers you trust. Anthropic does not control which tools developers make available and cannot verify that they will work as intended or that they won’t change.

View all plugins

Google Drive

Search, read, and upload files instantly

By Google

Add Google Drive in Claude (opens in new tab)

Microsoft 365

Access SharePoint, OneDrive, Outlook, and Teams directly in Claude

By Anthropic

Add Microsoft 365 in Claude (opens in new tab)

Slack

Auto-connect

Send messages, create canvases, and fetch Slack data

By Slack

Add Slack in Claude (opens in new tab)

Notion

Auto-connect

Connect your Notion workspace to search, update, and power workflows across tools

By Notion

Add Notion in Claude (opens in new tab)

Atlassian

Auto-connect

Search, read and update Jira, Confluence, Bitbucket, Loom and other Atlassian apps with your existing Atlassian permissions.

By Atlassian

Add Atlassian in Claude (opens in new tab)

Linear

Auto-connect

Manage issues, projects & team workflows in Linear

By Linear (Linear Orbit, Inc.)

Add Linear in Claude (opens in new tab)