SignWell

Model Context Protocol server that orchestrates SignWell's e-signature workflows — create, send, track, and manage documents and templates.

Add to Claude
(opens in new tab)

Model Context Protocol server that orchestrates SignWell's e-signature workflows — create, send, track, and manage documents and templates.

Tools

  • document_create
  • document_list
  • document_get
  • document_send_draft
  • document_send_reminder
  • document_completed_pdf
  • template_create
  • template_update
  • template_get
  • template_list
  • template_delete
  • template_create_document
  • file_store
  • file_validate_text_tags

Only use plugins from developers you trust. Anthropic does not control which tools developers make available and cannot verify that they will work as intended or that they won’t change.

View all plugins

Google Drive

Search, read, and upload files instantly

By Google

Add Google Drive in Claude (opens in new tab)

Gmail

Draft replies, summarize threads, & search your inbox

By Google

Add Gmail in Claude (opens in new tab)

Google Calendar

Manage your schedule and coordinate meetings effortlessly

By Google

Add Google Calendar in Claude (opens in new tab)

Microsoft 365

Access SharePoint, OneDrive, Outlook, and Teams directly in Claude

By Anthropic

Add Microsoft 365 in Claude (opens in new tab)

Canva

Auto-connect

Search, create, autofill, and export Canva designs

By Canva

Add Canva in Claude (opens in new tab)

Slack

Auto-connect

Send messages, create canvases, and fetch Slack data

By Slack

Add Slack in Claude (opens in new tab)