Singlestore

Official SingleStore plugin for Claude Code: hosted MCP, schema exploration, read-only Starter queries, and local Docker helpers.

Add to Claude
(opens in new tab)
  • Developer tierVerified plugins come from developers whose identity Anthropic has verified. Learn more. Verified
  • Made by SingleStore

What’s included

  • SinglestoreConnects to mcp.singlestore.com

  • singlestore-cloud-deployUse when a user wants to deploy SingleStore to the cloud, go to production, use SingleStore Helios, host a managed SingleStore service, create a Helios cluster, or migrate from a local SingleStore (Do…
  • singlestore-integrationsUse when the user wants to connect an app, driver, ORM, framework, or tool to SingleStore, or asks how a specific connector works.
  • singlestore-knowledgeSingleStore fundamentals and performance: architecture (aggregators, leaves, Helios clusters), shard/sort keys, rowstore vs columnstore, reference tables, indexes, projections, MySQL compatibility gap…

  • /singlestore-exploreSummarize database schema with shard keys, sort keys, and indexes.
  • /singlestore-localExplain how to run SingleStore Free in Docker for local development.
  • /singlestore-queryNatural language to read-only SQL via MCP.
  • /singlestore-setupConnect to SingleStore via hosted MCP. Verify OAuth sign-in, select an organization, and report capabilities.
View all plugins

Supabase

Auto-connect

Manage databases, authentication, and storage

Add Supabase in Claude (opens in new tab)

Cloudflare

Build websites and applications, and manage your Cloudflare account

Add Cloudflare in Claude (opens in new tab)

Notion

Auto-connect

Connect your Notion workspace to search, update, and power workflows across tools

Add Notion in Claude (opens in new tab)

Atlassian

Auto-connect

Search, read and update Jira, Confluence, Bitbucket, Loom and other Atlassian apps with your existing Atlassian permissions.

Add Atlassian in Claude (opens in new tab)

Superpowers

Core skills library for Claude Code: TDD, debugging, collaboration patterns, and proven techniques

Add Superpowers in Claude (opens in new tab)

Vercel

Auto-connect

Analyze, debug, and manage projects and deployments

Add Vercel in Claude (opens in new tab)