Sisense MCP

Ask your Sisense natural language questions, get visuals and insights

Add to Claude
(opens in new tab)

Sisense connects Claude to your organization's analytics, so you can ask questions of governed company data in plain language and get answers grounded in the models your data team maintains. No query language, no dashboard hunting.

Admins, one setting first: add https://*.claudemcpcontent.com to Sisense's CORS allowed origins. Without it, charts and dashboards don't render and users get text only.

Self-hosted Sisense: Add to Claude works only for Sisense Managed Cloud. Self-hosted customers add a custom connector with their own /mcp URL: https://docs.sisense.com/main/SisenseLinux/mcp-connect-ai-agent.htm

What you can do:

- Discover the data sources your account can access

- Inspect a model's tables and fields, and how they join

- Ask a business question in plain language. Sisense builds and runs the query and returns the numbers.

- Chart the result, then refine it: add a filter, switch the chart type, break a metric down another way. Each turn builds on the last.

- Open an existing dashboard, or build one from charts in the chat, then filter it or add an AI summary. Dashboards are drafts in the chat and are never saved to Sisense.

- Check your Pulses: see what fired, why, and the data behind it.

Charts and dashboards render as live Sisense visualizations in the conversation, using the same engine as your Sisense dashboards, so you can explore them instead of looking at a static image.

Access and governance: every request runs as the signed-in Sisense user, and existing permissions and data security apply unchanged. The connector never creates, edits or deletes dashboards, widgets, models or data. Running a Pulse on demand sends its notifications if it fires.

Before you connect, you need a Sisense account on an instance with Sisense Intelligence (Cloud-Linked Features) enabled, and access to the data you want to ask about.

Tools

  • getDataSources
  • getDataSourceFields
  • getDataPreview
  • buildQuery
  • loadSkill
  • createWidget
  • updateWidgetTitle
  • updateChartType
  • rebindWidgetQuery
  • updateWidgetSorting
  • updateChartTrendForecast
  • updateWidgetStyle
  • updateWidgetDataOptions
  • updateChartMeasureTypes
  • loadDashboard
  • createDashboard
  • addDashboardWidgets
  • removeDashboardWidgets
  • replaceDashboardWidgets
  • addDashboardFilters
  • addDashboardNarration
  • updateDashboardTitle
  • updateDashboardRowHeight
  • listPulses

Only use plugins from developers you trust. Anthropic does not control which tools developers make available and cannot verify that they will work as intended or that they won’t change.

View all plugins

Notion

Auto-connect

Connect your Notion workspace to search, update, and power workflows across tools

Add Notion in Claude (opens in new tab)

Supabase

Auto-connect

Manage databases, authentication, and storage

Add Supabase in Claude (opens in new tab)

Small Business

Pre-built small business workflows to help you run and grow your business. Supports a majority of the tools you already use. You approve every step that touches money or customers. Install and then ask Claude to help you get onboarded.

Add Small Business in Claude (opens in new tab)

Cloudflare

Build websites and applications, and manage your Cloudflare account

Add Cloudflare in Claude (opens in new tab)

Airtable

Bring your structured data to Claude

Add Airtable in Claude (opens in new tab)

Lovable

Auto-connect

Build, iterate, inspect, and deploy Lovable apps

Add Lovable in Claude (opens in new tab)