Sitelas

Build, edit and publish real websites from the conversation. Describe a site and Sitelas designs, writes, hosts and publishes it on your approval, then helps you edit it, answer its contact-form messages and connect your own domain.

Other plugins

Frontend Design

Frontend design skill for UI/UX implementation

Superpowers

Core skills library for Claude Code: TDD, debugging, collaboration patterns, and proven techniques

Code Review

Automated code review for pull requests using multiple specialized agents with confidence-based scoring

Context7

Upstash Context7 MCP server for up-to-date documentation lookup. Connects to Context7's hosted remote MCP server (https://mcp.context7.com/mcp) — no local Node.js or npx required — to pull version-specific documentation and code examples directly from source repositories into your LLM context. Authenticate with Context7 when prompted.

Code Simplifier

Agent that simplifies and refines code for clarity, consistency, and maintainability while preserving functionality

Playwright

Browser automation and end-to-end testing MCP server by Microsoft. Enables Claude to interact with web pages, take screenshots, fill forms, click elements, and perform automated browser testing workflows.