Sketch

Connect to Sketch's local MCP server to explore your designs, organize your documents, generate code, export assets, and more.

Add to Claude
(opens in new tab)

With Sketch's MCP server, you can explore, edit and export your designs with Claude.

You can:

• Explore designs and Libraries — compare code to components to Sketch and fix inconsistencies

• Expand and iterate on existing designs — try out new directions, generate alternative flows, and more

• Replace placeholders with lifelike data, or even pull from real data sets

• Organize and export assets

• Generate screens and components as code

• …and much more.

To get started:

1. Make sure Sketch is running

2. Open a document

3. Press **S** to open the command bar, type "MCP", and select "Start MCP Server"

The Sketch MCP server is built in to the Sketch Mac app and runs locally on your device with any open document.

View all plugins

Google Drive

Search, read, and upload files instantly

By Google

Add Google Drive in Claude (opens in new tab)

Gmail

Draft replies, summarize threads, & search your inbox

By Google

Add Gmail in Claude (opens in new tab)

Google Calendar

Manage your schedule and coordinate meetings effortlessly

By Google

Add Google Calendar in Claude (opens in new tab)

Microsoft 365

Access SharePoint, OneDrive, Outlook, and Teams directly in Claude

By Anthropic

Add Microsoft 365 in Claude (opens in new tab)

Canva

Auto-connect

Search, create, autofill, and export Canva designs

By Canva

Add Canva in Claude (opens in new tab)

Slack

Auto-connect

Send messages, create canvases, and fetch Slack data

By Slack

Add Slack in Claude (opens in new tab)