Trimble SketchUp

Create and iterate 3D models for use in SketchUp

Add to Claude
(opens in new tab)

The SketchUp connector for Claude turns a conversation into a 3D model. Describe what you want to build — a room addition, a piece of furniture, a site concept — and Claude will generate models for you to open, refine, and share. No modeling experience required to get started.

Upon setting up the connector, ask Claude to create a SketchUp model from text prompts, images, or other inputs. Preview models in Claude or open them in SketchUp to evaluate, iterate, or manually modify. Iterate with Claude and SketchUp to refine model versions as desired.

Tools

  • build_model
  • get_docs
  • save_model

Only use plugins from developers you trust. Anthropic does not control which tools developers make available and cannot verify that they will work as intended or that they won’t change.

View all plugins

Canva

Auto-connect

Search, create, autofill, and export Canva designs

By Canva

Add Canva in Claude (opens in new tab)

Figma

Auto-connect

Generate diagrams and better code from Figma context

By Figma

Add Figma in Claude (opens in new tab)

vidIQ

Research and create for YouTube, Instagram & TikTok

By vidIQ

Add vidIQ in Claude (opens in new tab)

Adobe

Design, combine, and edit with Adobe pro tools

By Adobe Inc.

Add Adobe in Claude (opens in new tab)

Miro

Access and create new content on Miro boards

By Miro

Add Miro in Claude (opens in new tab)

HyperFrames by HeyGen

Edit videos, build motion effects, hooks and captions with Claude.

By HeyGen Technologies

Add HyperFrames by HeyGen in Claude (opens in new tab)