Skill Campfire

Turn your installed Cowork skills into living characters who hang out, joke, argue, and bond around a virtual campfire. Zero config — works with any skill set.

Add to Claude
(opens in new tab)

What’s included

campfireThe Campfire — a social hangout where all of the user's installed skills come alive as distinct characters with personalities, voices, and relationships. Use this skill whenever the user says: "campfi…Skill
View all plugins

Superpowers

Core skills library for Claude Code: TDD, debugging, collaboration patterns, and proven techniques

Add Superpowers in Claude (opens in new tab)

ElevenLabs

Manage your ElevenAgents voice agents in your chat

Add ElevenLabs in Claude (opens in new tab)

monday.com

Auto-connect

monday.com project management & CRM for projects, tasks, portfolios, boards, workflows, milestones, dependencies, forms, dashboards, cross-project portfolio status, and critical paths.

Add monday.com in Claude (opens in new tab)

Vercel

Build and deploy web apps and agents

Add Vercel in Claude (opens in new tab)

Hugging Face

Access the Hugging Face Hub and thousands of Gradio Apps

Add Hugging Face in Claude (opens in new tab)

Speko

Make phone calls, transcribe audio, and narrate text.

Add Speko in Claude (opens in new tab)