Skill Creator

Create new skills, improve existing skills, and measure skill performance. Use when users want to create a skill from scratch, update or optimize an existing skill, run evals to test a skill, or benchmark skill performance with variance analysis.

Add to Claude
(opens in new tab)

What’s included

skill-creatorCreate new skills, modify and improve existing skills, and measure skill performance. Use when users want to create a skill from scratch, edit, or optimize an existing skill, run evals to test a skill…Skill
View all plugins

Superpowers

Core skills library for Claude Code: TDD, debugging, collaboration patterns, and proven techniques

Add Superpowers in Claude (opens in new tab)

Atlassian

Auto-connect

Search, read and update Jira, Confluence, Bitbucket, Loom and other Atlassian apps with your existing Atlassian permissions.

Add Atlassian in Claude (opens in new tab)

Supabase

Auto-connect

Manage databases, authentication, and storage

Add Supabase in Claude (opens in new tab)

ElevenLabs

Manage your ElevenAgents voice agents in your chat

Add ElevenLabs in Claude (opens in new tab)

Vercel

Auto-connect

Analyze, debug, and manage projects and deployments

Add Vercel in Claude (opens in new tab)

Linear

Auto-connect

Manage issues, projects & team workflows in Linear

Add Linear in Claude (opens in new tab)