Slack

Slack AI tools for users and developers: interact with your workspace via the Slack MCP server and use skills to develop Slack apps.

The Slack plugin connects Claude Cowork directly to your Slack workspace through the official Slack MCP server. Surface insights from live conversations, synthesize channel activity, and draft structured updates directly within your team's collaboration environment. Analyze discussions, identify key themes, and turn Slack context into shared, actionable communication without leaving your workflow.

Key capabilities include generating channel summaries and digests, surfacing discussions, drafting announcements and standups, and composing and editing messages to be sent to Slack. By embedding Slack-native search and messaging intelligence, the plugin transforms Slack into the interactive layer where agent insights become team-visible work.

How to use:
After connecting your Slack workspace, interact naturally with your channels and conversations. Try prompts like "Summarize the latest activity in #product", "Find discussions about Q3 planning", "Draft an announcement about the new release", "Generate my standup update from yesterday's activity", or "Create a digest of #eng and #sales this week". The plugin handles authentication, permissions, and Slack formatting automatically.

Other plugins

Frontend Design

Frontend design skill for UI/UX implementation

Superpowers

Core skills library for Claude Code: TDD, debugging, collaboration patterns, and proven techniques

Code Review

Automated code review for pull requests using multiple specialized agents with confidence-based scoring

Context7

Upstash Context7 MCP server for up-to-date documentation lookup. Connects to Context7's hosted remote MCP server (https://mcp.context7.com/mcp) — no local Node.js or npx required — to pull version-specific documentation and code examples directly from source repositories into your LLM context. Authenticate with Context7 when prompted.

Code Simplifier

Agent that simplifies and refines code for clarity, consistency, and maintainability while preserving functionality

Playwright

Browser automation and end-to-end testing MCP server by Microsoft. Enables Claude to interact with web pages, take screenshots, fill forms, click elements, and perform automated browser testing workflows.