Slack

Send messages, create canvases, and fetch Slack data

Add to Claude
(opens in new tab)

Connect to Slack to share messages and create canvases directly to simplify collaboration and boost productivity. Search and retrieve messages, channels, threads, files, and users, giving Claude the context to streamline your work.

Tools

  • slack_send_message
  • slack_search_public_and_private
  • slack_search_users
  • slack_search_channels
  • slack_search_public
  • slack_read_channel
  • slack_read_thread
  • slack_create_canvas
  • slack_update_canvas
  • slack_read_canvas
  • slack_read_user_profile

Only use plugins from developers you trust. Anthropic does not control which tools developers make available and cannot verify that they will work as intended or that they won’t change.

View all plugins

Microsoft 365

Access SharePoint, OneDrive, Outlook, and Teams directly in Claude

By Anthropic

Add Microsoft 365 in Claude (opens in new tab)

ClickUp

Auto-connect

Project management & collaboration for teams & agents

By ClickUp

Add ClickUp in Claude (opens in new tab)

Google Drive

Search, read, and upload files instantly

By Google

Add Google Drive in Claude (opens in new tab)

Gmail

Draft replies, summarize threads, & search your inbox

By Google

Add Gmail in Claude (opens in new tab)

Notion

Auto-connect

Connect your Notion workspace to search, update, and power workflows across tools

By Notion

Add Notion in Claude (opens in new tab)

Atlassian

Auto-connect

Search, read and update Jira, Confluence, Bitbucket, Loom and other Atlassian apps with your existing Atlassian permissions.

By Atlassian

Add Atlassian in Claude (opens in new tab)