SlickTrip

Search flights, hotels and seats, then get alerted the moment a price drops.

Add to Claude
(opens in new tab)

SlickTrip watches travel prices so you do not have to refresh a search.

Search flights and hotels with live prices, see the cheapest days for a route on a calendar, look up which seats are still open on a specific flight, and read a trip someone shared with you.

Then set an alert and SlickTrip keeps checking on its own: a specific fare, a hotel stay, a seat or a row with two seats together, or a bucket list for a route or a place with flexible dates and a price you are willing to pay. When the price drops or a seat opens, SlickTrip emails or texts you.

Ask what you are tracking at any time, change an alert's price bar or channel, stop one, or share a trip as a link. Connecting asks for a free SlickTrip account (Google, Apple or email). After that, search, alerts and saved lists all work right inside Claude.

SlickTrip does not sell tickets and takes no payment. When you are ready to buy, it lists the sellers currently offering that itinerary or stay and hands you to the airline's or seller's own checkout.

Tools

  • search_flights
  • track_flight
  • price_calendar
  • search_hotels
  • explore_destinations
  • add_flight_bucket_list
  • track_hotel
  • seat_availability
  • booking_options
  • search_return_flights
  • track_seats
  • hotel_booking_options
  • hotel_details
  • hotel_price_calendar
  • add_hotel_bucket_list
  • flight_lookup
  • route_airlines
  • find_places
  • recent_deals
  • check_my_watches
  • watch_list
  • watch_details
  • watch_change
  • watch_stop

Only use plugins from developers you trust. Anthropic does not control which tools developers make available and cannot verify that they will work as intended or that they won’t change.

View all plugins

Shopify

Build, manage, and analyze your Shopify store

By Shopify

Add Shopify in Claude (opens in new tab)

Yelp

Discover and connect with local services, restaurants, and nearby businesses

By Yelp Inc.

Add Yelp in Claude (opens in new tab)

Search and compare hotels with public and private wholesale rates.

By Brek

Add Brek - Hotel Wholesale Booking in Claude (opens in new tab)

AccuWeather®

Hyper-local forecasts & alerts

By AccuWeather Inc.

Add AccuWeather® in Claude (opens in new tab)

eDreams

Find flights and hotels

By eDreams ODIGEO

Add eDreams in Claude (opens in new tab)

Mapbox

Location infrastructure for AI. Build maps, dashboards, and apps with live location data.

By Mapbox

Add Mapbox in Claude (opens in new tab)