SlidesGPT

Make presentations and slides, export to PowerPoint

Add to Claude
(opens in new tab)

Use SlidesGPT to generate presentations with AI. First, name a topic that the presentation should be about. SlidesGPT will generate your presentation slides. Finally you can export to PowerPoint. Available features include: generate a structure and outline for a presentation, choose layouts and themes, refine slide content in a chat-based conversation, export and download as PowerPoint, Google Slides, PDF, and more.

Tools

  • create_slides
  • apply_theme

Only use plugins from developers you trust. Anthropic does not control which tools developers make available and cannot verify that they will work as intended or that they won’t change.

View all plugins

Google Drive

Search, read, and upload files instantly

By Google

Add Google Drive in Claude (opens in new tab)

Microsoft 365

Access SharePoint, OneDrive, Outlook, and Teams directly in Claude

By Anthropic

Add Microsoft 365 in Claude (opens in new tab)

Slack

Auto-connect

Send messages, create canvases, and fetch Slack data

By Slack

Add Slack in Claude (opens in new tab)

Notion

Auto-connect

Connect your Notion workspace to search, update, and power workflows across tools

By Notion

Add Notion in Claude (opens in new tab)

Atlassian

Auto-connect

Search, read and update Jira, Confluence, Bitbucket, Loom and other Atlassian apps with your existing Atlassian permissions.

By Atlassian

Add Atlassian in Claude (opens in new tab)

Linear

Auto-connect

Manage issues, projects & team workflows in Linear

By Linear (Linear Orbit, Inc.)

Add Linear in Claude (opens in new tab)