Slideworks

Build consulting-grade PowerPoint decks from Slideworks' curated library: browses its reference slides and core layouts for each slide, renders the deck on the Slideworks master, inserts it once.

Add to Claude
(opens in new tab)

What’s included

  • SlideworksConnects to mcp.slideworks.io

  • slideworks-deckBuild consulting-grade PowerPoint slides and decks with the Slideworks connector, which picks curated layouts on the Slideworks master and renders them. Use whenever the user asks for a deck, presenta…
View all plugins

Canva

Auto-connect

Search, create, autofill, and export Canva designs

Add Canva in Claude (opens in new tab)

Figma

Auto-connect

Generate diagrams and better code from Figma context

Add Figma in Claude (opens in new tab)

Frontend Design

Frontend design skill for UI/UX implementation

Add Frontend Design in Claude (opens in new tab)

vidIQ

Research and create for YouTube, Instagram & TikTok

Add vidIQ in Claude (opens in new tab)

Adobe

Design, combine, and edit with Adobe pro tools

Add Adobe in Claude (opens in new tab)

Design

Accelerate design workflows — critique, design system management, UX writing, accessibility audits, research synthesis, and dev handoff. From exploration to pixel-perfect specs.

Add Design in Claude (opens in new tab)