Slint AI Plugins

Enhances Claude's ability to work with, debug, and build Slint GUI applications

Add to Claude
(opens in new tab)
  • Developer tierVerified plugins come from developers whose identity Anthropic has verified. Learn more. Verified
  • Categories Engineering, Code

What’s included

  • Slint DocsConnects to docs.slint.dev

  • slintUse when writing, editing, debugging, or reviewing `.slint` UI code, or wiring it to Rust/C++/JS/Python — the Slint language, layout, compile-time gotchas, interop, and the MCP server for runtime chec…
View all plugins

Superpowers

Core skills library for Claude Code: TDD, debugging, collaboration patterns, and proven techniques

Add Superpowers in Claude (opens in new tab)

Supabase

Auto-connect

Manage databases, authentication, and storage

Add Supabase in Claude (opens in new tab)

Cloudflare

Build websites and applications, and manage your Cloudflare account

Add Cloudflare in Claude (opens in new tab)

Playwright

Browser automation and end-to-end testing MCP server by Microsoft. Enables Claude to interact with web pages, take screenshots, fill forms, click elements, and perform automated browser testing workflows.

Add Playwright in Claude (opens in new tab)

Atlassian

Auto-connect

Search, read and update Jira, Confluence, Bitbucket, Loom and other Atlassian apps with your existing Atlassian permissions.

Add Atlassian in Claude (opens in new tab)

Figma

Auto-connect

Generate diagrams and better code from Figma context

Add Figma in Claude (opens in new tab)