Small Business

Pre-built small business workflows to help you run and grow your business. Supports a majority of the tools you already use. You approve every step that touches money or customers. Install and then ask Claude to help you get onboarded.

Add to Claude
(opens in new tab)

Claude for Small Business gives owners 43 ready-to-run workflows for running and growing the business, inside the tools you already use. Describe the job in plain English or run a command, and Claude does the work. Every workflow starts in approval mode: Claude drafts and stages the work, and nothing sends, posts, or pays until you say so. Once you trust a workflow, you can let it run on its own schedule. Full spec here: https://academy.claude.com/tutorials/how-to-install-the-claude-for-small-business-plugin

Run the business

- /monday-brief: cash, sales, pipeline, your calendar, and the one thing that most needs you, on one page

- /close-month: reconciles your books against your payment processors and writes the close packet for your accountant

- /plan-payroll: checks you'll have the cash, chases overdue invoices, and gets the run ready for you to submit

- /pay-the-bills, /restock, and /tax-prep handle bills, reorders, and quarterly taxes or 1099s

Grow the business

- /speed-to-lead: answers new inquiries on nights and weekends with real meeting times and logs them to your CRM

- /grow-pipeline and /call-list: find prospects that look like your best customers, write outreach in your voice, and tell you who to call today

- /marketing-monday: what's working, what customers are saying, and what competitors changed

- Ask Claude to "turn this into a proposal," "plan next week's content," or "win back customers who stopped buying"

Make it yours

Run /smb-onboard (or say "set me up") and Claude learns your business and helps you connect your tools. If a tool you rely on doesn't have a connector, `build-connector` links it through Zapier. `build-agent` turns a task you do by hand every week into a workflow you can run by name or on a schedule.

Connectors‍

Works with 37 partner connectors, including Intuit QuickBooks, PayPal, HubSpot, Shopify, Salesforce, Gusto, Square, Stripe, Xero, Canva, Docusign, Google Workspace, Microsoft 365, Slack, and Zapier. No connectors? Upload a spreadsheet or statement and most workflows still run.

What’s included

  • ad-managerThe ads consultant that becomes an ads agent. Reads paid-ad performance natively through the TikTok Ads connector, or via a build-connector Zapier connection for other ad platforms, explains in plain…
  • ap-processorWorks the bill pile end to end: reads bills and vendor statements out of the AP inbox or from uploaded PDFs and phone photos, pulls out vendor, amount, due date, and line detail, codes each one to the…
  • brand-styleSets and updates the owner's brand look and output preferences, which every page and document the plugin produces then follows automatically. Captures the brand from a pasted website link or a plain-w…
  • build-agentTurns a task the owner keeps doing by hand into a named, reusable skill they can trigger by name or put on a schedule. Watches them do it once or listens to them describe it, works out what varies and…
  • build-connectorGets Claude talking to a tool nobody built an official connector for. Works out what the system is, checks the Claude connector directory for an existing connector first, and when there isn't one conn…
  • business-pulseProduces a one-page cross-functional business snapshot for SMB owners — cash position (the ledger: MYOB, NetSuite, QuickBooks, Xero, or Zoho Books), sales trend (PayPal/Square/Stripe), pipeline moveme…
View all plugins

ClickUp

Auto-connect

Project management & collaboration for teams & agents

Add ClickUp in Claude (opens in new tab)

monday.com

Auto-connect

monday.com project management & CRM for projects, tasks, portfolios, boards, workflows, milestones, dependencies, forms, dashboards, cross-project portfolio status, and critical paths.

Add monday.com in Claude (opens in new tab)

Microsoft 365

Access SharePoint, OneDrive, Outlook, and Teams directly in Claude

Add Microsoft 365 in Claude (opens in new tab)

Slack

Auto-connect

Send messages, create canvases, and fetch Slack data

Add Slack in Claude (opens in new tab)

Notion

Auto-connect

Connect your Notion workspace to search, update, and power workflows across tools

Add Notion in Claude (opens in new tab)

Atlassian

Auto-connect

Search, read and update Jira, Confluence, Bitbucket, Loom and other Atlassian apps with your existing Atlassian permissions.

Add Atlassian in Claude (opens in new tab)