SmartBear

Connects Claude to SmartBear tools, including BearQ, BugSnag, Collaborator, PactFlow, QMetry, QTM4J, Reflect, Swagger and Zephyr, through the SmartBear MCP server.

Add to Claude
(opens in new tab)

What’s included

SmartbearRuns on your computerConnector
View all plugins

Supabase

Auto-connect

Manage databases, authentication, and storage

Add Supabase in Claude (opens in new tab)

Vercel

Auto-connect

Analyze, debug, and manage projects and deployments

Add Vercel in Claude (opens in new tab)

Atlassian

Auto-connect

Search, read and update Jira, Confluence, Bitbucket, Loom and other Atlassian apps with your existing Atlassian permissions.

Add Atlassian in Claude (opens in new tab)

Superpowers

Core skills library for Claude Code: TDD, debugging, collaboration patterns, and proven techniques

Add Superpowers in Claude (opens in new tab)

Linear

Auto-connect

Manage issues, projects & team workflows in Linear

Add Linear in Claude (opens in new tab)

Cloudflare

Build websites and applications, and manage your Cloudflare account

Add Cloudflare in Claude (opens in new tab)