SmartBear MCP

MCP server for AI access to SmartBear tools, including BugSnag, PactFlow, QMetry, Reflect, Swagger, Zephyr and QTM4J.

Add to Claude
(opens in new tab)

MCP server for AI access to SmartBear tools, including BugSnag, PactFlow, QMetry, Reflect, Swagger, Zephyr and QTM4J.

View all plugins

Google Drive

Search, read, and upload files instantly

By Google

Add Google Drive in Claude (opens in new tab)

Gmail

Draft replies, summarize threads, & search your inbox

By Google

Add Gmail in Claude (opens in new tab)

Google Calendar

Manage your schedule and coordinate meetings effortlessly

By Google

Add Google Calendar in Claude (opens in new tab)

Microsoft 365

Access SharePoint, OneDrive, Outlook, and Teams directly in Claude

By Anthropic

Add Microsoft 365 in Claude (opens in new tab)

Canva

Auto-connect

Search, create, autofill, and export Canva designs

By Canva

Add Canva in Claude (opens in new tab)

Slack

Auto-connect

Send messages, create canvases, and fetch Slack data

By Slack

Add Slack in Claude (opens in new tab)