Smarter Drafter

Draft client-ready legal documents from your firm's approved templates, inside Claude.

Add to Claude
(opens in new tab)

Smarter Drafter MCP connects Claude to your firm's document automation engine, so you can draft client and courtroom ready documents through natural conversation. Describe what you need in a prompt. Claude identifies the right automation from your Smarter Drafter account, retrieves the full field schema, and asks only the questions required to complete it. Your answers flow directly into Smarter Drafter's assembly engine, and the finished document is returned in the conversation as PDF, DOCX, or EML.

Every word in the output comes from your firm's approved precedents. Claude gathers the information and selects the template, but the document is always generated deterministically by Smarter Drafter, identical to completing the form manually. No hallucinated clauses, no fabricated citations.

Tools

  • create_submission
  • get_fields_by_form
  • get_submission_generated_documents_url
  • search_forms
  • submit_submission
  • update_submission_answer

Only use plugins from developers you trust. Anthropic does not control which tools developers make available and cannot verify that they will work as intended or that they won’t change.

View all plugins

Google Drive

Search, read, and upload files instantly

By Google

Add Google Drive in Claude (opens in new tab)

Microsoft 365

Access SharePoint, OneDrive, Outlook, and Teams directly in Claude

By Anthropic

Add Microsoft 365 in Claude (opens in new tab)

Slack

Auto-connect

Send messages, create canvases, and fetch Slack data

By Slack

Add Slack in Claude (opens in new tab)

Notion

Auto-connect

Connect your Notion workspace to search, update, and power workflows across tools

By Notion

Add Notion in Claude (opens in new tab)

Atlassian

Auto-connect

Search, read and update Jira, Confluence, Bitbucket, Loom and other Atlassian apps with your existing Atlassian permissions.

By Atlassian

Add Atlassian in Claude (opens in new tab)

Linear

Auto-connect

Manage issues, projects & team workflows in Linear

By Linear (Linear Orbit, Inc.)

Add Linear in Claude (opens in new tab)