Smartling

Translate content and manage Smartling projects, jobs, and quality issues directly from your AI assistant.

Add to Claude
(opens in new tab)

Smartling is a cloud-based translation management platform used by global brands to translate and manage localized content at scale. This MCP server brings Smartling's translation and localization tools directly into your AI assistant.

What you can do:

- Translate text instantly using Smartling's MT API, applying your glossary, style guide, and preferred terminology

- Search, tag, and review strings across your projects

- Create, monitor, and manage translation jobs — add or remove content, authorize work, and review job history

- Raise, track, and resolve string issues and quality questions between reviewers and linguists

- Look up glossaries, style guides, translation memory, and linguistic packages to check terminology and brand voice

- Review vendor and translator assignments, word count reports, and workflow details

- List projects, users, and accounts across your Smartling organization

Who it's for:

Localization managers, project managers, and engineers already working in Smartling who want fast answers or bulk actions without leaving their AI assistant — checking a job's status, triaging quality issues, pulling a report, or getting an instant translation.

Tools

  • smartling_execute_read_only_tool
  • smartling_execute_write_tool
  • smartling_get_tools_definition
  • smartling_list_skills
  • smartling_list_tools
  • smartling_load_skill
  • smartling_search_tools

Only use plugins from developers you trust. Anthropic does not control which tools developers make available and cannot verify that they will work as intended or that they won’t change.

View all plugins

Atlassian

Auto-connect

Search, read and update Jira, Confluence, Bitbucket, Loom and other Atlassian apps with your existing Atlassian permissions.

By Atlassian

Add Atlassian in Claude (opens in new tab)

HubSpot

Auto-connect

CRM context for every answer, insight, and action

By HubSpot

Add HubSpot in Claude (opens in new tab)

Linear

Auto-connect

Manage issues, projects & team workflows in Linear

By Linear (Linear Orbit, Inc.)

Add Linear in Claude (opens in new tab)

Asana

Auto-connect

Connect to Asana to coordinate tasks, projects, and goals

By Asana

Add Asana in Claude (opens in new tab)

ClickUp

Auto-connect

Project management & collaboration for teams & agents

By ClickUp

Add ClickUp in Claude (opens in new tab)

monday.com

Auto-connect

monday.com project management & CRM for projects, tasks, portfolios, boards, workflows, milestones, dependencies, forms, dashboards, cross-project portfolio status, and critical paths.

By monday.com

Add monday.com in Claude (opens in new tab)