Smartsheet

Analyze and manage Smartsheet data with Claude

Add to Claude
(opens in new tab)

Make Smartsheet a native part of your AI workflow. Ask Claude to analyze project timelines, create graphs to summarize your sheet information, all through conversation. The Smartsheet connector eliminates manual data entry and repetitive updates, letting you focus on decisions while Claude handles the details. Transform how you manage projects with AI that understands your Smartsheet data and can act on it.

Tools

  • search
  • list_workspaces
  • get_sheet_summary
  • add_rows
  • update_rows
  • delete_rows
  • get_columns
  • add_columns
  • update_column
  • delete_column
  • browse_workspace
  • browse_folder
  • create_workspace
  • get_cell_history
  • get_sheet_version
  • add_comment
  • update_comment
  • delete_comment
  • get_discussion
  • delete_discussion
  • list_discussions
  • create_discussion
  • list_dashboards
  • get_dashboard

Only use plugins from developers you trust. Anthropic does not control which tools developers make available and cannot verify that they will work as intended or that they won’t change.

View all plugins

Atlassian

Auto-connect

Search, read and update Jira, Confluence, Bitbucket, Loom and other Atlassian apps with your existing Atlassian permissions.

By Atlassian

Add Atlassian in Claude (opens in new tab)

HubSpot

Auto-connect

CRM context for every answer, insight, and action

By HubSpot

Add HubSpot in Claude (opens in new tab)

Linear

Auto-connect

Manage issues, projects & team workflows in Linear

By Linear (Linear Orbit, Inc.)

Add Linear in Claude (opens in new tab)

Asana

Auto-connect

Connect to Asana to coordinate tasks, projects, and goals

By Asana

Add Asana in Claude (opens in new tab)

ClickUp

Auto-connect

Project management & collaboration for teams & agents

By ClickUp

Add ClickUp in Claude (opens in new tab)

monday.com

Auto-connect

monday.com project management & CRM for projects, tasks, portfolios, boards, workflows, milestones, dependencies, forms, dashboards, cross-project portfolio status, and critical paths.

By monday.com

Add monday.com in Claude (opens in new tab)