Smooth UX

Make a web app feel responsive: every click answers (pressed, busy, done), optimistic UI with revert, content-shaped skeletons, instant route feedback and cheap motion. For React and Next.js front ends.

Add to Claude
(opens in new tab)
  • Developer tierVerified plugins come from developers whose identity Anthropic has verified. Learn more. Verified
  • Made by Thinh Le
  • Categories Engineering, Code

What’s included

smooth-uxMake a web app feel responsive and alive. Every click answers (pressed, busy, done), predictable actions update optimistically and revert on failure, slow data shows content-shaped skeletons, route ch…Skill
View all plugins

Superpowers

Core skills library for Claude Code: TDD, debugging, collaboration patterns, and proven techniques

Add Superpowers in Claude (opens in new tab)

Supabase

Auto-connect

Manage databases, authentication, and storage

Add Supabase in Claude (opens in new tab)

Playwright

Browser automation and end-to-end testing MCP server by Microsoft. Enables Claude to interact with web pages, take screenshots, fill forms, click elements, and perform automated browser testing workflows.

Add Playwright in Claude (opens in new tab)

Cloudflare

Build websites and applications, and manage your Cloudflare account

Add Cloudflare in Claude (opens in new tab)

Atlassian

Auto-connect

Search, read and update Jira, Confluence, Bitbucket, Loom and other Atlassian apps with your existing Atlassian permissions.

Add Atlassian in Claude (opens in new tab)

Figma

Auto-connect

Generate diagrams and better code from Figma context

Add Figma in Claude (opens in new tab)