Snagajob

Find your next job.

Add to Claude
(opens in new tab)

Find hourly jobs on Snagajob without leaving the chat. Search by job title, location, or industry and browse listings from employers actively hiring near you. View job details, pay, and shift information, then head to Snagajob to apply when you're ready.

With Snagajob in the conversation, you can:

Search for hourly and part-time jobs near you

Filter by location, industry, and job type

View pay, hours, and employer details

Jump to Snagajob to apply in seconds

Whether you're looking for a first job, a side gig, or a full-time hourly role, Snagajob connects you to opportunities fast.

Tools

  • get_job_details
  • search_jobs

Only use plugins from developers you trust. Anthropic does not control which tools developers make available and cannot verify that they will work as intended or that they won’t change.

View all plugins

Indeed

Search for jobs on Indeed

By Indeed

Add Indeed in Claude (opens in new tab)

Upwork

Post jobs, hire talent, or find work

By Upwork

Add Upwork in Claude (opens in new tab)

ZipRecruiter

Search ZipRecruiter jobs and apply without leaving Claude. Find remote, part time and full time jobs near you.

By ZipRecruiter Inc.

Add ZipRecruiter in Claude (opens in new tab)

Dice

Find active tech jobs on Dice

By Dice.com

Add Dice in Claude (opens in new tab)

BoardWise

Calm board-defense guidance for licensed pros.

By BoardWise

Add BoardWise in Claude (opens in new tab)

Google Drive

Search, read, and upload files instantly

By Google

Add Google Drive in Claude (opens in new tab)