Snapchat Ads – Automations.app

12 Snapchat Ads skills for campaign planning, vertical creative, targeting, pacing, Snap Pixel and Conversions API QA, reporting, testing, and optimization.

Add to Claude
(opens in new tab)

What’s included

  • snapchat-ads-api-report-planDraft Snapchat Marketing API reporting requests and check stats grain, windows, pagination and spend units.
  • snapchat-ads-app-measurementReview Snapchat Ads app acquisition, install-to-event funnel and app attribution setup from aggregate reports.
  • snapchat-ads-audience-reviewReview Snapchat Ads ad-set audiences for overlap, prospecting, retargeting and test design.
  • snapchat-ads-campaign-planningTurn a business goal into a Snapchat Ads campaign brief with an objective, ad-set optimization goal, KPI, and landing experience.
  • snapchat-ads-commerce-catalogReview Snapchat Ads commerce feed health, Collection Ads concepts and product-level results.
  • snapchat-ads-creative-directionDraft or review Snapchat Ads creative, hooks, scripts and format choices for mobile-first ads.
View all plugins

Shopify

Build, manage, and analyze your Shopify store

Add Shopify in Claude (opens in new tab)

Schedule posts, analyze, and manage social media with AI

Add Metricool Social Media Management in Claude (opens in new tab)

Windsor.ai

Instagram, Meta Ads, Google Ads, Google Analytics, Google Search Console, Google Business Profile, YouTube, TikTok, LinkedIn & 350+ sources. Report on them and manage ads and posts.

Add Windsor.ai in Claude (opens in new tab)

Small Business

Pre-built small business workflows to help you run and grow your business. Supports a majority of the tools you already use. You approve every step that touches money or customers. Install and then ask Claude to help you get onboarded.

Add Small Business in Claude (opens in new tab)

Windsor.ai for Social Media

Analyze and post organic social content across Instagram, Facebook, TikTok, YouTube, LinkedIn, Threads and Google Business Profile. Reply to comments and reviews, update videos and listings.

Add Windsor.ai for Social Media in Claude (opens in new tab)

Realize Plugin

Query Realize campaigns, pull performance reports, and create/update campaigns, ad items, and conversion rules through natural language — powered by the Realize remote MCP.

Add Realize Plugin in Claude (opens in new tab)