Snapchat Ads by Markifact

Create, manage and report on Snapchat Ads in Claude. Markifact's Snapchat Ads MCP builds campaigns, ad squads and image, video, story and collection ads, manages budgets, audiences and lead forms, and pulls reports. Every change waits for your approval.

Other plugins

Frontend Design

Frontend design skill for UI/UX implementation

Superpowers

Core skills library for Claude Code: TDD, debugging, collaboration patterns, and proven techniques

Code Review

Automated code review for pull requests using multiple specialized agents with confidence-based scoring

Context7

Upstash Context7 MCP server for up-to-date documentation lookup. Connects to Context7's hosted remote MCP server (https://mcp.context7.com/mcp) — no local Node.js or npx required — to pull version-specific documentation and code examples directly from source repositories into your LLM context. Authenticate with Context7 when prompted.

Code Simplifier

Agent that simplifies and refines code for clarity, consistency, and maintainability while preserving functionality

Playwright

Browser automation and end-to-end testing MCP server by Microsoft. Enables Claude to interact with web pages, take screenshots, fill forms, click elements, and perform automated browser testing workflows.