SNOMED CT Terminology

Search, validate, and expand SNOMED CT concepts, directly from SNOMED International

Add to Claude
(opens in new tab)

SNOMED CT is the world's most comprehensive clinical terminology, used in electronic health records across more than 80 countries. This connector gives Claude direct access to it through SNOMED International's terminology server.

Use it to look up concepts by code or name, validate that a code exists and is active, test subsumption between concepts, navigate the hierarchy (ancestors, children, descendants), and expand value sets using Expression Constraint Language (ECL). It works across all SNOMED CT editions available on the connected backend, including the International, US and Australian editions.

Every tool is read-only, the connector never modifies terminology data. It runs as a stateless proxy to the configured Snowstorm instance, holding no query content or personal data between requests.

Built and maintained by SNOMED International, the owners of SNOMED CT.

Tools

  • fhir_metadata
  • list_terminologies
  • server_capabilities
  • server_health
  • snomed_expand
  • snomed_get_ancestors
  • snomed_get_children
  • snomed_get_descendants
  • snomed_lookup
  • snomed_subsumes
  • snomed_validate_code
  • snowstorm_get_concept_native
  • snowstorm_list_codesystems
  • snowstorm_list_versions
  • snowstorm_search_concepts

Only use plugins from developers you trust. Anthropic does not control which tools developers make available and cannot verify that they will work as intended or that they won’t change.

View all plugins

Vercel

Auto-connect

Analyze, debug, and manage projects and deployments

Add Vercel in Claude (opens in new tab)

PubMed

Search biomedical literature from PubMed

Add PubMed in Claude (opens in new tab)

Context7

Up-to-date docs for LLMs and AI code editors

Add Context7 in Claude (opens in new tab)

Stripe

Payment processing and financial infrastructure tools

Add Stripe in Claude (opens in new tab)

Clinical Trials

Access ClinicalTrials.gov data

Add Clinical Trials in Claude (opens in new tab)

ChEMBL

Access the ChEMBL Database

Add ChEMBL in Claude (opens in new tab)