Snowflake

Retrieve both structured and unstructured data

Add to Claude
(opens in new tab)

Snowflake MCP server can be used to securely and easily retrieve both structured and unstructured data from your Snowflake account. You can use natural language to execute SQL queries, making analytics accessible to all including business users. With support for Cortex Agents, the Snowflake MCP server empowers teams to unlock deep insights from their data.

Tools

  • Cortex Agents
  • Cortex Search

Only use plugins from developers you trust. Anthropic does not control which tools developers make available and cannot verify that they will work as intended or that they won’t change.

View all plugins

Google Cloud BigQuery

BigQuery: Advanced analytical insights for agents

By Google

Add Google Cloud BigQuery in Claude (opens in new tab)

Notion

Auto-connect

Connect your Notion workspace to search, update, and power workflows across tools

By Notion

Add Notion in Claude (opens in new tab)

Supabase

Auto-connect

Manage databases, authentication, and storage

By Supabase

Add Supabase in Claude (opens in new tab)

Airtable

Bring your structured data to Claude

By Airtable

Add Airtable in Claude (opens in new tab)

Cloudflare

Build websites and applications, and manage your Cloudflare account

By Cloudflare

Add Cloudflare in Claude (opens in new tab)

Lovable

Auto-connect

Build, iterate, inspect, and deploy Lovable apps

By Lovable

Add Lovable in Claude (opens in new tab)