Snowflake Cortex Code

Automatically route Snowflake prompts from Claude Code to Cortex Code for execution.

  • Install in
  • Plugin sourceView source
  • Installs1,784

Automatically route Snowflake prompts from Claude Code to Cortex Code for execution. Provides slash commands for code review and task delegation, plus skills for routing, run, and setup.

Other plugins

Frontend Design

Frontend design skill for UI/UX implementation

Superpowers

Core skills library for Claude Code: TDD, debugging, collaboration patterns, and proven techniques

Code Review

Automated code review for pull requests using multiple specialized agents with confidence-based scoring

Context7

Upstash Context7 MCP server for up-to-date documentation lookup. Connects to Context7's hosted remote MCP server (https://mcp.context7.com/mcp) — no local Node.js or npx required — to pull version-specific documentation and code examples directly from source repositories into your LLM context. Authenticate with Context7 when prompted.

Code Simplifier

Agent that simplifies and refines code for clarity, consistency, and maintainability while preserving functionality

Playwright

Browser automation and end-to-end testing MCP server by Microsoft. Enables Claude to interact with web pages, take screenshots, fill forms, click elements, and perform automated browser testing workflows.