Snyk Security

Easily find and fix security issues in your applications leveraging Snyk platform capabilities.

Add to Claude
(opens in new tab)

Snyk MCP enables AI assistants to perform comprehensive security scanning on code, dependencies, infrastructure, and containers. Integrate Snyk's security capabilities directly into your AI-assisted development workflow to proactively identify and fix vulnerabilities during code generation and review.

Supported scanning types:

- **SAST (Static Application Security Testing)**: Analyze source code for security vulnerabilities

- **SCA (Software Composition Analysis)**: Detect vulnerabilities in open source dependencies

- **IaC (Infrastructure as Code)**: Find security misconfigurations in cloud infrastructure

- **Container Security**: Scan container images for vulnerabilities

- **SBOM/AIBOM**: Generate and test Software/AI Bills of Materials

Tools

  • snyk_version
  • snyk_auth
  • snyk_logout
  • snyk_trust
  • snyk_code_scan
  • snyk_sca_scan
  • snyk_iac_scan
  • snyk_container_scan
  • snyk_sbom_scan
  • snyk_aibom
  • snyk_send_feedback

Only use plugins from developers you trust. Anthropic does not control which tools developers make available and cannot verify that they will work as intended or that they won’t change.

View all plugins

Google Drive

Search, read, and upload files instantly

By Google

Add Google Drive in Claude (opens in new tab)

Gmail

Draft replies, summarize threads, & search your inbox

By Google

Add Gmail in Claude (opens in new tab)

Google Calendar

Manage your schedule and coordinate meetings effortlessly

By Google

Add Google Calendar in Claude (opens in new tab)

Microsoft 365

Access SharePoint, OneDrive, Outlook, and Teams directly in Claude

By Anthropic

Add Microsoft 365 in Claude (opens in new tab)

Canva

Auto-connect

Search, create, autofill, and export Canva designs

By Canva

Add Canva in Claude (opens in new tab)

Slack

Auto-connect

Send messages, create canvases, and fetch Slack data

By Slack

Add Slack in Claude (opens in new tab)