Social Ads by OG: TikTok, LinkedIn, Meta, Snapchat, Pinterest & Reddit Ads

Create, manage and report on TikTok Ads, LinkedIn Ads, Meta Ads (Facebook Ads and Instagram ads), Snapchat Ads, Pinterest Ads and Reddit Ads in Claude, on your live accounts: campaigns, budgets, rejected ads, pixels and paid social reports across platforms. New campaigns start paused or, on LinkedIn, as drafts, and account changes show a preview first.

Add to Claude
(opens in new tab)

What’s included

  • linkedin-adsLinkedIn Ads with Opus Growth - campaign groups, campaigns (ad sets), Company Page posts and dark posts, sponsored content, text ads, targeting by job title, function, seniority, industry and company,…
  • meta-adsMeta Ads (Facebook and Instagram) with Opus Growth - campaigns, ad sets, ads, Instagram post ads, click-to-WhatsApp, Messenger and Instagram Direct ads, lead forms, audiences, pixels and conversions,…
  • pinterest-adsPinterest Ads with Opus Growth - ad accounts, campaigns, ad groups, ads and shopping ads with their review status, performance and targeting reports, search trends and keyword volumes, creating ads fr…
  • reddit-adsReddit Ads with Opus Growth - ad accounts, campaigns, ad groups and ads with their status and rejection reasons, performance reports and change history, pausing, budgets and edits, posts and the asset…
  • snapchat-adsSnapchat Ads with Opus Growth - ad accounts, campaigns, ad squads and ads with delivery and review status, performance reports with breakdowns and attribution windows, creatives and media, audiences a…
  • tiktok-adsTikTok Ads with Opus Growth - campaigns, ad groups, ads, Spark ads from existing posts, video and image uploads, identities, pixels and events, lead forms, direct message and WhatsApp ads, Smart+, aud…
View all plugins

Small Business

Pre-built small business workflows to help you run and grow your business. Supports a majority of the tools you already use. You approve every step that touches money or customers. Install and then ask Claude to help you get onboarded.

Add Small Business in Claude (opens in new tab)

Canva

Auto-connect

Search, create, autofill, and export Canva designs

Add Canva in Claude (opens in new tab)

Atlassian

Auto-connect

Search, read and update Jira, Confluence, Bitbucket, Loom and other Atlassian apps with your existing Atlassian permissions.

Add Atlassian in Claude (opens in new tab)

Figma

Auto-connect

Generate diagrams and better code from Figma context

Add Figma in Claude (opens in new tab)

Supabase

Auto-connect

Manage databases, authentication, and storage

Add Supabase in Claude (opens in new tab)

Frontend Design

Frontend design skill for UI/UX implementation

Add Frontend Design in Claude (opens in new tab)