Social Media & Scheduling - Automations.app

Plan social media content and social media scheduling with 10 skills. Turn a website URL, article, or launch into two weeks of posts for Instagram, Facebook, LinkedIn, TikTok, YouTube, X (Twitter), Threads, Pinterest, Bluesky, Snapchat, Reddit, and Mastodon. Write captions, threads, Reels and Shorts scripts, and carousels. Build a social scheduling calendar, export a review-ready CSV, and track clicks, signups, and sales.

Other plugins

Frontend Design

Frontend design skill for UI/UX implementation

Superpowers

Core skills library for Claude Code: TDD, debugging, collaboration patterns, and proven techniques

Code Review

Automated code review for pull requests using multiple specialized agents with confidence-based scoring

Context7

Upstash Context7 MCP server for up-to-date documentation lookup. Connects to Context7's hosted remote MCP server (https://mcp.context7.com/mcp) — no local Node.js or npx required — to pull version-specific documentation and code examples directly from source repositories into your LLM context. Authenticate with Context7 when prompted.

Code Simplifier

Agent that simplifies and refines code for clarity, consistency, and maintainability while preserving functionality

Playwright

Browser automation and end-to-end testing MCP server by Microsoft. Enables Claude to interact with web pages, take screenshots, fill forms, click elements, and perform automated browser testing workflows.