Social Posts Skills - Automations.app

15 platform-neutral Agent Skills for organic social post briefs, hooks, copy variants, carousel storyboards, short-video captions, threads, repurposing, calendars, accessibility, community drafts, UGC rights, analytics, experiments, link and CTA review, and editorial approval. Instruction-only; no built-in network client or telemetry.

Add to Claude
(opens in new tab)

What’s included

  • social-accessibility-reviewReview organic post copy, visual briefs and captions for clear, inclusive, understandable content and provide actionable corrections.
  • social-carousel-storyboardTurn a coherent concept into an accessible multi-card organic social carousel with a narrative, slide copy, layout notes and handoff.
  • social-community-reply-draftsTriage supplied comments and draft respectful human-reviewed public replies or private follow-up suggestions without sending or moderating content.
  • social-content-calendarDevelop a realistic organic social editorial calendar and approval workflow based on themes, production capacity and known goals.
  • social-editorial-experimentDesign a practical organic social content experiment with one controllable editorial variable, outcome contract and honest interpretation limits.
  • social-link-cta-reviewAssess whether organic post copy, link intent, destination and tracking plan support a clear honest next action.
View all plugins

Notion

Auto-connect

Connect your Notion workspace to search, update, and power workflows across tools

Add Notion in Claude (opens in new tab)

Zoom for Claude

Auto-connect

Search, recap, and act on your Zoom meetings

Add Zoom for Claude in Claude (opens in new tab)

Google Drive

Search, read, and upload files instantly

Add Google Drive in Claude (opens in new tab)

Microsoft 365

Access SharePoint, OneDrive, Outlook, and Teams directly in Claude

Add Microsoft 365 in Claude (opens in new tab)

Slack

Auto-connect

Send messages, create canvases, and fetch Slack data

Add Slack in Claude (opens in new tab)

Atlassian

Auto-connect

Search, read and update Jira, Confluence, Bitbucket, Loom and other Atlassian apps with your existing Atlassian permissions.

Add Atlassian in Claude (opens in new tab)