Socialinsider

Social media analytics for Instagram, Facebook, TikTok, YouTube, LinkedIn and X. Pull live engagement, reach and follower data from your Socialinsider account, then have Claude audit profiles, benchmark competitors and recap campaigns.

Other plugins

Frontend Design

Frontend design skill for UI/UX implementation

Superpowers

Core skills library for Claude Code: TDD, debugging, collaboration patterns, and proven techniques

Code Review

Automated code review for pull requests using multiple specialized agents with confidence-based scoring

Context7

Upstash Context7 MCP server for up-to-date documentation lookup. Connects to Context7's hosted remote MCP server (https://mcp.context7.com/mcp) — no local Node.js or npx required — to pull version-specific documentation and code examples directly from source repositories into your LLM context. Authenticate with Context7 when prompted.

Code Simplifier

Agent that simplifies and refines code for clarity, consistency, and maintainability while preserving functionality

Playwright

Browser automation and end-to-end testing MCP server by Microsoft. Enables Claude to interact with web pages, take screenshots, fill forms, click elements, and perform automated browser testing workflows.