Socket

Socket MCP server for scanning dependencies

Add to Claude
(opens in new tab)

__Secure your code by default.__

The Socket MCP server brings powerful, real-time dependency scanning directly into Claude. Instantly audit packages from npm, PyPI, Cargo, and more—right inside your chats—with zero setup. Built on the Model Context Protocol (MCP), this extension automatically evaluates packages for:

- Vulnerabilities and malware

- Supply chain risks

- Code quality and maintenance

- License compliance

With a single command, Claude will return detailed security scores (0–100) across five critical dimensions—helping you make informed decisions and avoid risky dependencies before they hit production.

Tools

  • depscore

Only use plugins from developers you trust. Anthropic does not control which tools developers make available and cannot verify that they will work as intended or that they won’t change.

View all plugins

Gmail

Draft replies, summarize threads, & search your inbox

By Google

Add Gmail in Claude (opens in new tab)

Google Calendar

Manage your schedule and coordinate meetings effortlessly

By Google

Add Google Calendar in Claude (opens in new tab)

Google Drive

Search, read, and upload files instantly

By Google

Add Google Drive in Claude (opens in new tab)

Shopping by Supraise

Shop Amazon, Walmart, Target, Best Buy and more in one place: compare prices, find gifts, and pay on Supraise.

By Supraise

Add Shopping by Supraise in Claude (opens in new tab)

Microsoft 365

Access SharePoint, OneDrive, Outlook, and Teams directly in Claude

By Anthropic

Add Microsoft 365 in Claude (opens in new tab)

Rampify

SEO and AI search visibility: site audits, keyword research, Search Console insights, and fix-ready specs for your codebase

By Rampify

Add Rampify in Claude (opens in new tab)