Softr

Build internal tools, workflows and databases all in one platform

Add to Claude
(opens in new tab)

Softr is an AI app builder that turns your data into apps, portals, and automations. This connector gives Claude direct access to your Softr workspace, so you can go from an idea to a working, published app in a single conversation.

Databases: create tables and the fields to match your project, structure and import records, and browse data sources you have already connected.

Applications: generate an app on top of your data, add and arrange pages and blocks, configure sign-up and login, set user groups and page permissions, and manage app users. Extend any page with a custom code block that Claude writes for you, with every version saved so you can roll back.

Workflows: build multi-step automations with triggers, actions, and branching logic, test each step against real data, and publish when it works.

Claude can preview the result and, when you ask it to, publish live. Everything it makes appears in Softr Studio exactly like work done by hand, so you and your team keep editing in the visual builder afterward - nothing is locked into the chat.

Day to day, Claude can also work with your data directly: search, filter, and aggregate records, and create or update them in bulk.

Every action runs with your own permissions, and you choose the access level per workspace when you connect: read-only, edit, or full access.

Tools

  • add_application_user
  • add_branch_node
  • add_node
  • aggregate_data
  • configure_application_email_sender
  • configure_application_sign_up
  • connect_vibe_coding_block_data_source
  • create_application
  • create_branch
  • create_database
  • create_field
  • create_page
  • create_record
  • create_records
  • create_table
  • create_vibe_coding_block
  • create_workflow
  • delete_database
  • delete_field
  • delete_node
  • delete_record
  • delete_records
  • delete_table
  • disconnect_vibe_coding_block_data_source

Only use plugins from developers you trust. Anthropic does not control which tools developers make available and cannot verify that they will work as intended or that they won’t change.

View all plugins

Atlassian

Auto-connect

Search, read and update Jira, Confluence, Bitbucket, Loom and other Atlassian apps with your existing Atlassian permissions.

By Atlassian

Add Atlassian in Claude (opens in new tab)

Linear

Auto-connect

Manage issues, projects & team workflows in Linear

By Linear (Linear Orbit, Inc.)

Add Linear in Claude (opens in new tab)

Wispr Flow

Auto-connect

Your meetings, notes, and tasks from Wispr Flow — now native context for Claude.

By Wispr Flow

Add Wispr Flow in Claude (opens in new tab)

Notion

Auto-connect

Connect your Notion workspace to search, update, and power workflows across tools

By Notion

Add Notion in Claude (opens in new tab)

Supabase

Auto-connect

Manage databases, authentication, and storage

By Supabase

Add Supabase in Claude (opens in new tab)

Vercel

Auto-connect

Analyze, debug, and manage projects and deployments

By Vercel

Add Vercel in Claude (opens in new tab)