Solidity Workbench

Solidity skills for coding agents. Solidity Storage Optimizer reduces what a contract pays for storage: fewer slots per record, and freed slots reused.

Add to Claude
(opens in new tab)

What’s included

storage-optimizerReduces the storage a Solidity contract pays for by packing struct fields into fewer 256-bit slots, quantizing uint256 values with uint-quantization-lib where exact packing is not enough, and reusing…Skill
View all plugins

Superpowers

Core skills library for Claude Code: TDD, debugging, collaboration patterns, and proven techniques

Add Superpowers in Claude (opens in new tab)

Supabase

Auto-connect

Manage databases, authentication, and storage

Add Supabase in Claude (opens in new tab)

Cloudflare

Build websites and applications, and manage your Cloudflare account

Add Cloudflare in Claude (opens in new tab)

Playwright

Browser automation and end-to-end testing MCP server by Microsoft. Enables Claude to interact with web pages, take screenshots, fill forms, click elements, and perform automated browser testing workflows.

Add Playwright in Claude (opens in new tab)

Atlassian

Auto-connect

Search, read and update Jira, Confluence, Bitbucket, Loom and other Atlassian apps with your existing Atlassian permissions.

Add Atlassian in Claude (opens in new tab)

Figma

Auto-connect

Generate diagrams and better code from Figma context

Add Figma in Claude (opens in new tab)