solstone

let Claude work from your solstone journal: the people, projects and conversations, kept on your own computer.

Add to Claude
(opens in new tab)

solstone is a personal journal platform. with this connector, Claude can work from your journal: look someone up before you meet them, catch up on a project, or find what was said in a conversation. ask Claude to remember something and it saves a note in your journal.

you choose what Claude can see, all of your journal or just parts of it. every request Claude makes shows up in your journal, and you can disconnect anytime.

you'll need the solstone journal on your mac, windows or linux computer, and solstone.me, a paid service that gives your journal an address Claude can reach. it relays what passes and can't read it. reach your journal another way? the setup guide on support.solstone.app covers both.

solstone is open source.

Tools

  • fetch
  • get_activity_sources
  • get_entity
  • get_transcript
  • get_week
  • list_activities
  • list_entities
  • list_facets
  • list_transcripts
  • recall_memory
  • save_memory
  • search
  • suggest_correction

Only use plugins from developers you trust. Anthropic does not control which tools developers make available and cannot verify that they will work as intended or that they won’t change.

View all plugins

Wispr Flow

Auto-connect

Your meetings, notes, and tasks from Wispr Flow — now native context for Claude.

Add Wispr Flow in Claude (opens in new tab)

Notion

Auto-connect

Connect your Notion workspace to search, update, and power workflows across tools

Add Notion in Claude (opens in new tab)

Atlassian

Auto-connect

Search, read and update Jira, Confluence, Bitbucket, Loom and other Atlassian apps with your existing Atlassian permissions.

Add Atlassian in Claude (opens in new tab)

HubSpot

Auto-connect

CRM context for every answer, insight, and action

Add HubSpot in Claude (opens in new tab)

Linear

Auto-connect

Manage issues, projects & team workflows in Linear

Add Linear in Claude (opens in new tab)

Granola

Auto-connect

The AI notepad for meetings, now in Claude. Ask about your notes, transcripts and meeting context.

Add Granola in Claude (opens in new tab)