Solve Intelligence

Search, draft, and chart patents

Add to Claude
(opens in new tab)

Connect to Solve Intelligence for patent workflows directly in Claude. Search across patent and non-patent literature, legal texts and case law, SEP technical standards, and the open web. Ask Claude to find prior art or infringing products, conduct legal research, map claims to standards, and analyse or draft patent documents.

Tools

  • search_patents
  • get_patent_content
  • search_npl
  • lookup_patent_search_entities
  • list_patent_law_and_standards
  • read_patent_law_and_standard
  • search_patent_law_and_standards
  • grep_patent_law_and_standards
  • get_patent_search_guidance

Only use plugins from developers you trust. Anthropic does not control which tools developers make available and cannot verify that they will work as intended or that they won’t change.

View all plugins

Vercel

Auto-connect

Analyze, debug, and manage projects and deployments

By Vercel

Add Vercel in Claude (opens in new tab)

PubMed

Search biomedical literature from PubMed

By Anthropic

Add PubMed in Claude (opens in new tab)

Firecrawl

Search and extract web data

By Firecrawl

Add Firecrawl in Claude (opens in new tab)

Context7

Up-to-date docs for LLMs and AI code editors

By Context7

Add Context7 in Claude (opens in new tab)

Stripe

Payment processing and financial infrastructure tools

By Stripe

Add Stripe in Claude (opens in new tab)

Consensus

Explore scientific research

By Consensus

Add Consensus in Claude (opens in new tab)