SonarQube

Automatically enforce SonarQube code quality and security in the agent coding loop.

  • Install in
  • Made bySonarSource
  • Plugin sourceView source
  • Installs6,433

SonarQube uses multi-layered analysis, built on deterministic verification and complemented by AI-powered capabilities. This allows Sonar to enforce organizational standards consistently, repeatedly, and automatically. The SonarQube plugin applies the same quality standards already governing developer-written code to every line of code Claude produces — 7,500+ rules, secrets scanning, agentic analysis, and quality gates across 40+ languages. With Agentic Analysis enabled, PostToolUse hooks run SonarQube analysis after every file edit, catching issues the moment they're introduced — not after a CI pipeline or pull request. Every file Claude reads and every prompt you enter is automatically scanned for 450+ secrets patterns before content reaches the LLM context window, preventing secrets from ever leaking to the model. Slash commands give you on-demand access to quality gate status, open issues, coverage, duplication metrics, and dependency risks without leaving the terminal.‍

‍The Plugin includes: SonarQube CLI, MCP Server, skills, hooks, slash commands, and secrets scanning. Coverage spans code smells, duplication, complexity, SAST, and secrets detection across 40+ languages.

‍‍How to use: Run /sonarqube:integrate after installation to walk through setup — CLI installation, authentication, and wiring up the MCP Server and hooks. From there, use slash commands like /sonarqube:quality-gate to check quality gates or interact naturally with prompts like "analyze my code for issues," "show open SonarQube findings," or "check my coverage." With Agentic Analysis enabled, verification happens automatically after each edit with no manual invocation required.‍

Prerequisites: Requires a SonarQube instance (Server, Cloud, or Community Build). Agentic Analysis requires SonarQube Cloud with those features enabled in your organization’s admin settings.

Other plugins

Frontend Design

Frontend design skill for UI/UX implementation

Superpowers

Core skills library for Claude Code: TDD, debugging, collaboration patterns, and proven techniques

Code Review

Automated code review for pull requests using multiple specialized agents with confidence-based scoring

Context7

Upstash Context7 MCP server for up-to-date documentation lookup. Connects to Context7's hosted remote MCP server (https://mcp.context7.com/mcp) — no local Node.js or npx required — to pull version-specific documentation and code examples directly from source repositories into your LLM context. Authenticate with Context7 when prompted.

Code Simplifier

Agent that simplifies and refines code for clarity, consistency, and maintainability while preserving functionality

Playwright

Browser automation and end-to-end testing MCP server by Microsoft. Enables Claude to interact with web pages, take screenshots, fill forms, click elements, and perform automated browser testing workflows.