SonarQube Agent Plugins

Integrate SonarQube code quality and security analysis into Claude Code: namespaced slash commands, a guided skill to...

  • Install in
  • Plugin source View source
  • Installs 1,170

Integrate SonarQube code quality and security analysis into Claude Code: namespaced slash commands, a guided skill to setup the SonarQube CLI, and a startup check for CLI wiring. MCP server registration and secrets-scanning hooks are installed by the SonarQube CLI as part of setup.

Other plugins

Frontend Design

Frontend design skill for UI/UX implementation

Superpowers

Core skills library for Claude Code: TDD, debugging, collaboration patterns, and proven techniques

Code Review

Automated code review for pull requests using multiple specialized agents with confidence-based scoring

Context7

Upstash Context7 MCP server for up-to-date documentation lookup. Connects to Context7's hosted remote MCP server (https://mcp.context7.com/mcp) — no local Node.js or npx required — to pull version-specific documentation and code examples directly from source repositories into your LLM context. Authenticate with Context7 when prompted.

Code Simplifier

Agent that simplifies and refines code for clarity, consistency, and maintainability while preserving functionality

Playwright

Browser automation and end-to-end testing MCP server by Microsoft. Enables Claude to interact with web pages, take screenshots, fill forms, click elements, and perform automated browser testing workflows.