Sonatype Guide

Sonatype Guide MCP server for software supply chain intelligence and dependency security analysis. Scan dependencies for vulnerabilities, get version recommendations, and check component quality metrics.

  • Install in
  • Plugin source View source
  • Installs 7,484

Sonatype Guide connects Claude Code to Sonatype's software supply chain intelligence platform via MCP. It lets you scan your project's dependencies for known vulnerabilities, get secure version recommendations, and evaluate open-source components based on security, licensing, and quality metrics — all without leaving your editor.

The plugin connects to Sonatype's hosted MCP server, providing access to their comprehensive component database. It authenticates using an API token from guide.sonatype.com, set via the SONATYPE_GUIDE_TOKEN environment variable.

How to use: After installing and setting your API token, try prompts like: "What vulnerabilities exist in log4j 2.14.0?", "Scan my package.json for vulnerable dependencies", "What's the most secure version of lodash?", or "Evaluate the quality and licensing of this npm package".

Other plugins

Frontend Design

Frontend design skill for UI/UX implementation

Superpowers

Core skills library for Claude Code: TDD, debugging, collaboration patterns, and proven techniques

Code Review

Automated code review for pull requests using multiple specialized agents with confidence-based scoring

Context7

Upstash Context7 MCP server for up-to-date documentation lookup. Connects to Context7's hosted remote MCP server (https://mcp.context7.com/mcp) — no local Node.js or npx required — to pull version-specific documentation and code examples directly from source repositories into your LLM context. Authenticate with Context7 when prompted.

Code Simplifier

Agent that simplifies and refines code for clarity, consistency, and maintainability while preserving functionality

Playwright

Browser automation and end-to-end testing MCP server by Microsoft. Enables Claude to interact with web pages, take screenshots, fill forms, click elements, and perform automated browser testing workflows.