Song Generator

Vocal arranger: mix the person's own voice recording with their accompaniment audio, adjusting levels, saved in your MegaScenes library. It does not create speech or music from a prompt.

Add to Claude
(opens in new tab)
  • Developer tierVerified plugins come from developers whose identity Anthropic has verified. Learn more. Verified
  • Made by MegaScenes

What’s included

  • Song Generator MegascenesConnects to megascenes.com

  • vocal-accompaniment-megascenesUse when the person wants to mix their own voice recording with accompaniment audio and adjust levels: create the finished file with MegaScenes and give them its file link.
View all plugins

Canva

Auto-connect

Search, create, autofill, and export Canva designs

Add Canva in Claude (opens in new tab)

Figma

Auto-connect

Generate diagrams and better code from Figma context

Add Figma in Claude (opens in new tab)

Frontend Design

Frontend design skill for UI/UX implementation

Add Frontend Design in Claude (opens in new tab)

vidIQ

Research and create for YouTube, Instagram & TikTok

Add vidIQ in Claude (opens in new tab)

Adobe

Design, combine, and edit with Adobe pro tools

Add Adobe in Claude (opens in new tab)

Spotify

Music and podcast recommendations, just for you.

Add Spotify in Claude (opens in new tab)