Sonos

Control your Sonos system

Add to Claude
(opens in new tab)

Control your Sonos system directly from Claude. Play music and radio from your connected music services, or your Sonos favorites and Sonos playlists. Group and ungroup rooms for synchronized multi-room listening, move the music from one room to another, and see what's playing anywhere in your home. Set volume and mute on a speaker or group.

All you need to enjoy Sonos, without leaving the conversation.

Tools

  • add_players_to_group
  • adjust_group_volume
  • adjust_player_volume
  • get_group_volume
  • get_households_and_groups_and_players
  • get_night_sound_and_speech_enhancement
  • get_now_playing
  • get_player_volume
  • get_registered_music_services
  • get_shuffle_repeat_crossfade
  • get_sonos_favorites
  • get_sonos_playlists
  • move_audio_to_players
  • pause
  • play_album
  • play_artist
  • play_player_line_in
  • play_playlist
  • play_radio
  • play_sonos_favorite
  • play_sonos_playlist
  • play_station
  • play_track
  • remove_players_from_group

Only use plugins from developers you trust. Anthropic does not control which tools developers make available and cannot verify that they will work as intended or that they won’t change.

View all plugins

Spotify

Music and podcast recommendations, just for you.

By Spotify

Add Spotify in Claude (opens in new tab)

Splice

Search Splice's sounds catalog, build stacks & more!

By Splice

Add Splice in Claude (opens in new tab)

Play Sheet Music

Ask Claude to generate and play some sheet music for you with a visual component

By Model Context Protocol Community

Add Play Sheet Music in Claude (opens in new tab)

Melon

Browse music charts & your personalized music picks

By Kakao Entertainment

Add Melon in Claude (opens in new tab)

Descript

Transcribe, edit, clean up, and clip videos and podcasts

By Descript

Add Descript in Claude (opens in new tab)

beehiiv

Connect your beehiiv workspace to draft, design, analyze, and more.

By beehiiv

Add beehiiv in Claude (opens in new tab)