Sosa Governor

SOSA (Supervised, Orchestrated, Secured, Agents) governance for Claude Code — classifies MCP tool calls by impact level, enforces approval gates for high-impact actions, tracks token budgets, and maintains audit logs.

Add to Claude
(opens in new tab)

What’s included

  • sosa-governorSOSA Governor for on-demand governance audits, compliance checks, and reporting. Use this skill when the user says "run SOSA audit", "check compliance", "show trust scores", "SOSA report", "governance…

  • PostToolUseRuns after a tool call
  • PreToolUseRuns before a tool call
  • SessionStartRuns when a session starts
View all plugins

Superpowers

Core skills library for Claude Code: TDD, debugging, collaboration patterns, and proven techniques

Add Superpowers in Claude (opens in new tab)

Supabase

Auto-connect

Manage databases, authentication, and storage

Add Supabase in Claude (opens in new tab)

ElevenLabs

Manage your ElevenAgents voice agents in your chat

Add ElevenLabs in Claude (opens in new tab)

Vercel

Auto-connect

Analyze, debug, and manage projects and deployments

Add Vercel in Claude (opens in new tab)

monday.com

Auto-connect

monday.com project management & CRM for projects, tasks, portfolios, boards, workflows, milestones, dependencies, forms, dashboards, cross-project portfolio status, and critical paths.

Add monday.com in Claude (opens in new tab)

Datadog

Auto-connect

Debug and resolve issues using Datadog telemetry

Add Datadog in Claude (opens in new tab)