Sourcegraph

Use Sourcegraph MCP from Claude Code for code search, navigation, history, and Deep Search.

  • Install in
  • Plugin source View source
  • Installs 13,515

Search, navigate, and understand code across all your repositories directly from Claude Code. This plugin connects to your Sourcegraph instance via MCP, giving you access to semantic search, keyword/regex search, commit and diff history, symbol navigation, reference tracing, and Sourcegraph's Deep Search — all without leaving your terminal.

With twelve integrated tools spanning search, code navigation, and analysis, you can explore unfamiliar codebases, trace how symbols are used across repositories, investigate incidents through commit history, audit code for security patterns, and assess the impact of refactors before making changes.

How to use: Set your SOURCEGRAPH_ENDPOINT and SOURCEGRAPH_ACCESS_TOKEN environment variables, then try these commands and prompts:

/sourcegraph:sg-search — Run a Sourcegraph search using natural language or keyword syntax (e.g., "find all callers of parseConfig across our Go services").
/sourcegraph:sg-file — Retrieve and summarize a file from any repository, highlighting key symbols and suggesting related files to explore.
"Search for all uses of the deprecated handleAuth function and show me which repos still depend on it."
"Find recent commits that modified database migration files across all backend repos."
"Trace where the UserSession type is defined and list every file that references it."

Other plugins

Frontend Design

Frontend design skill for UI/UX implementation

Superpowers

Core skills library for Claude Code: TDD, debugging, collaboration patterns, and proven techniques

Code Review

Automated code review for pull requests using multiple specialized agents with confidence-based scoring

Context7

Upstash Context7 MCP server for up-to-date documentation lookup. Connects to Context7's hosted remote MCP server (https://mcp.context7.com/mcp) — no local Node.js or npx required — to pull version-specific documentation and code examples directly from source repositories into your LLM context. Authenticate with Context7 when prompted.

Code Simplifier

Agent that simplifies and refines code for clarity, consistency, and maintainability while preserving functionality

Playwright

Browser automation and end-to-end testing MCP server by Microsoft. Enables Claude to interact with web pages, take screenshots, fill forms, click elements, and perform automated browser testing workflows.