Sourcegraph

Give Claude full enterprise-scale codebase context.

Add to Claude
(opens in new tab)

Connect Claude to Sourcegraph's powerful code intelligence APIs - enabling semantic code search, symbol lookup, file retrieval, and repository navigation across your entire codebase, including private and multi-repo setups.

Tools

  • commit_search
  • compare_revisions
  • deepsearch
  • deepsearch_read
  • diff_search
  • find_references
  • get_contributor_repos
  • go_to_definition
  • keyword_search
  • list_files
  • list_repos
  • nls_search
  • read_file

Only use plugins from developers you trust. Anthropic does not control which tools developers make available and cannot verify that they will work as intended or that they won’t change.

View all plugins

Superpowers

Core skills library for Claude Code: TDD, debugging, collaboration patterns, and proven techniques

Add Superpowers in Claude (opens in new tab)

Supabase

Auto-connect

Manage databases, authentication, and storage

Add Supabase in Claude (opens in new tab)

Playwright

Browser automation and end-to-end testing MCP server by Microsoft. Enables Claude to interact with web pages, take screenshots, fill forms, click elements, and perform automated browser testing workflows.

Add Playwright in Claude (opens in new tab)

Cloudflare

Build websites and applications, and manage your Cloudflare account

Add Cloudflare in Claude (opens in new tab)

Atlassian

Auto-connect

Search, read and update Jira, Confluence, Bitbucket, Loom and other Atlassian apps with your existing Atlassian permissions.

Add Atlassian in Claude (opens in new tab)

Figma

Auto-connect

Generate diagrams and better code from Figma context

Add Figma in Claude (opens in new tab)