S&P Global

S&P Global - Financial data and analytics skills including company tearsheets, earnings previews, and transaction summaries

Add to Claude
(opens in new tab)

Plugin skills include company tear sheets, industry transaction summaries, and earnings call previews, with more coming soon. Built for financial professionals who need institutional-grade research and analysis, grounded in the data that moves markets.

Generate a company tear sheet on demand:
"Make a corporate development tear sheet on BNY Mellon" — a cleanly formatted document with financials, peer comps, fit analysis, and integration considerations, sourced from S&P Capital IQ.

Industry deal flow digest:
"What deals closed in AI/ML this month?" — a single-slide .pptx summarizing recent funding rounds activity across the sector, with key takeaways, sourced from S&P Capital IQ.

Preview earnings before they release:
"Prep me for Salesforce's Q3 earnings" — a research report covering recent performance, competitor landscape, consensus estimates, and key themes to watch, sourced from S&P Capital IQ.

What’s included

  • SpglobalConnects to kfinance.kensho.com

  • earnings-preview-singleGenerate a concise 4-5 page equity research earnings preview for a single company. Analyzes the most recent earnings transcript, competitor landscape, valuation, and recent news to produce a professio…
  • funding-digestGenerate a polished one-page PowerPoint slide summarizing key takeaways from recent funding rounds and notable capital markets activity across a user's watched sectors or companies. Use this skill whe…
  • tear-sheetGenerate professional company tear sheets using S&P Capital IQ data via the Kensho LLM-ready API MCP server. Use this skill whenever the user asks for a tear sheet, company one-pager, company profile,…
View all plugins

Stripe

Payment processing and financial infrastructure tools

Add Stripe in Claude (opens in new tab)

Retiring January 2027. Send QuickBooks invoices, estimates, payment links; get reports, bills, customers, leads, payroll, benchmarks and loans. Move to Intuit QuickBooks to keep working in Claude.

Add [Retiring] Intuit QuickBooks in Claude (opens in new tab)

Vercel

Auto-connect

Analyze, debug, and manage projects and deployments

Add Vercel in Claude (opens in new tab)

Context7

Up-to-date docs for LLMs and AI code editors

Add Context7 in Claude (opens in new tab)

Small Business

Pre-built small business workflows to help you run and grow your business. Supports a majority of the tools you already use. You approve every step that touches money or customers. Install and then ask Claude to help you get onboarded.

Add Small Business in Claude (opens in new tab)

Equibles

Stock research on live market data: prices, options, financials, filings with line citations, earnings calls, 13F and insider ownership, screens and valuations, every figure dated and sourced.

Add Equibles in Claude (opens in new tab)