Spacefast

Build and share your AI work

Add to Claude
(opens in new tab)

Turn an idea into a website, dashboard, report, or small web tool you can share. Build it in your conversation, or bring something you already made, and publish it with Spacefast.

Keep improving it through chat. Change the content or design, share a preview, choose who can open it, connect your own domain, or restore an earlier version.

Connect your Spacefast account to publish and manage your team’s Spaces.

Tools

  • abandonSpaceTagRevision
  • abandonTeamTagRevision
  • acceptSpaceTransfer
  • acceptTeamInvitation
  • acknowledgeSpaceContentSync
  • addSpaceCustomDomain
  • addSpaceLabel
  • addSubTeamMember
  • analyzeSpaceSourceConnection
  • applyDomainDnsRecordBatch
  • applySpaceRuntimeChanges
  • applySpaceTagConfig
  • applyTeamTagConfig
  • approveSpaceAccessRequest
  • approveSpaceTagRevision
  • approveTeamTagRevision
  • archiveSpace
  • askDocs
  • attachDomainDnsProviderZone
  • cancelBuild
  • cancelSpaceTransfer
  • checkDomainAvailabilityBatch
  • checkSpaceGrantAccess
  • choose_space

Only use plugins from developers you trust. Anthropic does not control which tools developers make available and cannot verify that they will work as intended or that they won’t change.

View all plugins

Canva

Auto-connect

Search, create, autofill, and export Canva designs

By Canva

Add Canva in Claude (opens in new tab)

Atlassian

Auto-connect

Search, read and update Jira, Confluence, Bitbucket, Loom and other Atlassian apps with your existing Atlassian permissions.

By Atlassian

Add Atlassian in Claude (opens in new tab)

Figma

Auto-connect

Generate diagrams and better code from Figma context

By Figma

Add Figma in Claude (opens in new tab)

Linear

Auto-connect

Manage issues, projects & team workflows in Linear

By Linear (Linear Orbit, Inc.)

Add Linear in Claude (opens in new tab)

Adobe

Design, combine, and edit with Adobe pro tools

By Adobe Inc.

Add Adobe in Claude (opens in new tab)

Wispr Flow

Auto-connect

Your meetings, notes, and tasks from Wispr Flow — now native context for Claude.

By Wispr Flow

Add Wispr Flow in Claude (opens in new tab)