Spanner

Connect and interact with Spanner data using natural language.

Add to Claude
(opens in new tab)
  • Developer tierVerified plugins come from developers whose identity Anthropic has verified. Learn more. Verified
  • Install in
  • Categories Databases
  • Installs 241

Connect and interact with Spanner data using natural language.

What’s included

SpannerRuns on your computerConnector
View all plugins

Notion

Auto-connect

Connect your Notion workspace to search, update, and power workflows across tools

Add Notion in Claude (opens in new tab)

Supabase

Auto-connect

Manage databases, authentication, and storage

Add Supabase in Claude (opens in new tab)

Small Business

Pre-built small business workflows to help you run and grow your business. Supports a majority of the tools you already use. You approve every step that touches money or customers. Install and then ask Claude to help you get onboarded.

Add Small Business in Claude (opens in new tab)

Cloudflare

Build websites and applications, and manage your Cloudflare account

Add Cloudflare in Claude (opens in new tab)

Airtable

Bring your structured data to Claude

Add Airtable in Claude (opens in new tab)

Lovable

Auto-connect

Build, iterate, inspect, and deploy Lovable apps

Add Lovable in Claude (opens in new tab)