Spara

Build the agents that run your GTM.

Add to Claude
(opens in new tab)

Spara is the platform for agent-led growth. GTM teams, from high-growth startups to the Fortune 500, win more revenue by putting AI agents to work across the full sales cycle, while their reps stay focused on the deals that need them. Spara agents talk directly to buyers across chat, phone, email, and text: engaging and qualifying every website visitor, running interactive AI product demos, reactivating dormant leads, following up after events, and handling customer onboarding.

Tools

  • analyze
  • askQuestion
  • create_agent_folder
  • create_channel
  • getPage
  • get_agent_config
  • get_channel
  • get_conversations
  • get_lead
  • list_agents
  • list_channels
  • list_conversations
  • list_crm_fields
  • list_data_model_fields
  • list_leads
  • list_product_demo_features
  • list_voices
  • propose_instruction_edit
  • searchDocumentation
  • submit_feedback
  • update_channel

Only use plugins from developers you trust. Anthropic does not control which tools developers make available and cannot verify that they will work as intended or that they won’t change.

View all plugins

Google Cloud BigQuery

BigQuery: Advanced analytical insights for agents

By Google

Add Google Cloud BigQuery in Claude (opens in new tab)

Notion

Auto-connect

Connect your Notion workspace to search, update, and power workflows across tools

By Notion

Add Notion in Claude (opens in new tab)

Supabase

Auto-connect

Manage databases, authentication, and storage

By Supabase

Add Supabase in Claude (opens in new tab)

HubSpot

Auto-connect

CRM context for every answer, insight, and action

By HubSpot

Add HubSpot in Claude (opens in new tab)

Schedule posts, analyze, and manage social media with AI

By Metricool

Add Metricool Social Media Management in Claude (opens in new tab)

Windsor.ai

Instagram, Meta Ads, Google Ads, Google Analytics, Google Search Console, Google Business Profile, YouTube, TikTok, LinkedIn & 350+ sources. Report on them and manage ads and posts.

By Windsor.ai

Add Windsor.ai in Claude (opens in new tab)