Spark

Connect Claude to your inbox — read, draft, triage, and act on email, calendars, meetings, and contacts.

Add to Claude
(opens in new tab)

Connect Claude to Spark on macOS or Windows to give your agent access to your emails. Ask about your inbox, then let Claude do the work — read threads, organize your inbox, and draft replies without leaving the conversation.

Tools are discovered dynamically when Spark Desktop is running, so Claude always sees what’s actually available.

Key Features:

• **Connect any account** — Give Claude access to any Spark email account, including Gmail, Outlook, Exchange, iCloud, Yahoo, and IMAP.

• **Read and search your workspace** — Browse and search emails, list folders, read full threads with bodies and attachments, look up contacts, and review meeting transcripts.

• **Check schedules and availability** — Look up calendar events and find mutual availability with teammates.

• **Manage your calendar** — Create, update, delete, and RSVP to events, and invite or remove attendees (send access).

• **Compose, send, and share drafts** — Create new emails, replies, and forwards (with attachments or from saved templates), send them now or schedule them for later, and share them with teammates for review.

• **Triage conversations** — Archive, pin, snooze, move, label, mark as done, share with the team, and assign or delegate messages.

• **Organize and manage** — Reclassify smart categories and manage contacts (block/accept, set category, mark important/primary, toggle auto-summary).

• **Collaborate in context** — Post team chat comments on shared threads.

**Access and Permissions**: Each account and shared inbox has its own access level — read-only, triage, or send — configurable in Spark Desktop > Settings > AI Agents. Write access (drafting, triage, and contact management) and send access (sending drafts and managing calendar events) are only available where you’ve enabled them.

Tools

  • accounts
  • folders
  • emails
  • search
  • thread
  • attachment
  • events
  • event
  • availability
  • contacts
  • team
  • meetings
  • meeting
  • templates
  • template
  • draft
  • comment
  • action
  • contact-action

Only use plugins from developers you trust. Anthropic does not control which tools developers make available and cannot verify that they will work as intended or that they won’t change.

View all plugins

Google Drive

Search, read, and upload files instantly

Add Google Drive in Claude (opens in new tab)

Gmail

Draft replies, summarize threads, & search your inbox

Add Gmail in Claude (opens in new tab)

Google Calendar

Manage your schedule and coordinate meetings effortlessly

Add Google Calendar in Claude (opens in new tab)

Microsoft 365

Access SharePoint, OneDrive, Outlook, and Teams directly in Claude

Add Microsoft 365 in Claude (opens in new tab)

Canva

Auto-connect

Search, create, autofill, and export Canva designs

Add Canva in Claude (opens in new tab)

Slack

Auto-connect

Send messages, create canvases, and fetch Slack data

Add Slack in Claude (opens in new tab)