spArxx.io | Zero-Knowledge Blockchain Timestamping

Prove you made it first. Timestamp your creative work on the blockchain via Claude or any MCP-enabled AI agent.

Add to Claude
(opens in new tab)

A tool for human creators to register and protect what they brought into existence. Your file is never uploaded, watermarked, or altered. Our process is zero-knowledge by design, only your file's cryptographic fingerprint ever reaches spArxx.io. What comes back is a timestamp: your independently verifiable record of having registered it first. The contents of your files remain private to you.

Built on MCP (the same open standard Claude uses for secure, authenticated tool access), the spArxx.io connector lets your AI register timestamps, check your balance, retrieve receipts, and verify blockchain anchors ... all mid-conversation, no app-switching. Every timestamp anchors to the Polygon blockchain, independently verifiable forever after ... no trust in spArxx.io required beyond the public chain itself.

spArxx.io is built for human creators, and that shows up in how it's provisioned, not just in its purpose: connecting gets your AI access to the tools, but a human still provisions the account behind the connection. This is deliberate, since this registration only means something with a human behind it.

Priced to use: agentic timestamps run at 20 spArks (~$0.20) ... the lowest rate on the platform.

Tools

  • create_timestamp
  • get_balance
  • get_evidence
  • get_pricing
  • list_evidence
  • verify_certificate

Only use plugins from developers you trust. Anthropic does not control which tools developers make available and cannot verify that they will work as intended or that they won’t change.

View all plugins

Canva

Auto-connect

Search, create, autofill, and export Canva designs

By Canva

Add Canva in Claude (opens in new tab)

Atlassian

Auto-connect

Search, read and update Jira, Confluence, Bitbucket, Loom and other Atlassian apps with your existing Atlassian permissions.

By Atlassian

Add Atlassian in Claude (opens in new tab)

Figma

Auto-connect

Generate diagrams and better code from Figma context

By Figma

Add Figma in Claude (opens in new tab)

vidIQ

Research and create for YouTube, Instagram & TikTok

By vidIQ

Add vidIQ in Claude (opens in new tab)

Linear

Auto-connect

Manage issues, projects & team workflows in Linear

By Linear (Linear Orbit, Inc.)

Add Linear in Claude (opens in new tab)

Adobe

Design, combine, and edit with Adobe pro tools

By Adobe Inc.

Add Adobe in Claude (opens in new tab)