Speak AI

Search transcripts, summarize meetings, extract quotes, create clips, and manage Speak AI media through MCP.

  • Install in
  • Made by Speak AI
  • Plugin source View source
  • Installs 93

Search transcripts, summarize meetings, extract quotes, create clips, and manage Speak AI media through MCP.

Other plugins

Frontend Design

Frontend design skill for UI/UX implementation

Superpowers

Core skills library for Claude Code: TDD, debugging, collaboration patterns, and proven techniques

Code Review

Automated code review for pull requests using multiple specialized agents with confidence-based scoring

Context7

Upstash Context7 MCP server for up-to-date documentation lookup. Connects to Context7's hosted remote MCP server (https://mcp.context7.com/mcp) — no local Node.js or npx required — to pull version-specific documentation and code examples directly from source repositories into your LLM context. Authenticate with Context7 when prompted.

Code Simplifier

Agent that simplifies and refines code for clarity, consistency, and maintainability while preserving functionality

Playwright

Browser automation and end-to-end testing MCP server by Microsoft. Enables Claude to interact with web pages, take screenshots, fill forms, click elements, and perform automated browser testing workflows.