SpecSheriff

Spec-anchored development: the skills, the SpecSheriff guidelines and the SpecSheriff tools that hold a specification, its tests and its code to one another.

Add to Claude
(opens in new tab)

What’s included

  • SpecsheriffRuns on your computer

  • specThe guidelines that say how this project's specification is kept and implemented. Load this skill before writing or changing a node of the specification, before writing or changing code or a test that…
  • spec-adoptTurning a project's existing documents — a specification, requirements, design notes — into nodes of the specification, and binding its existing code and tests to the rules with SpecTags. Use when a p…
  • spec-doctorChecking a repository's setup for SpecSheriff and going over its instruction files for agents with the user. Use when the user suspects that the SpecSheriff tools no longer check the repository, or wh…
  • spec-initSetting a repository up for SpecSheriff — its git hooks, the plugin declared for every clone, its settings and its own guidelines naming the owner. Use when a project takes up the method, before anyth…
  • spec-removeTaking SpecSheriff out of a repository, the reverse of spec-init — its git hooks, the plugin declared for every clone and its settings — leaving its specification as it is. Use when a project is to st…
  • spec-reviewHow to work on the specification with its owners — drafting a node, showing it and getting it approved, one node at a time. Use whenever a node is drafted or changed, whenever a node is shown to an ow…
  • spec-settingsShowing and changing the settings that only an owner of the specification changes — its approval status, its strict flag and the extensions of the guidelines that the project has chosen. Use when an o…

  • PostToolUseRuns after a tool call
  • PreToolUseRuns before a tool call
  • SessionStartRuns when a session starts
View all plugins

Superpowers

Core skills library for Claude Code: TDD, debugging, collaboration patterns, and proven techniques

Add Superpowers in Claude (opens in new tab)

Supabase

Auto-connect

Manage databases, authentication, and storage

Add Supabase in Claude (opens in new tab)

Vercel

Auto-connect

Analyze, debug, and manage projects and deployments

Add Vercel in Claude (opens in new tab)

Context7

Up-to-date docs for LLMs and AI code editors

Add Context7 in Claude (opens in new tab)

Cloudflare

Build websites and applications, and manage your Cloudflare account

Add Cloudflare in Claude (opens in new tab)

Playwright

Browser automation and end-to-end testing MCP server by Microsoft. Enables Claude to interact with web pages, take screenshots, fill forms, click elements, and perform automated browser testing workflows.

Add Playwright in Claude (opens in new tab)