Specter

Company discovery & research

Add to Claude
(opens in new tab)

Discover and research companies, founders, and investors with Specter’s proprietary data and live signals, directly in Claude. Find your next investment, identify promising hires, or build a targeted prospect list.

Spot founders building in stealth, fast-growing companies, and emerging investor interest. Explore funding histories, talent moves, revenue and valuation estimates, and competitors. See your team’s connections to the people behind a business and find warm introduction paths through network tracking.

Describe what you’re looking for in plain English. Find contact details, build lists of companies and people, and revisit saved searches to discover new matches, all within your conversation.

Tools

  • create_list
  • create_saved_search
  • delete_list
  • delete_saved_search
  • find_company
  • find_investor
  • find_person
  • get_company_acquisitions
  • get_company_competitors
  • get_company_funding_rounds
  • get_company_intelligence
  • get_company_investor_interest_signals
  • get_company_ipos
  • get_company_latest_revenue
  • get_company_latest_valuation
  • get_company_news_signals
  • get_company_profile
  • get_entity_memberships
  • get_investor_funding_rounds
  • get_investor_interest_signals
  • get_investor_profile
  • get_list_items
  • get_lists
  • get_person_email

Only use plugins from developers you trust. Anthropic does not control which tools developers make available and cannot verify that they will work as intended or that they won’t change.

View all plugins

Intuit QuickBooks

Categorize bank transactions, reconcile accounts, send invoices, and run reports with QuickBooks in Claude.

By Intuit QuickBooks

Add Intuit QuickBooks in Claude (opens in new tab)

Intuit Accountant Suite

Beta

Categorize, reconcile, close and report on QuickBooks client books, built for accounting and bookkeeping firms.

By Intuit QuickBooks

Add Intuit Accountant Suite in Claude (opens in new tab)

Pennylane

Ask Claude about your Pennylane data: invoices, bank transactions, ledger, financial statements and VAT, read-only.

By Pennylane

Add Pennylane in Claude (opens in new tab)

AnythingMCP

Connect Claude to SAP, weclapp, DATEV, Odoo, Etsy, Shopware, Billbee, Sendcloud, Deutsche Bahn, Telegram, Bundesbank & 180+ business APIs — or turn any REST, SOAP, GraphQL or SQL API into MCP tools.

By helpcode.ai

Add AnythingMCP in Claude (opens in new tab)

Gemini

Connect AI assistants to live crypto markets, prediction markets, your trading accounts, all through our secure read-only plugin

By Gemini Space Station, LLC

Add Gemini in Claude (opens in new tab)

etoro

etoro. Where Our Collective Intelligence Meets Your Claude

By etoro

Add etoro in Claude (opens in new tab)