Speeda

Bring Speeda's trusted business intelligence into your AI apps and tools: standardized company financials, industry reports, expert insights, and startup data.

Add to Claude
(opens in new tab)

The Speeda connector brings Speeda's trusted business intelligence on companies, industries, and markets directly into your AI apps and tools. Access standardized company financials, analyst-written industry and trend reports, expert insights, and primary disclosures such as securities reports and timely disclosures, with new data and features added continuously.

Tools

  • bulk_lookup_companies
  • bulk_lookup_kpis
  • fetch_company_report
  • fetch_insights
  • fetch_kpis_by_single_company
  • fetch_single_company
  • fetch_single_insight
  • fetch_single_report
  • get_as_reported_financial_statements
  • get_business_segments
  • get_company
  • get_company_financial_indicators
  • get_company_financial_reports
  • get_company_industries
  • get_company_issue_by_id
  • get_company_issues
  • get_daily_quotes
  • get_element_value
  • get_financial_results_briefing_long_summary
  • get_flash_earnings_report_content
  • get_industry
  • get_industry_report
  • get_industry_segments
  • get_integrated_report_long_summary

Only use plugins from developers you trust. Anthropic does not control which tools developers make available and cannot verify that they will work as intended or that they won’t change.

View all plugins

Stripe

Payment processing and financial infrastructure tools

By Stripe

Add Stripe in Claude (opens in new tab)

Retiring January 2027. Send QuickBooks invoices, estimates, payment links; get reports, bills, customers, leads, payroll, benchmarks and loans. Move to Intuit QuickBooks to keep working in Claude.

By Intuit QuickBooks

Add [Retiring] Intuit QuickBooks in Claude (opens in new tab)

Xero

Access your Xero financials from any conversation

By Xero Limited

Add Xero in Claude (opens in new tab)

Hostinger Connector

Manage your Hostinger services via Claude — deploy websites, launch eCommerce stores, configure domains and DNS, control VPS servers, run email marketing campaigns, and manage your subscriptions.

By Hostinger

Add Hostinger Connector in Claude (opens in new tab)

Interactive Brokers (IBKR)

Trade, invest, analyze, and manage global markets

By Interactive Brokers

Add Interactive Brokers (IBKR) in Claude (opens in new tab)

NetSuite

Connect Claude to NetSuite data for analysis & insights

By Oracle NetSuite

Add NetSuite in Claude (opens in new tab)