Speko

Make phone calls, transcribe audio, and narrate text.

Add to Claude
(opens in new tab)

Speko is a voice AI platform: voice agents that make and take phone calls, with one API across 73 text-to-speech, 54 speech-to-text and 20 speech-to-speech models.

Connect it and Claude can make phone calls, transcribe audio, and narrate text. Say “Call this number and ask if they are open on Sunday” and Claude calls from a number on your Speko account, then brings back the transcript and recording. Paste a link and say “Transcribe this Dropbox recording with word timestamps”. Paste a script, pick one of 100+ voices, and get the audio file back. Claude can also build and test voice agents in a simulated conversation (no phone rings), buy a phone number after a short business declaration so an agent takes inbound calls, and turn a Vapi, Retell, LiveKit or Pipecat config into a Speko draft.

Sign in once with OAuth; Google or GitHub sign-up works in the flow. No API keys to paste.

Start by typing: “Narrate this paragraph in a calm voice.”

First prompts for the Use cases step:

1. Call this number and ask if they are open on Sunday.

2. Transcribe this Drive recording and give me word timestamps.

3. Narrate this paragraph in a calm voice and send me the audio file.

Tools

  • agent_access.oauth_grant.revoke
  • agent_access.overview
  • agents.apply_prompt_fix
  • agents.apply_stack_fix
  • agents.calls.list
  • agents.config_structure.get
  • agents.create
  • agents.delete
  • agents.deploy
  • agents.duplicate
  • agents.evals.character.set
  • agents.evals.create
  • agents.evals.delete
  • agents.evals.generate
  • agents.evals.list
  • agents.evals.run
  • agents.evals.runs.list
  • agents.evals.runs.suggest_fix
  • agents.evals.suggest_prompt_fix
  • agents.evals.trends.get
  • agents.evals.update
  • agents.get
  • agents.graph.get
  • agents.graph.replace

Only use plugins from developers you trust. Anthropic does not control which tools developers make available and cannot verify that they will work as intended or that they won’t change.

View all plugins

ElevenLabs

Manage your ElevenAgents voice agents in your chat

By ElevenLabs

Add ElevenLabs in Claude (opens in new tab)

monday.com

Auto-connect

monday.com project management & CRM for projects, tasks, portfolios, boards, workflows, milestones, dependencies, forms, dashboards, cross-project portfolio status, and critical paths.

By monday.com

Add monday.com in Claude (opens in new tab)

Hugging Face

Access the Hugging Face Hub and thousands of Gradio Apps

By Hugging Face

Add Hugging Face in Claude (opens in new tab)

MyChatBot

Build and run an AI sales agent for your business

By MyChatBot Corp

Add MyChatBot in Claude (opens in new tab)

CodeWords

Build AI agents and automations by chatting

By Agemo

Add CodeWords in Claude (opens in new tab)

Roboflow

Build, search, and run computer vision with Roboflow

By Roboflow

Add Roboflow in Claude (opens in new tab)