Spinach AI

The system of action for conversation data

Add to Claude
(opens in new tab)

Connect Claude to your Spinach AI meeting history. Access summaries, key decisions, and action items from your team syncs directly within your workflow. Ask Claude questions about recent discussions, track open tasks, and recall specific project details. Use your meeting context to seamlessly draft follow-up emails, project updates, and strategy documents without leaving the chat.

Tools

  • TestConnection
  • Search
  • Fetch

Only use plugins from developers you trust. Anthropic does not control which tools developers make available and cannot verify that they will work as intended or that they won’t change.

View all plugins

Notion

Auto-connect

Connect your Notion workspace to search, update, and power workflows across tools

By Notion

Add Notion in Claude (opens in new tab)

Granola

Auto-connect

The AI notepad for meetings, now in Claude. Ask about your notes, transcripts and meeting context.

By Granola

Add Granola in Claude (opens in new tab)

Zoom for Claude

Auto-connect

Search, recap, and act on your Zoom meetings

By Zoom

Add Zoom for Claude in Claude (opens in new tab)

Wispr Flow

Auto-connect

Your meetings, notes, and tasks from Wispr Flow — now native context for Claude.

By Wispr Flow

Add Wispr Flow in Claude (opens in new tab)

Your meeting notes, transcripts, and context – now part of every Claude conversation

By Fathom

Add Fathom – Your Meeting Intelligence Layer in Claude (opens in new tab)

Plaud

Search and extract insights from your Plaud recordings.

By Plaud

Add Plaud in Claude (opens in new tab)