Splice

Search Splice's sounds catalog, build stacks & more!

Add to Claude
(opens in new tab)

Splice MCP Server provides access to discovery and ideation tools that empower music creators with the power of Splices's extensive catalog of royalty-free samples. The Describe a Sound (Beta) tool enables search via natural language to find just the right sound. The Create tool builds stacks of complementary sounds that can inspire your next project. More tools will be added over time to the Splice MCP Server that bring more of the capabilities of Splice to your workflows.

Tools

  • describe_a_sound
  • create_stack
  • prompt_to_stack
  • share_stack
  • download_asset

Only use plugins from developers you trust. Anthropic does not control which tools developers make available and cannot verify that they will work as intended or that they won’t change.

View all plugins

Spotify

Music and podcast recommendations, just for you.

By Spotify

Add Spotify in Claude (opens in new tab)

Sonos

Control your Sonos system

By Sonos, Inc.

Add Sonos in Claude (opens in new tab)

Play Sheet Music

Ask Claude to generate and play some sheet music for you with a visual component

By Model Context Protocol Community

Add Play Sheet Music in Claude (opens in new tab)

Melon

Browse music charts & your personalized music picks

By Kakao Entertainment

Add Melon in Claude (opens in new tab)

Descript

Transcribe, edit, clean up, and clip videos and podcasts

By Descript

Add Descript in Claude (opens in new tab)

beehiiv

Connect your beehiiv workspace to draft, design, analyze, and more.

By beehiiv

Add beehiiv in Claude (opens in new tab)