SpotDraft

Search, review, and manage contracts from your SpotDraft workspace, right inside Claude.

Add to Claude
(opens in new tab)

Connect Claude to SpotDraft to work with your contracts right where you are. Pull up contract details, metadata, and version history; search and filter across your entire contract repository; look up counterparties and templates; and kick off approvals or send contracts out for signature. Claude can also query legal intake requests and tasks, and run analytics queries against your contract data for reporting.

Built for legal, sales, and ops teams who live in SpotDraft daily and want contract context without leaving their workflow.

Tools

  • add_contract_comment
  • create_contract_approvals
  • create_legal_intake
  • delete_legal_intake
  • get_analytics_catalog
  • get_contract_activity_log
  • get_contract_approvals
  • get_contract_content
  • get_contract_details
  • get_contract_download_link
  • get_contract_key_pointers
  • get_contract_list
  • get_contract_status
  • get_contract_types
  • get_contract_versions
  • get_counter_parties
  • get_counter_party_details
  • get_key_pointers
  • get_legal_intake_by_id
  • get_legal_intakes
  • get_related_contracts
  • get_template_details
  • get_template_metadata
  • get_templates

Only use plugins from developers you trust. Anthropic does not control which tools developers make available and cannot verify that they will work as intended or that they won’t change.

View all plugins

Arca FDA, Trials & PubMed

Free biomedical research and regulatory intelligence: FDA guidance, warning letters, drug labels, device approvals & scientific literature, with original-source citations. No account needed.

By Arca

Add Arca FDA, Trials & PubMed in Claude (opens in new tab)

Clio

Research the law, analyze dockets and develop case strategy with Clio Library and Clio Docket, with citations back to the sources.

By Themis Solutions Inc. (DBA Clio)

Add Clio in Claude (opens in new tab)

DocSend

Manage data rooms, track engagement, and move deals forward with Dropbox DocSend in Claude

By Dropbox DocSend

Add DocSend in Claude (opens in new tab)

Airwallex

Manage global finances

By Airwallex

Add Airwallex in Claude (opens in new tab)

Zoho Sign

Zoho Sign MCP Server lets AI assistants manage document signing workflows using natural language.

By Zoho Corporation

Add Zoho Sign in Claude (opens in new tab)

GleanMark

Live USPTO trademark search, conflict screening, and TTAB and office-action research across 14M records.

By GleanMark

Add GleanMark in Claude (opens in new tab)