Spotify

Music and podcast recommendations, just for you.

Add to Claude
(opens in new tab)

Explore a new way to discover music, podcasts, and audiobooks, with recommendations that are uniquely you. Want music to power your next run, study session, or party? Just ask and Spotify will drop the right songs, artists, or playlists into your conversation. With Spotify in Claude you can: Ask for songs, artists, albums, or playlists and play them in Spotify. Find podcasts and audiobooks that match your interests. Spotify Premium listeners can describe a vibe and get a personalized playlist made to match. Easily see where Spotify is playing and switch devices to keep listening wherever you are.

Tools

  • create_playlist
  • get_currently_playing
  • search
  • add_to_library
  • fetch_tracks
  • Remove_from_library

Only use plugins from developers you trust. Anthropic does not control which tools developers make available and cannot verify that they will work as intended or that they won’t change.

View all plugins

Sonos

Control your Sonos system

By Sonos, Inc.

Add Sonos in Claude (opens in new tab)

Splice

Search Splice's sounds catalog, build stacks & more!

By Splice

Add Splice in Claude (opens in new tab)

Play Sheet Music

Ask Claude to generate and play some sheet music for you with a visual component

By Model Context Protocol Community

Add Play Sheet Music in Claude (opens in new tab)

Melon

Browse music charts & your personalized music picks

By Kakao Entertainment

Add Melon in Claude (opens in new tab)

Descript

Transcribe, edit, clean up, and clip videos and podcasts

By Descript

Add Descript in Claude (opens in new tab)

beehiiv

Connect your beehiiv workspace to draft, design, analyze, and more.

By beehiiv

Add beehiiv in Claude (opens in new tab)