Spotify Ads API

Manage Spotify ad campaigns, audiences, measurement, account access, assets, and reporting with natural language and OAuth.

  • Developer tierVerified plugins come from developers whose identity Anthropic has verified. Learn more. Verified
  • Install in
  • Installs 1,297

Manage Spotify ad campaigns with natural language. Create campaigns, ad sets, ads, pull reports, and handle OAuth — all through conversation.

What’s included

  • Spotify Ads API ReferenceThis skill should be used when the user asks to "call the Spotify Ads API", "create a Spotify ad campaign", "manage Spotify ads", "pull Spotify ad reports", "set up ad sets or ads", "upload ad assets"…
  • account-adminAdminister Spotify Ads API businesses and ad accounts: discover businesses and accounts, inspect or update supported profile and billing fields, create businesses or ad accounts, list members and role…
  • adsList or get Spotify Ads API ad sets and ads, and stage their creation or updates through drafts by default. Use direct live writes only when explicitly requested.
  • assetsUpload, list, and manage Spotify Ads API creative assets — audio, video, and images for ad campaigns.
  • audiencesManage Spotify Ads API audiences: upload or replace customer lists, create custom web-event or ad-engagement audiences, create lookalikes, list/get/edit audiences, inspect eligible datasets, and delet…
  • build-campaignCreate a full campaign (campaign + ad sets + ads) from a plain-text description. Parses natural language into structured API calls. Prefers the draft workflow for safer creation with batch validation.…

  • spotify-ads-request-builderUse this agent when the user describes an advertising task in natural language and needs it translated into Spotify Ads API calls.

  • PreToolUseRuns before a tool call
View all plugins

Google Drive

Search, read, and upload files instantly

Add Google Drive in Claude (opens in new tab)

Gmail

Draft replies, summarize threads, & search your inbox

Add Gmail in Claude (opens in new tab)

Google Calendar

Manage your schedule and coordinate meetings effortlessly

Add Google Calendar in Claude (opens in new tab)

Microsoft 365

Access SharePoint, OneDrive, Outlook, and Teams directly in Claude

Add Microsoft 365 in Claude (opens in new tab)

Canva

Auto-connect

Search, create, autofill, and export Canva designs

Add Canva in Claude (opens in new tab)

Slack

Auto-connect

Send messages, create canvases, and fetch Slack data

Add Slack in Claude (opens in new tab)