Spotify Ads by Markifact

Create, manage and report on Spotify Ads in Claude. Markifact's Spotify Ads MCP builds campaigns, ad sets and audio, video, display and carousel ads, manages budgets, targeting and audiences, and pulls reports. Every change waits for your approval.

Other plugins

Frontend Design

Frontend design skill for UI/UX implementation

Superpowers

Core skills library for Claude Code: TDD, debugging, collaboration patterns, and proven techniques

Code Review

Automated code review for pull requests using multiple specialized agents with confidence-based scoring

Context7

Upstash Context7 MCP server for up-to-date documentation lookup. Connects to Context7's hosted remote MCP server (https://mcp.context7.com/mcp) — no local Node.js or npx required — to pull version-specific documentation and code examples directly from source repositories into your LLM context. Authenticate with Context7 when prompted.

Code Simplifier

Agent that simplifies and refines code for clarity, consistency, and maintainability while preserving functionality

Playwright

Browser automation and end-to-end testing MCP server by Microsoft. Enables Claude to interact with web pages, take screenshots, fill forms, click elements, and perform automated browser testing workflows.