Sprinto helps authorized organization users inspect compliance status, search policies and evidence, answer security questionnaires, manage audits, controls, risks, vendors, people, policies, tasks, evidence and much more.
Tools
- action__ACCESS_USER_REVIEW_ACTION
- action__ADD_BULK_ORG_RISK_ITEMS
- action__ADD_CONTROL_FRAMEWORK_MAP
- action__ADD_CONTROL_TO_AUDIT
- action__ADD_CUSTOM_CHECK
- action__ADD_CUSTOM_ORG_RISK_ITEM
- action__ADD_FRAMEWORK_PRINCIPLE
- action__ADD_MANUAL_BG_CHECK
- action__ADD_MANUAL_EVIDENCE
- action__ADD_MONITOR_CUSTOM_EVIDENCE
- action__ADD_MONITOR_EXCEPTION
- action__ADD_ORG_RISK_MITIGATING_NOTE
- action__ADD_POLICY
- action__ADD_POLICY_EXCEPTION
- action__ADD_PROGRAMMABLE_MONITOR
- action__ADD_STAFF_ROLE
- action__ADD_SYSTEM_GROUP_MEMBERSHIP
- action__ADD_VENDORS
- action__ADD_VENDOR_DOCUMENTS
- action__ADD_VULNERABILITY_SCANNING_PROVIDERS
- action__APPROVE_POLICY_V2
- action__APPROVE_RISK_V2
- action__ARCHIVE_ORG_EVIDENCE_REQUEST
- action__ASSIGN_POLICY_ACK_TO_EMPLOYEES
Only use plugins from developers you trust. Anthropic does not control which tools developers make available and cannot verify that they will work as intended or that they won’t change.

