Sprites

Let Claude manage your Sprites

Add to Claude
(opens in new tab)

A Sprite is a hardware-isolated execution environment for arbitrary code: a persistent Linux computer. When working with Claude on your next great idea, Sprites are the simplest answer for "where should I run a blob of code". This MCP server gives you full access to create and manage all of your sprites in a safe way.

Tools

  • checkpoint_create
  • checkpoint_get
  • checkpoint_list
  • checkpoint_restore
  • create_sprite
  • destroy_sprite
  • exec
  • exec_kill
  • exec_list
  • list_sprites
  • policy_network_get
  • policy_network_update
  • service_create
  • service_get
  • service_list
  • service_logs
  • service_start
  • service_stop

Only use plugins from developers you trust. Anthropic does not control which tools developers make available and cannot verify that they will work as intended or that they won’t change.

View all plugins

Supabase

Auto-connect

Manage databases, authentication, and storage

By Supabase

Add Supabase in Claude (opens in new tab)

Vercel

Auto-connect

Analyze, debug, and manage projects and deployments

By Vercel

Add Vercel in Claude (opens in new tab)

Cloudflare

Build websites and applications, and manage your Cloudflare account

By Cloudflare

Add Cloudflare in Claude (opens in new tab)

Datadog

Auto-connect

Debug and resolve issues using Datadog telemetry

By Datadog

Add Datadog in Claude (opens in new tab)

Netlify

Create, deploy, manage, and secure websites on Netlify.

By Netlify

Add Netlify in Claude (opens in new tab)

Atlassian

Auto-connect

Search, read and update Jira, Confluence, Bitbucket, Loom and other Atlassian apps with your existing Atlassian permissions.

By Atlassian

Add Atlassian in Claude (opens in new tab)