Sprouts Data Intelligence

From query to qualified lead in seconds.

Add to Claude
(opens in new tab)

Access Sprouts.ai's B2B prospect database through natural language queries. Search for contacts and companies by job title, industry, location, company size, and more

Tools

  • sprouts_data_intelligence
  • move_to_sprouts
  • query_templates
  • query_refinement
  • search_history
  • icp_analysis
  • sprouts_user_preferences

Only use plugins from developers you trust. Anthropic does not control which tools developers make available and cannot verify that they will work as intended or that they won’t change.

View all plugins

HubSpot

Auto-connect

CRM context for every answer, insight, and action

By HubSpot

Add HubSpot in Claude (opens in new tab)

Apollo.io

Auto-connect

Find leads by hiring and funding signals, enrich contacts, and manage outreach sequences

By Apollo.io

Add Apollo.io in Claude (opens in new tab)

Shopify

Build, manage, and analyze your Shopify store

By Shopify

Add Shopify in Claude (opens in new tab)

monday.com

Auto-connect

monday.com project management & CRM for projects, tasks, portfolios, boards, workflows, milestones, dependencies, forms, dashboards, cross-project portfolio status, and critical paths.

By monday.com

Add monday.com in Claude (opens in new tab)

Retiring January 2027. Send QuickBooks invoices, estimates, payment links; get reports, bills, customers, leads, payroll, benchmarks and loans. Move to Intuit QuickBooks to keep working in Claude.

By Intuit QuickBooks

Add [Retiring] Intuit QuickBooks in Claude (opens in new tab)

Salesforce - Beta

Sell, serve, and operate at scale with Salesforce.

By Salesforce

Add Salesforce - Beta in Claude (opens in new tab)