Square

Search and manage transaction, merchant, and payment data

Add to Claude
(opens in new tab)

Access Square’s commerce platform to view transaction data, manage customer profiles, track inventory, process payments, and analyze sales patterns. Handle point-of-sale operations, generate financial reports, and manage business operations through Claude’s natural language interface for streamlined commerce management.

Tools

  • get_service_info
  • get_type_info
  • make_api_request

Only use plugins from developers you trust. Anthropic does not control which tools developers make available and cannot verify that they will work as intended or that they won’t change.

View all plugins

Retiring January 2027. Send QuickBooks invoices, estimates, payment links; get reports, bills, customers, leads, payroll, benchmarks and loans. Move to Intuit QuickBooks to keep working in Claude.

By Intuit QuickBooks

Add [Retiring] Intuit QuickBooks in Claude (opens in new tab)

Shopify

Build, manage, and analyze your Shopify store

By Shopify

Add Shopify in Claude (opens in new tab)

HubSpot

Auto-connect

CRM context for every answer, insight, and action

By HubSpot

Add HubSpot in Claude (opens in new tab)

monday.com

Auto-connect

monday.com project management & CRM for projects, tasks, portfolios, boards, workflows, milestones, dependencies, forms, dashboards, cross-project portfolio status, and critical paths.

By monday.com

Add monday.com in Claude (opens in new tab)

Stripe

Payment processing and financial infrastructure tools

By Stripe

Add Stripe in Claude (opens in new tab)

Apollo.io

Auto-connect

Find leads by hiring and funding signals, enrich contacts, and manage outreach sequences

By Apollo.io

Add Apollo.io in Claude (opens in new tab)