Squarespace

Find a domain name for your next idea, and run your Squarespace store's orders, products and customers, all from Claude.

Add to Claude
(opens in new tab)

Find a name and a domain for your next idea. Ask Claude whether a domain is available and what it costs, or get name ideas that fit your business.

Already selling on Squarespace? See your latest orders, add and update products, and keep your customer contacts up to date, all in the same conversation.

Tools

  • account_websites_list
  • squarespace_create_contact
  • squarespace_create_gift_card_product
  • squarespace_create_physical_product
  • squarespace_create_service_product
  • squarespace_generate_domain_names
  • squarespace_get_contact
  • squarespace_get_order
  • squarespace_get_product
  • squarespace_list_store_pages
  • squarespace_query_contacts
  • squarespace_query_orders
  • squarespace_query_products
  • squarespace_search_domains
  • squarespace_update_contact
  • squarespace_update_product

Only use plugins from developers you trust. Anthropic does not control which tools developers make available and cannot verify that they will work as intended or that they won’t change.

View all plugins

HubSpot

Auto-connect

CRM context for every answer, insight, and action

By HubSpot

Add HubSpot in Claude (opens in new tab)

Wispr Flow

Auto-connect

Your meetings, notes, and tasks from Wispr Flow — now native context for Claude.

By Wispr Flow

Add Wispr Flow in Claude (opens in new tab)

Notion

Auto-connect

Connect your Notion workspace to search, update, and power workflows across tools

By Notion

Add Notion in Claude (opens in new tab)

Atlassian

Auto-connect

Search, read and update Jira, Confluence, Bitbucket, Loom and other Atlassian apps with your existing Atlassian permissions.

By Atlassian

Add Atlassian in Claude (opens in new tab)

Shopify

Build, manage, and analyze your Shopify store

By Shopify

Add Shopify in Claude (opens in new tab)

Linear

Auto-connect

Manage issues, projects & team workflows in Linear

By Linear (Linear Orbit, Inc.)

Add Linear in Claude (opens in new tab)