Stack Internal

Access trusted knowledge

Add to Claude
(opens in new tab)
  • Developer tierVerified plugins come from developers whose identity Anthropic has verified. Learn more. Verified
  • Made by Stack Exchange, Inc.
  • Categories Reference docs

What’s included

  • Stack Internal MCP EUConnects to mcp.eu.stackinternal.com
  • Stack Internal MCP USConnects to mcp.stackinternal.com

  • searchSearch Stack Internal when the user asks about their organization's knowledge, policies, technical decisions, or documentation, or explicitly asks to look something up in Stack Internal.
View all plugins

Vercel

Auto-connect

Analyze, debug, and manage projects and deployments

Add Vercel in Claude (opens in new tab)

Context7

Up-to-date docs for LLMs and AI code editors

Add Context7 in Claude (opens in new tab)

Stripe

Payment processing and financial infrastructure tools

Add Stripe in Claude (opens in new tab)

Microsoft Learn

Search trusted Microsoft docs to power your development

Add Microsoft Learn in Claude (opens in new tab)

Marketing

Create content, plan campaigns, and analyze performance across marketing channels. Maintain brand voice consistency, track competitors, and report on what's working.

Add Marketing in Claude (opens in new tab)

Exa

Auto-connect

Web Search + Code Docs Search

Add Exa in Claude (opens in new tab)