Stack Overflow

Access Stack Overflow's trusted content

Add to Claude
(opens in new tab)

Enables AI tools and agents to access trusted developer knowledge from Stack Overflow.

Tools

  • so_search
  • get_content
  • answers

Only use plugins from developers you trust. Anthropic does not control which tools developers make available and cannot verify that they will work as intended or that they won’t change.

View all plugins

Vercel

Auto-connect

Analyze, debug, and manage projects and deployments

Add Vercel in Claude (opens in new tab)

Context7

Up-to-date docs for LLMs and AI code editors

Add Context7 in Claude (opens in new tab)

Atlassian

Auto-connect

Search, read and update Jira, Confluence, Bitbucket, Loom and other Atlassian apps with your existing Atlassian permissions.

Add Atlassian in Claude (opens in new tab)

Superpowers

Core skills library for Claude Code: TDD, debugging, collaboration patterns, and proven techniques

Add Superpowers in Claude (opens in new tab)

Supabase

Auto-connect

Manage databases, authentication, and storage

Add Supabase in Claude (opens in new tab)

Linear

Auto-connect

Manage issues, projects & team workflows in Linear

Add Linear in Claude (opens in new tab)