StackHawk API

Query the StackHawk platform API for security posture reporting, findings analysis, and app management. Guides agents through authentication, data retrieval, and result presentation.

Add to Claude
(opens in new tab)

Query the StackHawk platform API for security posture reporting, findings analysis, and app management. Guides agents through authentication, data retrieval, and result presentation.

What’s included

apiUse this skill when a user or agent needs to query the StackHawk platform for security reporting, findings analysis, or app management. Triggers include: "stackhawk api", "security posture", "findings…Skill
View all plugins

Atlassian

Auto-connect

Search, read and update Jira, Confluence, Bitbucket, Loom and other Atlassian apps with your existing Atlassian permissions.

Add Atlassian in Claude (opens in new tab)

Supabase

Auto-connect

Manage databases, authentication, and storage

Add Supabase in Claude (opens in new tab)

Vercel

Auto-connect

Analyze, debug, and manage projects and deployments

Add Vercel in Claude (opens in new tab)

HubSpot

Auto-connect

CRM context for every answer, insight, and action

Add HubSpot in Claude (opens in new tab)

Linear

Auto-connect

Manage issues, projects & team workflows in Linear

Add Linear in Claude (opens in new tab)

Asana

Auto-connect

Connect to Asana to coordinate tasks, projects, and goals

Add Asana in Claude (opens in new tab)