StackHawk HawkScan

Configure, run, and interpret HawkScan DAST results inside Claude Code. Generates stackhawk.yml configs, runs scans via CLI or Docker, and transforms security findings into prioritized fix tasks for your coding agent.

  • Install in
  • Plugin source View source
  • Installs 43

Configure, run, and interpret HawkScan DAST results inside Claude Code. Generates stackhawk.yml configs, runs scans via CLI or Docker, and transforms security findings into prioritized fix tasks for your coding agent.

Other plugins

Frontend Design

Frontend design skill for UI/UX implementation

Superpowers

Core skills library for Claude Code: TDD, debugging, collaboration patterns, and proven techniques

Code Review

Automated code review for pull requests using multiple specialized agents with confidence-based scoring

Context7

Upstash Context7 MCP server for up-to-date documentation lookup. Connects to Context7's hosted remote MCP server (https://mcp.context7.com/mcp) — no local Node.js or npx required — to pull version-specific documentation and code examples directly from source repositories into your LLM context. Authenticate with Context7 when prompted.

Code Simplifier

Agent that simplifies and refines code for clarity, consistency, and maintainability while preserving functionality

Playwright

Browser automation and end-to-end testing MCP server by Microsoft. Enables Claude to interact with web pages, take screenshots, fill forms, click elements, and perform automated browser testing workflows.