StackQL MCP Server

SQL-native query and provisioning engine for cloud infrastructure, served over MCP via 'stackql mcp'. Multiplatform bundle: contains the darwin, linux and windows binaries; the host selects via platform_overrides.

Add to Claude
(opens in new tab)

SQL-native query and provisioning engine for cloud infrastructure, served over MCP via 'stackql mcp'. Multiplatform bundle: contains the darwin, linux and windows binaries; the host selects via platform_overrides.

View all plugins

Google Drive

Search, read, and upload files instantly

By Google

Add Google Drive in Claude (opens in new tab)

Gmail

Draft replies, summarize threads, & search your inbox

By Google

Add Gmail in Claude (opens in new tab)

Google Calendar

Manage your schedule and coordinate meetings effortlessly

By Google

Add Google Calendar in Claude (opens in new tab)

Microsoft 365

Access SharePoint, OneDrive, Outlook, and Teams directly in Claude

By Anthropic

Add Microsoft 365 in Claude (opens in new tab)

Canva

Auto-connect

Search, create, autofill, and export Canva designs

By Canva

Add Canva in Claude (opens in new tab)

Slack

Auto-connect

Send messages, create canvases, and fetch Slack data

By Slack

Add Slack in Claude (opens in new tab)