Stagehand

Stagehand automation for Claude Code. Automate web tasks, extract data, navigate websites using natural language.

Stagehand brings browser automation to Claude Code, letting you control a web browser through natural language. Powered by Browserbase, it supports both local Chrome and remote sessions with anti-bot stealth, automatic CAPTCHA solving, and residential proxies across 201 countries. Navigate pages, fill forms, click buttons, extract data, and take screenshots — all from your conversation with Claude.

The plugin uses a CLI-based browse command under the hood with a structured snapshot workflow: open a URL, capture the accessibility tree to get element references, interact with those elements, and verify results. It automatically handles pagination, tab management, and session cleanup. Remote mode via Browserbase is available for sites with bot detection, rate limiting, or geo-restrictions.

How to use: Ask Claude to perform web tasks in plain language. Example prompts:

  • "Go to https://news.ycombinator.com and summarize the top 5 stories"
  • "Open my app at localhost:3000 and test the login flow"
  • "Extract all product prices from this e-commerce page"
  • "Fill out the contact form on example.com with my details"
  • "Take a screenshot of the homepage and check if the hero banner is visible"

For sites with bot protection, Claude can automatically switch to Browserbase remote mode for stealth browsing. Set BROWSERBASE_API_KEY and BROWSERBASE_PROJECT_ID environment variables to enable remote sessions.

Other plugins

Frontend Design

Frontend design skill for UI/UX implementation

Superpowers

Core skills library for Claude Code: TDD, debugging, collaboration patterns, and proven techniques

Code Review

Automated code review for pull requests using multiple specialized agents with confidence-based scoring

Context7

Upstash Context7 MCP server for up-to-date documentation lookup. Connects to Context7's hosted remote MCP server (https://mcp.context7.com/mcp) — no local Node.js or npx required — to pull version-specific documentation and code examples directly from source repositories into your LLM context. Authenticate with Context7 when prompted.

Code Simplifier

Agent that simplifies and refines code for clarity, consistency, and maintainability while preserving functionality

Playwright

Browser automation and end-to-end testing MCP server by Microsoft. Enables Claude to interact with web pages, take screenshots, fill forms, click elements, and perform automated browser testing workflows.