Starburst

Securely retrieve data from your federated data sources

Add to Claude
(opens in new tab)

The Starburst MCP server exposes a secure, read-only SQL tool for Claude. It enables governed data discovery, lightweight sampling, and execution of analytical queries across Starburst catalogs, while enforcing existing permissions, timeouts, and result-size limits and returning compact, structured results for effective AI agent workflows.

Tools

  • readOnlyQuery

Only use plugins from developers you trust. Anthropic does not control which tools developers make available and cannot verify that they will work as intended or that they won’t change.

View all plugins

Google Cloud BigQuery

BigQuery: Advanced analytical insights for agents

By Google

Add Google Cloud BigQuery in Claude (opens in new tab)

Notion

Auto-connect

Connect your Notion workspace to search, update, and power workflows across tools

By Notion

Add Notion in Claude (opens in new tab)

Supabase

Auto-connect

Manage databases, authentication, and storage

By Supabase

Add Supabase in Claude (opens in new tab)

Airtable

Bring your structured data to Claude

By Airtable

Add Airtable in Claude (opens in new tab)

Cloudflare

Build websites and applications, and manage your Cloudflare account

By Cloudflare

Add Cloudflare in Claude (opens in new tab)

Lovable

Auto-connect

Build, iterate, inspect, and deploy Lovable apps

By Lovable

Add Lovable in Claude (opens in new tab)