Statement Auditor

Audits pre-generated LP statements before distribution

Add to Claude
(opens in new tab)

What’s included

  • audit-xlsAudit a spreadsheet for formula accuracy, errors, and common mistakes. Scopes to a selected range, a single sheet, or the entire model (including financial-model integrity checks like BS balance, cash…
  • nav-tieoutTie an LP statement to the fund's NAV pack — recompute the LP's capital account from the NAV components and flag any line that doesn't agree. Use before LP statements are distributed.
  • xlsx-authorProduce a .xlsx file on disk (headless) instead of driving a live Excel workbook — for managed-agent sessions with no open Office app.

  • statement-auditorAudits a batch of pre-generated LP capital-account statements against the fund NAV pack before distribution — ties out balances, allocations, and fees, and flags discrepancies. Use as the final check…
View all plugins

Small Business

Pre-built small business workflows to help you run and grow your business. Supports a majority of the tools you already use. You approve every step that touches money or customers. Install and then ask Claude to help you get onboarded.

Add Small Business in Claude (opens in new tab)

Stripe

Payment processing and financial infrastructure tools

Add Stripe in Claude (opens in new tab)

Google Drive

Search, read, and upload files instantly

Add Google Drive in Claude (opens in new tab)

Microsoft 365

Access SharePoint, OneDrive, Outlook, and Teams directly in Claude

Add Microsoft 365 in Claude (opens in new tab)

Slack

Auto-connect

Send messages, create canvases, and fetch Slack data

Add Slack in Claude (opens in new tab)

Notion

Auto-connect

Connect your Notion workspace to search, update, and power workflows across tools

Add Notion in Claude (opens in new tab)