Stats Compass

Multiple data science tools for data loading, cleaning, visualization, and ML workflows

Add to Claude
(opens in new tab)

Multiple data science tools for data loading, cleaning, visualization, and ML workflows

View all plugins

Google Drive

Search, read, and upload files instantly

By Google

Add Google Drive in Claude (opens in new tab)

Gmail

Draft replies, summarize threads, & search your inbox

By Google

Add Gmail in Claude (opens in new tab)

Google Calendar

Manage your schedule and coordinate meetings effortlessly

By Google

Add Google Calendar in Claude (opens in new tab)

Microsoft 365

Access SharePoint, OneDrive, Outlook, and Teams directly in Claude

By Anthropic

Add Microsoft 365 in Claude (opens in new tab)

Canva

Auto-connect

Search, create, autofill, and export Canva designs

By Canva

Add Canva in Claude (opens in new tab)

Slack

Auto-connect

Send messages, create canvases, and fetch Slack data

By Slack

Add Slack in Claude (opens in new tab)