Statsig

Explore experiments, inspect feature flags, and manage Statsig project configuration from Claude.

Add to Claude
(opens in new tab)

Connect Claude to your Statsig project to inspect feature flags, experiments, dynamic configs, and metrics. Find resources by name, review targeting and configuration history, and retrieve available experiment results.

With write access, create resources and make authorized configuration changes. Discover additional supported operations for dashboards, layers, segments, Parameter Stores, and other Statsig products.

The connector uses your authorized Statsig project access. Project permissions and review requirements apply, and updates and sensitive operations require confirmation. Available tools depend on your access and project configuration.

Sign in to Statsig when connecting and select the project and access level you want to authorize.

Tools

  • api_destructive
  • api_read
  • api_write
  • discover_tools
  • dynamic_config_create
  • dynamic_config_read
  • dynamic_config_update
  • experiment_create
  • experiment_read
  • experiment_update
  • fetch
  • gate_create
  • gate_read
  • gate_update
  • get_context
  • log_read
  • metric_read
  • search

Only use plugins from developers you trust. Anthropic does not control which tools developers make available and cannot verify that they will work as intended or that they won’t change.

View all plugins

Supabase

Auto-connect

Manage databases, authentication, and storage

By Supabase

Add Supabase in Claude (opens in new tab)

Cloudflare

Build websites and applications, and manage your Cloudflare account

By Cloudflare

Add Cloudflare in Claude (opens in new tab)

Google Cloud BigQuery

BigQuery: Advanced analytical insights for agents

By Google

Add Google Cloud BigQuery in Claude (opens in new tab)

Notion

Auto-connect

Connect your Notion workspace to search, update, and power workflows across tools

By Notion

Add Notion in Claude (opens in new tab)

Atlassian

Auto-connect

Search, read and update Jira, Confluence, Bitbucket, Loom and other Atlassian apps with your existing Atlassian permissions.

By Atlassian

Add Atlassian in Claude (opens in new tab)

Vercel

Auto-connect

Analyze, debug, and manage projects and deployments

By Vercel

Add Vercel in Claude (opens in new tab)