Steadybit

Explore your systems, assess service reliability, design and run chaos experiments, and explain experiment runs in Steadybit.

Add to Claude
(opens in new tab)

What’s included

  • get-startedGet a user started with Steadybit right after they connect it, or when they ask to set up, try or get started with Steadybit, or what they can do with it. Finds out where they stand (a new trial on sa…
  • steadybitUse the Steadybit MCP server to explore a system under test, assess service reliability, design and run chaos experiments, and explain experiment runs. Covers the order of tool calls, the experiment f…
View all plugins

Supabase

Auto-connect

Manage databases, authentication, and storage

Add Supabase in Claude (opens in new tab)

Vercel

Auto-connect

Analyze, debug, and manage projects and deployments

Add Vercel in Claude (opens in new tab)

Datadog

Auto-connect

Debug and resolve issues using Datadog telemetry

Add Datadog in Claude (opens in new tab)

Netlify

Create, deploy, manage, and secure websites on Netlify.

Add Netlify in Claude (opens in new tab)

Cloudflare

Build websites and applications, and manage your Cloudflare account

Add Cloudflare in Claude (opens in new tab)

Sentry

Search, query, and debug errors intelligently

Add Sentry in Claude (opens in new tab)