Steadybit

Find reliability risks in your systems: design, run, and analyze chaos experiments.

Add to Claude
(opens in new tab)

Steadybit is a reliability and chaos engineering platform. This connector lets Claude work with your own Steadybit tenant: explore what you run, design and execute chaos experiments against it, and interpret the results.

**Discover your systems**

Browse environments, teams, and services. Search targets — hosts, containers, Kubernetes workloads, cloud resources — with Steadybit's query language, inspect their attributes, and see which chaos actions your teams are allowed to use.

**Design and run experiments**

Search and read existing experiment designs, draft new ones from a plain-language description, create them from your own templates, and start or cancel runs. Steadybit's AI can suggest experiments tailored to a service and its weak points.

**Understand what happened**

Review past executions step by step, read execution logs, query the metrics recorded during a run, and pull reliability advice and service risk reports. Ask why an experiment failed and get an analysis grounded in the actual run data, not guesswork.

Everything Claude sees is scoped to your own permissions: the connector acts as you, limited to your teams, their environments, and the actions they may run. Read-only tools are annotated as such, and starting an experiment is marked destructive, so Claude asks before injecting a fault.

Tools

  • analyze_execution
  • cancel_execution
  • create_experiment
  • create_experiment_from_template
  • draft_experiment
  • get_action
  • get_execution
  • get_execution_artifact
  • get_execution_log
  • get_execution_metric
  • get_execution_report
  • get_experiment
  • get_reliability_advice
  • get_service
  • get_service_risk_report
  • get_target
  • get_target_stats
  • get_template
  • list_environments
  • list_execution_metrics
  • list_metric_label_values
  • list_teams
  • list_templates
  • run_experiment

Only use plugins from developers you trust. Anthropic does not control which tools developers make available and cannot verify that they will work as intended or that they won’t change.

View all plugins

Supabase

Auto-connect

Manage databases, authentication, and storage

By Supabase

Add Supabase in Claude (opens in new tab)

Vercel

Auto-connect

Analyze, debug, and manage projects and deployments

By Vercel

Add Vercel in Claude (opens in new tab)

Datadog

Auto-connect

Debug and resolve issues using Datadog telemetry

By Datadog

Add Datadog in Claude (opens in new tab)

Cloudflare

Build websites and applications, and manage your Cloudflare account

By Cloudflare

Add Cloudflare in Claude (opens in new tab)

Netlify

Create, deploy, manage, and secure websites on Netlify.

By Netlify

Add Netlify in Claude (opens in new tab)

Sentry

Search, query, and debug errors intelligently

By Sentry.io

Add Sentry in Claude (opens in new tab)