Stewdio
Create motion graphics, brand assets, and animations by describing them to Claude, then refine them in Stewdio's visual editor.
Add to Claude (opens in new tab)Design and edit motion graphics and visual assets with Stewdio. Create product launch animations, feature explainers, animated UI demos, and brand assets. Describe what you want to make to Claude, then refine the result with precise control in Stewdio's visual editor to adjust colors, typography, layout, animation timing, and much more. Preview your work as you edit.
Tools
- capture
- create_assets
- create_comment
- create_file
- delete_asset
- delete_file
- edit_xml
- list_assets
- list_comment_threads
- list_files
- open_stewdio
- read_documentation
- read_xml
- rename_asset
- rename_file
- resolve_comment_thread
- send_feedback
- write_xml
Only use plugins from developers you trust. Anthropic does not control which tools developers make available and cannot verify that they will work as intended or that they won’t change.

