Store Manager for Horoshop by MakeBox

Manage your Horoshop (Хорошоп) online store from chat: orders, statuses, payments and tracking numbers (ТТН), products, prices, discounts, sales and stock, price list import, sales reports, catalog audit, and product descriptions with SEO in Ukrainian and Russian. You approve every change.

Add to Claude
(opens in new tab)

What’s included

  • Makebox HoroshopConnects to ua.makebox.ai

  • check-catalogAudit a Horoshop (Хорошоп) catalog without changing it - products without photos, description or SEO, wrong old prices and discounts, zero prices, sold-out products still shown, hidden products in sto…
  • check-paymentsCompare a bank statement or a list of payments from the seller with unpaid Horoshop (Хорошоп) orders and mark the confirmed ones as paid after approval. Use for "check payments", "звір оплати", "хто н…
  • connect-horoshopCheck that Store Manager for Horoshop by MakeBox is active and the store is connected, and explain how to add or replace the store connection and what a connector error means. Use for "connect my stor…
  • control-stockFind Horoshop (Хорошоп) products that are running out, already sold out or not selling, using recent orders and current stock, and prepare a purchase list. Use for "what to reorder", "що закінчується"…
  • import-price-listCompare a supplier price list, a spreadsheet or a pasted table with a Horoshop (Хорошоп) catalog and update prices, stock and new products after approval. Use for "update prices from this file", "онов…
  • manage-catalogFind and edit Horoshop (Хорошоп) products and categories - create products, change names, prices, old prices, discounts, availability or stock per warehouse, images, stickers and SEO, move products be…

  • makebox-horoshop-managerRuns a seller's own Horoshop (Хорошоп) online store from chat - reviews the day, processes orders and tracking numbers, keeps prices, stock and the catalog in order, prepares sales, purchase lists and…
View all plugins

Small Business

Pre-built small business workflows to help you run and grow your business. Supports a majority of the tools you already use. You approve every step that touches money or customers. Install and then ask Claude to help you get onboarded.

Add Small Business in Claude (opens in new tab)

monday.com

Auto-connect

monday.com project management & CRM for projects, tasks, portfolios, boards, workflows, milestones, dependencies, forms, dashboards, cross-project portfolio status, and critical paths.

Add monday.com in Claude (opens in new tab)

Atlassian

Auto-connect

Search, read and update Jira, Confluence, Bitbucket, Loom and other Atlassian apps with your existing Atlassian permissions.

Add Atlassian in Claude (opens in new tab)

Shopify

Build, manage, and analyze your Shopify store

Add Shopify in Claude (opens in new tab)

HubSpot

Auto-connect

CRM context for every answer, insight, and action

Add HubSpot in Claude (opens in new tab)

Linear

Auto-connect

Manage issues, projects & team workflows in Linear

Add Linear in Claude (opens in new tab)