StoreConnect Agent Skills

Portable skills and specialist agents for building, reviewing, and operating StoreConnect storefronts and point of sale (POS).

Add to Claude
(opens in new tab)

What’s included

  • StoreconnectConnects to mcp.storeconnect.com

  • storeconnect-apex-integrationCustomer-owned Apex and other Salesforce-side patterns around a StoreConnect storefront — deciding whether a requirement needs Apex, using supported records and automation, safely generating storefron…
  • storeconnect-componentsStoreConnect reloadable Liquid components and storefront interactivity — the {% component %} tag and its reload events, {% context %} state that survives a reload, lazy and deferred rendering, remote…
  • storeconnect-controllersRun server-side logic around a StoreConnect page request using Liquid controller templates — the before/after/final phases, the registered controller/action key rule, action tags (params, variables, r…
  • storeconnect-debug-performanceInstrument and speed up StoreConnect Liquid — the web Console, the debug and timer tags, drop and record introspection, cache key design and invalidation, collection and pagination cost, per-item hot…
  • storeconnect-formsStoreConnect storefront forms — the Liquid form tag, registered form names and usable fields (login, register, account, add-to-cart, cart, the four checkout steps, vouchers, promo codes, account credi…
  • storeconnect-liquidWrite StoreConnect Liquid template logic and read record data — Drops and their exact attributes, the {% query %} tag, {% cache %}, {% component %}, {% paginate %}, {% update %}, search pages, store-r…

  • /sc-authSign in to one store now and confirm the store, environment, and signed-in identity. For platform and tool-selection rules, load `storeconnect-platform`.
  • /sc-publishPublish one staged change now — review, explicit human approval, submit, then verify live. For deployment planning and cache rules, load `storeconnect-sync-deploy`.
  • /sc-theme-reviewAudit one theme path, template, or page URL now and return ranked, verified findings. For the check catalog and severity rubric, load `storeconnect-theme-review`.

  • sc-pos-developerConfigure and extend StoreConnect POS, including outlets, registers, payments, fulfillment, layouts, views, actions, printing, sync, and hardware. Use for StoreConnect point-of-sale work.
  • sc-salesforce-managerManage StoreConnect records and relationships through connected StoreConnect tools or Salesforce data tooling. Use for store content, catalog, theme, and configuration data operations.
  • sc-store-designerPlan StoreConnect builds and redesigns, coordinate content, data, theme, and quality work, and define a safe implementation sequence. Use for a new store or major redesign.
  • sc-theme-developerImplement StoreConnect Liquid templates, theme assets, forms, components, controllers, and styling. Use for storefront theme and frontend work.
  • sc-theme-reviewerRead-only audit of a StoreConnect storefront or theme, run in a separate context. Follows `storeconnect-theme-review`, verifies findings against source, and changes nothing.
View all plugins

Supabase

Auto-connect

Manage databases, authentication, and storage

Add Supabase in Claude (opens in new tab)

Cloudflare

Build websites and applications, and manage your Cloudflare account

Add Cloudflare in Claude (opens in new tab)

Playwright

Browser automation and end-to-end testing MCP server by Microsoft. Enables Claude to interact with web pages, take screenshots, fill forms, click elements, and perform automated browser testing workflows.

Add Playwright in Claude (opens in new tab)

Lovable

Auto-connect

Build, iterate, inspect, and deploy Lovable apps

Add Lovable in Claude (opens in new tab)

Notion

Auto-connect

Connect your Notion workspace to search, update, and power workflows across tools

Add Notion in Claude (opens in new tab)

Atlassian

Auto-connect

Search, read and update Jira, Confluence, Bitbucket, Loom and other Atlassian apps with your existing Atlassian permissions.

Add Atlassian in Claude (opens in new tab)