Strand AI

Predict spatial proteomics from H&E histology slides

Add to Claude
(opens in new tab)

Strand AI builds AI models that predict missing biological readouts from the data researchers already have. The first capability available through this connector is Lattice, which predicts spatially resolved protein-marker channels (virtual multiplex immunofluorescence) from routine H&E histology slides, so teams can recover spatial proteomics from archival tissue without extra staining or sample consumption.

In Claude, researchers can upload a de-identified whole-slide image, browse samples and available markers, estimate credits before submitting, run or cancel an inference job, request cell segmentation, and download OME-Zarr or OME-TIFF results.

OAuth binds each connection to one Strand AI user and organization. Reads, marker discovery, segmentation, and dry-run estimates are credit-free; a real submission reserves the displayed estimate. Slide and result bytes transfer directly between the client and Strand AI-managed storage. Slides must be de-identified. Research use only. Not for clinical or diagnostic procedures.

Tools

  • cancel_job
  • download_results
  • get_job
  • get_sample
  • list_markers
  • list_samples
  • segment_sample
  • submit_job
  • update_sample
  • upload_sample

Only use plugins from developers you trust. Anthropic does not control which tools developers make available and cannot verify that they will work as intended or that they won’t change.

View all plugins

Google Cloud BigQuery

BigQuery: Advanced analytical insights for agents

By Google

Add Google Cloud BigQuery in Claude (opens in new tab)

Notion

Auto-connect

Connect your Notion workspace to search, update, and power workflows across tools

By Notion

Add Notion in Claude (opens in new tab)

Supabase

Auto-connect

Manage databases, authentication, and storage

By Supabase

Add Supabase in Claude (opens in new tab)

PubMed

Search biomedical literature from PubMed

By Anthropic

Add PubMed in Claude (opens in new tab)

Airtable

Bring your structured data to Claude

By Airtable

Add Airtable in Claude (opens in new tab)

Cloudflare

Build websites and applications, and manage your Cloudflare account

By Cloudflare

Add Cloudflare in Claude (opens in new tab)