Strava

Analyze, summarize, and explore your Strava data

Add to Claude
(opens in new tab)

You'll be able to ask questions about your Strava performance. Use it to help spot training patterns, suggest improvements, cheer you on, or whatever else you can dream up.

Tools

  • health
  • get_athlete_profile
  • list_activities
  • get_athlete_zones
  • get_activity_streams
  • get_activity_performance
  • get_club_info
  • get_gear

Only use plugins from developers you trust. Anthropic does not control which tools developers make available and cannot verify that they will work as intended or that they won’t change.

View all plugins

Movena

New

Connect Claude to Movena. Gym owners and staff ask about leads, member check-ins, bookings and their gym; members ask about their own training. Read-only, and only with your approval in Movena.

Add Movena in Claude (opens in new tab)

athletedata

Connect Garmin, WHOOP, Oura, Apple Health and 40+ apps so Claude can analyse your training, sleep and HRV and send workouts straight to your watch.

Add athletedata in Claude (opens in new tab)

Hevy

Hevy is a mobile app for tracking gym workouts. Analyse your workouts, build programs and save them to Hevy.

Add Hevy in Claude (opens in new tab)

AllTrails

Find your next hike

Add AllTrails in Claude (opens in new tab)

Function Health

Lab test insights, health answers, nutrition plans

Add Function Health in Claude (opens in new tab)

HealthEx

Connect your health records for personalized insights

Add HealthEx in Claude (opens in new tab)