Streaming Skills Plugin

Skills for streaming application developers, covering Kafka and Flink client libraries and Schema Registry

Add to Claude
(opens in new tab)

What’s included

  • Bad_FrontmatterHelps with stuff.
  • confluent-cloud-cdc-tableflowSet up end-to-end Change Data Capture (CDC) pipelines on Confluent Cloud using Debezium source connectors, Flink for transformation, and Tableflow for data lake integration. Supports JSON_SR, Avro, an…
  • confluent-cloud-flink-sqlWrite and debug Flink SQL that runs on Confluent Cloud, enforcing the CC-vs-Apache-Flink (OSS) dialect boundary. Use when the working directory is a Confluent Cloud Flink workspace, when a Flink SQL s…
  • confluent-cloud-provider-integrationGuide a user through setting up and validating a Confluent Cloud provider integration, so fully-managed connectors and Tableflow reach cloud provider (CSP) resources via a short-lived assumed identity…
  • confluent-skill-creatorCreate Confluent-specific skills for external users. Use this skill when users want to create, build, or author a new skill related to Confluent Cloud, Confluent Platform, Apache Kafka, WarpStream, Fl…
  • confluent-skill-reviewerReview a Confluent agent skill in this repo against the Agent Skills spec (agentskills.io), Confluent conventions in CLAUDE.md, the PR template gates, and the evals-as-contract rule. Use this skill wh…
View all plugins

Supabase

Auto-connect

Manage databases, authentication, and storage

Add Supabase in Claude (opens in new tab)

Cloudflare

Build websites and applications, and manage your Cloudflare account

Add Cloudflare in Claude (opens in new tab)

Lovable

Auto-connect

Build, iterate, inspect, and deploy Lovable apps

Add Lovable in Claude (opens in new tab)

Superpowers

Core skills library for Claude Code: TDD, debugging, collaboration patterns, and proven techniques

Add Superpowers in Claude (opens in new tab)

Vercel

Auto-connect

Analyze, debug, and manage projects and deployments

Add Vercel in Claude (opens in new tab)

Small Business

Pre-built small business workflows to help you run and grow your business. Supports a majority of the tools you already use. You approve every step that touches money or customers. Install and then ask Claude to help you get onboarded.

Add Small Business in Claude (opens in new tab)