Streamline Icons
Anthropic verifiedInsert PNG and SVG icons, illustrations, elements and emojis from Streamline, plus open-source sets like Lucide, Heroicons, Phosphor and Font Awesome.
- Made by Streamline
Other plugins
Frontend Design
Anthropic verifiedFrontend design skill for UI/UX implementation
Superpowers
Anthropic verifiedCore skills library for Claude Code: TDD, debugging, collaboration patterns, and proven techniques
Code Review
Anthropic verifiedAutomated code review for pull requests using multiple specialized agents with confidence-based scoring
Context7
Anthropic verifiedUpstash Context7 MCP server for up-to-date documentation lookup. Connects to Context7's hosted remote MCP server (https://mcp.context7.com/mcp) — no local Node.js or npx required — to pull version-specific documentation and code examples directly from source repositories into your LLM context. Authenticate with Context7 when prompted.
Code Simplifier
Anthropic verifiedAgent that simplifies and refines code for clarity, consistency, and maintainability while preserving functionality
Playwright
Anthropic verifiedBrowser automation and end-to-end testing MCP server by Microsoft. Enables Claude to interact with web pages, take screenshots, fill forms, click elements, and perform automated browser testing workflows.