Stripe

Accept payments and manage your business with Stripe. Build and debug integrations with help from the Docs. Set up hosting, domains, and databases. Incorporate your company with Stripe Atlas.

  • Install in
  • Plugin source View source
  • Installs 61,066

The Stripe plugin connects Claude to Stripe's MCP server, enabling AI-assisted payment integration development. It provides best practices guidance for implementing checkout flows, subscriptions, webhooks, and Connect platforms while helping you avoid deprecated APIs and follow Stripe's recommended patterns.

Key features include error explanation with code examples in your programming language, test card references organized by scenario, and guidance on modern Stripe APIs like CheckoutSessions, PaymentIntents, and Billing APIs. The plugin steers you toward Stripe-hosted checkout and Payment Element while warning against legacy patterns like the Charges API.

How to use:

Use /explain-error followed by a Stripe error code or message to get plain English explanations, common causes, and remediation code. Use /test-cards to quickly access test card numbers for different scenarios like declined payments, 3D Secure, or fraud testing. Ask Claude about Stripe best practices when implementing payment flows, and it will guide you using Stripe's recommended CheckoutSessions API and modern payment methods.

Other plugins

Frontend Design

Frontend design skill for UI/UX implementation

Superpowers

Core skills library for Claude Code: TDD, debugging, collaboration patterns, and proven techniques

Code Review

Automated code review for pull requests using multiple specialized agents with confidence-based scoring

Context7

Upstash Context7 MCP server for up-to-date documentation lookup. Connects to Context7's hosted remote MCP server (https://mcp.context7.com/mcp) — no local Node.js or npx required — to pull version-specific documentation and code examples directly from source repositories into your LLM context. Authenticate with Context7 when prompted.

Code Simplifier

Agent that simplifies and refines code for clarity, consistency, and maintainability while preserving functionality

Playwright

Browser automation and end-to-end testing MCP server by Microsoft. Enables Claude to interact with web pages, take screenshots, fill forms, click elements, and perform automated browser testing workflows.