Stripe

Payment processing and financial infrastructure tools

Add to Claude
(opens in new tab)

The Stripe Model Context Protocol server defines a set of tools that AI agents can use to interact with the Stripe API and search its knowledge base (including documentation and support articles).

Tools

  • stripe_implementation_planner
  • send_stripe_mcp_feedback
  • search_stripe_documentation
  • stripe_api_search
  • stripe_api_details
  • stripe_api_read
  • stripe_api_write
  • get_balance_summary
  • stripe_analytics
  • list_available_accounts_or_orgs
  • manage_stripe_accounts

Only use plugins from developers you trust. Anthropic does not control which tools developers make available and cannot verify that they will work as intended or that they won’t change.

View all plugins

Retiring January 2027. Send QuickBooks invoices, estimates, payment links; get reports, bills, customers, leads, payroll, benchmarks and loans. Move to Intuit QuickBooks to keep working in Claude.

By Intuit QuickBooks

Add [Retiring] Intuit QuickBooks in Claude (opens in new tab)

Vercel

Auto-connect

Analyze, debug, and manage projects and deployments

By Vercel

Add Vercel in Claude (opens in new tab)

Context7

Up-to-date docs for LLMs and AI code editors

By Context7

Add Context7 in Claude (opens in new tab)

Microsoft Learn

Search trusted Microsoft docs to power your development

By Microsoft

Add Microsoft Learn in Claude (opens in new tab)

Query your Pine Labs payments data in plain language — orders, transactions, settlements, subscriptions and success rates, plus integration help for developers.

By Pine Labs

Add Pine Labs Payments Assistant in Claude (opens in new tab)

Xero

Access your Xero financials from any conversation

By Xero Limited

Add Xero in Claude (opens in new tab)