stub

Super simple AI native accounting

Add to Claude
(opens in new tab)

Do any accounting operation via MCP, if it's possible in the application it's possible by AI.

Tools

  • add_document_item_salestax
  • add_document_line
  • add_entity_salestax
  • add_entity_salestaxes
  • add_journal_line
  • add_salestax_to_entities
  • attach_file
  • clear_entity_tags
  • create_account
  • create_asset
  • create_bank_account
  • create_folder
  • create_income_expenses_bulk
  • create_tag
  • delete_client
  • delete_clients_bulk
  • delete_document
  • delete_document_line
  • delete_expense
  • delete_income
  • delete_journal_entry
  • delete_message
  • delete_product
  • delete_supplier

Only use plugins from developers you trust. Anthropic does not control which tools developers make available and cannot verify that they will work as intended or that they won’t change.

View all plugins

Google Cloud BigQuery

BigQuery: Advanced analytical insights for agents

By Google

Add Google Cloud BigQuery in Claude (opens in new tab)

Notion

Auto-connect

Connect your Notion workspace to search, update, and power workflows across tools

By Notion

Add Notion in Claude (opens in new tab)

Supabase

Auto-connect

Manage databases, authentication, and storage

By Supabase

Add Supabase in Claude (opens in new tab)

Airtable

Bring your structured data to Claude

By Airtable

Add Airtable in Claude (opens in new tab)

Cloudflare

Build websites and applications, and manage your Cloudflare account

By Cloudflare

Add Cloudflare in Claude (opens in new tab)

Lovable

Auto-connect

Build, iterate, inspect, and deploy Lovable apps

By Lovable

Add Lovable in Claude (opens in new tab)