StubHub

Find tickets on the World's Largest Ticket Marketplace

Add to Claude
(opens in new tab)

StubHub makes it easy to explore live events directly from Claude. Access live ticket availability, pricing, and view quality in real time with an assistant that remembers your preferences. With over 50 million listings across 200+ countries, you can discover concerts, sports, theater, comedy, festivals, and more — all in one place.

Tools

  • event_search
  • fetch_listings
  • highlight_listing

Only use plugins from developers you trust. Anthropic does not control which tools developers make available and cannot verify that they will work as intended or that they won’t change.

View all plugins

Google Calendar

Manage your schedule and coordinate meetings effortlessly

By Google

Add Google Calendar in Claude (opens in new tab)

Microsoft 365

Access SharePoint, OneDrive, Outlook, and Teams directly in Claude

By Anthropic

Add Microsoft 365 in Claude (opens in new tab)

Wispr Flow

Auto-connect

Your meetings, notes, and tasks from Wispr Flow — now native context for Claude.

By Wispr Flow

Add Wispr Flow in Claude (opens in new tab)

Ticketmaster

Search Ticketmaster For Events And View Tickets

By Ticketmaster

Add Ticketmaster in Claude (opens in new tab)

Fever Event Discovery

Discover live entertainment events worldwide

By Fever

Add Fever Event Discovery in Claude (opens in new tab)

Calendly

Manage scheduling and access meeting recaps

By Calendly

Add Calendly in Claude (opens in new tab)