Studytote

Homework, assignments and exams from your own courses, plus flashcards, quizzes, exam prep and study plans, for university and adult learners aged 18+. Connects the Studytote MCP server and adds five study-coaching skills.

Add to Claude
(opens in new tab)

What’s included

  • StudytoteConnects to studytote.com

  • assignment-coachHelp a student understand an assignment or homework task, its rubric and how to plan it, without doing the work for them. Use when a student asks about a specific assignment, essay, lab report, proble…
  • exam-prepBuild an exam revision plan and practice questions from the student's own syllabus, lecture notes and weak topics. Use when a student mentions an upcoming exam, midterm, final or quiz.
  • flashcard-reviewRun a spaced-repetition flashcard review of the student's saved cards that are due. Use for "quiz me", "review my flashcards", "test me on my cards".
  • study-coachHow to tutor a student with Studytote. Use whenever a student asks for help with a course, homework, an assignment, an exam, flashcards or a study plan and the Studytote tools are available.
  • whats-dueShow a student what homework, assignments, quizzes and exams are due soon across all their courses and what to start first. Use for "what's due", "what homework do I have", "what should I work on toda…
View all plugins

Wispr Flow

Auto-connect

Your meetings, notes, and tasks from Wispr Flow — now native context for Claude.

Add Wispr Flow in Claude (opens in new tab)

Notion

Auto-connect

Connect your Notion workspace to search, update, and power workflows across tools

Add Notion in Claude (opens in new tab)

Atlassian

Auto-connect

Search, read and update Jira, Confluence, Bitbucket, Loom and other Atlassian apps with your existing Atlassian permissions.

Add Atlassian in Claude (opens in new tab)

HubSpot

Auto-connect

CRM context for every answer, insight, and action

Add HubSpot in Claude (opens in new tab)

Linear

Auto-connect

Manage issues, projects & team workflows in Linear

Add Linear in Claude (opens in new tab)

Granola

Auto-connect

The AI notepad for meetings, now in Claude. Ask about your notes, transcripts and meeting context.

Add Granola in Claude (opens in new tab)