Stytch

Manage your Stytch Project

Add to Claude
(opens in new tab)

The Stytch MCP Server enables AI assistants to programmatically manage your Stytch Project like Redirect URLs, Email Templates, and more.

Tools

  • createProject
  • listProjects
  • createRedirectURL
  • getAllRedirectURLs
  • updateRedirectURL
  • deleteRedirectURL
  • createPublicToken
  • getAllPublicTokens
  • deletePublicToken
  • createSecret
  • deleteSecret
  • createEmailTemplate
  • getAllEmailTemplates
  • deleteEmailTemplate
  • updateEmailTemplate
  • getPasswordStrengthConfig
  • setPasswordStrengthConfig
  • getConsumerSDKConfig
  • getB2BSDKConfig
  • updateConsumerSDKConfig
  • updateB2BSDKConfig

Only use plugins from developers you trust. Anthropic does not control which tools developers make available and cannot verify that they will work as intended or that they won’t change.

View all plugins

Atlassian

Auto-connect

Search, read and update Jira, Confluence, Bitbucket, Loom and other Atlassian apps with your existing Atlassian permissions.

By Atlassian

Add Atlassian in Claude (opens in new tab)

Supabase

Auto-connect

Manage databases, authentication, and storage

By Supabase

Add Supabase in Claude (opens in new tab)

Vercel

Auto-connect

Analyze, debug, and manage projects and deployments

By Vercel

Add Vercel in Claude (opens in new tab)

Linear

Auto-connect

Manage issues, projects & team workflows in Linear

By Linear (Linear Orbit, Inc.)

Add Linear in Claude (opens in new tab)

Context7

Up-to-date docs for LLMs and AI code editors

By Context7

Add Context7 in Claude (opens in new tab)

Cloudflare

Build websites and applications, and manage your Cloudflare account

By Cloudflare

Add Cloudflare in Claude (opens in new tab)