Subbly

The all-in-one ecommerce platform

Add to Claude
(opens in new tab)

Subbly is an all-in-one ecommerce platform allowing you to use AI to launch, run, and grow any ecommerce or subscription ecommerce business model.

Subbly provides everything you need to get started building your dream ecommerce website using AI, and to grow your business. Subbly is used by first time entrepreneurs and established brands who are scaling.

Free trial available for new users.

Tools

  • apply_subscription_discount
  • apply_subscription_item_discount
  • archive_bundle
  • archive_bundle_plan
  • archive_collection
  • archive_coupon
  • archive_inventory_item
  • archive_one_time_product
  • archive_order
  • archive_plan
  • archive_subscription_product
  • archive_variant
  • batch_bundle_items
  • batch_collection_items
  • batch_order_shipping_items
  • batch_variants
  • cancel_order
  • cancel_subscription
  • change_customer_balance
  • change_subscription_item_plan
  • change_subscription_item_variant
  • change_subscription_plans
  • create_address
  • create_bundle

Only use plugins from developers you trust. Anthropic does not control which tools developers make available and cannot verify that they will work as intended or that they won’t change.

View all plugins

Shopify

Build, manage, and analyze your Shopify store

By Shopify

Add Shopify in Claude (opens in new tab)

Zillow

Search homes, rentals, neighborhoods, and affordability

By Zillow Inc.

Add Zillow in Claude (opens in new tab)

Bling MCP

Access and manage your Bling directly in Claude.

By Bling

Add Bling MCP in Claude (opens in new tab)

Yelp

Discover and connect with local services, restaurants, and nearby businesses

By Yelp Inc.

Add Yelp in Claude (opens in new tab)

Salesforce

New

Sell, serve, and operate at scale with Salesforce.

By Salesforce

Add Salesforce in Claude (opens in new tab)

Print.com BV

Get inspired,configure and price print products from our full catalogue and manage Print.com orders without leaving Claude.

By Print.com

Add Print.com BV in Claude (opens in new tab)