Subbly Ecommerce Toolkit

Connect your AI assistant to Subbly, the ecommerce platform. Manage products, bundles, subscriptions, customers, orders, coupons and webhooks in your store, and build custom storefronts with the Subbly SDK and cart widget.

Add to Claude
(opens in new tab)

What’s included

  • subblyStart here for any Subbly task. Subbly is a subscription commerce platform for subscription boxes, memberships and one-time products. Use when the user mentions Subbly, their Subbly store, shop or adm…
  • subbly-cart-and-checkoutHelps you write storefront code for the Subbly cart and checkout: load the hosted cart widget (SubblyCart.js), add products, plans, variants, bundles and surveys to the cart with `useSubblyCart` from…
  • subbly-catalogCreate and change what a Subbly store sells: one-time products, gift cards, subscription products, variants, plans, prices, fixed and build-your-own bundles (subscription boxes, kits, curated or custo…
  • subbly-couponsCreate, change and retire Subbly coupons and discount codes: percent or amount off, first box free or discounted, free shipping, free gift products with an order, limits on who can use a code and how…
  • subbly-customers-and-ordersLook up and manage Subbly customers, orders and billing: find a customer, edit their details, tags, consent, notes, saved addresses, pickup contacts and payment methods, give or remove store credit, e…
  • subbly-store-insightsAnswer business questions about a Subbly store from live data, without changing anything: how many active subscribers, new signups, cancellations and why customers cancel, revenue and paid invoices fo…
View all plugins

Small Business

Pre-built small business workflows to help you run and grow your business. Supports a majority of the tools you already use. You approve every step that touches money or customers. Install and then ask Claude to help you get onboarded.

Add Small Business in Claude (opens in new tab)

Google Drive

Search, read, and upload files instantly

Add Google Drive in Claude (opens in new tab)

Microsoft 365

Access SharePoint, OneDrive, Outlook, and Teams directly in Claude

Add Microsoft 365 in Claude (opens in new tab)

Slack

Auto-connect

Send messages, create canvases, and fetch Slack data

Add Slack in Claude (opens in new tab)

Notion

Auto-connect

Connect your Notion workspace to search, update, and power workflows across tools

Add Notion in Claude (opens in new tab)

Atlassian

Auto-connect

Search, read and update Jira, Confluence, Bitbucket, Loom and other Atlassian apps with your existing Atlassian permissions.

Add Atlassian in Claude (opens in new tab)