Subframe

Design and edit UI in Subframe with the design canvas in chat. A free Figma alternative where you can create or redesign web and mobile app screens, dashboards, and websites.

Add to Claude
(opens in new tab)

Design or redesign mobile and desktop app screens and websites that reflect your taste, not generic AI slop. Subframe is a visual design tool built on HTML and CSS. Start with inspiration from real apps and landing pages, then compare variations side by side on the design canvas in chat. All designs open fullscreen for review and visual editing on desktop and phones. Subframe learns your preferences, and design documents record your decisions so new screens build on them.

Subframe enables you to build a design system with code-ready headless components (Radix, shadcn, Base UI) and design tokens in a theme. The design system is a single source of truth, so new screens are designed with those same components and tokens and every screen updates when they change.

A coding agent can implement designs in your codebase in any frontend stack, including React, Vue or plain HTML, styled with Tailwind or CSS. You can also export a page or component as a PNG, JPG or PDF to share the design with someone. Requires a Subframe account. No limit on MCP tool calls, on every plan.

Tools

  • add_fonts
  • add_icons
  • add_images
  • create_asset_upload
  • create_component
  • create_page
  • create_project
  • delete_canvas
  • delete_component
  • delete_design_document
  • delete_folder
  • delete_fonts
  • delete_icons
  • delete_images
  • delete_page
  • delete_project
  • delete_snippet
  • delete_theme
  • design_component
  • design_page
  • design_snippet
  • duplicate
  • edit_component
  • edit_page

Only use plugins from developers you trust. Anthropic does not control which tools developers make available and cannot verify that they will work as intended or that they won’t change.

View all plugins

Canva

Auto-connect

Search, create, autofill, and export Canva designs

By Canva

Add Canva in Claude (opens in new tab)

Atlassian

Auto-connect

Search, read and update Jira, Confluence, Bitbucket, Loom and other Atlassian apps with your existing Atlassian permissions.

By Atlassian

Add Atlassian in Claude (opens in new tab)

Figma

Auto-connect

Generate diagrams and better code from Figma context

By Figma

Add Figma in Claude (opens in new tab)

Linear

Auto-connect

Manage issues, projects & team workflows in Linear

By Linear (Linear Orbit, Inc.)

Add Linear in Claude (opens in new tab)

Adobe

Design, combine, and edit with Adobe pro tools

By Adobe Inc.

Add Adobe in Claude (opens in new tab)

Wispr Flow

Auto-connect

Your meetings, notes, and tasks from Wispr Flow — now native context for Claude.

By Wispr Flow

Add Wispr Flow in Claude (opens in new tab)