Subtext
Anthropic verifiedReview Subtext session recordings and manage privacy rules
- Plugin sourceView source
Other plugins
Frontend Design
Anthropic verifiedFrontend design skill for UI/UX implementation
Superpowers
Anthropic verifiedCore skills library for Claude Code: TDD, debugging, collaboration patterns, and proven techniques
Code Review
Anthropic verifiedAutomated code review for pull requests using multiple specialized agents with confidence-based scoring
Context7
Anthropic verifiedUpstash Context7 MCP server for up-to-date documentation lookup. Connects to Context7's hosted remote MCP server (https://mcp.context7.com/mcp) — no local Node.js or npx required — to pull version-specific documentation and code examples directly from source repositories into your LLM context. Authenticate with Context7 when prompted.
Code Simplifier
Anthropic verifiedAgent that simplifies and refines code for clarity, consistency, and maintainability while preserving functionality
Playwright
Anthropic verifiedBrowser automation and end-to-end testing MCP server by Microsoft. Enables Claude to interact with web pages, take screenshots, fill forms, click elements, and perform automated browser testing workflows.