Subtext

Session replay, built for agents. Give Claude a session link and it investigates the real production session—DOM, screenshots, console, network—to find the root cause.

Add to Claude
(opens in new tab)

**Subtext is session replay built for agents instead of humans.**

Connect it and your Claude agents can open real production sessions and investigate them directly—no scrubbing a timeline, no video to watch. Learn more at https://subtext.fullstory.com/docs/introduction

Hand your agent a Subtext link from wherever it already looks—a Sentry issue, a Linear ticket, a support thread, a PR—and it jumps to the right moment, inspects screenshots and accessibility trees, diffs DOM state, and reads console and network activity to find the root cause. Then it files the fix or hands you the finding. You review the answer, not the replay.

What your agent gets:

* **Session tools it calls directly**: open a session, jump to a moment, inspect and compare state—purpose-built so agents traverse dense session data efficiently, with fewer tokens than pointing a general agent at raw replay.

* **Best-in-class capture from Fullstory**: Fullcapture behavior, pixel-perfect screenshots on demand, DOM diffs, and windowed console and network context.

* **Privacy built for production**: precision tools for agents to mask or exclude sensitive fields, plus agent-friendly DLP scanning tools over MCP.

* **Cost-effective**: Capture every session without sampling and never miss a critical user experience or bug report. Agents review the ones that matter most.

Works with Claude Code or any MCP-compatible agent. Code-first install, self-serve signup, generous free tier, usage-based pricing. Bring your own agent harness—Subtext is the session context it was missing.

Session replay used to be something humans watched. Now it's evidence your agents act on.

Tools

  • privacy-create
  • privacy-delete
  • privacy-list
  • privacy-promote
  • privacy-propose
  • review-close
  • review-snapshot
  • review-list-sessions
  • review-open
  • review-summary
  • review-zoom
  • privacy-url-list
  • privacy-url-create
  • privacy-network-list
  • privacy-network-create

Only use plugins from developers you trust. Anthropic does not control which tools developers make available and cannot verify that they will work as intended or that they won’t change.

View all plugins

Supabase

Auto-connect

Manage databases, authentication, and storage

By Supabase

Add Supabase in Claude (opens in new tab)

Vercel

Auto-connect

Analyze, debug, and manage projects and deployments

By Vercel

Add Vercel in Claude (opens in new tab)

Datadog

Auto-connect

Debug and resolve issues using Datadog telemetry

By Datadog

Add Datadog in Claude (opens in new tab)

Sentry

Search, query, and debug errors intelligently

By Sentry.io

Add Sentry in Claude (opens in new tab)

Atlassian

Auto-connect

Search, read and update Jira, Confluence, Bitbucket, Loom and other Atlassian apps with your existing Atlassian permissions.

By Atlassian

Add Atlassian in Claude (opens in new tab)

Superpowers

Core skills library for Claude Code: TDD, debugging, collaboration patterns, and proven techniques

Skills and hooks · obra/superpowers

Add Superpowers in Claude (opens in new tab)