Subtotal: For Brands

Ask questions about the verified retail purchases your customers share with your brand, and manage which retailers appear in Subtotal Link.

Add to Claude
(opens in new tab)

Subtotal connects brands to verified purchase history that consumers choose to share from their retailer accounts, such as Amazon, Walmart and Target. Subtotal: For Brands brings that data into Claude, so marketing, insights and operations teams can ask questions in plain English instead of writing SQL or exporting reports.

What you can do:

- Ask about purchases, items, brands, retailers and connections: top products, spend by retailer, monthly trends, average order value, repeat buyers

- Open a single purchase to see its items, prices and quantities

- See a connection's activity history: when it was created, activated or disconnected, and by whom

- See which retailers are enabled for your account, with their Subtotal Link URLs

- Enable or disable a retailer and control who sees it in Subtotal Link

- Manage product groups, Link tokens, webhooks, flows and team invites, and disconnect a connection

Every answer is scoped to your own team's data and access settings. Queries are read-only, with limits on rows, response size and run time. Tools that change your account are marked as write actions, and those that remove or overwrite something as destructive.

Requires a Subtotal account with an active plan. Sign in with your Subtotal dashboard credentials and choose the team to connect.

Tools

  • ask
  • create_flow
  • create_link_token
  • create_product_group
  • create_webhook
  • delete_product_group
  • delete_simulated_connection
  • delete_webhook
  • disconnect_connection
  • get_account
  • get_connection
  • get_connection_activity
  • get_data_model
  • get_flow
  • get_metric
  • get_product
  • get_purchase
  • get_retailers
  • get_usage
  • invite_team_member
  • list_connection_purchases
  • list_connections
  • list_flow_actions
  • list_flow_activity

Only use plugins from developers you trust. Anthropic does not control which tools developers make available and cannot verify that they will work as intended or that they won’t change.

View all plugins

Google Cloud BigQuery

BigQuery: Advanced analytical insights for agents

By Google

Add Google Cloud BigQuery in Claude (opens in new tab)

Notion

Auto-connect

Connect your Notion workspace to search, update, and power workflows across tools

By Notion

Add Notion in Claude (opens in new tab)

Supabase

Auto-connect

Manage databases, authentication, and storage

By Supabase

Add Supabase in Claude (opens in new tab)

Shopify

Build, manage, and analyze your Shopify store

By Shopify

Add Shopify in Claude (opens in new tab)

Airtable

Bring your structured data to Claude

By Airtable

Add Airtable in Claude (opens in new tab)

Cloudflare

Build websites and applications, and manage your Cloudflare account

By Cloudflare

Add Cloudflare in Claude (opens in new tab)