Sumble

Deep research any account's teams, tech, and people

Add to Claude
(opens in new tab)

Research any company directly from Claude. See what technologies an organization uses, who works there, and what roles they're hiring for. Explore team structures, reporting lines, and active initiatives inside your target accounts.

Find decision-makers by job function and seniority. Enrich contacts with email addresses. Track hiring signals from job postings. Build and manage account and contact lists without leaving your conversation.

Sumble turning hours of manual account research into a single query.

Tools

  • GetAccountInformation
  • GetMyCompanyProfile
  • LogOut
  • SearchTechnologies
  • FindOrganizations
  • EnrichOrganization
  • MatchOrganizations
  • ListOrganizationLists
  • GetOrganizationList
  • CreateOrganizationList
  • AddOrganizationsToList
  • ListContactLists
  • GetContactList
  • CreateContactList
  • AddContactsToList
  • FindJobs
  • GetJobDescription
  • FindRelatedPeopleToJob
  • FindPeople
  • EnrichPerson
  • FindRelatedPeopleToPerson
  • Query
  • ListTables

Only use plugins from developers you trust. Anthropic does not control which tools developers make available and cannot verify that they will work as intended or that they won’t change.