Summ

Connect your Summ account to your AI assistant to review crypto transactions, resolve reconciliation issues, and check tax reports in plain language.

Add to Claude
(opens in new tab)

Summ turns transaction history from exchanges, wallets, and blockchains into accountant-ready crypto tax reports. This connector gives your AI assistant direct access to your Summ account, so you can work through your data by asking rather than clicking.

Once connected, you can ask your assistant to:

• Search and filter transactions across every connected source, exchange, and chain

• Find and work through reconciliation issues — missing purchase history, negative balances, unpriced transactions

• Bulk edit transactions, with an undo path if a change doesn't land the way you expected

• Check capital gains, income, and inventory reports for any tax year

• Review your tax settings and see how they affect a calculation

• Confirm an import has finished syncing before relying on the numbers

This is built for people with messy portfolios: years of history, multiple exchanges, DeFi activity across several chains. It's equally useful for accountants reconciling a client's data before lodgement.

Tools

  • add_manual_transaction
  • bulk_edit_transactions
  • connect_exchange
  • connect_wallet
  • create_rule
  • edit_transaction
  • export_report
  • find_integration
  • get_account_import_url
  • get_accounts
  • get_amma_statement_status
  • get_data_issues
  • get_dividend_reinvestment
  • get_filter_options
  • get_import_instructions
  • get_pending_corporate_actions
  • get_plans
  • get_portfolio
  • get_summ_skill
  • get_tax_report
  • get_tax_settings
  • get_transaction_merge_plan
  • inspect_transaction
  • list_summ_rules

Only use plugins from developers you trust. Anthropic does not control which tools developers make available and cannot verify that they will work as intended or that they won’t change.

View all plugins

Intuit QuickBooks

Categorize bank transactions, reconcile accounts, send invoices, and run reports with QuickBooks in Claude.

By Intuit QuickBooks

Add Intuit QuickBooks in Claude (opens in new tab)

Intuit Accountant Suite

Beta

Categorize, reconcile, close and report on QuickBooks client books, built for accounting and bookkeeping firms.

By Intuit QuickBooks

Add Intuit Accountant Suite in Claude (opens in new tab)

Pennylane

Ask Claude about your Pennylane data: invoices, bank transactions, ledger, financial statements and VAT, read-only.

By Pennylane

Add Pennylane in Claude (opens in new tab)

AnythingMCP

Connect Claude to SAP, weclapp, DATEV, Odoo, Etsy, Shopware, Billbee, Sendcloud, Deutsche Bahn, Telegram, Bundesbank & 180+ business APIs — or turn any REST, SOAP, GraphQL or SQL API into MCP tools.

By helpcode.ai

Add AnythingMCP in Claude (opens in new tab)

Gemini

Connect AI assistants to live crypto markets, prediction markets, your trading accounts, all through our secure read-only plugin

By Gemini Space Station, LLC

Add Gemini in Claude (opens in new tab)

etoro

etoro. Where Our Collective Intelligence Meets Your Claude

By etoro

Add etoro in Claude (opens in new tab)