Sumo Logic

Query logs, investigate security insights, search alerts, and manage dashboards across your Sumo Logic environment.

Add to Claude
(opens in new tab)

Connect Claude to your Sumo Logic environment to query logs, investigate security insights, and manage operational dashboards through natural language.

**Log Search** — Run Sumo Logic queries with time-range filtering, aggregation, and auto-parsing. Discover partitions, custom fields, and field extraction rules to build targeted queries.

**Cloud SIEM** — List and investigate security insights by severity, entity, or status. Update insight status and assignees. Query and create detection rules (match and threshold rules).

**Alerts** — Search and retrieve alerts by status, severity, and monitor name.

**Dashboards** — Create, retrieve, list, and update dashboards.

Supports OAuth 2.0 authentication with deployment-specific regional endpoints. Requires a Sumo Logic account with MCP Server access enabled (enabled by default).

Tools

  • alerts___alertsReadById
  • alerts___alertsSearch
  • dashboards___createDashboard
  • dashboards___getDashboard
  • dashboards___listDashboards
  • dashboards___updateDashboard
  • discovery___listCustomFields
  • discovery___listExtractionRules
  • discovery___listPartitions
  • insights___getAllInsights
  • insights___getInsight
  • insights___getInsights
  • insights___updateInsightAssignee
  • insights___updateInsightStatus
  • log-search___runLogSearch
  • rules___createTemplatedMatchRule
  • rules___createThresholdRule
  • rules___getRule
  • rules___getRules
  • x_amz_bedrock_agentcore_search

Only use plugins from developers you trust. Anthropic does not control which tools developers make available and cannot verify that they will work as intended or that they won’t change.

View all plugins

Supabase

Auto-connect

Manage databases, authentication, and storage

Add Supabase in Claude (opens in new tab)

Cloudflare

Build websites and applications, and manage your Cloudflare account

Add Cloudflare in Claude (opens in new tab)

Notion

Auto-connect

Connect your Notion workspace to search, update, and power workflows across tools

Add Notion in Claude (opens in new tab)

Atlassian

Auto-connect

Search, read and update Jira, Confluence, Bitbucket, Loom and other Atlassian apps with your existing Atlassian permissions.

Add Atlassian in Claude (opens in new tab)

Superpowers

Core skills library for Claude Code: TDD, debugging, collaboration patterns, and proven techniques

Add Superpowers in Claude (opens in new tab)

Vercel

Auto-connect

Analyze, debug, and manage projects and deployments

Add Vercel in Claude (opens in new tab)