Sumo Logic
Anthropic verifiedSumo Logic observability for Claude Code. Investigate logs, analyze incidents, check alerts, review security insights, and manage dashboards using the Sumo Logic MCP server.
Other plugins
Frontend Design
Anthropic verifiedFrontend design skill for UI/UX implementation
Superpowers
Anthropic verifiedCore skills library for Claude Code: TDD, debugging, collaboration patterns, and proven techniques
Code Review
Anthropic verifiedAutomated code review for pull requests using multiple specialized agents with confidence-based scoring
Context7
Anthropic verifiedUpstash Context7 MCP server for up-to-date documentation lookup. Connects to Context7's hosted remote MCP server (https://mcp.context7.com/mcp) — no local Node.js or npx required — to pull version-specific documentation and code examples directly from source repositories into your LLM context. Authenticate with Context7 when prompted.
Code Simplifier
Anthropic verifiedAgent that simplifies and refines code for clarity, consistency, and maintainability while preserving functionality
Playwright
Anthropic verifiedBrowser automation and end-to-end testing MCP server by Microsoft. Enables Claude to interact with web pages, take screenshots, fill forms, click elements, and perform automated browser testing workflows.