Sumsub

Verify identities, businesses, and prevent fraud

Add to Claude
(opens in new tab)

Bring your compliance operations into Claude. Connect to your Sumsub account to onboard applicants, generate verification links, and pull live data on identities, businesses, transactions, AML screening cases, and fraud networks—all in plain language. Triage your review queue by risk, assemble due-diligence dossiers, investigate suspicious activity, and draft regulatory reports without clicking through the Dashboard. Turn full-cycle verification into an AI-powered workflow that moves at the speed of conversation.

Tools

  • how_to_sumsub
  • verification_level_list
  • verification_level_get
  • questionnaire_list
  • questionnaire_get
  • vasp_list
  • applicant_status_get
  • applicant_list
  • applicant_get
  • applicant_timeline_get
  • transaction_get
  • transaction_list
  • applicant_aml_case_get
  • applicant_fraud_network_list
  • applicant_create_individual
  • applicant_create_company
  • verification_link_create
  • feedback

Only use plugins from developers you trust. Anthropic does not control which tools developers make available and cannot verify that they will work as intended or that they won’t change.

View all plugins

Stripe

Payment processing and financial infrastructure tools

By Stripe

Add Stripe in Claude (opens in new tab)

Retiring January 2027. Send QuickBooks invoices, estimates, payment links; get reports, bills, customers, leads, payroll, benchmarks and loans. Move to Intuit QuickBooks to keep working in Claude.

By Intuit QuickBooks

Add [Retiring] Intuit QuickBooks in Claude (opens in new tab)

Xero

Access your Xero financials from any conversation

By Xero Limited

Add Xero in Claude (opens in new tab)

Hostinger Connector

Manage your Hostinger services via Claude — deploy websites, launch eCommerce stores, configure domains and DNS, control VPS servers, run email marketing campaigns, and manage your subscriptions.

By Hostinger

Add Hostinger Connector in Claude (opens in new tab)

Interactive Brokers (IBKR)

Trade, invest, analyze, and manage global markets

By Interactive Brokers

Add Interactive Brokers (IBKR) in Claude (opens in new tab)

NetSuite

Connect Claude to NetSuite data for analysis & insights

By Oracle NetSuite

Add NetSuite in Claude (opens in new tab)