SumUp

Skills for SumUp payment integrations across terminal and online checkout flows

  • Install in
  • Plugin source View source
  • Installs 2,389

Integrate SumUp payment processing into your apps with guided implementation across terminal and online checkout flows. This plugin provides a comprehensive decision framework that helps you choose the right integration path — whether you're building in-person POS apps with card readers, embedding online checkout widgets, or orchestrating payments server-side via API. It connects to SumUp's MCP server for live API access and bundles detailed reference documentation for 18 integration types including server SDKs (Node.js, Python, Go, Java, PHP, Rust, .NET), terminal solutions (Android Reader SDK, iOS Terminal SDK, Tap to Pay, Cloud API, Payment Switch), and online options (Checkout Widget, Checkouts API, React Native SDK, Swift Checkout SDK, webhooks, and alternative payment methods).

The plugin enforces SumUp's security best practices throughout development — keeping API keys server-side, preventing raw card data handling, ensuring server-to-server checkout creation, and requiring unique transaction references for duplicate prevention. Every implementation includes failure handling strategies and validation test plans.

How to use: Ask Claude to help you build a SumUp integration. For example, try "Integrate SumUp card payments into my Android POS app", "Add SumUp online checkout to my e-commerce site", "Set up SumUp Cloud API to control a Solo card reader remotely", or "Add SumUp payment processing to my Node.js backend". The plugin will identify the right integration path, walk you through the implementation end-to-end, and provide endpoint specifications with retry and error handling.

Other plugins

Frontend Design

Frontend design skill for UI/UX implementation

Superpowers

Core skills library for Claude Code: TDD, debugging, collaboration patterns, and proven techniques

Code Review

Automated code review for pull requests using multiple specialized agents with confidence-based scoring

Context7

Upstash Context7 MCP server for up-to-date documentation lookup. Connects to Context7's hosted remote MCP server (https://mcp.context7.com/mcp) — no local Node.js or npx required — to pull version-specific documentation and code examples directly from source repositories into your LLM context. Authenticate with Context7 when prompted.

Code Simplifier

Agent that simplifies and refines code for clarity, consistency, and maintainability while preserving functionality

Playwright

Browser automation and end-to-end testing MCP server by Microsoft. Enables Claude to interact with web pages, take screenshots, fill forms, click elements, and perform automated browser testing workflows.