Supabase

Official Supabase plugin for Claude Code with bundled Supabase skills and MCP access for project management, database work, auth, storage, and Postgres best practices.

  • Install in
  • Plugin source View source
  • Installs 118,617

Connect Claude directly to your Supabase backend for seamless database management, project operations, and development workflows. This plugin provides over 20 tools for managing your Supabase infrastructure through natural conversation.

Key features include SQL query execution, table design with migration tracking, project creation and management, log retrieval for debugging, TypeScript type generation from your schema, Edge Function deployment, and experimental database branching for development workflows.

How to use: After connecting your Supabase account, you can interact with your projects naturally. Try prompts like "List all my Supabase projects", "Run a SQL query to get all users created this month", "Generate TypeScript types for my database schema", "Show me the logs for my Edge Functions", or "Create a new migration to add an email column to the users table".

Other plugins

Frontend Design

Frontend design skill for UI/UX implementation

Superpowers

Core skills library for Claude Code: TDD, debugging, collaboration patterns, and proven techniques

Code Review

Automated code review for pull requests using multiple specialized agents with confidence-based scoring

Context7

Upstash Context7 MCP server for up-to-date documentation lookup. Connects to Context7's hosted remote MCP server (https://mcp.context7.com/mcp) — no local Node.js or npx required — to pull version-specific documentation and code examples directly from source repositories into your LLM context. Authenticate with Context7 when prompted.

Code Simplifier

Agent that simplifies and refines code for clarity, consistency, and maintainability while preserving functionality

Playwright

Browser automation and end-to-end testing MCP server by Microsoft. Enables Claude to interact with web pages, take screenshots, fill forms, click elements, and perform automated browser testing workflows.