Supabase

Manage databases, authentication, and storage

Add to Claude
(opens in new tab)

Manage Supabase projects directly through Claude. Execute SQL queries on PostgreSQL databases, design and modify table schemas, deploy serverless edge functions, and configure user authentication. Access real-time logs for debugging, generate TypeScript types for your schema, create and apply database migrations, and manage development branches through natural language commands.

Tools

  • list_organizations
  • get_organization
  • list_projects
  • get_project
  • get_cost
  • confirm_cost
  • create_project
  • pause_project
  • restore_project
  • create_branch
  • list_branches
  • delete_branch
  • merge_branch
  • reset_branch
  • rebase_branch
  • list_tables
  • list_extensions
  • list_migrations
  • apply_migration
  • execute_sql
  • query_logs
  • get_issues
  • get_advisors
  • get_project_url

Only use plugins from developers you trust. Anthropic does not control which tools developers make available and cannot verify that they will work as intended or that they won’t change.

View all plugins

Vercel

Auto-connect

Analyze, debug, and manage projects and deployments

By Vercel

Add Vercel in Claude (opens in new tab)

Cloudflare

Build websites and applications, and manage your Cloudflare account

By Cloudflare

Add Cloudflare in Claude (opens in new tab)

Datadog

Auto-connect

Debug and resolve issues using Datadog telemetry

By Datadog

Add Datadog in Claude (opens in new tab)

Netlify

Create, deploy, manage, and secure websites on Netlify.

By Netlify

Add Netlify in Claude (opens in new tab)

Lovable

Auto-connect

Build, iterate, inspect, and deploy Lovable apps

By Lovable

Add Lovable in Claude (opens in new tab)

Sentry

Search, query, and debug errors intelligently

By Sentry.io

Add Sentry in Claude (opens in new tab)