Super.com

Compare hotels and find the lowest rate

Add to Claude
(opens in new tab)

Find hotel deals on Super.com, right inside Claude. Ask for the cheapest room at a specific hotel, or compare prices across an entire city to find the best value. Results include hotel ratings, amenities, photos, and a direct booking link, so you can compare options and book with confidence on Super.com.

Tools

  • get_rates_for_hotel
  • get_lowest_price_for_hotel
  • get_rates_for_city
  • get_experiences_for_city

Only use plugins from developers you trust. Anthropic does not control which tools developers make available and cannot verify that they will work as intended or that they won’t change.

View all plugins

Booking.com

Find hotels, homes and more

Add Booking.com in Claude (opens in new tab)

Expedia

Plan travel: search flights and hotels with real-time prices and maps

Add Expedia in Claude (opens in new tab)

Kiwi.com

Search flights in Claude

Add Kiwi.com in Claude (opens in new tab)

AccuWeather®

Hyper-local forecasts & alerts

Add AccuWeather® in Claude (opens in new tab)

lastminute.com

Search, compare and book flights, dynamic packages (flight + hotel) and hotels across global airlines and hotel suppliers.

Add lastminute.com in Claude (opens in new tab)

SlickTrip

Search flights, hotels and seats, then get alerted the moment a price drops.

Add SlickTrip in Claude (opens in new tab)