SuperBooks

Financial OS for small businesses

Add to Claude
(opens in new tab)

SuperBooks is bookkeeping for freelancers and small teams: bank transactions with AI categorisation, invoices, customers, a receipt inbox and document vault, a time tracker, and financial reports. The SuperBooks connector lets Claude work your books from your own account - list and inspect transactions, fix a category or status, find unpaid or overdue invoices, draft a new invoice (never sent until you say so), look up or add customers, search receipts and documents, match a receipt to a transaction, track time, and pull profit & loss, burn rate, runway, spending, revenue, balances, top customers and recurring expenses. It serves Claude two tools, search_tools and execute_typescript, through which it reaches these operations.

Safety is built in. Every connection goes through OAuth with per-scope consent, and a tool whose scope you did not grant is never offered. Destructive operations (deletes and voiding invoices) sit behind a team-level "Destructive AI tools" switch that is OFF by default, in addition to the credential's scope. Credentials are rate-limited to 120 calls a minute and can be revoked instantly from Settings > Developer.

The connector never moves money: bank connections, payments and billing exist only in the app. Sending an invoice emails it to your customer, and nothing else leaves your account. No purchases are made in-chat, no images, video or audio are generated, and no ads are served. Works on every SuperBooks plan.

Tools

  • search_tools
  • execute_typescript

Only use plugins from developers you trust. Anthropic does not control which tools developers make available and cannot verify that they will work as intended or that they won’t change.

View all plugins

Notion

Auto-connect

Connect your Notion workspace to search, update, and power workflows across tools

By Notion

Add Notion in Claude (opens in new tab)

Wispr Flow

Auto-connect

Your meetings, notes, and tasks from Wispr Flow — now native context for Claude.

By Wispr Flow

Add Wispr Flow in Claude (opens in new tab)

Google Cloud BigQuery

BigQuery: Advanced analytical insights for agents

By Google

Add Google Cloud BigQuery in Claude (opens in new tab)

Atlassian

Auto-connect

Search, read and update Jira, Confluence, Bitbucket, Loom and other Atlassian apps with your existing Atlassian permissions.

By Atlassian

Add Atlassian in Claude (opens in new tab)

Supabase

Auto-connect

Manage databases, authentication, and storage

By Supabase

Add Supabase in Claude (opens in new tab)

HubSpot

Auto-connect

CRM context for every answer, insight, and action

By HubSpot

Add HubSpot in Claude (opens in new tab)