Superclock

Real alarms on your iPhone, set from a conversation.

Add to Claude
(opens in new tab)

What’s included

  • SuperclockConnects to mcp.superclock.app

  • superclock-alarmsSet, change and remove real alarms on the person's iPhone with Superclock, start and stop timers, set limits on time in apps, see and undo changes, and send feedback. Use when the person asks for an a…
  • superclock-cannot-doWhat Superclock cannot do, so an assistant says so instead of pretending. Use when the person asks Superclock to pick the apps a limit counts, read their texts, calendar, Health or contacts, ring for…
  • superclock-onboardingSet up Superclock: connect it, then check an iPhone (or, for timers, a Mac) is signed in. Use when the person first connects Superclock, asks what it can do, or a tool answers that no iPhone or Mac is…
View all plugins

Strava

Analyze, summarize, and explore your Strava data

Add Strava in Claude (opens in new tab)

Movena

New

Connect Claude to Movena. Gym owners and staff ask about leads, member check-ins, bookings and their gym; members ask about their own training. Read-only, and only with your approval in Movena.

Add Movena in Claude (opens in new tab)

athletedata

Connect Garmin, WHOOP, Oura, Apple Health and 40+ apps so Claude can analyse your training, sleep and HRV and send workouts straight to your watch.

Add athletedata in Claude (opens in new tab)

Hevy

Hevy is a mobile app for tracking gym workouts. Analyse your workouts, build programs and save them to Hevy.

Add Hevy in Claude (opens in new tab)

AllTrails

Find your next hike

Add AllTrails in Claude (opens in new tab)

Function Health

Lab test insights, health answers, nutrition plans

Add Function Health in Claude (opens in new tab)