Superdesign

Design or redesign frontend UI, presentations, and marketing graphics on the Superdesign infinite canvas. Uses approved slide outlines, project context, and branchable drafts you refine.

Add to Claude
(opens in new tab)

What’s included

superdesignDesign or redesign frontend UI, presentations, and graphics on the Superdesign canvas with a choice of leading AI models. Use whenever the user wants to design a page, feature, flow, slide deck, or br…Skill
View all plugins

Canva

Auto-connect

Search, create, autofill, and export Canva designs

Add Canva in Claude (opens in new tab)

Figma

Auto-connect

Generate diagrams and better code from Figma context

Add Figma in Claude (opens in new tab)

Frontend Design

Frontend design skill for UI/UX implementation

Add Frontend Design in Claude (opens in new tab)

Adobe

Design, combine, and edit with Adobe pro tools

Add Adobe in Claude (opens in new tab)

Design

Accelerate design workflows — critique, design system management, UX writing, accessibility audits, research synthesis, and dev handoff. From exploration to pixel-perfect specs.

Add Design in Claude (opens in new tab)

Shopify

Build, manage, and analyze your Shopify store

Add Shopify in Claude (opens in new tab)