Superhuman Docs

Create, search, update docs and tables

Add to Claude
(opens in new tab)

Connect Claude with Superhuman Docs to bring your docs, tables, and data into your AI workflow. Create new docs and tables from simple descriptions; turn rough notes into polished, shareable write-ups; update existing tables & charts without leaving the conversation; and search your content right from claude without needing to dig through your workspace.

Tools

  • tool_guide
  • name_match
  • url_convert
  • document_create
  • document_delete
  • document_outline
  • page_create
  • page_update
  • page_delete
  • page_describe
  • content_read
  • content_modify
  • content_duplicate
  • content_image_upload
  • table_create
  • table_delete
  • table_columns_read
  • table_columns_manage
  • table_columns_delete
  • table_rows_read
  • table_rows_manage
  • table_rows_delete
  • table_view_manage
  • table_view_delete

Only use plugins from developers you trust. Anthropic does not control which tools developers make available and cannot verify that they will work as intended or that they won’t change.

View all plugins

Google Drive

Search, read, and upload files instantly

Add Google Drive in Claude (opens in new tab)

Microsoft 365

Access SharePoint, OneDrive, Outlook, and Teams directly in Claude

Add Microsoft 365 in Claude (opens in new tab)

Slack

Auto-connect

Send messages, create canvases, and fetch Slack data

Add Slack in Claude (opens in new tab)

Notion

Auto-connect

Connect your Notion workspace to search, update, and power workflows across tools

Add Notion in Claude (opens in new tab)

Atlassian

Auto-connect

Search, read and update Jira, Confluence, Bitbucket, Loom and other Atlassian apps with your existing Atlassian permissions.

Add Atlassian in Claude (opens in new tab)

Linear

Auto-connect

Manage issues, projects & team workflows in Linear

Add Linear in Claude (opens in new tab)