Superhuman Mail

The best email & calendar assistant for Gmail & Outlook

Add to Claude
(opens in new tab)

Superhuman Mail helps you stay on top of email:

* **Auto Labels.** Separates what needs a reply from what is FYI.

* **Auto Drafts.** Drafts replies in your own voice, so you can respond faster.

* **Auto Archive.** Moves low-priority emails out of your inbox without deleting them.

You can also use Superhuman Mail to build powerful workflows across Gmail, Outlook, and Google Calendar. Search your inboxes and calendars, draft replies, check Read Statuses, send email, schedule events, get reminders to follow-up, add reusable Snippets, comment on emails with your team, and manage multiple Gmail and Outlook accounts—all from Claude.

For example:

* Summarize your emails: "every morning, summarize all tech newsletters I received this week"

* Draft emails in your voice and tone: "draft an email introducing myself to the new team"

* Send emails from Claude: "forward the last invoice to finance@acme.co and say it’s approved"

* Check read statuses: "who hasn’t opened the exec dinner invite yet?"

* Prepare for your day: "what do I need to prepare for tomorrow's meetings?"

* Manage multiple accounts: "add maya@acme.xyz to Superhuman Mail"

Tools

  • get_attachment
  • mark_spam
  • list_splits
  • create_or_update_draft
  • create_or_update_event
  • discard_draft
  • get_availability
  • get_labels
  • get_message
  • get_read_statuses
  • get_thread
  • list_threads
  • query_email_and_calendar
  • send_draft
  • trash_thread
  • undo_send
  • unsubscribe
  • update_personalization
  • update_thread
  • get_draft_send_status
  • list_accounts
  • list_drafts
  • get_draft
  • get_read_status_feed

Only use plugins from developers you trust. Anthropic does not control which tools developers make available and cannot verify that they will work as intended or that they won’t change.

View all plugins

Microsoft 365

Access SharePoint, OneDrive, Outlook, and Teams directly in Claude

By Anthropic

Add Microsoft 365 in Claude (opens in new tab)

Gmail

Draft replies, summarize threads, & search your inbox

By Google

Add Gmail in Claude (opens in new tab)

Google Calendar

Manage your schedule and coordinate meetings effortlessly

By Google

Add Google Calendar in Claude (opens in new tab)

Slack

Auto-connect

Send messages, create canvases, and fetch Slack data

By Slack

Add Slack in Claude (opens in new tab)

ClickUp

Auto-connect

Project management & collaboration for teams & agents

By ClickUp

Add ClickUp in Claude (opens in new tab)

Wispr Flow

Auto-connect

Your meetings, notes, and tasks from Wispr Flow — now native context for Claude.

By Wispr Flow

Add Wispr Flow in Claude (opens in new tab)