SuperLawyer

Answer Korean law questions, analyze case documents, and browse your cases

Add to Claude
(opens in new tab)

Put SuperLawyer’s expertise in Korean law to work in your Claude conversations. The SuperLawyer MCP server answers questions on Korean statutes and case law with cited sources, from applicable provisions and their interpretation to similar Supreme Court and lower court precedents and counterarguments to opposing claims. It also supports analysis over documents in your case knowledge bases, such as case records, documentary evidence, and briefs, and lets you list the cases in your workspace so you can pick the one to ask about. Built by Law&Company; a SuperLawyer account is required.

Claude 대화 속에서 슈퍼로이어의 한국법 전문성을 활용해 보세요. 슈퍼로이어 MCP 서버는 한국 법령과 판례에 관한 질문에 근거 출처와 함께 답변합니다. 쟁점에 적용되는 조문과 그 해석은 물론, 사안과 유사한 대법원·하급심 판례, 상대방 주장에 대한 반박 논거까지 제시합니다. 사건별 지식베이스에 저장된 기록·서증·준비서면 등의 문서를 대상으로 한 분석도 지원하며, 워크스페이스의 사건 목록을 불러와 질문할 사건을 바로 선택할 수 있습니다. 로앤컴퍼니가 만들었으며, 이용에는 슈퍼로이어 계정이 필요합니다.

Tools

  • ask_superlawyer
  • ask_with_matter
  • list_matters

Only use plugins from developers you trust. Anthropic does not control which tools developers make available and cannot verify that they will work as intended or that they won’t change.

View all plugins

Brightflag

Connect to Brightflag to interact with matter, vendor and spend data within Claude.

By Brightflag

Add Brightflag in Claude (opens in new tab)

Legal Data Hunter

Search 23M+ legal docs in 160+ jurisdictions.

By GoodLegal

Add Legal Data Hunter in Claude (opens in new tab)

CourtListener

Legal research across millions of court records

By Free Law Project

Add CourtListener in Claude (opens in new tab)

iManage Work

Governed knowledge. AI ready.

By iManage LLC

Add iManage Work in Claude (opens in new tab)

CoCounsel Legal

Thomson Reuters CoCounsel Legal, in Claude

By Thomson Reuters

Add CoCounsel Legal in Claude (opens in new tab)

Arca FDA, Trials & PubMed

Free biomedical research and regulatory intelligence: FDA guidance, warning letters, drug labels, device approvals & scientific literature, with original-source citations. No account needed.

By Arca

Add Arca FDA, Trials & PubMed in Claude (opens in new tab)