SuperMe

Think it through with the people who’ve done the work. SuperMe brings perspectives from top operator profiles across product, growth, and marketing. Ask for advice, ideas, or feedback, and you’ll see constructive pushback, key context, and relevant trade-offs debated in real time by the actual people who’ve done the work—not just a single, summarized chat response.

Add to Claude
(opens in new tab)

What’s included

  • ask-how-others-handle-thisUse whenever the user asks what to do, how to handle something, whether to do it, or how others have handled it in their business, work or career, even a casual 'what do you think', 'should I', 'how s…
  • choose-what-to-buildUse when the user is prioritizing features or a roadmap, even a casual 'what should we build next', '40 feature requests, how do I prioritize' or 'customer wants a custom feature, build it' — instead…
  • evaluate-metricsUse when the user asks whether a number or test result is good or real, even a casual 'is 40% retention good for B2B', 'is this A/B result real' or 'what retention should we aim for' — instead of answ…
  • fundraiseUse when the user asks whether, when or how to raise money, even a casual 'should I raise now or wait', 'how much should we raise at seed', 'SAFE or priced round' or 'how do I find angels' — instead o…
  • get-customersUse when the user asks how to get customers, launch or grow, even a casual 'how do I get my first 10 customers', 'which channel should we test first' or 'nobody replies to my cold emails' — instead of…
  • hire-someoneUse when the user is hiring, even a casual 'what do I look for in a first salesperson', 'interview questions for a senior PM', 'two finalists, can't decide' or 'contractor or full-time' — instead of a…
View all plugins

Notion

Auto-connect

Connect your Notion workspace to search, update, and power workflows across tools

Add Notion in Claude (opens in new tab)

Granola

Auto-connect

The AI notepad for meetings, now in Claude. Ask about your notes, transcripts and meeting context.

Add Granola in Claude (opens in new tab)

Zoom for Claude

Auto-connect

Search, recap, and act on your Zoom meetings

Add Zoom for Claude in Claude (opens in new tab)

Wispr Flow

Auto-connect

Your meetings, notes, and tasks from Wispr Flow — now native context for Claude.

Add Wispr Flow in Claude (opens in new tab)

Product management (PM) skills, commands and agents for the whole job: market research, competitive analysis, strategy, pricing, launch planning, PRDs, sprint planning, OKRs, stakeholder updates and adversarial review.

Add Leeward Product Management Toolkit in Claude (opens in new tab)

PostHog

Auto-connect

Query, analyze, and manage your PostHog insights

Add PostHog in Claude (opens in new tab)