SuperMe

Ask people who've been there, get multiple perspectives, and make better decisions about your work.

Add to Claude
(opens in new tab)

SuperMe is for builders who need to think it through with people who’ve done it before. For the people with that experience, it’s a way to let your work speak for itself, turning what you know into reputation without self-promotion.

With SuperMe in Claude, ask a business question to find the people with the most experience on your problem, get instant perspectives grounded in their work, compare answers, and go deeper with that group or individual profiles. You can also search profiles and work groups, ask individual SuperMe profiles, or talk to your own profile.

SuperMe brings the people and knowledge you trust into the tools where you already work.

Tools

  • ask
  • ask_read
  • people_search
  • people_profile_read
  • file_upload
  • file_read
  • work_group_list
  • work_group_create
  • work_group_update
  • work_group_delete

Only use plugins from developers you trust. Anthropic does not control which tools developers make available and cannot verify that they will work as intended or that they won’t change.

View all plugins

Small Business

Pre-built small business workflows to help you run and grow your business. Supports a majority of the tools you already use. You approve every step that touches money or customers. Install and then ask Claude to help you get onboarded.

Add Small Business in Claude (opens in new tab)

Notion

Auto-connect

Connect your Notion workspace to search, update, and power workflows across tools

Add Notion in Claude (opens in new tab)

Atlassian

Auto-connect

Search, read and update Jira, Confluence, Bitbucket, Loom and other Atlassian apps with your existing Atlassian permissions.

Add Atlassian in Claude (opens in new tab)

Supabase

Auto-connect

Manage databases, authentication, and storage

Add Supabase in Claude (opens in new tab)

HubSpot

Auto-connect

CRM context for every answer, insight, and action

Add HubSpot in Claude (opens in new tab)

Linear

Auto-connect

Manage issues, projects & team workflows in Linear

Add Linear in Claude (opens in new tab)