Supermetrics Ads & Marketing Analytics

Google Ads, Meta Ads (Facebook, Instagram), GA4, TikTok Ads, LinkedIn Ads, Search Console, Shopify, HubSpot, 150+ more: advertising analytics, marketing reporting, PPC, paid social, SEO, organic social. Social media scheduling and posting: schedule social posts, reply to comments. Weekly reports, daily checks, audits and alerts: ROAS, search terms, wasted spend, budget pacing, ad fatigue. Agency client reports, dashboards, campaign management. Read-only analysis; changes need your OK.

Add to Claude
(opens in new tab)

What’s included

  • ad-account-auditAd account audits through Supermetrics: a one-off review of one Google Ads, Meta Ads, Microsoft Advertising, LinkedIn Ads, TikTok Ads or Snapchat account, with findings ranked by severity on tracking,…
  • ad-fatigueCreative fatigue check across Meta, TikTok, LinkedIn and other connected ad platforms: ads with rising frequency and falling CTR that need a creative refresh. Analysis only. Use for "ad fatigue", "whi…
  • amazon-adsAmazon Ads reporting through Supermetrics — Sponsored Products, Sponsored Brands and Sponsored Display spend, sales, ACoS and ROAS by campaign, keyword, search term and ASIN, plus Seller Central sales…
  • briefingWeekly cross-channel marketing briefing: the one priority to fix this week, what is working and what to ignore, across ads, GA4, Search Console and store or CRM. Use for "weekly briefing", "what shoul…
  • budget-pacingBudget pacing across ad platforms: month-to-date spend against budget, with a month-end forecast per channel. Analysis only. Use for "budget pacing", "are we on track with spend", "will we overspend t…
  • business-profileSave and reuse the team's marketing targets and context — target CPA/ROAS/CPL, monthly budgets, business type, KPIs, fiscal calendar, naming conventions, brand rules, and "known context" like intentio…

  • portfolio-analystRead-only health sweep across many ad accounts or agency clients in one pass. Use when the user manages several clients or accounts and asks "how are all my accounts doing", "which clients need attent…
View all plugins

Small Business

Pre-built small business workflows to help you run and grow your business. Supports a majority of the tools you already use. You approve every step that touches money or customers. Install and then ask Claude to help you get onboarded.

Add Small Business in Claude (opens in new tab)

Shopify

Build, manage, and analyze your Shopify store

Add Shopify in Claude (opens in new tab)

HubSpot

Auto-connect

CRM context for every answer, insight, and action

Add HubSpot in Claude (opens in new tab)

Gmail

Draft replies, summarize threads, & search your inbox

Add Gmail in Claude (opens in new tab)

Microsoft 365

Access SharePoint, OneDrive, Outlook, and Teams directly in Claude

Add Microsoft 365 in Claude (opens in new tab)

Canva

Auto-connect

Search, create, autofill, and export Canva designs

Add Canva in Claude (opens in new tab)