Supermetrics Marketing Analytics

Analyze & manage ad campaigns & social. PPC, SEO, ecommerce & social media analytics. Google Ads, Meta Ads, Facebook Ads, TikTok Ads, LinkedIn Ads, Instagram, Google Analytics, Search Console & more

Add to Claude
(opens in new tab)

Query data, analyze performance & manage ad campaigns across 200+ platforms. No existing Supermetrics account needed. Share Claude-generated live dashboards. Supports Google Ads, Facebook Ads (Meta Ads), Google Analytics, Instagram, TikTok, YouTube, LinkedIn, Shopify, Google Business Profile, Google Search Console, Amazon Ads, Microsoft Advertising (Bing), Pinterest, Snapchat, Klaviyo, HubSpot, Salesforce. Covers advertising, analytics, social media, CRM, ecommerce & email marketing

Tools

  • data_query
  • manage_campaign
  • manage_social_media
  • manage_dashboards
  • manage_business_context
  • manage_audits_and_monitors
  • campaign_and_resource_get
  • marketing_utilities
  • creative_picker
  • supermetrics_guide
  • data_source_discovery
  • accounts_discovery
  • field_discovery
  • get_async_query_results
  • get_today
  • get_user_and_team
  • manage_user_and_team
  • get_support_tickets
  • contact_supermetrics
  • get_business_context
  • get_dashboards
  • read_audits_and_monitors
  • instagram_insights

Only use plugins from developers you trust. Anthropic does not control which tools developers make available and cannot verify that they will work as intended or that they won’t change.

View all plugins

Schedule posts, analyze, and manage social media with AI

By Metricool

Add Metricool Social Media Management in Claude (opens in new tab)

Windsor.ai

Instagram, Meta Ads, Google Ads, Google Analytics, Google Search Console, Google Business Profile, YouTube, TikTok, LinkedIn & 350+ sources. Report on them and manage ads and posts.

By Windsor.ai

Add Windsor.ai in Claude (opens in new tab)

Windsor.ai for Social Media

Analyze and post organic social content across Instagram, Facebook, TikTok, YouTube, LinkedIn, Threads and Google Business Profile. Reply to comments and reviews, update videos and listings.

By Windsor.ai

Add Windsor.ai for Social Media in Claude (opens in new tab)

Buffer

Plan, schedule and analyze your social media posts

By Buffer

Add Buffer in Claude (opens in new tab)

Klaviyo

Report, strategize & create with real-time Klaviyo data

By Klaviyo

Add Klaviyo in Claude (opens in new tab)

Semrush

Auto-connect

SEO, keyword research, competitor analysis, traffic and market analytics, backlink analysis, domain analysis, and PPC

By Semrush Holdings, Inc.

Add Semrush in Claude (opens in new tab)