Superpass

Where the chip is in your passport or ID card, and how to read it with your iPhone.

Add to Claude
(opens in new tab)
  • Developer tierVerified plugins come from developers whose identity Anthropic has verified. Learn more. Verified
  • Made by system operator

What’s included

  • SuperpassConnects to mcp.superpass.me

  • superpass-passportAnswer where the chip is in a passport or ID card, and how to hold an iPhone to read it, from Superpass's research. Use when the person asks where the chip is in their passport or ID card, why their i…
View all plugins

Vercel

Auto-connect

Analyze, debug, and manage projects and deployments

Add Vercel in Claude (opens in new tab)

Context7

Up-to-date docs for LLMs and AI code editors

Add Context7 in Claude (opens in new tab)

Stripe

Payment processing and financial infrastructure tools

Add Stripe in Claude (opens in new tab)

Microsoft Learn

Search trusted Microsoft docs to power your development

Add Microsoft Learn in Claude (opens in new tab)

Marketing

Create content, plan campaigns, and analyze performance across marketing channels. Maintain brand voice consistency, track competitors, and report on what's working.

Add Marketing in Claude (opens in new tab)

Booking.com

Find hotels, homes and more

Add Booking.com in Claude (opens in new tab)