Superpowers

Core skills library for Claude Code: TDD, debugging, collaboration patterns, and proven techniques

  • Install in
  • Plugin source View source
  • Installs 1,009,371

Superpowers is a comprehensive skills framework that teaches Claude structured software development methodologies. It provides composable skills for test-driven development (TDD), systematic debugging, brainstorming, subagent-driven development with built-in code review, and the ability to author new skills.

The plugin enforces disciplined practices like "red-green-refactor" TDD cycles where tests must fail before implementation, a four-phase debugging methodology that requires root cause investigation before any fixes, and Socratic brainstorming sessions that refine requirements before coding begins.

How to use: Invoke skills with slash commands like /brainstorming to explore requirements and design before implementation, or /execute-plan to run batched implementation plans with review checkpoints. The framework includes a code-reviewer agent that evaluates implementations against plans, coding standards, and architectural principles.

For debugging, the systematic methodology guides you through root cause investigation, pattern analysis, hypothesis testing, and implementation—with safeguards that trigger architectural review after three failed fix attempts. The writing-skills module teaches you to author and test new skills using TDD principles applied to documentation.

Other plugins

Frontend Design

Frontend design skill for UI/UX implementation

Code Review

Automated code review for pull requests using multiple specialized agents with confidence-based scoring

Context7

Upstash Context7 MCP server for up-to-date documentation lookup. Connects to Context7's hosted remote MCP server (https://mcp.context7.com/mcp) — no local Node.js or npx required — to pull version-specific documentation and code examples directly from source repositories into your LLM context. Authenticate with Context7 when prompted.

Code Simplifier

Agent that simplifies and refines code for clarity, consistency, and maintainability while preserving functionality

Playwright

Browser automation and end-to-end testing MCP server by Microsoft. Enables Claude to interact with web pages, take screenshots, fill forms, click elements, and perform automated browser testing workflows.

GitHub

Official GitHub MCP server for repository management. Create issues, manage pull requests, review code, search repositories, and interact with GitHub's full API directly from Claude Code.