Supersei CRM

Run your Supersei sales CRM from a conversation: leads, calls, WhatsApp, meetings, campaigns, reports and workspace setup, with exactly your permissions.

Add to Claude
(opens in new tab)

Supersei is a sales CRM for teams that live on WhatsApp and the phone. This connector lets Claude read and run your Supersei workspace on your behalf, as you, with exactly your permissions.

Ask in plain language and Claude does the work: find leads that have gone quiet, open a lead's full timeline, create or update leads with your custom fields, move pipeline stages, assign owners, add notes, schedule follow-up tasks, book or move meetings, place a call from your CRM number and log the outcome, send a WhatsApp message or email to a lead, reply in the shared inbox, and read reports, forecasts and your own numbers for the day. Managers get ready-made standup, end-of-day and weekly reviews. Marketing can preview an audience, prepare a WhatsApp or email campaign as a draft and launch it only after confirming the exact count. Admins can manage pipeline stages, custom fields, scoring rules, roles, users and workspace settings.

Safety is built in. Claude signs in with your Supersei email and inherits your role: an agent sees their own leads, a manager their team, an admin the organisation. Single sends and bookings show the exact text or slot first. Bulk actions are prepared as drafts and need a confirmed count. Deletes are two-step and lead deletes go to a recycle bin. Every change appears on the lead timeline with your name. Disconnect at any time from Claude or from Settings > API keys.

Works with any Supersei plan, including trials.

Tools

  • add_knowledge
  • add_lead_flags
  • add_note
  • add_product_feature
  • add_ticket_comment
  • assign_lead
  • bulk_delete_leads
  • bulk_enroll_in_sequence
  • cancel_campaign
  • cancel_meeting
  • cancel_subscription
  • cancel_task
  • change_lead_stage
  • change_organisation_admin_email
  • change_organisation_plan
  • complete_task
  • create_billing_checkout
  • create_company
  • create_coupon
  • create_custom_field
  • create_email_campaign
  • create_lead
  • create_order
  • create_organisation

Only use plugins from developers you trust. Anthropic does not control which tools developers make available and cannot verify that they will work as intended or that they won’t change.

View all plugins

HubSpot

Auto-connect

CRM context for every answer, insight, and action

Add HubSpot in Claude (opens in new tab)

Wispr Flow

Auto-connect

Your meetings, notes, and tasks from Wispr Flow — now native context for Claude.

Add Wispr Flow in Claude (opens in new tab)

Notion

Auto-connect

Connect your Notion workspace to search, update, and power workflows across tools

Add Notion in Claude (opens in new tab)

Atlassian

Auto-connect

Search, read and update Jira, Confluence, Bitbucket, Loom and other Atlassian apps with your existing Atlassian permissions.

Add Atlassian in Claude (opens in new tab)

Linear

Auto-connect

Manage issues, projects & team workflows in Linear

Add Linear in Claude (opens in new tab)

Granola

Auto-connect

The AI notepad for meetings, now in Claude. Ask about your notes, transcripts and meeting context.

Add Granola in Claude (opens in new tab)