Supersql

SQL client and database client for Postgres and SQLite files on your Mac. In Claude, check, fix, convert and explain SQL for Postgres, MySQL and SQLite, and ask a CSV, Excel, Parquet or SQLite file questions, free and with no account. Your own databases need the Supersql app on your Mac: Claude cannot reach them without it. It never asks for a password. Skills cover connecting, a database health check, indexes, schema design, slow queries and moving to Postgres.

Add to Claude
(opens in new tab)

What’s included

  • SupersqlConnects to mcp.supersql.app

  • supersql-agentsAgents on the person's own Postgres and SQLite databases, through the Supersql app on a Mac: Claude Code, Claude Desktop and Cursor through the app's local MCP server, read only, with every change wai…
  • supersql-appSQL client and database client for Mac, iPhone and iPad, for Postgres, SQLite, DuckDB and data files, the Supersql app: a folder opens as a project with its data files as tables and its .sql files as…
  • supersql-check-numbersWrong numbers in SQL: totals too high, rows missing, two reports that disagree, a dashboard that does not match Stripe or the spreadsheet. How to find the cause in a few queries: joins that repeat row…
  • supersql-cleaning-filesMessy CSV, Excel and Parquet files cleaned with DuckDB SQL: read the file as text, find the bad values, cast, trim, remove duplicates, save it. Use when the person has a messy CSV, Excel sheet or Parq…
  • supersql-connect-databaseDatabase connection strings that work: Postgres on PlanetScale, Supabase, Neon, AWS RDS or your own server, the direct address or the pooler, TLS, a role that can only read, and each connection error…
  • supersql-data-filesCSV, Excel, Parquet and JSON files asked in SQL: add a file, see its columns, answer a question from it, join two files, and get the result as another kind of file. Use when the person gives a spreads…
View all plugins

Notion

Auto-connect

Connect your Notion workspace to search, update, and power workflows across tools

Add Notion in Claude (opens in new tab)

Supabase

Auto-connect

Manage databases, authentication, and storage

Add Supabase in Claude (opens in new tab)

Cloudflare

Build websites and applications, and manage your Cloudflare account

Add Cloudflare in Claude (opens in new tab)

Small Business

Pre-built small business workflows to help you run and grow your business. Supports a majority of the tools you already use. You approve every step that touches money or customers. Install and then ask Claude to help you get onboarded.

Add Small Business in Claude (opens in new tab)

Lovable

Auto-connect

Build, iterate, inspect, and deploy Lovable apps

Add Lovable in Claude (opens in new tab)

Google Drive

Search, read, and upload files instantly

Add Google Drive in Claude (opens in new tab)