Supersurf

Where and when to surf: forecasts, tides, spots and surf schools.

Add to Claude
(opens in new tab)
  • Developer tierVerified plugins come from developers whose identity Anthropic has verified. Learn more. Verified
  • Made by system operator
  • Categories Travel, Trips

What’s included

  • SupersurfConnects to mcp.supersurf.app

  • supersurf-forecastAnswer where and when to surf, a spot's forecast and tides, and the surf schools near it, from Supersurf's forecasts. Use when the person asks where or when to surf, how the waves or wind look at a sp…
View all plugins

Booking.com

Find hotels, homes and more

Add Booking.com in Claude (opens in new tab)

Expedia

Plan travel: search flights and hotels with real-time prices and maps

Add Expedia in Claude (opens in new tab)

Kiwi.com

Search flights in Claude

Add Kiwi.com in Claude (opens in new tab)

AccuWeather®

Hyper-local forecasts & alerts

Add AccuWeather® in Claude (opens in new tab)

lastminute.com

Search, compare and book flights, dynamic packages (flight + hotel) and hotels across global airlines and hotel suppliers.

Add lastminute.com in Claude (opens in new tab)

SlickTrip

Search flights, hotels and seats, then get alerted the moment a price drops.

Add SlickTrip in Claude (opens in new tab)