Survey Builder

Create, edit and share Jotform surveys, manage response collection and explore permitted replies. Connect your Jotform account to work with forms you can access.

Add to Claude
(opens in new tab)
  • Developer tierVerified plugins come from developers whose identity Anthropic has verified. Learn more. Verified
  • Made by Jotform Inc.

What’s included

  • Survey BuilderConnects to mcp.jotform.com

  • create-surveyCreate a new styled survey from an idea. Use edit-survey for an existing survey.
  • edit-surveyChange survey questions, order or design. Use share-survey for publishing or closing.
  • find-surveysBrowse or find survey forms. Use show-survey to preview a selected source.
  • share-surveyShare the checked respondent link or manage survey collection including publication.
  • show-surveyPreview one survey without changes. Use share-survey for its live link.
  • survey-resultsExplore survey responses, ratings, recommendation scores, themes and individual replies.
View all plugins

Atlassian

Auto-connect

Search, read and update Jira, Confluence, Bitbucket, Loom and other Atlassian apps with your existing Atlassian permissions.

Add Atlassian in Claude (opens in new tab)

HubSpot

Auto-connect

CRM context for every answer, insight, and action

Add HubSpot in Claude (opens in new tab)

Linear

Auto-connect

Manage issues, projects & team workflows in Linear

Add Linear in Claude (opens in new tab)

Asana

Auto-connect

Connect to Asana to coordinate tasks, projects, and goals

Add Asana in Claude (opens in new tab)

ClickUp

Auto-connect

Project management & collaboration for teams & agents

Add ClickUp in Claude (opens in new tab)

monday.com

Auto-connect

monday.com project management & CRM for projects, tasks, portfolios, boards, workflows, milestones, dependencies, forms, dashboards, cross-project portfolio status, and critical paths.

Add monday.com in Claude (opens in new tab)