SurveyMonkey

Design surveys, collect responses, and analyze results

Add to Claude
(opens in new tab)

Build surveys, analyze responses, and uncover trends in SurveyMonkey—right from Claude. Turn feedback into clear next steps without leaving your workflow.

Tools

  • add_page
  • add_question
  • create_survey
  • create_weblink_collector
  • delete_question
  • edit_question
  • generate_survey_plan
  • get_page
  • get_pages
  • get_question
  • get_question_types
  • get_questions
  • get_response_count
  • get_responses
  • get_server_info
  • get_survey
  • reorder_questions
  • search_surveys
  • update_survey
  • get_response_summary

Only use plugins from developers you trust. Anthropic does not control which tools developers make available and cannot verify that they will work as intended or that they won’t change.

View all plugins

Wispr Flow

Auto-connect

Your meetings, notes, and tasks from Wispr Flow — now native context for Claude.

By Wispr Flow

Add Wispr Flow in Claude (opens in new tab)

Notion

Auto-connect

Connect your Notion workspace to search, update, and power workflows across tools

By Notion

Add Notion in Claude (opens in new tab)

Atlassian

Auto-connect

Search, read and update Jira, Confluence, Bitbucket, Loom and other Atlassian apps with your existing Atlassian permissions.

By Atlassian

Add Atlassian in Claude (opens in new tab)

HubSpot

Auto-connect

CRM context for every answer, insight, and action

By HubSpot

Add HubSpot in Claude (opens in new tab)

Linear

Auto-connect

Manage issues, projects & team workflows in Linear

By Linear (Linear Orbit, Inc.)

Add Linear in Claude (opens in new tab)

Granola

Auto-connect

The AI notepad for meetings, now in Claude. Ask about your notes, transcripts and meeting context.

By Granola

Add Granola in Claude (opens in new tab)