SVG Logo & Icon Maker

Get a logo, icon, badge or label as a PNG, PDF or EPS file. Claude draws it as SVG, or takes an SVG you already have, exports it at the size you need and gives you the SVG code to change later.

Add to Claude
(opens in new tab)

What’s included

  • Pagespool for InkscapeConnects to api.pagespool.com

  • svg-exportUse before drawing or converting an SVG that has to become a PNG, PDF or EPS file, for example a logo, icon, badge, sticker, label, sign or diagram, or when an exported SVG came out black, without its…
View all plugins

Adobe

Design, combine, and edit with Adobe pro tools

Add Adobe in Claude (opens in new tab)

Small Business

Pre-built small business workflows to help you run and grow your business. Supports a majority of the tools you already use. You approve every step that touches money or customers. Install and then ask Claude to help you get onboarded.

Add Small Business in Claude (opens in new tab)

Miro

Access and create new content on Miro boards

Add Miro in Claude (opens in new tab)

Google Drive

Search, read, and upload files instantly

Add Google Drive in Claude (opens in new tab)

Microsoft 365

Access SharePoint, OneDrive, Outlook, and Teams directly in Claude

Add Microsoft 365 in Claude (opens in new tab)

Canva

Auto-connect

Search, create, autofill, and export Canva designs

Add Canva in Claude (opens in new tab)