Swagger

Build, govern, and document APIs

Add to Claude
(opens in new tab)

Work with your APIs and documentation through natural conversation using Swagger. Generate APIs from natural language, explore and search your API library with full context, and validate specifications against organizational governance policies. Automatically standardize and fix non-compliant APIs, and create, manage, and publish documentation portals and API definitions.

Tools

  • list_portals
  • get_portal
  • create_portal
  • update_portal
  • list_portal_products
  • get_portal_product
  • create_portal_product
  • update_portal_product
  • delete_portal_product
  • publish_portal_product
  • list_portal_product_sections
  • create_table_of_contents
  • list_table_of_contents
  • delete_table_of_contents
  • get_document
  • update_document
  • search_apis_and_domains
  • get_api_definition
  • create_or_update_api
  • scan_api_standardization
  • create_api_from_prompt
  • standardize_api

Only use plugins from developers you trust. Anthropic does not control which tools developers make available and cannot verify that they will work as intended or that they won’t change.

View all plugins

Vercel

Auto-connect

Analyze, debug, and manage projects and deployments

Add Vercel in Claude (opens in new tab)

Context7

Up-to-date docs for LLMs and AI code editors

Add Context7 in Claude (opens in new tab)

Atlassian

Auto-connect

Search, read and update Jira, Confluence, Bitbucket, Loom and other Atlassian apps with your existing Atlassian permissions.

Add Atlassian in Claude (opens in new tab)

Superpowers

Core skills library for Claude Code: TDD, debugging, collaboration patterns, and proven techniques

Add Superpowers in Claude (opens in new tab)

Supabase

Auto-connect

Manage databases, authentication, and storage

Add Supabase in Claude (opens in new tab)

Linear

Auto-connect

Manage issues, projects & team workflows in Linear

Add Linear in Claude (opens in new tab)