Swagger Contract Testing

Expert assistant for PactFlow and Pact contract testing — consumer-driven contracts, provider verification, can-i-deploy, BDCT, Drift CLI, and OpenAPI spec parsing. Includes specialized agents for reviewing and generating pact tests.

Add to Claude
(opens in new tab)
  • Developer tierVerified plugins come from developers whose identity Anthropic has verified. Learn more. Verified
  • Categories Engineering, APIs, Code

What’s included

  • SmartbearRuns on your computer

  • asyncapi-generatorGenerates an AsyncAPI 3.x YAML spec from a service codebase using ripwire when no spec exists. Invoke this skill whenever the user needs an AsyncAPI spec for an event-driven service that doesn't have…
  • asyncapi-parserParses AsyncAPI 3.x specs and generates Drift test cases from them. Use whenever the user wants to generate, write, or scaffold Drift tests from an AsyncAPI spec — especially when the spec contains co…
  • drift-testingVerifies API implementations against OpenAPI specifications using the Drift CLI, catching spec drift and supporting Bi-Directional Contract Testing (BDCT). Use when the user mentions Drift, API contra…
  • oas-generatorGenerates an OpenAPI 3.x YAML spec from a provider codebase using ripwire when no spec exists. Invoke this skill whenever the user needs an OpenAPI spec for a service that doesn't have one published —…
  • openapi-parserParses complex OpenAPI specs and generates Drift test cases from them. Use whenever the user wants to generate, write, or scaffold Drift tests from an OpenAPI spec — especially when the spec contains…
  • pact-coverageRuns a coverage check to find which API operations, status codes, request body required fields, and response body required fields are NOT exercised by existing Pact consumer tests. Invoke this skill w…
  • pactflowExpert assistant for PactFlow and Pact contract testing. Use this skill whenever the user mentions PactFlow, Pact, contract testing, consumer-driven contracts, provider verification, can-i-deploy, pac…

  • bdct-testerAgentic BDCT (Bi-Directional Contract Testing) driver. Invoke this agent when the user wants to implement a full BDCT flow end-to-end: it generates high-coverage consumer Pact tests and a provider Ope…
  • pact-coverageRuns Pact consumer coverage. Uses any available code-intelligence / knowledge-graph tool (ripwire, codebase-memory-mcp, repowise, graphify, Aider repo-map, ...) or plain Read/Grep/Glob on the consumer…
  • pact-generatorSpecialized agent for generating new Pact consumer tests and provider state handlers from existing code, OpenAPI specs, or example request/response pairs. Invoke this agent when the user wants to writ…
  • pact-implementorSpecialized agent for building a new Pact client library from scratch in any language. Invoke this agent when the user wants to create a Pact implementation for a language that doesn't have one yet —…
  • pact-maintainerPact ecosystem maintenance agent. Invoke when the user wants to audit the health of their PactFlow workspace, fix failing verifications, clean up stale branches or old versions, update consumer tests…
  • pact-reviewerSpecialized agent for reviewing Pact consumer tests and provider verification code. Invoke this agent when the user wants to audit existing pact tests for best practice violations, identify false posi…

  • PostToolUseRuns after a tool call
  • SessionStartRuns when a session starts
View all plugins

Superpowers

Core skills library for Claude Code: TDD, debugging, collaboration patterns, and proven techniques

Add Superpowers in Claude (opens in new tab)

Supabase

Auto-connect

Manage databases, authentication, and storage

Add Supabase in Claude (opens in new tab)

Cloudflare

Build websites and applications, and manage your Cloudflare account

Add Cloudflare in Claude (opens in new tab)

Playwright

Browser automation and end-to-end testing MCP server by Microsoft. Enables Claude to interact with web pages, take screenshots, fill forms, click elements, and perform automated browser testing workflows.

Add Playwright in Claude (opens in new tab)

Atlassian

Auto-connect

Search, read and update Jira, Confluence, Bitbucket, Loom and other Atlassian apps with your existing Atlassian permissions.

Add Atlassian in Claude (opens in new tab)

Figma

Auto-connect

Generate diagrams and better code from Figma context

Add Figma in Claude (opens in new tab)