Swift LSP

Swift language server (SourceKit-LSP) for Claude Code, providing code intelligence for Swift projects.

  • Install in
  • Plugin sourceView source
  • Installs23,378

Swift LSP integrates Apple's SourceKit-LSP language server with Claude Code, providing powerful code intelligence for Swift development. It enables features like code completion, jump-to-definition, find references, and real-time diagnostics for .swift files.

The plugin works with Swift Package Manager projects and provides cross-language support for Swift and C-based languages. SourceKit-LSP comes bundled with the Swift toolchain, so no separate installation is required beyond having Swift installed on your system.

How to use: Simply install Swift on your system (via Xcode on macOS or from swift.org on Linux), then open any Swift project. The language server activates automatically when you work with .swift files, providing intelligent code assistance as you develop.

Other plugins

Frontend Design

Frontend design skill for UI/UX implementation

Superpowers

Core skills library for Claude Code: TDD, debugging, collaboration patterns, and proven techniques

Code Review

Automated code review for pull requests using multiple specialized agents with confidence-based scoring

Context7

Upstash Context7 MCP server for up-to-date documentation lookup. Connects to Context7's hosted remote MCP server (https://mcp.context7.com/mcp) — no local Node.js or npx required — to pull version-specific documentation and code examples directly from source repositories into your LLM context. Authenticate with Context7 when prompted.

Code Simplifier

Agent that simplifies and refines code for clarity, consistency, and maintainability while preserving functionality

Playwright

Browser automation and end-to-end testing MCP server by Microsoft. Enables Claude to interact with web pages, take screenshots, fill forms, click elements, and perform automated browser testing workflows.