Swift LSP

Real-time Swift code intelligence for Claude — instant diagnostics, go-to-definition, find references, and type info via SourceKit-LSP.

Add to Claude
(opens in new tab)
  • Developer tierVerified plugins come from developers whose identity Anthropic has verified. Learn more. Verified
  • Categories Engineering, Code

What’s included

swift-lspReal-time Swift code intelligence via SourceKit-LSP. Gives Claude instant error detection, go-to-definition, find-references, and type info for .swift files. Trigger on: "swift lsp", "enable swift dia…Skill
View all plugins

Superpowers

Core skills library for Claude Code: TDD, debugging, collaboration patterns, and proven techniques

Add Superpowers in Claude (opens in new tab)

Supabase

Auto-connect

Manage databases, authentication, and storage

Add Supabase in Claude (opens in new tab)

Playwright

Browser automation and end-to-end testing MCP server by Microsoft. Enables Claude to interact with web pages, take screenshots, fill forms, click elements, and perform automated browser testing workflows.

Add Playwright in Claude (opens in new tab)

Cloudflare

Build websites and applications, and manage your Cloudflare account

Add Cloudflare in Claude (opens in new tab)

Atlassian

Auto-connect

Search, read and update Jira, Confluence, Bitbucket, Loom and other Atlassian apps with your existing Atlassian permissions.

Add Atlassian in Claude (opens in new tab)

Figma

Auto-connect

Generate diagrams and better code from Figma context

Add Figma in Claude (opens in new tab)