Sybill

Ask AI about your sales calls, deals & pipeline

Add to Claude
(opens in new tab)

Sybill is the context layer for your revenue org. Connect it to Claude and ask anything about your sales conversations, deals, and pipeline grounded in real call transcripts, AI-generated summaries, MEDDIC scores, and CRM data. Surface action items from calls, identify at-risk deals, prep for meetings with full conversation history, and spot patterns across your team's interactions. Sybill unifies the fragmented signals across calls, emails, and CRM into a single coherent picture that Claude can reason over.

Tools

  • ask_sybill
  • list_conversations
  • get_conversation
  • list_deals
  • get_deal

Only use plugins from developers you trust. Anthropic does not control which tools developers make available and cannot verify that they will work as intended or that they won’t change.

View all plugins

HubSpot

Auto-connect

CRM context for every answer, insight, and action

By HubSpot

Add HubSpot in Claude (opens in new tab)

Apollo.io

Auto-connect

Find leads by hiring and funding signals, enrich contacts, and manage outreach sequences

By Apollo.io

Add Apollo.io in Claude (opens in new tab)

Salesforce - Beta

Sell, serve, and operate at scale with Salesforce.

By Salesforce

Add Salesforce - Beta in Claude (opens in new tab)

Pipedrive

Find deals, update records, manage activities and work with your live CRM data using natural language.

By Pipedrive

Add Pipedrive in Claude (opens in new tab)

Jotform

Create forms, surveys, quizzes & analyze submissions

By Jotform

Add Jotform in Claude (opens in new tab)

Tally

Create beautiful forms

By Tally Forms

Add Tally in Claude (opens in new tab)