Synapse

Synapse.org MCP server by Sage Bionetworks for collaborative research data management

Add to Claude
(opens in new tab)

What’s included

View all plugins

Notion

Auto-connect

Connect your Notion workspace to search, update, and power workflows across tools

Add Notion in Claude (opens in new tab)

Small Business

Pre-built small business workflows to help you run and grow your business. Supports a majority of the tools you already use. You approve every step that touches money or customers. Install and then ask Claude to help you get onboarded.

Add Small Business in Claude (opens in new tab)

Google Drive

Search, read, and upload files instantly

Add Google Drive in Claude (opens in new tab)

Microsoft 365

Access SharePoint, OneDrive, Outlook, and Teams directly in Claude

Add Microsoft 365 in Claude (opens in new tab)

Slack

Auto-connect

Send messages, create canvases, and fetch Slack data

Add Slack in Claude (opens in new tab)

Atlassian

Auto-connect

Search, read and update Jira, Confluence, Bitbucket, Loom and other Atlassian apps with your existing Atlassian permissions.

Add Atlassian in Claude (opens in new tab)