Synapse.org

Search and metadata tools for Synapse scientific data

Add to Claude
(opens in new tab)

Discover and explore scientific datasets from collaborative research projects. Search Synapse for genomics, imaging, clinical data on cancer, neurodegenerative diseases, rare diseases, and more. Navigate project hierarchies and get detailed metadata and provenance to understand what datasets contain before you download.

When using an MCP server with Claude, please review Anthropic's data handling policies to understand how your data is processed:

• [Consumer accounts](https://privacy.claude.com/en/collections/10672565-data-handling-retention)

• [Commercial accounts](https://privacy.claude.com/en/collections/10672411-data-handling-retention)

You remain responsible for compliance with any data use restrictions and Synapse [Terms of Service](https://www.synapse.org/TrustCenter:TermsOfService)

Tools

  • get_entity
  • get_entity_annotations
  • get_entity_provenance
  • get_entity_children
  • search_synapse

Only use plugins from developers you trust. Anthropic does not control which tools developers make available and cannot verify that they will work as intended or that they won’t change.

View all plugins

Consensus

Explore scientific research

By Consensus

Add Consensus in Claude (opens in new tab)

SciSpace

Search 280M+ research papers for literature reviews, then build evidence tables with AI columns for methods, results, limitations and datasets

By SciSpace

Add SciSpace in Claude (opens in new tab)

Scite

Evidence-based answers grounded in research

By Scite

Add Scite in Claude (opens in new tab)

bioRxiv

Access bioRxiv and medRxiv preprint data

By Anthropic

Add bioRxiv in Claude (opens in new tab)

Elicit

Search and analyze scientific papers

By Elicit, inc.

Add Elicit in Claude (opens in new tab)

alphaXiv

Fast search and full-text access over arXiv pre-prints

By alphaXiv

Add alphaXiv in Claude (opens in new tab)