Synthesize Bio

Generate gene expression from a virtual human

Add to Claude
(opens in new tab)

Synthesize Bio lets Claude generate and analyze gene expression data from a virtual human from a natural language prompt. Describe any experiment — "tumor vs normal lung tissue" or "KRAS knockout vs control" — and the platform generates realistic human expression profiles using its Gene Expression Model (GEM). You can use this gene expression data just as if you had done a laboratory experiment on human samples. Supports both bulk and single-cell RNA-seq modalities. See https://www.synthesize.bio/ to learn more about virtual humans, GEM, and to register for an account.

Tools

  • resolve_sample_metadata
  • analyze_gene_expression
  • get_analysis_results
  • get_saved_analysis_report
  • annotate_genes
  • get_counts_data_url

Only use plugins from developers you trust. Anthropic does not control which tools developers make available and cannot verify that they will work as intended or that they won’t change.

View all plugins

PubMed

Search biomedical literature from PubMed

By Anthropic

Add PubMed in Claude (opens in new tab)

athletedata

Connect Garmin, WHOOP, Oura, Apple Health and 40+ apps so Claude can analyse your training, sleep and HRV and send workouts straight to your watch.

By HealthspanOS AG

Add athletedata in Claude (opens in new tab)

Clinical Trials

Access ClinicalTrials.gov data

By Anthropic

Add Clinical Trials in Claude (opens in new tab)

OpenAlex

Search 250M+ research papers, citations and authors

By OurResearch

Add OpenAlex in Claude (opens in new tab)

Hevy

Hevy is a mobile app for tracking gym workouts. Analyse your workouts, build programs and save them to Hevy.

By Hevy Studios S.L.

Add Hevy in Claude (opens in new tab)

bioRxiv

Access bioRxiv and medRxiv preprint data

By Anthropic

Add bioRxiv in Claude (opens in new tab)