Synthflow

Connects Claude Code to the Synthflow AI voice-agent platform through its hosted MCP server, with skills for reviewing calls and auditing agent prompts, plus a docs-search connector.

Connects Claude to the Synthflow AI voice-agent platform through Synthflow's hosted MCP server. Create and configure voice assistants, manage phone numbers, calls, knowledge bases and actions, and run agent simulations from Claude. Ships two skills: call-review audits an agent's recent calls for unresolved outcomes, repetition, dropout and compliance risks; prompt-review checks a voice-agent prompt for contradictions, missing context, tool/action alignment and escalation gaps before deployment. A docs-search connector lets Claude look up Synthflow setup and features without signing in.

Example prompts

  • Create a new inbound support assistant with a friendly tone that greets callers and routes billing questions to a human.
  • Pull the transcript and outcome of my last 10 calls and summarize the most common reasons people called.
  • Review the last 100 calls for my Appointment Booking agent and flag anything that went wrong.
  • Audit my workspace: which assistants have no phone number assigned, and which numbers are unused?

Other plugins

Frontend Design

Frontend design skill for UI/UX implementation

Superpowers

Core skills library for Claude Code: TDD, debugging, collaboration patterns, and proven techniques

Code Review

Automated code review for pull requests using multiple specialized agents with confidence-based scoring

Context7

Upstash Context7 MCP server for up-to-date documentation lookup. Connects to Context7's hosted remote MCP server (https://mcp.context7.com/mcp) — no local Node.js or npx required — to pull version-specific documentation and code examples directly from source repositories into your LLM context. Authenticate with Context7 when prompted.

Code Simplifier

Agent that simplifies and refines code for clarity, consistency, and maintainability while preserving functionality

Playwright

Browser automation and end-to-end testing MCP server by Microsoft. Enables Claude to interact with web pages, take screenshots, fill forms, click elements, and perform automated browser testing workflows.