Synthflow

Build and manage AI voice agents from chat

Add to Claude
(opens in new tab)

Synthflow lets you build and operate AI voice agents that make and take phone calls. This connector brings your Synthflow workspace into your assistant, so you can create and configure voice agents; manage their actions (SMS, call transfers, bookings, custom API calls, and data extraction); organize knowledge bases, phone numbers, and contacts; review calls and analytics; and run agent simulations all from your favourite AI tool. It reads your workspace data and can make changes on your behalf; destructive actions like deletions are clearly marked and confirmed.

Tools

  • add_knowledge_base_files
  • add_knowledge_base_item
  • attach_action_to_agent
  • attach_knowledge_base_to_agent
  • attach_phone_numbers_to_agent_pooling
  • batch_update_agents_by_filter
  • create_action
  • create_agent
  • create_contact
  • create_knowledge_base
  • create_phone_book
  • create_simulation_case
  • create_simulation_suite
  • delete_action
  • delete_agent
  • delete_knowledge_base
  • delete_knowledge_base_items
  • delete_phone_book
  • delete_simulation_case
  • delete_simulation_suite
  • detach_action_from_agent
  • detach_knowledge_base_from_agent
  • detach_phone_number_from_agent_pooling
  • execute_simulation_suite

Only use plugins from developers you trust. Anthropic does not control which tools developers make available and cannot verify that they will work as intended or that they won’t change.

View all plugins

monday.com

Auto-connect

monday.com project management & CRM for projects, tasks, portfolios, boards, workflows, milestones, dependencies, forms, dashboards, cross-project portfolio status, and critical paths.

By monday.com

Add monday.com in Claude (opens in new tab)

Superpowers

Core skills library for Claude Code: TDD, debugging, collaboration patterns, and proven techniques

Skills and hooks · obra/superpowers

Add Superpowers in Claude (opens in new tab)

Shopify

Build, manage, and analyze your Shopify store

By Shopify

Add Shopify in Claude (opens in new tab)

ElevenLabs

Manage your ElevenAgents voice agents in your chat

By ElevenLabs

Add ElevenLabs in Claude (opens in new tab)

HubSpot

Auto-connect

CRM context for every answer, insight, and action

By HubSpot

Add HubSpot in Claude (opens in new tab)

Small Business

Pre-built small business workflows to help you run and grow your business. Supports a majority of the tools you already use. You approve every step that touches money or customers. Install and then ask Claude to help you get onboarded.

Skills · anthropics/knowledge-work-plugins

Add Small Business in Claude (opens in new tab)