Tableau
Anthropic verifiedExplore Tableau content and generate/modify Tableau workbooks through the hosted Tableau MCP server.
- Made by Salesforce, Inc.
Other plugins
Frontend Design
Anthropic verifiedFrontend design skill for UI/UX implementation
Superpowers
Anthropic verifiedCore skills library for Claude Code: TDD, debugging, collaboration patterns, and proven techniques
Code Review
Anthropic verifiedAutomated code review for pull requests using multiple specialized agents with confidence-based scoring
Context7
Anthropic verifiedUpstash Context7 MCP server for up-to-date documentation lookup. Connects to Context7's hosted remote MCP server (https://mcp.context7.com/mcp) — no local Node.js or npx required — to pull version-specific documentation and code examples directly from source repositories into your LLM context. Authenticate with Context7 when prompted.
Code Simplifier
Anthropic verifiedAgent that simplifies and refines code for clarity, consistency, and maintainability while preserving functionality
Playwright
Anthropic verifiedBrowser automation and end-to-end testing MCP server by Microsoft. Enables Claude to interact with web pages, take screenshots, fill forms, click elements, and perform automated browser testing workflows.