Tableau

Helping agents see and understand data.

Add to Claude
(opens in new tab)
  • Developer tierVerified plugins come from developers whose identity Anthropic has verified. Learn more. Verified
  • Made by Tableau

Helping agents see and understand data.

Tools

  • list-datasources
  • delete-datasource
  • list-extract-refresh-tasks
  • delete-extract-refresh-task
  • update-cloud-extract-refresh-task
  • list-jobs
  • list-users
  • list-workbooks
  • delete-workbook
  • list-projects
  • list-views
  • list-custom-views
  • query-datasource
  • get-datasource-metadata
  • get-oauth-token
  • get-workbook
  • get-view
  • get-view-data
  • get-view-image
  • get-custom-view-data
  • get-custom-view-image
  • list-all-pulse-metric-definitions
  • list-pulse-metric-definitions-from-definition-ids
  • list-pulse-metrics-from-metric-definition-id

Only use plugins from developers you trust. Anthropic does not control which tools developers make available and cannot verify that they will work as intended or that they won’t change.

View all plugins

Google Drive

Search, read, and upload files instantly

By Google

Add Google Drive in Claude (opens in new tab)

Gmail

Draft replies, summarize threads, & search your inbox

By Google

Add Gmail in Claude (opens in new tab)

Google Calendar

Manage your schedule and coordinate meetings effortlessly

By Google

Add Google Calendar in Claude (opens in new tab)

Microsoft 365

Access SharePoint, OneDrive, Outlook, and Teams directly in Claude

By Anthropic

Add Microsoft 365 in Claude (opens in new tab)

Canva

Auto-connect

Search, create, autofill, and export Canva designs

By Canva

Add Canva in Claude (opens in new tab)

Slack

Auto-connect

Send messages, create canvases, and fetch Slack data

By Slack

Add Slack in Claude (opens in new tab)