Tabs

Make complex revenue simple at scale.

Add to Claude
(opens in new tab)

The Tabs MCP connector lets AI assistants like Claude query your billing, revenue, and contract data through the Model Context Protocol. Connect your AI tools to Tabs and ask questions in natural language — no custom integration code required.

Tools

  • commitments_get
  • commitments_list
  • contracts_billing_term_groups_get
  • contracts_get
  • contracts_list
  • contracts_performance_obligations_get
  • contracts_usage_get
  • credit_memos_by_invoice
  • credit_memos_get
  • credit_memos_list
  • customers_contacts_list
  • customers_get
  • customers_list
  • invoices_get
  • invoices_list
  • items_get
  • items_list
  • list_merchants
  • merchants_info_get
  • payments_get
  • payments_list
  • products_get
  • products_list
  • renewals_list

Only use plugins from developers you trust. Anthropic does not control which tools developers make available and cannot verify that they will work as intended or that they won’t change.

View all plugins

Stripe

Payment processing and financial infrastructure tools

By Stripe

Add Stripe in Claude (opens in new tab)

Retiring January 2027. Send QuickBooks invoices, estimates, payment links; get reports, bills, customers, leads, payroll, benchmarks and loans. Move to Intuit QuickBooks to keep working in Claude.

By Intuit QuickBooks

Add [Retiring] Intuit QuickBooks in Claude (opens in new tab)

Xero

Access your Xero financials from any conversation

By Xero Limited

Add Xero in Claude (opens in new tab)

NetSuite

Connect Claude to NetSuite data for analysis & insights

By Oracle NetSuite

Add NetSuite in Claude (opens in new tab)

freee

freeeの各種プロダクトへのデータ下書作成、自動登録、登録済みデータの分析 / Draft, register, and analyze data across freee products

By freee K.K.

Add freee in Claude (opens in new tab)

Ramp

Auto-connect

Analyze spend and handle expenses, bills and approvals in Ramp

By Ramp

Add Ramp in Claude (opens in new tab)