Tactiq

Your meetings in Claude: transcripts, summaries, quotes and decisions, with sources.

Add to Claude
(opens in new tab)

Search, read, and summarise meeting transcripts and summaries from Google Meet, Zoom, and Microsoft Teams - directly from Claude. Meetings as context: ask what was decided, who you spoke with, or what’s come up across any call. Your entire meeting history, answerable.

Tools

  • expand_transcript_excerpt
  • get_generation_status
  • get_meeting
  • get_meeting_artifact
  • get_transcript
  • get_transcript_excerpts
  • list_meeting_artifacts
  • list_recent_meetings
  • search_meetings

Only use plugins from developers you trust. Anthropic does not control which tools developers make available and cannot verify that they will work as intended or that they won’t change.

View all plugins

Notion

Auto-connect

Connect your Notion workspace to search, update, and power workflows across tools

Add Notion in Claude (opens in new tab)

Granola

Auto-connect

The AI notepad for meetings, now in Claude. Ask about your notes, transcripts and meeting context.

Add Granola in Claude (opens in new tab)

Zoom for Claude

Auto-connect

Search, recap, and act on your Zoom meetings

Add Zoom for Claude in Claude (opens in new tab)

Wispr Flow

Auto-connect

Your meetings, notes, and tasks from Wispr Flow — now native context for Claude.

Add Wispr Flow in Claude (opens in new tab)

Your meeting notes, transcripts, and context – now part of every Claude conversation

Add Fathom – Your Meeting Intelligence Layer in Claude (opens in new tab)

Plaud

Search and extract insights from your Plaud recordings.

Add Plaud in Claude (opens in new tab)