Taktile

Build, test, and explain automated decisions in Taktile

Add to Claude
(opens in new tab)

Taktile is the AI decision platform for financial services. Credit,

fraud, onboarding, and compliance teams use it to build, run, and

monitor automated decisions, with AI models and Taktile Agents as part

of the logic. This connector brings your Taktile workspace into Claude.

What you can do

- Build and edit draft decision logic, including AI steps, plus

schemas and test data.

- Find any decision, read its inputs and outcome, and compare versions.

- Look up and update cases in Case Management.

- Inspect and update your Taktile Agents.

Tools

  • agents__create_agent
  • agents__create_agent_version
  • agents__duplicate_agent_version
  • agents__get_agent_version
  • agents__invoke_agent_playground
  • agents__list_agent_versions
  • agents__list_agent_versions_depending_on_flow
  • agents__list_agents
  • agents__list_credentials
  • agents__list_models
  • agents__read_playground_session
  • agents__test_credential
  • agents__update_agent
  • agents__update_agent_version
  • ai__get_quotas
  • ai__list_models
  • audit__list_events
  • case_management__add_case_comment
  • case_management__complete_case_task
  • case_management__create_case
  • case_management__create_queue
  • case_management__create_template
  • case_management__create_template_version
  • case_management__get_case

Only use plugins from developers you trust. Anthropic does not control which tools developers make available and cannot verify that they will work as intended or that they won’t change.

View all plugins

Intuit QuickBooks

Categorize bank transactions, reconcile accounts, send invoices, and run reports with QuickBooks in Claude.

By Intuit QuickBooks

Add Intuit QuickBooks in Claude (opens in new tab)

Intuit Accountant Suite

Beta

Categorize, reconcile, close and report on QuickBooks client books, built for accounting and bookkeeping firms.

By Intuit QuickBooks

Add Intuit Accountant Suite in Claude (opens in new tab)

Pennylane

Ask Claude about your Pennylane data: invoices, bank transactions, ledger, financial statements and VAT, read-only.

By Pennylane

Add Pennylane in Claude (opens in new tab)

AnythingMCP

Connect Claude to SAP, weclapp, DATEV, Odoo, Etsy, Shopware, Billbee, Sendcloud, Deutsche Bahn, Telegram, Bundesbank & 180+ business APIs — or turn any REST, SOAP, GraphQL or SQL API into MCP tools.

By helpcode.ai

Add AnythingMCP in Claude (opens in new tab)

Gemini

Connect AI assistants to live crypto markets, prediction markets, your trading accounts, all through our secure read-only plugin

By Gemini Space Station, LLC

Add Gemini in Claude (opens in new tab)

etoro

etoro. Where Our Collective Intelligence Meets Your Claude

By etoro

Add etoro in Claude (opens in new tab)