Tally

Create beautiful forms

Add to Claude
(opens in new tab)

Create Tally forms faster with AI. Describe what you need in plain English, and the app generates clear, well-structured questions you can use right away. Perfect for surveys, feedback forms, applications, and registrations, it helps you go from idea to ready-to-build form in seconds while keeping your workflow simple and efficient.

Tools

  • apply_logic
  • configure_blocks
  • create_blocks
  • create_new_form
  • extract_brand
  • fetch_insights
  • fetch_submissions
  • inspect_custom_css
  • list_blocks
  • list_forms
  • list_workspaces
  • load_form
  • move_blocks
  • publish_form
  • remove_blocks
  • remove_pages
  • remove_questions
  • reposition_pages
  • reposition_questions
  • search_documentation
  • set_column_layout
  • set_form_title
  • update_custom_css
  • update_settings

Only use plugins from developers you trust. Anthropic does not control which tools developers make available and cannot verify that they will work as intended or that they won’t change.

View all plugins

Notion

Auto-connect

Connect your Notion workspace to search, update, and power workflows across tools

By Notion

Add Notion in Claude (opens in new tab)

HubSpot

Auto-connect

CRM context for every answer, insight, and action

By HubSpot

Add HubSpot in Claude (opens in new tab)

Wispr Flow

Auto-connect

Your meetings, notes, and tasks from Wispr Flow — now native context for Claude.

By Wispr Flow

Add Wispr Flow in Claude (opens in new tab)

Google Cloud BigQuery

BigQuery: Advanced analytical insights for agents

By Google

Add Google Cloud BigQuery in Claude (opens in new tab)

Atlassian

Auto-connect

Search, read and update Jira, Confluence, Bitbucket, Loom and other Atlassian apps with your existing Atlassian permissions.

By Atlassian

Add Atlassian in Claude (opens in new tab)

Supabase

Auto-connect

Manage databases, authentication, and storage

By Supabase

Add Supabase in Claude (opens in new tab)