Tana

Your meetings, decisions, and docs as Claude context.

Add to Claude
(opens in new tab)

Tana turns meetings into shipped work and structured knowledge. Connect Tana to Claude to use that context: meeting transcripts, decisions, typed documents, and action items as fuel for any Claude conversation. Write new items back to your team's knowledge graph without leaving Claude. Everything stays connected, searchable, and ready for the next conversation, whether human or AI.

Tools

  • approveProposals
  • contextRetrieval
  • createAgent
  • createArtifact
  • createEvent
  • createItems
  • createSkill
  • deleteItems
  • generateImageDocuments
  • getItemInfo
  • getShareLink
  • getTypes
  • listCalendars
  • listEdges
  • listEvents
  • listProposals
  • manageAccess
  • manageSpace
  • manageTypes
  • manipulateTable
  • moveDocuments
  • pinItem
  • readEvent
  • readFullTranscript

Only use plugins from developers you trust. Anthropic does not control which tools developers make available and cannot verify that they will work as intended or that they won’t change.

View all plugins

ClickUp

Auto-connect

Project management & collaboration for teams & agents

By ClickUp

Add ClickUp in Claude (opens in new tab)

Wispr Flow

Auto-connect

Your meetings, notes, and tasks from Wispr Flow — now native context for Claude.

By Wispr Flow

Add Wispr Flow in Claude (opens in new tab)

Gmail

Draft replies, summarize threads, & search your inbox

By Google

Add Gmail in Claude (opens in new tab)

Microsoft 365

Access SharePoint, OneDrive, Outlook, and Teams directly in Claude

By Anthropic

Add Microsoft 365 in Claude (opens in new tab)

Slack

Auto-connect

Send messages, create canvases, and fetch Slack data

By Slack

Add Slack in Claude (opens in new tab)

Notion

Auto-connect

Connect your Notion workspace to search, update, and power workflows across tools

By Notion

Add Notion in Claude (opens in new tab)