Tango

Search for US Government Contracting Data

Add to Claude
(opens in new tab)

The Tango server gives AI agents access to reliable, LLM-friendly federal procurement competitive intelligence so that procurement professionals can focus on delivering on mission.

Tools

  • resolve
  • search
  • search_opportunities
  • get_details

Only use plugins from developers you trust. Anthropic does not control which tools developers make available and cannot verify that they will work as intended or that they won’t change.

View all plugins

GovTribe

Search government procurement & spending data

By Government Executive Media Group LLC

Add GovTribe in Claude (opens in new tab)

Google Drive

Search, read, and upload files instantly

By Google

Add Google Drive in Claude (opens in new tab)

Gmail

Draft replies, summarize threads, & search your inbox

By Google

Add Gmail in Claude (opens in new tab)

Google Calendar

Manage your schedule and coordinate meetings effortlessly

By Google

Add Google Calendar in Claude (opens in new tab)

Microsoft 365

Access SharePoint, OneDrive, Outlook, and Teams directly in Claude

By Anthropic

Add Microsoft 365 in Claude (opens in new tab)

Canva

Auto-connect

Search, create, autofill, and export Canva designs

By Canva

Add Canva in Claude (opens in new tab)