Taokeh

Accounting and payroll for Malaysian small businesses. Claude reads your live books and files drafts you approve in Taokeh. Nothing posts by itself.

Add to Claude
(opens in new tab)

Taokeh is accounting software for Malaysian small businesses: double-entry books, invoicing, stock, payroll and SST. This connector links Claude to one Taokeh company.

Reading: ask about sales, cash, who owes you money, stock, expenses, payroll, or the profit and loss for any period. The figures come straight from the ledger.

Writing: hand Claude a receipt or a supplier bill and it files a pending draft in Taokeh. Someone in your company checks the draft against the original and approves it there, and only that approval posts it. Bank statement lines land in a review queue, where a person confirms each one. The connector has no tool that posts to the ledger, changes a posted document, deletes anything or sends an email.

Claude reads your documents. Taokeh's server never calls a language model on connector requests. It checks the fields Claude sends, recomputes the arithmetic and files the draft.

Sign-in is OAuth. Before anything is granted, the consent screen names the company and the access you are giving, and each connection is bound to that one company.

You need a Taokeh account (taokeh.my). The connector is an RM29/month add-on and is included in the 14-day free trial.

Tools

  • ap_aging
  • ar_aging
  • asset_register
  • balance_sheet
  • bank_reconciliation_report
  • bank_reconciliation_status
  • bank_review_queue
  • business_snapshot
  • cash_forecast
  • cash_position
  • channel_summary
  • counter_day
  • create_asset_disposal_draft
  • create_asset_draft
  • create_bank_account_draft
  • create_bank_clearing_draft
  • create_bill_draft
  • create_contact_draft
  • create_contra_draft
  • create_credit_note_draft
  • create_customer_refund_draft
  • create_debit_note_draft
  • create_delivery_order_draft
  • create_delivery_order_invoice_draft

Only use plugins from developers you trust. Anthropic does not control which tools developers make available and cannot verify that they will work as intended or that they won’t change.

View all plugins

Wispr Flow

Auto-connect

Your meetings, notes, and tasks from Wispr Flow — now native context for Claude.

By Wispr Flow

Add Wispr Flow in Claude (opens in new tab)

Notion

Auto-connect

Connect your Notion workspace to search, update, and power workflows across tools

By Notion

Add Notion in Claude (opens in new tab)

Atlassian

Auto-connect

Search, read and update Jira, Confluence, Bitbucket, Loom and other Atlassian apps with your existing Atlassian permissions.

By Atlassian

Add Atlassian in Claude (opens in new tab)

HubSpot

Auto-connect

CRM context for every answer, insight, and action

By HubSpot

Add HubSpot in Claude (opens in new tab)

Linear

Auto-connect

Manage issues, projects & team workflows in Linear

By Linear (Linear Orbit, Inc.)

Add Linear in Claude (opens in new tab)

Granola

Auto-connect

The AI notepad for meetings, now in Claude. Ask about your notes, transcripts and meeting context.

By Granola

Add Granola in Claude (opens in new tab)