Taplio

Run your LinkedIn by talking to Claude. Schedule content, pull inspiration from 5M+ viral posts, and get your analytics as plain answers.

Add to Claude
(opens in new tab)

Run your LinkedIn by talking to Claude. Schedule content, pull inspiration from 5M+ viral posts, and get your analytics as plain answers.

- "Turn my newsletter into a post and queue it for tomorrow morning."

- "Find three hooks that are working in my niche and draft each one."

- "How did my posts do this month, and what should I do next?"

Ask in plain language, and Taplio does the work for you. No tab switching, no copy and paste.

With Taplio tools, Claude **researches posts that are genuinely performing in your niche**, writes drafts that sound like you using your profile and preferences, attaches your images or video, queues posts for your best times, and reads your analytics back as plain answers instead of another dashboard to decode.

**Four guided workflows are built in:**

- **Post now.** From idea to queued draft in one exchange.

- **Performance debrief.** What worked this month, and what to do next.

- **Build a series.** Inspiration pulled from our 5M+ viral posts database.

- **Plan your week.** A full week of content, drafted and scheduled.

Media stays in the chat. Claude opens a panel showing the library you have already built, or a drop zone for a new file, and it lands straight on the draft.

It runs on your own Taplio account, connected to your LinkedIn. It is not a scraper driving a hidden browser. Nothing to install, nothing to host, no cookie or password shared.

Drafts can wait for you in Taplio, or just ask Claude to schedule them. **Nothing reaches LinkedIn until you grant Claude permission to schedule or publish.**

You will need a Taplio account on a plan that includes API access, with your LinkedIn connected.

Tools

  • attach_media_from_url
  • create_draft
  • create_media_upload_url
  • delete_draft
  • get_analytics_overview
  • get_draft
  • get_me
  • get_post
  • get_post_analytics
  • list_drafts
  • list_media
  • list_posts
  • pick_media
  • publish_draft
  • schedule_draft
  • search_inspiration
  • unschedule
  • update_draft
  • upload_media

Only use plugins from developers you trust. Anthropic does not control which tools developers make available and cannot verify that they will work as intended or that they won’t change.

View all plugins

Gmail

Draft replies, summarize threads, & search your inbox

By Google

Add Gmail in Claude (opens in new tab)

Microsoft 365

Access SharePoint, OneDrive, Outlook, and Teams directly in Claude

By Anthropic

Add Microsoft 365 in Claude (opens in new tab)

Slack

Auto-connect

Send messages, create canvases, and fetch Slack data

By Slack

Add Slack in Claude (opens in new tab)

vidIQ

Research and create for YouTube, Instagram & TikTok

By vidIQ

Add vidIQ in Claude (opens in new tab)

HubSpot

Auto-connect

CRM context for every answer, insight, and action

By HubSpot

Add HubSpot in Claude (opens in new tab)

Schedule posts, analyze, and manage social media with AI

By Metricool

Add Metricool Social Media Management in Claude (opens in new tab)