Task Manager for GoHighLevel

Run your GoHighLevel tasks from the chat: a plan for today, overdue and open tasks by person, new tasks from plain words, new dates, done marks, and your project boards when Project Management is on in your location. You get all MakeBox tools for GoHighLevel, not only tasks: more than 700 actions for contacts, conversations, calendars, deals, workflows, invoices, emails, social posts and more. One MakeBox plan covers all the tools and all MakeBox plugins for GoHighLevel.

Add to Claude
(opens in new tab)

What’s included

  • Makebox GhlConnects to mcp.makebox.ai

  • add-tasksAdd one or several GoHighLevel tasks from plain words, meeting notes or a message, each with customer, date, time and owner, after approval. Use when someone says remind me, add a task or to-do, note…
  • complete-tasksMark GoHighLevel tasks as done or open them again, one or several, after showing exactly which ones, after approval. Use when someone says done, finished, called or sent it, tick off, close or complet…
  • find-tasksSearch GoHighLevel tasks - open, overdue or done, by owner, customer, date or words - and show who has how much to do. Use when someone asks which tasks are open or late, what a colleague is working o…
  • more-gohighlevel-toolsRead or change any other part of GoHighLevel than tasks, and show everything MakeBox can do there. Use when no other installed skill fits, always before the first tool call, also for a short complete…
  • move-tasksChange the date, owner or text of GoHighLevel tasks, one or many, for example move everything overdue to Monday or hand over the tasks of a colleague, with old and new values shown first, after approv…
  • plan-my-dayMake a plan for the day or week from GoHighLevel tasks - overdue, today and later, in a sensible order with the customer behind each one. Use when someone asks what to do today, what is on my list, fo…
  • project-boardsWork with GoHighLevel Project Management - see spaces, lists and columns, add project tasks, move them to another column or list, assign, comment, after approval. Use when someone mentions a project,…
View all plugins

Small Business

Pre-built small business workflows to help you run and grow your business. Supports a majority of the tools you already use. You approve every step that touches money or customers. Install and then ask Claude to help you get onboarded.

Add Small Business in Claude (opens in new tab)

HubSpot

Auto-connect

CRM context for every answer, insight, and action

Add HubSpot in Claude (opens in new tab)

monday.com

Auto-connect

monday.com project management & CRM for projects, tasks, portfolios, boards, workflows, milestones, dependencies, forms, dashboards, cross-project portfolio status, and critical paths.

Add monday.com in Claude (opens in new tab)

Atlassian

Auto-connect

Search, read and update Jira, Confluence, Bitbucket, Loom and other Atlassian apps with your existing Atlassian permissions.

Add Atlassian in Claude (opens in new tab)

Shopify

Build, manage, and analyze your Shopify store

Add Shopify in Claude (opens in new tab)

Linear

Auto-connect

Manage issues, projects & team workflows in Linear

Add Linear in Claude (opens in new tab)