Taskaid
Anthropic verifiedTask management between you and your agents. Keep work, context and next steps connected across conversations and assistants.
- Made by Satria Technologies Private Limited
Other plugins
Frontend Design
Anthropic verifiedFrontend design skill for UI/UX implementation
Superpowers
Anthropic verifiedCore skills library for Claude Code: TDD, debugging, collaboration patterns, and proven techniques
Code Review
Anthropic verifiedAutomated code review for pull requests using multiple specialized agents with confidence-based scoring
Context7
Anthropic verifiedUpstash Context7 MCP server for up-to-date documentation lookup. Connects to Context7's hosted remote MCP server (https://mcp.context7.com/mcp) — no local Node.js or npx required — to pull version-specific documentation and code examples directly from source repositories into your LLM context. Authenticate with Context7 when prompted.
Code Simplifier
Anthropic verifiedAgent that simplifies and refines code for clarity, consistency, and maintainability while preserving functionality
Playwright
Anthropic verifiedBrowser automation and end-to-end testing MCP server by Microsoft. Enables Claude to interact with web pages, take screenshots, fill forms, click elements, and perform automated browser testing workflows.