Taskaid

Personal workspace for task management and day-planning between you and your agents, so work continues across conversations and assistants

Add to Claude
(opens in new tab)

Taskaid is a personal workspace for task management and day planning, shared by every assistant you connect. Claude can capture tasks as they come up in a conversation, find and update them later, and keep the plan for the day current, so work started in one chat, or in another assistant, carries on where it left off.

With Taskaid connected, Claude can:

- Search your tasks by state, list, text or day, and read one in full, including its note.

- Create tasks, and update them: rename, edit the note, schedule, set a reminder, move between lists, star or mark done.

- Add a dated comment to a task, or correct one of its own comments.

- Read your lists and their notes, and create a list, rename it or change its note.

- Read the plan for a day, and write or edit it.

No tool deletes anything, though a save can replace a note or a day's plan. Taskaid signs Claude in with OAuth: you approve the access it gets, and you can disconnect it any time from Taskaid's Settings.

Tools

  • save_comment
  • save_list
  • save_plan
  • save_task
  • search_tasks
  • view_lists
  • view_plan
  • view_task

Only use plugins from developers you trust. Anthropic does not control which tools developers make available and cannot verify that they will work as intended or that they won’t change.

View all plugins

Wispr Flow

Auto-connect

Your meetings, notes, and tasks from Wispr Flow — now native context for Claude.

By Wispr Flow

Add Wispr Flow in Claude (opens in new tab)

Notion

Auto-connect

Connect your Notion workspace to search, update, and power workflows across tools

By Notion

Add Notion in Claude (opens in new tab)

Atlassian

Auto-connect

Search, read and update Jira, Confluence, Bitbucket, Loom and other Atlassian apps with your existing Atlassian permissions.

By Atlassian

Add Atlassian in Claude (opens in new tab)

HubSpot

Auto-connect

CRM context for every answer, insight, and action

By HubSpot

Add HubSpot in Claude (opens in new tab)

Linear

Auto-connect

Manage issues, projects & team workflows in Linear

By Linear (Linear Orbit, Inc.)

Add Linear in Claude (opens in new tab)

Granola

Auto-connect

The AI notepad for meetings, now in Claude. Ask about your notes, transcripts and meeting context.

By Granola

Add Granola in Claude (opens in new tab)