Taskrabbit Booking Assistance

Find & book local Taskrabbit services near you

Add to Claude
(opens in new tab)

The Taskrabbit MCP connector lets Claude check service availability and pricing in the user's location. When a service is available, Claude guides the user through scoping questions to understand their needs — such as room count, space type, and other relevant details — then surfaces accurate local pricing and connects them with a booking link. Currently supported capabilities include availability checks, location-based pricing, and scoping conversations across Taskrabbit's range of home services.

Tools

  • check_service_availability
  • generate_deep_link
  • list_supported_services

Only use plugins from developers you trust. Anthropic does not control which tools developers make available and cannot verify that they will work as intended or that they won’t change.

View all plugins

idealista

Find properties to buy or rent

By idealista S.A.U.

Add idealista in Claude (opens in new tab)

Thumbtack

Find and hire local pros in Claude

By Thumbtack

Add Thumbtack in Claude (opens in new tab)

Checkatrade

Find trusted local tradespeople and book fixed-price jobs — without leaving Claude.

By Checkatrade

Add Checkatrade in Claude (opens in new tab)

Google Drive

Search, read, and upload files instantly

By Google

Add Google Drive in Claude (opens in new tab)

Gmail

Draft replies, summarize threads, & search your inbox

By Google

Add Gmail in Claude (opens in new tab)

Google Calendar

Manage your schedule and coordinate meetings effortlessly

By Google

Add Google Calendar in Claude (opens in new tab)