Tavily

Build AI applications with real-time web data using Tavily's search, extract, crawl, and research APIs.

  • Install in
  • Plugin source View source
  • Installs 403

Tavily brings real-time web intelligence into Claude Code through a suite of search, extraction, crawling, and research skills powered by the Tavily CLI. Search the web with LLM-optimized results, extract clean content from URLs (including JavaScript-rendered pages), crawl entire websites into local markdown files, discover all URLs on a site with the map skill, and run comprehensive AI-powered research that synthesizes multiple sources into cited reports.

Key features include domain and time-range filtering, multiple search depths (ultra-fast to advanced), topic-specialized queries (general, news, finance), semantic content filtering for crawls, and research reports with configurable citation formats (numbered, MLA, APA, Chicago). Results are structured as JSON for easy downstream processing.

How to use: Ask Claude to search the web and it will use Tavily automatically — try prompts like "search for the latest developments in quantum computing", "extract the content from this URL", "crawl the docs at docs.example.com and save them locally", "map all the URLs on example.com", or "research the competitive landscape for AI code editors and cite your sources". You can also use the skills directly: /tavily-search, /tavily-extract, /tavily-crawl, /tavily-map, and /tavily-research.

Requires a Tavily API key from tavily.com. After installing, authenticate with the Tavily CLI to get started.

Other plugins

Frontend Design

Frontend design skill for UI/UX implementation

Superpowers

Core skills library for Claude Code: TDD, debugging, collaboration patterns, and proven techniques

Code Review

Automated code review for pull requests using multiple specialized agents with confidence-based scoring

Context7

Upstash Context7 MCP server for up-to-date documentation lookup. Connects to Context7's hosted remote MCP server (https://mcp.context7.com/mcp) — no local Node.js or npx required — to pull version-specific documentation and code examples directly from source repositories into your LLM context. Authenticate with Context7 when prompted.

Code Simplifier

Agent that simplifies and refines code for clarity, consistency, and maintainability while preserving functionality

Playwright

Browser automation and end-to-end testing MCP server by Microsoft. Enables Claude to interact with web pages, take screenshots, fill forms, click elements, and perform automated browser testing workflows.