Tavily

Connect your AI agents to the web

Add to Claude
(opens in new tab)

Give Claude real-time web access with Tavily. One API for search, extraction, and research. Built for the accuracy, speed, and security production agents require. You can use Tavily to ground answers in live data, optimize token usage by extracting relevant content, and ship with security built in with PII redaction and prompt injection protection.

Tools

  • tavily_search
  • tavily_extract
  • tavily_crawl
  • tavily_map
  • tavily_research

Only use plugins from developers you trust. Anthropic does not control which tools developers make available and cannot verify that they will work as intended or that they won’t change.

View all plugins

Shopify

Build, manage, and analyze your Shopify store

By Shopify

Add Shopify in Claude (opens in new tab)

HubSpot

Auto-connect

CRM context for every answer, insight, and action

By HubSpot

Add HubSpot in Claude (opens in new tab)

Firecrawl

Search and extract web data

By Firecrawl

Add Firecrawl in Claude (opens in new tab)

Playwright

Browser automation and end-to-end testing MCP server by Microsoft. Enables Claude to interact with web pages, take screenshots, fill forms, click elements, and perform automated browser testing workflows.

anthropics/claude-plugins-official

Add Playwright in Claude (opens in new tab)

Netlify

Create, deploy, manage, and secure websites on Netlify.

By Netlify

Add Netlify in Claude (opens in new tab)

Lovable

Auto-connect

Build, iterate, inspect, and deploy Lovable apps

By Lovable

Add Lovable in Claude (opens in new tab)