TaxAct

Estimate your refund, and check what documents you need

Add to Claude
(opens in new tab)

Compare filing costs, estimate your refund, and check what documents you need.

Tools

  • compare_filing_costs
  • estimate_taxes
  • connect_with_expert
  • tax_document_checklist
  • ask_tax_question
  • find_interview_topic
  • tax_deadlines
  • explain_tax_document

Only use plugins from developers you trust. Anthropic does not control which tools developers make available and cannot verify that they will work as intended or that they won’t change.

View all plugins

Stripe

Payment processing and financial infrastructure tools

By Stripe

Add Stripe in Claude (opens in new tab)

Retiring January 2027. Send QuickBooks invoices, estimates, payment links; get reports, bills, customers, leads, payroll, benchmarks and loans. Move to Intuit QuickBooks to keep working in Claude.

By Intuit QuickBooks

Add [Retiring] Intuit QuickBooks in Claude (opens in new tab)

Interactive Brokers (IBKR)

Trade, invest, analyze, and manage global markets

By Interactive Brokers

Add Interactive Brokers (IBKR) in Claude (opens in new tab)

Era Context

Manage your personal finances using Claude

By Tinwell Labs Inc, DBA Era

Add Era Context in Claude (opens in new tab)

PocketSmith Complete Access

Search and categorise transactions, track your budgets and analyse spending trends, forecast your net worth and monitor your cashflow! Work with your live PocketSmith data in plain language.

By PocketSmith Ltd

Add PocketSmith Complete Access in Claude (opens in new tab)

Intuit Credit Karma

Credit score factors & insights

By Intuit Credit Karma

Add Intuit Credit Karma in Claude (opens in new tab)