Teable

Work with your Teable projects from Claude: browse tables and fields, query, create, update and delete records, run read-only SQL, reach the rest of the Teable API, and build Teable apps locally with the teable CLI. AI fields, routines, App Builder and the AI steps in apps and automations run on AI models that Teable operates: Teable's models, not Claude, write those results.

Add to Claude
(opens in new tab)
  • Developer tierVerified plugins come from developers whose identity Anthropic has verified. Learn more. Verified
  • Made by Teable
  • Categories Code, Databases

What’s included

  • TeableConnects to mcp.teable.ai

  • teable-app-builderBuild, change, run and publish a Teable app (an App Builder app, Next.js on Teable data) from this machine with the `teable` CLI instead of the in-app chat. Use when the user wants to create a Teable…
  • teable-assistant-opsOperate Teable projects — tables, fields, views, records, SQL queries, automations, headless routines, and apps — through the `teable` CLI. Requires an environment that can run shell commands. Trigger…
View all plugins

Supabase

Auto-connect

Manage databases, authentication, and storage

Add Supabase in Claude (opens in new tab)

Cloudflare

Build websites and applications, and manage your Cloudflare account

Add Cloudflare in Claude (opens in new tab)

Lovable

Auto-connect

Build, iterate, inspect, and deploy Lovable apps

Add Lovable in Claude (opens in new tab)

Notion

Auto-connect

Connect your Notion workspace to search, update, and power workflows across tools

Add Notion in Claude (opens in new tab)

Figma

Auto-connect

Generate diagrams and better code from Figma context

Add Figma in Claude (opens in new tab)

Superpowers

Core skills library for Claude Code: TDD, debugging, collaboration patterns, and proven techniques

Add Superpowers in Claude (opens in new tab)