TeamCity CLI

Agent skill for interacting with TeamCity CI/CD using the teamcity CLI. Enables Claude to explore builds, view logs, start jobs, manage queues, agents, and more.

  • Install in
  • Plugin source View source
  • Installs 531

Agent skill for interacting with TeamCity CI/CD using the teamcity CLI. Enables Claude to explore builds, view logs, start jobs, manage queues, agents, and more.

Other plugins

Frontend Design

Frontend design skill for UI/UX implementation

Superpowers

Core skills library for Claude Code: TDD, debugging, collaboration patterns, and proven techniques

Code Review

Automated code review for pull requests using multiple specialized agents with confidence-based scoring

Context7

Upstash Context7 MCP server for up-to-date documentation lookup. Connects to Context7's hosted remote MCP server (https://mcp.context7.com/mcp) — no local Node.js or npx required — to pull version-specific documentation and code examples directly from source repositories into your LLM context. Authenticate with Context7 when prompted.

Code Simplifier

Agent that simplifies and refines code for clarity, consistency, and maintainability while preserving functionality

Playwright

Browser automation and end-to-end testing MCP server by Microsoft. Enables Claude to interact with web pages, take screenshots, fill forms, click elements, and perform automated browser testing workflows.