Teamtailor

Chat with your recruitment data: jobs, candidates, pipelines, and todos from Teamtailor.

Add to Claude
(opens in new tab)

Teamtailor brings your hiring work into the conversation. Ask about your open jobs, see how candidates move through each recruitment pipeline stage, and get quick summaries of a candidate's profile, application, and activity history.

You can also act on what you find: move applications between stages, add tags, set custom fields, manage todos, and leave the data ready for your next hiring decision. On the job side, update postings with screening questions, required skills and traits, and interview kits — everything a recruiter needs to keep candidates moving toward an offer.

Typical things to ask:

"Which jobs are actively hiring right now?"

"Show the hiring pipeline for the Backend Engineer role"

"Summarize the candidates in the interview stage"

"Who applied this week?"

"Move Anna to the next stage and tag her as top-candidate"

Works with your existing Teamtailor account and respects your user's permissions.

Tools

  • add_candidate_comment
  • add_candidate_to_job
  • add_job_interview_kit
  • add_job_question
  • add_job_skill_or_trait
  • add_tag
  • archive_question
  • complete_todo
  • create_candidate
  • create_question
  • create_todo
  • delete_todo
  • get_application
  • get_candidate
  • get_job
  • get_job_pipeline
  • get_meeting_event
  • get_meeting_event_transcript
  • get_question
  • list_applications
  • list_candidates
  • list_comments
  • list_custom_fields
  • list_departments

Only use plugins from developers you trust. Anthropic does not control which tools developers make available and cannot verify that they will work as intended or that they won’t change.

View all plugins

Atlassian

Auto-connect

Search, read and update Jira, Confluence, Bitbucket, Loom and other Atlassian apps with your existing Atlassian permissions.

Add Atlassian in Claude (opens in new tab)

HubSpot

Auto-connect

CRM context for every answer, insight, and action

Add HubSpot in Claude (opens in new tab)

Linear

Auto-connect

Manage issues, projects & team workflows in Linear

Add Linear in Claude (opens in new tab)

Asana

Auto-connect

Connect to Asana to coordinate tasks, projects, and goals

Add Asana in Claude (opens in new tab)

ClickUp

Auto-connect

Project management & collaboration for teams & agents

Add ClickUp in Claude (opens in new tab)

monday.com

Auto-connect

monday.com project management & CRM for projects, tasks, portfolios, boards, workflows, milestones, dependencies, forms, dashboards, cross-project portfolio status, and critical paths.

Add monday.com in Claude (opens in new tab)