Techpool

Techpool field service operations in Claude: missions, schedules, field work reports, timesheets, expenses, invoices and clients, through the Techpool MCP connector. Your admin installs it once; every tech has it.

Add to Claude
(opens in new tab)

What’s included

  • TechpoolConnects to mcp.techpool.tech

  • techpoolWork in a company's Techpool account (field service operations) through the Techpool MCP server. Use when the user asks about field work reports or service reports, timesheets and hours, technicians,…
View all plugins

Small Business

Pre-built small business workflows to help you run and grow your business. Supports a majority of the tools you already use. You approve every step that touches money or customers. Install and then ask Claude to help you get onboarded.

Add Small Business in Claude (opens in new tab)

monday.com

Auto-connect

monday.com project management & CRM for projects, tasks, portfolios, boards, workflows, milestones, dependencies, forms, dashboards, cross-project portfolio status, and critical paths.

Add monday.com in Claude (opens in new tab)

Atlassian

Auto-connect

Search, read and update Jira, Confluence, Bitbucket, Loom and other Atlassian apps with your existing Atlassian permissions.

Add Atlassian in Claude (opens in new tab)

HubSpot

Auto-connect

CRM context for every answer, insight, and action

Add HubSpot in Claude (opens in new tab)

Linear

Auto-connect

Manage issues, projects & team workflows in Linear

Add Linear in Claude (opens in new tab)

ClickUp

Auto-connect

Project management & collaboration for teams & agents

Add ClickUp in Claude (opens in new tab)