Telegram

Telegram channel for Claude Code — messaging bridge with built-in access control. Manage pairing, allowlists, and policy via /telegram:access.

  • Install in
  • Plugin source View source
  • Installs 100,332

Telegram messaging bridge with built-in access control. Manage pairing, allowlists, and policy via /telegram:access.

Other plugins

Frontend Design

Frontend design skill for UI/UX implementation

Superpowers

Core skills library for Claude Code: TDD, debugging, collaboration patterns, and proven techniques

Code Review

Automated code review for pull requests using multiple specialized agents with confidence-based scoring

Context7

Upstash Context7 MCP server for up-to-date documentation lookup. Connects to Context7's hosted remote MCP server (https://mcp.context7.com/mcp) — no local Node.js or npx required — to pull version-specific documentation and code examples directly from source repositories into your LLM context. Authenticate with Context7 when prompted.

Code Simplifier

Agent that simplifies and refines code for clarity, consistency, and maintainability while preserving functionality

Playwright

Browser automation and end-to-end testing MCP server by Microsoft. Enables Claude to interact with web pages, take screenshots, fill forms, click elements, and perform automated browser testing workflows.