Telegram Posts Skills - Automations.app

12 practical Telegram Posts Agent Skills for channel and group briefs, announcements, message formatting, media posts, link digests, discussion prompts, polls, pinned guides, offers, moderation notices, corrections, and approval-ready handoffs.

Add to Claude
(opens in new tab)

What’s included

  • telegram-channel-announcementDraft or improve a Telegram channel announcement, product update, event reminder, service launch or breaking operational notice using dated, verified facts.
  • telegram-channel-group-post-briefPlan or revise a Telegram message brief; choose channel broadcast versus group discussion, one audience, purpose, message format, and appropriate participation or reading action.
  • telegram-correction-status-updatePrepare Telegram channel or group correction, delay, cancellation, incident update or clarification posts with accurate chronology, uncertainty, clear action and evidence.
  • telegram-editorial-link-digestCreate a useful Telegram channel digest, weekly roundup, resource bundle or news post with accurate summaries, dates, clear sources, and verified links.
  • telegram-group-discussion-promptDraft Telegram group discussion starters, community questions, member Q&A openings, or linked channel discussion prompts that invite relevant voluntary participation.
  • telegram-media-post-briefPrepare Telegram image, document, media-album or attachment post briefs with clear captions, asset order, accessible context, rights, and safe attachment handling.
View all plugins

Gmail

Draft replies, summarize threads, & search your inbox

Add Gmail in Claude (opens in new tab)

Microsoft 365

Access SharePoint, OneDrive, Outlook, and Teams directly in Claude

Add Microsoft 365 in Claude (opens in new tab)

Slack

Auto-connect

Send messages, create canvases, and fetch Slack data

Add Slack in Claude (opens in new tab)

Schedule posts, analyze, and manage social media with AI

Add Metricool Social Media Management in Claude (opens in new tab)

ClickUp

Auto-connect

Project management & collaboration for teams & agents

Add ClickUp in Claude (opens in new tab)

Windsor.ai

Instagram, Meta Ads, Google Ads, Google Analytics, Google Search Console, Google Business Profile, YouTube, TikTok, LinkedIn & 350+ sources. Report on them and manage ads and posts.

Add Windsor.ai in Claude (opens in new tab)