Tella

Edit your Tella videos with Claude: connects the Tella MCP server and adds skills for removing mistakes, auto cuts, layouts, Shorts, planning videos, launch and changelog videos, titles, callouts, transitions and camera moves.

Other plugins

Frontend Design

Frontend design skill for UI/UX implementation

Superpowers

Core skills library for Claude Code: TDD, debugging, collaboration patterns, and proven techniques

Code Review

Automated code review for pull requests using multiple specialized agents with confidence-based scoring

Context7

Upstash Context7 MCP server for up-to-date documentation lookup. Connects to Context7's hosted remote MCP server (https://mcp.context7.com/mcp) — no local Node.js or npx required — to pull version-specific documentation and code examples directly from source repositories into your LLM context. Authenticate with Context7 when prompted.

Code Simplifier

Agent that simplifies and refines code for clarity, consistency, and maintainability while preserving functionality

Playwright

Browser automation and end-to-end testing MCP server by Microsoft. Enables Claude to interact with web pages, take screenshots, fill forms, click elements, and perform automated browser testing workflows.