Tella

Edit, polish, and publish your Tella videos by chatting with Claude.

Add to Claude
(opens in new tab)

Tella is the easiest way to record and share great-looking videos - screen recordings, demos, tutorials, and talking-head videos.

This connector brings your entire Tella library into Claude, so you can edit and manage videos in plain language.

Ask Claude to trim a clip, cut a section by quoting the transcript, remove silences and filler words, or tighten a 10-minute recording into a 2-minute cut.

Claude can apply Tella's signature polish for you: automatic zooms, camera and screen layouts, backgrounds, blurs, highlights, overlays, and background music.

Key features:

- Edit by transcript: say "cut the part where I talk about pricing" and Claude finds and removes it

- Clean up recordings: remove silences, filler words, and mistakes in one request

- Auto-polish: generate zooms and layouts, add music, sound effects, and overlays

- Organize your library: search videos, manage playlists, tags, chapters, and thumbnails

- Share and ship: set thumbnails, add collaborators, and export finished videos without leaving Claude

Perfect for founders, educators, and teams who record often and want editing to take minutes, not hours.

Tools

  • add_blur
  • add_collaborator_to_video
  • add_highlight
  • add_layout
  • add_library_item
  • add_overlay
  • add_sound_effect
  • add_text_overlay
  • add_video_tag
  • add_video_to_playlist
  • add_zoom
  • apply_video_edits
  • auto_crop
  • create_playlist
  • create_playlist_group
  • create_source
  • create_tag
  • create_video
  • cut_clip
  • cut_clip_by_transcript
  • delete_clip
  • delete_playlist
  • delete_playlist_group
  • delete_tag

Only use plugins from developers you trust. Anthropic does not control which tools developers make available and cannot verify that they will work as intended or that they won’t change.

View all plugins

Canva

Auto-connect

Search, create, autofill, and export Canva designs

By Canva

Add Canva in Claude (opens in new tab)

Figma

Auto-connect

Generate diagrams and better code from Figma context

By Figma

Add Figma in Claude (opens in new tab)

Frontend Design

Frontend design skill for UI/UX implementation

Skills · anthropics/claude-plugins-official

Add Frontend Design in Claude (opens in new tab)

vidIQ

Research and create for YouTube, Instagram & TikTok

By vidIQ

Add vidIQ in Claude (opens in new tab)

Adobe

Design, combine, and edit with Adobe pro tools

By Adobe Inc.

Add Adobe in Claude (opens in new tab)

Design

Accelerate design workflows — critique, design system management, UX writing, accessibility audits, research synthesis, and dev handoff. From exploration to pixel-perfect specs.

Skills · anthropics/knowledge-work-plugins

Add Design in Claude (opens in new tab)