Telnyx AI

Troubleshoot Telnyx messaging, numbers, voice events and AI Assistants with ten offline guides. Compare sample configurations and interpret delivery, routing and indexing results.

Add to Claude
(opens in new tab)

What’s included

  • assistant-diffCompare two synthetic Telnyx AI assistant configuration snapshots for model, tags and webhook timeout changes. Use for configuration review, not conversation performance.
  • conversation-qualityInterpret synthetic Telnyx conversation quality records to count reported errors and compare measured p95 response latencies against a chosen threshold.
  • embedding-statusExplain an existing Telnyx knowledge base embedding task status, including partial success, and recommend the next diagnostic check without starting another task.
  • telnyx-messagingOffline Telnyx diagnostic: SMS and MMS delivery evidence. The application counted an accepted message as delivered.
  • telnyx-numbersOffline Telnyx diagnostic: Number availability and account ownership. Does a phone number in an availability search belong to my account?
  • telnyx-porting-inOffline Telnyx diagnostic: Inbound number porting. A portable number has not moved to the new carrier.
View all plugins

Supabase

Auto-connect

Manage databases, authentication, and storage

Add Supabase in Claude (opens in new tab)

Vercel

Auto-connect

Analyze, debug, and manage projects and deployments

Add Vercel in Claude (opens in new tab)

Datadog

Auto-connect

Debug and resolve issues using Datadog telemetry

Add Datadog in Claude (opens in new tab)

Atlassian

Auto-connect

Search, read and update Jira, Confluence, Bitbucket, Loom and other Atlassian apps with your existing Atlassian permissions.

Add Atlassian in Claude (opens in new tab)

Superpowers

Core skills library for Claude Code: TDD, debugging, collaboration patterns, and proven techniques

Add Superpowers in Claude (opens in new tab)

Linear

Auto-connect

Manage issues, projects & team workflows in Linear

Add Linear in Claude (opens in new tab)