Temporal

Comprehensive skill for the entire Temporal lifecycle — developing applications, using the Temporal CLI, running and managing Temporal Server, and working with Temporal Cloud.

Add to Claude
(opens in new tab)

What’s included

  • temporal-cloud-setupSet up Temporal Cloud and run a sample Workflow on it for the user, doing the work end to end. Use when the user wants to set up Temporal Cloud, get started on Temporal Cloud, install the unified Temp…
  • temporal-developerDevelop, debug, and manage Temporal applications across Python, TypeScript, Go, Java, .NET, Ruby, and Rust. Use when the user is building workflows, activities, or workers with a Temporal SDK, debuggi…
  • temporal-opsAdminister and diagnose running Temporal Cloud or self-hosted Temporal Server environments via CLI (temporal, tcld) — not SDK code. Operations: namespace CRUD, Cloud capacity/APS, API-key rotation, mT…
  • temporal-serverlessDeploy and operate Temporal Workers on serverless compute (AWS Lambda) driven by the Worker Controller Instance (WCI). Use when the user mentions: "serverless worker", "Temporal serverless", "Worker C…
View all plugins

Supabase

Auto-connect

Manage databases, authentication, and storage

Add Supabase in Claude (opens in new tab)

Vercel

Auto-connect

Analyze, debug, and manage projects and deployments

Add Vercel in Claude (opens in new tab)

Cloudflare

Build websites and applications, and manage your Cloudflare account

Add Cloudflare in Claude (opens in new tab)

Netlify

Create, deploy, manage, and secure websites on Netlify.

Add Netlify in Claude (opens in new tab)

Superpowers

Core skills library for Claude Code: TDD, debugging, collaboration patterns, and proven techniques

Add Superpowers in Claude (opens in new tab)

Playwright

Browser automation and end-to-end testing MCP server by Microsoft. Enables Claude to interact with web pages, take screenshots, fill forms, click elements, and perform automated browser testing workflows.

Add Playwright in Claude (opens in new tab)