Terminal49

Track ocean shipments and containers

Add to Claude
(opens in new tab)

Terminal49 helps users find and monitor ocean shipments and containers, inspect routes and transport events, check supported shipping lines, and create new tracking requests.

Tools

  • get_container
  • get_container_route
  • get_container_transport_events
  • get_shipment_details
  • get_supported_shipping_lines
  • list_containers
  • list_shipments
  • list_tracking_requests
  • search_container
  • track_container
  • list_parties
  • summarize_containers
  • search_docs

Only use plugins from developers you trust. Anthropic does not control which tools developers make available and cannot verify that they will work as intended or that they won’t change.

View all plugins

Small Business

Pre-built small business workflows to help you run and grow your business. Supports a majority of the tools you already use. You approve every step that touches money or customers. Install and then ask Claude to help you get onboarded.

Add Small Business in Claude (opens in new tab)

MyGeotab MCP

Bring your fleet into Claude — analyze, manage, and act

Add MyGeotab MCP in Claude (opens in new tab)

CargoAi

Instant air cargo rates, quotes & tracking

Add CargoAi in Claude (opens in new tab)

Operations

Optimize business operations — vendor management, process documentation, change management, capacity planning, and compliance tracking. Keep your organization running efficiently.

Add Operations in Claude (opens in new tab)

Plugin Management

Create, customize, and manage plugins tailored to your organization's tools and workflows. Configure MCP servers, adjust plugin behavior, and adapt templates to match how your team works.

Add Plugin Management in Claude (opens in new tab)

Enterprise Search

Search across all of your company's tools in one place. Find anything across email, chat, documents, and wikis without switching between apps.

Add Enterprise Search in Claude (opens in new tab)