Terraform

The Terraform MCP Server provides seamless integration with Terraform ecosystem, enabling advanced automation and interaction capabilities for Infrastructure as Code (IaC) development.

  • Install in
  • Plugin source View source
  • Installs 10,280

The Terraform MCP Server provides seamless integration with Terraform ecosystem, enabling advanced automation and interaction capabilities for Infrastructure as Code (IaC) development.

Other plugins

Frontend Design

Frontend design skill for UI/UX implementation

Superpowers

Core skills library for Claude Code: TDD, debugging, collaboration patterns, and proven techniques

Code Review

Automated code review for pull requests using multiple specialized agents with confidence-based scoring

Context7

Upstash Context7 MCP server for up-to-date documentation lookup. Connects to Context7's hosted remote MCP server (https://mcp.context7.com/mcp) — no local Node.js or npx required — to pull version-specific documentation and code examples directly from source repositories into your LLM context. Authenticate with Context7 when prompted.

Code Simplifier

Agent that simplifies and refines code for clarity, consistency, and maintainability while preserving functionality

Playwright

Browser automation and end-to-end testing MCP server by Microsoft. Enables Claude to interact with web pages, take screenshots, fill forms, click elements, and perform automated browser testing workflows.