TestChimp MCP

QA platform for coding agents: plan, write, run and maintain tests from Claude.

Add to Claude
(opens in new tab)

TestChimp gives Claude a full QA workflow for your repo. It connects to your TestChimp project to read coverage signals, including scenario coverage, API contract coverage and TrueCoverage from real user behaviour. It keeps test plans as Markdown in your repo, and it writes or fixes Playwright tests where coverage is missing. It runs Smart-Smoke to execute only the tests relevant to a change, flags agent-patched tests for human review, and checks release readiness against verified tests and open issues. Sign-in is OAuth, and you pick the project on the consent page, so there are no API keys to copy. It works best with the TestChimp Claude Code plugin. Data is hosted in the US.

Tools

  • ack-bot-events
  • approve-agentwatch-pairing
  • compare-perf-to-baseline
  • create-issue
  • create-test-scenario
  • create-user-story
  • destroy-ephemeral-environment
  • fetch-execution-report
  • get-api-operation-detail
  • get-batch-view-url
  • get-bot-compat
  • get-bot-credentials
  • get-bot-profile
  • get-branch-specific-endpoint-config
  • get-bunnyshell-workflow-job-logs
  • get-eaas-config
  • get-ephemeral-environment-status
  • get-execution-history
  • get-git-folder-mapping
  • get-issue-details
  • get-last-run-workflow-detail
  • get-manual-session-details
  • get-meeting-set
  • get-meeting-transcript

Only use plugins from developers you trust. Anthropic does not control which tools developers make available and cannot verify that they will work as intended or that they won’t change.

View all plugins

Atlassian

Auto-connect

Search, read and update Jira, Confluence, Bitbucket, Loom and other Atlassian apps with your existing Atlassian permissions.

By Atlassian

Add Atlassian in Claude (opens in new tab)

Supabase

Auto-connect

Manage databases, authentication, and storage

By Supabase

Add Supabase in Claude (opens in new tab)

Vercel

Auto-connect

Analyze, debug, and manage projects and deployments

By Vercel

Add Vercel in Claude (opens in new tab)

Linear

Auto-connect

Manage issues, projects & team workflows in Linear

By Linear (Linear Orbit, Inc.)

Add Linear in Claude (opens in new tab)

Context7

Up-to-date docs for LLMs and AI code editors

By Context7

Add Context7 in Claude (opens in new tab)

Cloudflare

Build websites and applications, and manage your Cloudflare account

By Cloudflare

Add Cloudflare in Claude (opens in new tab)