Testing

Connect to Kobiton mobile testing platform - manage devices, run automation suites, and view test results

Add to Claude
(opens in new tab)

What’s included

  • KobitonConnects to api.kobiton.com

  • create-test-runCreate a Kobiton test run from a test case or suite, then offer to monitor it. When the user gives only partial details (or just a test case id), fill the rest with sensible defaults that match the cr…
  • drive-automation-sessionDrive an already-reserved Kobiton device from a natural-language intent. Opens an automation Appium session directly against the Kobiton WebDriver hub, runs an observe-decide-act loop with one action…
  • monitor-test-runWatch a running Kobiton test run and narrate it to the user: read the org's live-remediation flag up front, poll the run until every execution is terminal, surface the live-remediation URL the moment…
  • run-automation-suiteRun local Appium test scripts against Kobiton devices. Guides through app upload, device selection, capability parsing, and local execution. Use when the user asks to run mobile tests, validate an APK…
  • run-interactive-sessionPerform interactive testing on Kobiton devices using natural language. Translates user intents into CLI commands - WebDriver actions (find elements, type, click, swipe), device operations (adb shell,…

  • /doctorRun read-only health checks on the Kobiton automate plugin (CLI, credentials, profile).
  • /setupFetch Kobiton credentials from the authenticated MCP server and write them to ~/.kobiton/.credentials.

  • SessionStartRuns when a session starts
View all plugins

Supabase

Auto-connect

Manage databases, authentication, and storage

Add Supabase in Claude (opens in new tab)

Vercel

Auto-connect

Analyze, debug, and manage projects and deployments

Add Vercel in Claude (opens in new tab)

Cloudflare

Build websites and applications, and manage your Cloudflare account

Add Cloudflare in Claude (opens in new tab)

Netlify

Create, deploy, manage, and secure websites on Netlify.

Add Netlify in Claude (opens in new tab)

Datadog

Auto-connect

Debug and resolve issues using Datadog telemetry

Add Datadog in Claude (opens in new tab)

Superpowers

Core skills library for Claude Code: TDD, debugging, collaboration patterns, and proven techniques

Add Superpowers in Claude (opens in new tab)