TEXT TO QUANT

Backtest trading strategies written in plain English on real market data, with graded, honesty flagged reports.

Add to Claude
(opens in new tab)

TextToQuant turns a plain English trading idea into a real backtest on real market data. Describe a strategy in words asset, timeframe, entry and exit rules, stops and targets and it parses it into exact rules, runs the backtest, and returns a graded report with honesty flags (zero fees, missing stops, thin sample) so a result is never over-trusted.

What you can do from Claude:

• Run and rerun backtests across crypto, forex and equities, then see the full report: price chart with trade markers, equity and drawdown, trade ledger, Monte Carlo and the metrics board.

• Stress test a strategy: parameter sweeps, walk-forward tests, multi-asset checks and an overfitting verdict (Deflated Sharpe, PBO).

• See where the edge lives: performance by market regime and by indicator context.

• Compare strategy variants side by side and build shared-capital multi-asset portfolios.

• Author custom indicators in Pine Script, JavaScript or Python and use them in strategies.

• Scan the crypto market, set alerts, export a strategy to Pine Script, and share any run as a public interactive report.

Research and education only: nothing is traded and nothing is sold inside Claude. Runs bill from the same plan and credits as your TextToQuant account.

Tools

  • analyze_conditions
  • cancel_backtest
  • cancel_portfolio_sweep
  • compare_backtests
  • create_scan_alert
  • custom_benchmark
  • delete_indicator
  • delete_scan_alert
  • describe_capabilities
  • diff_iterations
  • edit_backtest
  • explain_grade
  • explain_parse
  • export_pine
  • filter_by_context
  • get_analysis
  • get_backtest
  • get_backtest_data
  • get_candles
  • get_context_trades
  • get_indicator
  • get_indicator_preview
  • get_iterations
  • get_notification_channels

Only use plugins from developers you trust. Anthropic does not control which tools developers make available and cannot verify that they will work as intended or that they won’t change.

View all plugins

Notion

Auto-connect

Connect your Notion workspace to search, update, and power workflows across tools

By Notion

Add Notion in Claude (opens in new tab)

Atlassian

Auto-connect

Search, read and update Jira, Confluence, Bitbucket, Loom and other Atlassian apps with your existing Atlassian permissions.

By Atlassian

Add Atlassian in Claude (opens in new tab)

Supabase

Auto-connect

Manage databases, authentication, and storage

By Supabase

Add Supabase in Claude (opens in new tab)

Linear

Auto-connect

Manage issues, projects & team workflows in Linear

By Linear (Linear Orbit, Inc.)

Add Linear in Claude (opens in new tab)

Cloudflare

Build websites and applications, and manage your Cloudflare account

By Cloudflare

Add Cloudflare in Claude (opens in new tab)

Wispr Flow

Auto-connect

Your meetings, notes, and tasks from Wispr Flow — now native context for Claude.

By Wispr Flow

Add Wispr Flow in Claude (opens in new tab)