The Economist - Graphs

Polls, charts & insights

Add to Claude
(opens in new tab)

Retrieves and visualises data from The Economist’s Trump tracker. Information is available on the president's popularity at a national and state level, as well as on various issues, including the economy, health care and immigration. Answers can be broken down by age, education, race and sex. The tool returns the latest figures and analyses trends where time-series data are available.

Tools

  • economist_trump_approval_tracker

Only use plugins from developers you trust. Anthropic does not control which tools developers make available and cannot verify that they will work as intended or that they won’t change.

View all plugins

Notion

Auto-connect

Connect your Notion workspace to search, update, and power workflows across tools

Add Notion in Claude (opens in new tab)

Supabase

Auto-connect

Manage databases, authentication, and storage

Add Supabase in Claude (opens in new tab)

vidIQ

Research and create for YouTube, Instagram & TikTok

Add vidIQ in Claude (opens in new tab)

Small Business

Pre-built small business workflows to help you run and grow your business. Supports a majority of the tools you already use. You approve every step that touches money or customers. Install and then ask Claude to help you get onboarded.

Add Small Business in Claude (opens in new tab)

Airtable

Bring your structured data to Claude

Add Airtable in Claude (opens in new tab)

Cloudflare

Build websites and applications, and manage your Cloudflare account

Add Cloudflare in Claude (opens in new tab)