The Machine
Anthropic verifiedConnects Claude to your own Machine, with skills that say when and how to use it: your to-dos, promises, people and how you write.
- Made by The Machine
Other plugins
Frontend Design
Anthropic verifiedFrontend design skill for UI/UX implementation
Superpowers
Anthropic verifiedCore skills library for Claude Code: TDD, debugging, collaboration patterns, and proven techniques
Code Review
Anthropic verifiedAutomated code review for pull requests using multiple specialized agents with confidence-based scoring
Context7
Anthropic verifiedUpstash Context7 MCP server for up-to-date documentation lookup. Connects to Context7's hosted remote MCP server (https://mcp.context7.com/mcp) — no local Node.js or npx required — to pull version-specific documentation and code examples directly from source repositories into your LLM context. Authenticate with Context7 when prompted.
Code Simplifier
Anthropic verifiedAgent that simplifies and refines code for clarity, consistency, and maintainability while preserving functionality
Playwright
Anthropic verifiedBrowser automation and end-to-end testing MCP server by Microsoft. Enables Claude to interact with web pages, take screenshots, fill forms, click elements, and perform automated browser testing workflows.