Theme Examples

An example plugin to read, copy and change: thirty-eight animated backdrops behind the chat in the desktop app, with frosted-glass panels: one per project or per session. /custom-theme list names them. Fireworks go off over the theme when Claude says "merged"; /fireworks sets them off by hand.

Add to Claude
(opens in new tab)
  • Developer tierVerified plugins come from developers whose identity Anthropic has verified. Learn more. Verified
  • Categories Claude settings

What’s included

register.tsxHook
View all plugins

Desktop Commander

MCP server for terminal commands, process management, and file operations across text, code, PDF, DOCX, Excel, images, and structured data.

Add Desktop Commander in Claude (opens in new tab)

Plugin Management

Create, customize, and manage plugins tailored to your organization's tools and workflows. Configure MCP servers, adjust plugin behavior, and adapt templates to match how your team works.

Add Plugin Management in Claude (opens in new tab)

Hookify

Easily create hooks to prevent unwanted behaviors by analyzing conversation patterns

Add Hookify in Claude (opens in new tab)

Lawve AI

Discover expert-written skills for legal work

Add Lawve AI in Claude (opens in new tab)

Provision direct cloud access (Vertex AI, Bedrock, Azure AI Foundry, or LLM gateway) for the Claude Office add-in. Generates the customized add-in manifest, walks through Azure admin consent, and writes per-user config via Microsoft Graph extension attributes.

Add Claude for Microsoft 365 Install in Claude (opens in new tab)

pg-aiguide

Search pg and Tiger docs, learn database skills

Add pg-aiguide in Claude (opens in new tab)