Theysaid

Run AI-powered usability tests on any live app, prototype, or design and get actionable insights, all from your chat

Add to Claude
(opens in new tab)

TheySaid lets you launch AI usability tests against live URLs, Figma prototypes, or designs built in tools like v0, Bolt, and Lovable. AI testers navigate your product, surface friction points, and deliver plain-language findings you can act on immediately. Check test status, explore results and themes, compare across projects, and dig into individual responses, without ever leaving the conversation. No existing account needed: the OAuth flow handles sign-up and workspace creation inline.

Tools

  • channel_breakdown
  • check_design_snapshot
  • company_data
  • contact_detail
  • contact_list
  • cross_project_comparison
  • flag_result
  • generate_chart
  • get_question
  • get_test_results
  • get_test_status
  • insight_video_metadata
  • launch_usability_test
  • list_projects
  • org_documents
  • ping
  • prepare_design_snapshot
  • project_estimated_duration
  • project_overview
  • project_stats
  • propose_usability_test
  • question_breakdown
  • recent_responses
  • relaunch_usability_test

Only use plugins from developers you trust. Anthropic does not control which tools developers make available and cannot verify that they will work as intended or that they won’t change.

View all plugins

Notion

Auto-connect

Connect your Notion workspace to search, update, and power workflows across tools

Add Notion in Claude (opens in new tab)

Small Business

Pre-built small business workflows to help you run and grow your business. Supports a majority of the tools you already use. You approve every step that touches money or customers. Install and then ask Claude to help you get onboarded.

Add Small Business in Claude (opens in new tab)

Wispr Flow

Auto-connect

Your meetings, notes, and tasks from Wispr Flow — now native context for Claude.

Add Wispr Flow in Claude (opens in new tab)

Atlassian

Auto-connect

Search, read and update Jira, Confluence, Bitbucket, Loom and other Atlassian apps with your existing Atlassian permissions.

Add Atlassian in Claude (opens in new tab)

Supabase

Auto-connect

Manage databases, authentication, and storage

Add Supabase in Claude (opens in new tab)

HubSpot

Auto-connect

CRM context for every answer, insight, and action

Add HubSpot in Claude (opens in new tab)