Things (AppleScript)

Claude Desktop Extension for Things, the award-winning personal task manager

Add to Claude
(opens in new tab)

This extension provides seamless integration between Claude Desktop and Things task manager through AppleScript automation. Create, manage, and organize your tasks directly from Claude conversations. Features include creating to-dos, projects, areas, tags, and managing your task workflow efficiently.

Tools

  • add_todo
  • add_project
  • get_areas
  • get_todos
  • get_projects
  • get_inbox
  • get_today
  • get_upcoming
  • get_anytime
  • get_someday
  • get_logbook
  • get_trash
  • get_tags
  • get_tagged_items
  • search_todos
  • search_advanced
  • get_recent
  • update_todo
  • update_project
  • show_item
  • search_items

Only use plugins from developers you trust. Anthropic does not control which tools developers make available and cannot verify that they will work as intended or that they won’t change.

View all plugins

Gmail

Draft replies, summarize threads, & search your inbox

By Google

Add Gmail in Claude (opens in new tab)

Google Calendar

Manage your schedule and coordinate meetings effortlessly

By Google

Add Google Calendar in Claude (opens in new tab)

Google Drive

Search, read, and upload files instantly

By Google

Add Google Drive in Claude (opens in new tab)

Shopping by Supraise

Shop Amazon, Walmart, Target, Best Buy and more in one place: compare prices, find gifts, and pay on Supraise.

By Supraise

Add Shopping by Supraise in Claude (opens in new tab)

Microsoft 365

Access SharePoint, OneDrive, Outlook, and Teams directly in Claude

By Anthropic

Add Microsoft 365 in Claude (opens in new tab)

Rampify

SEO and AI search visibility: site audits, keyword research, Search Console insights, and fix-ready specs for your codebase

By Rampify

Add Rampify in Claude (opens in new tab)