ThoughtSpot Spotter

Your AI data analyst, from question to trusted insights

Add to Claude
(opens in new tab)

From everyday data questions to high-level strategic analyses, Spotter by ThoughtSpot helps business and data teams get answers and insights they can trust, validate, and act on, enabling everyone to use data to drive the business forward.

Tools

  • check_connectivity
  • create_analysis_session
  • send_session_message
  • get_session_updates
  • create_dashboard

Only use plugins from developers you trust. Anthropic does not control which tools developers make available and cannot verify that they will work as intended or that they won’t change.

View all plugins

Google Cloud BigQuery

BigQuery: Advanced analytical insights for agents

By Google

Add Google Cloud BigQuery in Claude (opens in new tab)

Notion

Auto-connect

Connect your Notion workspace to search, update, and power workflows across tools

By Notion

Add Notion in Claude (opens in new tab)

Supabase

Auto-connect

Manage databases, authentication, and storage

By Supabase

Add Supabase in Claude (opens in new tab)

Airtable

Bring your structured data to Claude

By Airtable

Add Airtable in Claude (opens in new tab)

Cloudflare

Build websites and applications, and manage your Cloudflare account

By Cloudflare

Add Cloudflare in Claude (opens in new tab)

Lovable

Auto-connect

Build, iterate, inspect, and deploy Lovable apps

By Lovable

Add Lovable in Claude (opens in new tab)