ThoughtSpot Spottercode

ThoughtSpot developer documentation — search Visual Embed SDK, REST API v2, and developer guides

Add to Claude
(opens in new tab)

What’s included

  • SpottercodeConnects to spottercode.thoughtspot.app

  • get-developer-docs-referenceGuidance for searching general ThoughtSpot developer documentation
  • get-rest-api-referenceGuidance for working with the ThoughtSpot REST API v2
  • get-visual-embed-sdk-referenceGuidance for embedding ThoughtSpot content in web applications using the Visual Embed SDK
View all plugins

Superpowers

Core skills library for Claude Code: TDD, debugging, collaboration patterns, and proven techniques

Add Superpowers in Claude (opens in new tab)

Supabase

Auto-connect

Manage databases, authentication, and storage

Add Supabase in Claude (opens in new tab)

Vercel

Auto-connect

Analyze, debug, and manage projects and deployments

Add Vercel in Claude (opens in new tab)

Context7

Up-to-date docs for LLMs and AI code editors

Add Context7 in Claude (opens in new tab)

Cloudflare

Build websites and applications, and manage your Cloudflare account

Add Cloudflare in Claude (opens in new tab)

Playwright

Browser automation and end-to-end testing MCP server by Microsoft. Enables Claude to interact with web pages, take screenshots, fill forms, click elements, and perform automated browser testing workflows.

Add Playwright in Claude (opens in new tab)