Threads Insights - Automations.app

Threads analytics skills for post and account insights, follower growth, audience breakdowns, link attribution, content testing, and organic performance reporting.

Add to Claude
(opens in new tab)
  • Developer tierVerified plugins come from developers whose identity Anthropic has verified. Learn more. Verified
  • Made by Automations.app
  • Categories Marketing, Websites

What’s included

  • threads-account-auditReview an authorized Threads account’s organic analytics when a team asks what is working or why overall performance changed.
  • threads-api-readinessPrepare or troubleshoot authorized Threads API analytics access and separate permissions from empty or unavailable data.
  • threads-audience-demographicsInterpret available aggregate Threads audience locations or demographic breakdowns without exposing individual data.
  • threads-content-experimentsDesign a bounded organic Threads test for hooks, topics, formats or calls to action.
  • threads-conversation-qualityAssess whether Threads generated meaningful conversation rather than passive views or likes.
  • threads-discovery-sourcesExplain where users discovered Threads content when native Insights shows a source breakdown.
View all plugins

Shopify

Build, manage, and analyze your Shopify store

Add Shopify in Claude (opens in new tab)

HubSpot

Auto-connect

CRM context for every answer, insight, and action

Add HubSpot in Claude (opens in new tab)

Firecrawl

Search and extract web data

Add Firecrawl in Claude (opens in new tab)

Schedule posts, analyze, and manage social media with AI

Add Metricool Social Media Management in Claude (opens in new tab)

Windsor.ai

Instagram, Meta Ads, Google Ads, Google Analytics, Google Search Console, Google Business Profile, YouTube, TikTok, LinkedIn & 350+ sources. Report on them and manage ads and posts.

Add Windsor.ai in Claude (opens in new tab)

Playwright

Browser automation and end-to-end testing MCP server by Microsoft. Enables Claude to interact with web pages, take screenshots, fill forms, click elements, and perform automated browser testing workflows.

Add Playwright in Claude (opens in new tab)