Three.js 3D Viewer

Demo 3D viewer that renders interactive 3D scenes and models using Three.js

Add to Claude
(opens in new tab)

Demo interactive 3D viewer powered by Three.js, a popular JavaScript library for rendering 3D graphics in the browser. Generates and displays 3D scenes, models, and animations directly in the conversation.

View all plugins

Canva

Auto-connect

Search, create, autofill, and export Canva designs

Add Canva in Claude (opens in new tab)

Figma

Auto-connect

Generate diagrams and better code from Figma context

Add Figma in Claude (opens in new tab)

Frontend Design

Frontend design skill for UI/UX implementation

Add Frontend Design in Claude (opens in new tab)

vidIQ

Research and create for YouTube, Instagram & TikTok

Add vidIQ in Claude (opens in new tab)

Adobe

Design, combine, and edit with Adobe pro tools

Add Adobe in Claude (opens in new tab)

Design

Accelerate design workflows — critique, design system management, UX writing, accessibility audits, research synthesis, and dev handoff. From exploration to pixel-perfect specs.

Add Design in Claude (opens in new tab)