Thumbtack

Find and hire local pros in Claude

Add to Claude
(opens in new tab)

Thumbtack is integrated into Claude to help you take action on home projects. Ask questions about repairs, maintenance, or improvements and get matched with local pros. From leaky faucets to landscape design, we've got pros for every home project. Browse recommendations and connect with the right pro, making it easier to go from project planning to hiring without leaving the conversation.

Tools

  • Search_home_service_pros
  • filter_home_service_pros
  • get_reviews_for_pros
  • get_category_recommendations

Only use plugins from developers you trust. Anthropic does not control which tools developers make available and cannot verify that they will work as intended or that they won’t change.

View all plugins

idealista

Find properties to buy or rent

By idealista S.A.U.

Add idealista in Claude (opens in new tab)

Find & book local Taskrabbit services near you

By Taskrabbit

Add Taskrabbit Booking Assistance in Claude (opens in new tab)

Checkatrade

Find trusted local tradespeople and book fixed-price jobs — without leaving Claude.

By Checkatrade

Add Checkatrade in Claude (opens in new tab)

Google Drive

Search, read, and upload files instantly

By Google

Add Google Drive in Claude (opens in new tab)

Gmail

Draft replies, summarize threads, & search your inbox

By Google

Add Gmail in Claude (opens in new tab)

Google Calendar

Manage your schedule and coordinate meetings effortlessly

By Google

Add Google Calendar in Claude (opens in new tab)