ThunderPhone

Build, test and run AI phone agents from Claude: create agents, get numbers, place calls, run test suites and campaigns, and review recordings and transcripts.

Add to Claude
(opens in new tab)

ThunderPhone is a voice AI platform for phone agents that answer and place real calls. This connector gives Claude your ThunderPhone workspace.

What you can do:

- Create an agent from a plain-language description, pick a voice and languages, attach a knowledge base, and deploy it.

- Search for and provision phone numbers, or bring your own SIP/VoIP numbers.

- Generate test scenarios, run simulated calls against a draft, and read per-scenario results before going live.

- Place outbound calls and run campaigns, with pause and stop.

- Review calls: status, transcript, grade, recording link and exports.

- Import existing agents from Vapi, Retell, ElevenLabs or Bland.

- Check balance and pricing, manage webhooks and integrations, and search the ThunderPhone docs.

Safety: sign-in is OAuth 2.1 with scoped access, and every tool is limited to the organization you approve. Deleting an agent or phone number, discarding a draft, and starting a campaign all need a second confirmation step before anything changes. Pausing or stopping a campaign never waits. Outbound calling requires consent from the people you call.

Tools

  • add_campaign_contacts
  • add_knowledge_document
  • campaign_action
  • create_agent
  • create_campaign
  • create_integration
  • create_knowledge_base
  • create_mcp_server
  • create_test_scenario
  • create_webhook_endpoint
  • delete_agent
  • delete_phone_number
  • deploy_agent
  • discard_agent_draft
  • duplicate_agent
  • export_calls
  • generate_test_scenarios
  • get_agent
  • get_billing_summary
  • get_call
  • get_call_audio_url
  • get_call_grade
  • get_call_transcript
  • get_campaign_stats

Only use plugins from developers you trust. Anthropic does not control which tools developers make available and cannot verify that they will work as intended or that they won’t change.

View all plugins

Gmail

Draft replies, summarize threads, & search your inbox

By Google

Add Gmail in Claude (opens in new tab)

Microsoft 365

Access SharePoint, OneDrive, Outlook, and Teams directly in Claude

By Anthropic

Add Microsoft 365 in Claude (opens in new tab)

Slack

Auto-connect

Send messages, create canvases, and fetch Slack data

By Slack

Add Slack in Claude (opens in new tab)

Atlassian

Auto-connect

Search, read and update Jira, Confluence, Bitbucket, Loom and other Atlassian apps with your existing Atlassian permissions.

By Atlassian

Add Atlassian in Claude (opens in new tab)

Supabase

Auto-connect

Manage databases, authentication, and storage

By Supabase

Add Supabase in Claude (opens in new tab)

Vercel

Auto-connect

Analyze, debug, and manage projects and deployments

By Vercel

Add Vercel in Claude (opens in new tab)