Thuztra

Teaches Claude Code to use the Thuztra desktop app: check data, scan for look-ahead, backtest Python strategies through Thuztra, and read its curve-fit verdict honestly. Skill only; the workflow needs the Thuztra app (Mac, Windows or Linux).

Other plugins

Frontend Design

Frontend design skill for UI/UX implementation

Superpowers

Core skills library for Claude Code: TDD, debugging, collaboration patterns, and proven techniques

Code Review

Automated code review for pull requests using multiple specialized agents with confidence-based scoring

Context7

Upstash Context7 MCP server for up-to-date documentation lookup. Connects to Context7's hosted remote MCP server (https://mcp.context7.com/mcp) — no local Node.js or npx required — to pull version-specific documentation and code examples directly from source repositories into your LLM context. Authenticate with Context7 when prompted.

Code Simplifier

Agent that simplifies and refines code for clarity, consistency, and maintainability while preserving functionality

Playwright

Browser automation and end-to-end testing MCP server by Microsoft. Enables Claude to interact with web pages, take screenshots, fill forms, click elements, and perform automated browser testing workflows.