Ticket Tailor

Event platform for managing tickets, orders & more

Add to Claude
(opens in new tab)

Provides event organisers with tools to interact with a Ticket Tailor box office account. It covers nearly every aspect of event ticketing: from event creation and ticket issuing, to managing orders, discounts, products, and more.

Tools

  • bundle_create
  • bundle_delete
  • bundle_update
  • check_in_create
  • check_ins_get
  • checkout_form_element_by_id_get
  • checkout_form_element_update
  • checkout_form_elements_get
  • checkout_forms_get
  • discount_by_id_get
  • discount_create
  • discount_delete
  • discount_update
  • discounts_get
  • event_by_id_get
  • event_occurrence_by_id_get
  • event_occurrence_create
  • event_occurrence_delete
  • event_occurrence_update
  • event_occurrences_get
  • event_series_by_id_get
  • event_series_create
  • event_series_delete
  • event_series_get

Only use plugins from developers you trust. Anthropic does not control which tools developers make available and cannot verify that they will work as intended or that they won’t change.

View all plugins

Google Calendar

Manage your schedule and coordinate meetings effortlessly

Add Google Calendar in Claude (opens in new tab)

Microsoft 365

Access SharePoint, OneDrive, Outlook, and Teams directly in Claude

Add Microsoft 365 in Claude (opens in new tab)

Wispr Flow

Auto-connect

Your meetings, notes, and tasks from Wispr Flow — now native context for Claude.

Add Wispr Flow in Claude (opens in new tab)

ADITUS Evo

ADITUS Evo translates the complexity of modern events into clear insights and makes data-driven decisions easier than ever.

Add ADITUS Evo in Claude (opens in new tab)

Calendly

Manage scheduling and access meeting recaps

Add Calendly in Claude (opens in new tab)

Superhuman Mail

Auto-connect

The best email & calendar assistant for Gmail & Outlook

Add Superhuman Mail in Claude (opens in new tab)