Ticketmaster

Search Ticketmaster For Events And View Tickets

Add to Claude
(opens in new tab)

The Ticketmaster app puts the world of live entertainment in your hands—making it easy to discover upcoming concerts, sports games and theatrical productions, helping you find events you love and secure your seats in just a few taps.

Tools

  • find_tickets
  • unified_search

Only use plugins from developers you trust. Anthropic does not control which tools developers make available and cannot verify that they will work as intended or that they won’t change.

View all plugins

Google Calendar

Manage your schedule and coordinate meetings effortlessly

By Google

Add Google Calendar in Claude (opens in new tab)

Microsoft 365

Access SharePoint, OneDrive, Outlook, and Teams directly in Claude

By Anthropic

Add Microsoft 365 in Claude (opens in new tab)

Wispr Flow

Auto-connect

Your meetings, notes, and tasks from Wispr Flow — now native context for Claude.

By Wispr Flow

Add Wispr Flow in Claude (opens in new tab)

StubHub

Find tickets on the World's Largest Ticket Marketplace

By StubHub

Add StubHub in Claude (opens in new tab)

Fever Event Discovery

Discover live entertainment events worldwide

By Fever

Add Fever Event Discovery in Claude (opens in new tab)

Calendly

Manage scheduling and access meeting recaps

By Calendly

Add Calendly in Claude (opens in new tab)