TikTok Ads by Markifact

Create, manage and report on TikTok Ads in Claude. Markifact's TikTok Ads MCP builds campaigns, ad groups and video and image ads, manages budgets, statuses and targeting, and pulls reports including GMV Max. Every change waits for your approval.

Other plugins

Frontend Design

Frontend design skill for UI/UX implementation

Superpowers

Core skills library for Claude Code: TDD, debugging, collaboration patterns, and proven techniques

Code Review

Automated code review for pull requests using multiple specialized agents with confidence-based scoring

Context7

Upstash Context7 MCP server for up-to-date documentation lookup. Connects to Context7's hosted remote MCP server (https://mcp.context7.com/mcp) — no local Node.js or npx required — to pull version-specific documentation and code examples directly from source repositories into your LLM context. Authenticate with Context7 when prompted.

Code Simplifier

Agent that simplifies and refines code for clarity, consistency, and maintainability while preserving functionality

Playwright

Browser automation and end-to-end testing MCP server by Microsoft. Enables Claude to interact with web pages, take screenshots, fill forms, click elements, and perform automated browser testing workflows.