TikTok Ads Optimizer - Automations.app

Audit TikTok Ads campaigns, diagnose Pixel and Events API, plan Spark Ads and creative tests, and review Smart+, budgets, targeting, and catalog performance. Includes 11 read-only agent skills.

Add to Claude
(opens in new tab)

What’s included

  • tiktok-ads-account-auditAudit TikTok campaign performance and isolate measurement, delivery, creative, or conversion bottlenecks.
  • tiktok-ads-action-planTurn verified TikTok campaign findings into an evidence-backed optimization plan and review checklist.
  • tiktok-ads-auction-budgetReview TikTok spend pacing, bids, learning status and marginal cost before proposing budget changes.
  • tiktok-ads-catalog-commerceAudit TikTok web/app Catalog Ads and eligible TikTok Shop campaigns without conflating workflows.
  • tiktok-ads-conversion-qaDiagnose browser/server conversion events, deduplication, attribution and Pixel/Events API discrepancies.
  • tiktok-ads-creative-retentionReview vertical TikTok ads, interpret video retention, and draft testable hook, proof, and CTA variants.
View all plugins

Shopify

Build, manage, and analyze your Shopify store

Add Shopify in Claude (opens in new tab)

Schedule posts, analyze, and manage social media with AI

Add Metricool Social Media Management in Claude (opens in new tab)

Windsor.ai

Instagram, Meta Ads, Google Ads, Google Analytics, Google Search Console, Google Business Profile, YouTube, TikTok, LinkedIn & 350+ sources. Report on them and manage ads and posts.

Add Windsor.ai in Claude (opens in new tab)

Small Business

Pre-built small business workflows to help you run and grow your business. Supports a majority of the tools you already use. You approve every step that touches money or customers. Install and then ask Claude to help you get onboarded.

Add Small Business in Claude (opens in new tab)

Windsor.ai for Social Media

Analyze and post organic social content across Instagram, Facebook, TikTok, YouTube, LinkedIn, Threads and Google Business Profile. Reply to comments and reviews, update videos and listings.

Add Windsor.ai for Social Media in Claude (opens in new tab)

Realize Plugin

Query Realize campaigns, pull performance reports, and create/update campaigns, ad items, and conversion rules through natural language — powered by the Realize remote MCP.

Add Realize Plugin in Claude (opens in new tab)