TikTok Ads Skills by PaidSync.ai

TikTok Ads skills: account audit, wasted spend, pixel and Events API check, creative fatigue, campaign build and results recap. Work from your TikTok Ads Manager exports, or live through the bundled PaidSync connector and the skills ask for your approval before any change.

Add to Claude
(opens in new tab)

What’s included

  • PaidsyncConnects to mcp.paidsync.ai

  • tiktok-account-auditAudits a TikTok Ads Manager account end to end: tracking first, whether each ad group can leave learning on its optimisation event, attribution settings, campaign and ad group structure, budget split,…
  • tiktok-campaign-buildPlans a complete TikTok campaign from a short brief: objective, optimisation event, budget and bid, ad groups with locations, audiences and placements, ads with ad text counted to the limit and the vi…
  • tiktok-creative-fatigueFinds TikTok ads that are wearing out: compares each ad's first and second half on CPM, CTR (destination), frequency, cost per result and, from exports, hook rate (2-second and 6-second views), comple…
  • tiktok-pixel-events-checkChecks whether TikTok is told about the sales and leads an account optimises for: each key event received by the TikTok Pixel and the Events API, deduplication by event ID, the click ID and customer m…
  • tiktok-results-recapWrites a plain TikTok Ads results recap for a week, a month or any two periods: cost, conversions, cost per result and return against target and against the previous period, what moved and why, the ca…
  • tiktok-wasted-spendFinds TikTok ad spend that is not paying back: ad groups and ads with cost but no conversions, cost per result far above target, placements and audiences that only buy cheap views, and budgets spread…
View all plugins

Small Business

Pre-built small business workflows to help you run and grow your business. Supports a majority of the tools you already use. You approve every step that touches money or customers. Install and then ask Claude to help you get onboarded.

Add Small Business in Claude (opens in new tab)

Google Drive

Search, read, and upload files instantly

Add Google Drive in Claude (opens in new tab)

Microsoft 365

Access SharePoint, OneDrive, Outlook, and Teams directly in Claude

Add Microsoft 365 in Claude (opens in new tab)

Slack

Auto-connect

Send messages, create canvases, and fetch Slack data

Add Slack in Claude (opens in new tab)

Notion

Auto-connect

Connect your Notion workspace to search, update, and power workflows across tools

Add Notion in Claude (opens in new tab)

Atlassian

Auto-connect

Search, read and update Jira, Confluence, Bitbucket, Loom and other Atlassian apps with your existing Atlassian permissions.

Add Atlassian in Claude (opens in new tab)