TikTok for Business

Create, manage, and analyze advertising campaigns on TikTok

Add to Claude
(opens in new tab)

TikTok for Business MCP Server is a standardized bridge built on the Model Context Protocol (MCP) that enables developers and advertisers to connect Claude directly to the TikTok Ads platform. By exposing core advertising functions — campaign management, performance reporting, audience configuration, and creative operations — as a set of reliable, production-ready tools, the MCP Server allows AI agents to manage, optimize, and report on TikTok advertising through simple, structured instructions.

Tools

  • advertiser_info_get
  • app_info_get
  • app_list_get
  • app_optimization_event_get
  • auth_advertiser_get
  • bc_get
  • catalog_feed_get
  • catalog_get
  • catalog_overview_get
  • catalog_product_get
  • catalog_set_get
  • catalog_video_package_get
  • creative_portfolio_list_get
  • custom_conversion_list_get
  • dmp_custom_audience_list_get
  • dmp_saved_audience_list_get
  • file_image_ad_search
  • file_music_get
  • identity_get
  • identity_video_get
  • page_get
  • pixel_list_get
  • report_integrated_get
  • smart_plus_ad_create

Only use plugins from developers you trust. Anthropic does not control which tools developers make available and cannot verify that they will work as intended or that they won’t change.

View all plugins

Canva

Auto-connect

Search, create, autofill, and export Canva designs

Add Canva in Claude (opens in new tab)

Figma

Auto-connect

Generate diagrams and better code from Figma context

Add Figma in Claude (opens in new tab)

Frontend Design

Frontend design skill for UI/UX implementation

Add Frontend Design in Claude (opens in new tab)

vidIQ

Research and create for YouTube, Instagram & TikTok

Add vidIQ in Claude (opens in new tab)

Schedule posts, analyze, and manage social media with AI

Add Metricool Social Media Management in Claude (opens in new tab)

Adobe

Design, combine, and edit with Adobe pro tools

Add Adobe in Claude (opens in new tab)