Tiller

Connect to your transactions in your Tiller spreadsheet

Add to Claude
(opens in new tab)

This allows Claude to access your transactions in your Tiller spreadsheet so that you can ask Claude questions about your spending.

Tools

  • list_categories
  • list_spreadsheets
  • query_transactions
  • update_transactions

Only use plugins from developers you trust. Anthropic does not control which tools developers make available and cannot verify that they will work as intended or that they won’t change.

View all plugins

Stripe

Payment processing and financial infrastructure tools

By Stripe

Add Stripe in Claude (opens in new tab)

Retiring January 2027. Send QuickBooks invoices, estimates, payment links; get reports, bills, customers, leads, payroll, benchmarks and loans. Move to Intuit QuickBooks to keep working in Claude.

By Intuit QuickBooks

Add [Retiring] Intuit QuickBooks in Claude (opens in new tab)

Interactive Brokers (IBKR)

Trade, invest, analyze, and manage global markets

By Interactive Brokers

Add Interactive Brokers (IBKR) in Claude (opens in new tab)

Era Context

Manage your personal finances using Claude

By Tinwell Labs Inc, DBA Era

Add Era Context in Claude (opens in new tab)

PocketSmith Complete Access

Search and categorise transactions, track your budgets and analyse spending trends, forecast your net worth and monitor your cashflow! Work with your live PocketSmith data in plain language.

By PocketSmith Ltd

Add PocketSmith Complete Access in Claude (opens in new tab)

Intuit Credit Karma

Credit score factors & insights

By Intuit Credit Karma

Add Intuit Credit Karma in Claude (opens in new tab)