Timebase Atlas

Timebase Atlas is the knowledge model for industrial data - a knowledge graph that turns tags, rows and topics from across your plant into a model people and agents can actually reason over

Add to Claude
(opens in new tab)

What’s included

  • AtlasSends data to another service

  • bind-historian-tagsBind Timebase Atlas properties to Timebase Historian tags - find the tags, match them to instances and properties, work out the binding paths for a whole series, check the property ranges and pins, wr…
  • build-domainDesign and build a Timebase Atlas domain ontology end to end - interview the user, plan entity types, properties, data types and relationships, get approval, write them with the Atlas MCP tools, compi…
  • build-libraryCreate or extend a shared Timebase Atlas library - reusable entity types, properties, data types, enumerations, relationships and functions that several domains import. Use when the user wants a compa…
  • calculate-propertiesAdd calculated properties to a Timebase Atlas domain or library - write a function (a typed signature with a C# body), wire it to a property with a Calculated strategy in an instance map, compile, and…
  • connectConnect Claude Code to a Timebase Atlas MCP server, or fix a connection that is not working. Use when the user wants to add, set up or sign in to Atlas from Claude Code, when no Atlas tools (ListDomai…
  • explain-modelRead a Timebase Atlas domain or library and explain its structure in plain language - the type hierarchy, what each type carries, how types relate, which libraries it builds on, and how it is populate…
  • map-instancesPopulate a Timebase Atlas domain with instances by authoring instance maps (.map.json definitions) - equipment, sites, tags and the relationships between them, with static values, live connector bindi…
  • query-atlasAnswer questions about a compiled Timebase Atlas domain by writing and running Cypher with ExecuteCypherQuery - what exists, what is connected to what, upstream and downstream impact traces, current l…

  • architectDesigns a Timebase Atlas domain ontology or shared library from a confirmed domain summary or brief. Inspects existing domains and libraries over the Atlas MCP tools, reuses library vocabulary, and re…
  • builderExecutes an approved Timebase Atlas ontology or library plan over the Atlas MCP write tools - creates the domain or library, adds imports, defines entity types, enumerations, properties, data types an…
  • domain-analystTurns source material about a domain (a description, interview notes, documents, tag lists, equipment registers, exports) into a structured Timebase Atlas domain summary - entity types, records that a…
  • reviewerChecks a Timebase Atlas domain or library and reports findings without changing anything. Three uses - before a change (does this plan conflict with or duplicate what already exists), after a change (…
View all plugins

Supabase

Auto-connect

Manage databases, authentication, and storage

Add Supabase in Claude (opens in new tab)

Vercel

Auto-connect

Analyze, debug, and manage projects and deployments

Add Vercel in Claude (opens in new tab)

Cloudflare

Build websites and applications, and manage your Cloudflare account

Add Cloudflare in Claude (opens in new tab)

Datadog

Auto-connect

Debug and resolve issues using Datadog telemetry

Add Datadog in Claude (opens in new tab)

Netlify

Create, deploy, manage, and secure websites on Netlify.

Add Netlify in Claude (opens in new tab)

Sentry

Search, query, and debug errors intelligently

Add Sentry in Claude (opens in new tab)