Timebase Historian

Timebase Historian is a time series historian built for easy adoption, fast industrial data ingestion, and millisecond queries

Add to Claude
(opens in new tab)

What’s included

  • HistorianSends data to another service

  • analyze-historyRead and analyze process history from the Timebase Historian - trends, averages, minimum and maximum, totals of running or stopped time, when something changed, comparisons between tags or periods, ga…
  • connectConnect Claude Code to a Timebase Historian MCP server, or fix a connection that is not working. Use when the user wants to add, set up or sign in to the Historian from Claude Code, when no Historian…
  • find-tagsFind datasets and tags in the Timebase Historian and say what they hold - which datasets exist, which tags are in one, what a tag measures, its units and its latest value. Use when the user asks what…
  • manage-tagsCreate datasets and add or edit tags in the Timebase Historian - a new dataset with its retention, new tags with their data type, description and units, or changes to an existing tag's details or a da…
  • tag-namingRead and write Timebase Historian tag names using the industrial ISA conventions - ISA-5.1 instrument identification (FIC-101, TT-205, LAH-301) and the ISA-95 and ISA-88 equipment hierarchy (site, are…
  • write-valuesWrite time-series values into existing tags in the Timebase Historian - manual readings, lab results, values from a file or a calculation, or test data. Use when the user wants to enter, load, import…
View all plugins

Supabase

Auto-connect

Manage databases, authentication, and storage

Add Supabase in Claude (opens in new tab)

Vercel

Auto-connect

Analyze, debug, and manage projects and deployments

Add Vercel in Claude (opens in new tab)

Cloudflare

Build websites and applications, and manage your Cloudflare account

Add Cloudflare in Claude (opens in new tab)

Datadog

Auto-connect

Debug and resolve issues using Datadog telemetry

Add Datadog in Claude (opens in new tab)

Sentry

Search, query, and debug errors intelligently

Add Sentry in Claude (opens in new tab)

Notion

Auto-connect

Connect your Notion workspace to search, update, and power workflows across tools

Add Notion in Claude (opens in new tab)