Tineo

Connect Tineo to Claude to review trips, flights, hotels and activities, and add or update itinerary details. Organize and share plans with friends in Tineo.

Add to Claude
(opens in new tab)

Plan trips with friends and your AI assistant, and keep everything in one place. Tineo brings flights, stays, transport, activities, tickets, and travel documents into a shared itinerary you can build and update as your plans take shape.

Tineo app available on iOS, Android, MacOS, Windows, and the web!

Looking for a TripIt alternative? Tineo combines travel organization with conversational planning, travel search, and collaboration. Add plans directly, forward booking confirmations, connect a supported email account, or tell Claude or the Tineo assistant what you want to add or change.

Connect Tineo to Claude to:

• Create trips and add or edit itinerary items.

• Search flights, hotels, Airbnb stays, restaurants, and things to do.

• Invite travel companions and assign travelers to individual plans.

• Check flight status and trip weather, generate packing lists, and review expenses.

• Find details across your trips and travel documents.

Plan together in Tineo with shared itineraries, polls, and checklists, so everyone can help shape the trip and keep up with changes.

A Tineo account is required. Changes update your Tineo itinerary; they do not book, cancel, or change reservations with travel providers or charge your card.

Learn more on https://tineo.ai

Tools

  • affiliate_program_catalog
  • assistant_airbnb_search_trip
  • assistant_airbnb_search_user
  • audit_travel_documents
  • batch_segment_create
  • diagnose_failed_import
  • discover
  • fetch
  • flight_booking_link
  • flight_quickadd
  • flight_quickadd_lookup
  • flight_route_lookup
  • flight_status_for_segment
  • friend_request_accept
  • friend_request_decline
  • friend_request_resend
  • friend_request_send
  • friend_requests_pending
  • friends_list
  • generate_packing_list
  • get_day_of_travel_brief
  • get_flight_airport_conditions
  • get_flight_change_history
  • get_travel_stats

Only use plugins from developers you trust. Anthropic does not control which tools developers make available and cannot verify that they will work as intended or that they won’t change.

View all plugins

ClickUp

Auto-connect

Project management & collaboration for teams & agents

By ClickUp

Add ClickUp in Claude (opens in new tab)

Wispr Flow

Auto-connect

Your meetings, notes, and tasks from Wispr Flow — now native context for Claude.

By Wispr Flow

Add Wispr Flow in Claude (opens in new tab)

Gmail

Draft replies, summarize threads, & search your inbox

By Google

Add Gmail in Claude (opens in new tab)

Microsoft 365

Access SharePoint, OneDrive, Outlook, and Teams directly in Claude

By Anthropic

Add Microsoft 365 in Claude (opens in new tab)

Slack

Auto-connect

Send messages, create canvases, and fetch Slack data

By Slack

Add Slack in Claude (opens in new tab)

Notion

Auto-connect

Connect your Notion workspace to search, update, and power workflows across tools

By Notion

Add Notion in Claude (opens in new tab)