Tines

Securely deploy servers in a matter of seconds in Tines

Add to Claude
(opens in new tab)

Build custom MCP servers securely in Tines. Connect templates, send-to-story workflows, and custom tools and make them accessible to external MCP clients.

View all plugins

Freshservice

Manage tickets, assets, changes, and IT requests

By Freshworks

Add Freshservice in Claude (opens in new tab)

Drata

Agentic Trust Management on demand.

By Drata Inc.

Add Drata in Claude (opens in new tab)

Sprinto MCP

Manage trust workflows

By Sprinto

Add Sprinto MCP in Claude (opens in new tab)

Phished

Phished's entire ZIR app at your fingertips directly in Claude

By Phished BV

Add Phished in Claude (opens in new tab)

Fingerprint

Fraud prevention through device intelligence. Query identification events and manage your Fingerprint workspace to detect bots, account takeovers, and suspicious activity.

By Fingerprint

Add Fingerprint in Claude (opens in new tab)

atlasFindings

Search, investigate, and act on Atlas data

By eSentire

Add atlasFindings in Claude (opens in new tab)