Tines 3B

Create, test, and ship apps, agents, and automations on Tines 3B without leaving Claude.

Add to Claude
(opens in new tab)

Tines 3B is an AI-native platform for building agents, apps, and automations. This connector lets Claude work directly in your 3B tenant — building, running, and shipping workflows, and managing the workspace around them — all through a conversation.

You sign in with your own 3B account over OAuth, so Claude acts with your permissions across the spaces you can access.

Key capabilities:

• Build workflows directly — create a workflow, author and edit its steps, run code in a sandbox to test them, checkpoint your changes, and publish live. In git-synced spaces, changes publish as a pull request to the connected repo instead.

• Run and debug — trigger workflows and inspect their runs, executions, outputs, and logs.

• Manage connectors and skills — connect steps to third-party apps, test connections, and create or publish reusable Agent Skills.

• Administer and report — manage users, roles, and service accounts, and pull usage and dependency reports.

Read-only tools can run without per-call confirmation; actions that change or delete data are flagged so Claude asks first.

Tools

  • bash
  • commit_changes
  • connect_step_to_app
  • create_role
  • create_service_account
  • create_service_account_federation
  • create_skill
  • create_user_group
  • create_workflow
  • deactivate_user
  • delete_oidc_provider
  • delete_role
  • delete_service_account_federation
  • delete_user_group
  • disconnect_step_from_app
  • edit_file
  • execute
  • get_ai_report
  • get_billable_usage_report
  • get_connector_docs
  • get_connectors_report
  • get_dependencies_report
  • get_execution
  • get_execution_logs

Only use plugins from developers you trust. Anthropic does not control which tools developers make available and cannot verify that they will work as intended or that they won’t change.

View all plugins

Notion

Auto-connect

Connect your Notion workspace to search, update, and power workflows across tools

By Notion

Add Notion in Claude (opens in new tab)

Atlassian

Auto-connect

Search, read and update Jira, Confluence, Bitbucket, Loom and other Atlassian apps with your existing Atlassian permissions.

By Atlassian

Add Atlassian in Claude (opens in new tab)

Supabase

Auto-connect

Manage databases, authentication, and storage

By Supabase

Add Supabase in Claude (opens in new tab)

Linear

Auto-connect

Manage issues, projects & team workflows in Linear

By Linear (Linear Orbit, Inc.)

Add Linear in Claude (opens in new tab)

Cloudflare

Build websites and applications, and manage your Cloudflare account

By Cloudflare

Add Cloudflare in Claude (opens in new tab)

Wispr Flow

Auto-connect

Your meetings, notes, and tasks from Wispr Flow — now native context for Claude.

By Wispr Flow

Add Wispr Flow in Claude (opens in new tab)