Tinydot

Write, edit, review and customize tinydot sites from the tinydot folder on your Mac, or through the tinydot connector anywhere

Add to Claude
(opens in new tab)

What’s included

  • TinydotConnects to mcp.tinydot.com

  • tinydot-contentUse when working with tinydot sites, pages, markdown content, wikilinks, embeds, frontmatter, or site customization. Activates for any tinydot content editing or publishing task.
  • tinydot-sitesUse when the person works on their tinydot sites and the tinydot folder is not on this computer (Claude on the web or a phone, Cowork). Makes and changes sites through the tinydot connector at mcp.tin…

  • /customizeChange a site's settings and look: settings.json for menus, lists and pages, root index.md frontmatter for its template's colors
  • /draftCreate a new page in a tinydot site
  • /editEdit an existing page in a tinydot site
  • /importImport an external website into a tinydot site
  • /reviewReview site content for issues and improvements
  • /sitesList tinydot sites with their URLs and page counts
View all plugins

Google Drive

Search, read, and upload files instantly

Add Google Drive in Claude (opens in new tab)

Microsoft 365

Access SharePoint, OneDrive, Outlook, and Teams directly in Claude

Add Microsoft 365 in Claude (opens in new tab)

Slack

Auto-connect

Send messages, create canvases, and fetch Slack data

Add Slack in Claude (opens in new tab)

Notion

Auto-connect

Connect your Notion workspace to search, update, and power workflows across tools

Add Notion in Claude (opens in new tab)

Atlassian

Auto-connect

Search, read and update Jira, Confluence, Bitbucket, Loom and other Atlassian apps with your existing Atlassian permissions.

Add Atlassian in Claude (opens in new tab)

Shopify

Build, manage, and analyze your Shopify store

Add Shopify in Claude (opens in new tab)