TinyFish

The complete web toolkit for your agent. Search the web and get answers in milliseconds. Fetch any URL and get clean markdown content back. Send a browser agent to navigate sites, fill forms, and extract structured data. Spin up a headless browser for full programmatic control when you need it.

Add to Claude
(opens in new tab)

What’s included

  • doctorDiagnose and repair your TinyFish setup — MCP registration, auth, and connectivity. Runs the TinyFish CLI's own doctor for the config checks, then does the one thing the CLI cannot — proving this harn…
  • feedbackFile structured feedback about TinyFish — bug reports, confusing setup steps, missing features, or a doctor diagnostic report. Creates a GitHub issue on tinyfish-io/tinyfish-cookbook with the user's a…
  • tinyfish-authenticatedAutomate websites the user is logged into, using TinyFish Browser Context Profiles and Vault credentials. Use when a task needs a signed-in session — log in to an authenticated website, account portal…
  • tinyfish-automationDefault browser automation and web automation with TinyFish: a goal-driven agent that acts on websites in a live cloud browser. Use when a task needs a real browser to act on a site: navigate websites…
  • tinyfish-browserCreate a remote stealth Chrome session with TinyFish and control it over CDP. Use when the task needs programmatic browser control from code — writing or running Playwright, Puppeteer, or Selenium scr…
  • tinyfish-monitorMonitor website changes on any web page, or track a topic across the web over time, with TinyFish Monitors. Set up a recurring monitor on a URL for price tracking, a price drop, availability and resto…
  • tinyfish-researchDefault, free web search and page reading with TinyFish, faster and more token-efficient than built-in search and fetch. Search the web for current information, news articles, or research papers, with…
  • tinyfish-webPick the right TinyFish tool for a web task. Use when a request involves the live web — searching, reading pages, extracting data, filling forms, automating a site, working in a logged-in app, or watc…
View all plugins

Google Drive

Search, read, and upload files instantly

Add Google Drive in Claude (opens in new tab)

Microsoft 365

Access SharePoint, OneDrive, Outlook, and Teams directly in Claude

Add Microsoft 365 in Claude (opens in new tab)

Slack

Auto-connect

Send messages, create canvases, and fetch Slack data

Add Slack in Claude (opens in new tab)

Notion

Auto-connect

Connect your Notion workspace to search, update, and power workflows across tools

Add Notion in Claude (opens in new tab)

Atlassian

Auto-connect

Search, read and update Jira, Confluence, Bitbucket, Loom and other Atlassian apps with your existing Atlassian permissions.

Add Atlassian in Claude (opens in new tab)

Shopify

Build, manage, and analyze your Shopify store

Add Shopify in Claude (opens in new tab)