TinyFish

Browser automation, web scraping, web search and fetch via a cloud browser agent: automate websites, log in to portals, submit forms, scrape social media, listings, prices, reviews, monitor changes.

Add to Claude
(opens in new tab)

TinyFish gives Claude a cloud browser and web agent to search, read, and operate the live web. Use it for web automation and browser automation on real websites: navigating pages, clicking through multi-step workflows, logging in to websites and account portals, filling out and submitting web forms, online applications, and job applications, and extracting structured data that only appears after real page interaction.

Three core tools cover the workflow. Web search finds relevant pages and news across the public web. Fetch reads a web page or webpage and extracts clean, token-efficient content, including JavaScript-rendered pages, so Claude can read, summarize, or scrape up to 10 URLs at once. The web agent automates website tasks that static fetching can't reach: it runs in a remote stealth Chrome browser with built-in anti-bot protection and proxy rotation, can reuse saved logged-in sessions to log in and check account status or dashboards, and returns results as structured JSON. The same task can run across many sites in parallel for price comparison and shopping: compare prices, check product availability and stock availability, gather ecommerce product data, product listings, job listings, and real estate listings.

Website monitoring: TinyFish monitors websites for changes. Set up a recurring monitor on a web page or search topic for price tracking, change detection, content updates, and alerts when something new appears. For direct control, open a headless cloud browser session with CDP access for Playwright, Puppeteer, or Selenium.

Common uses include web scraping and data extraction behind logins and navigation, a web scraper for tables, app reviews, and local businesses for lead generation, a social media scraper for public profiles and posts, website screenshots, public records and trademark search, downloading invoices, receipts, and billing statements from a customer portal, research across many sources, and pulling live data from web apps.

Tools

  • batch_cancel
  • batch_status
  • cancel_monitor
  • cancel_run
  • close_browser_session
  • create_browser_session
  • create_monitor
  • fetch_content
  • get_monitor
  • get_run
  • get_search_usage
  • get_wallet
  • guide_next_step
  • list_browser_sessions
  • list_fetch_usage
  • list_monitors
  • list_runs
  • pause_monitor
  • resume_monitor
  • run_monitor
  • run_web_automation
  • run_web_automation_async
  • search
  • update_monitor

Only use plugins from developers you trust. Anthropic does not control which tools developers make available and cannot verify that they will work as intended or that they won’t change.

View all plugins

Shopify

Build, manage, and analyze your Shopify store

By Shopify

Add Shopify in Claude (opens in new tab)

HubSpot

Auto-connect

CRM context for every answer, insight, and action

By HubSpot

Add HubSpot in Claude (opens in new tab)

Firecrawl

Search and extract web data

By Firecrawl

Add Firecrawl in Claude (opens in new tab)

Playwright

Browser automation and end-to-end testing MCP server by Microsoft. Enables Claude to interact with web pages, take screenshots, fill forms, click elements, and perform automated browser testing workflows.

anthropics/claude-plugins-official

Add Playwright in Claude (opens in new tab)

Netlify

Create, deploy, manage, and secure websites on Netlify.

By Netlify

Add Netlify in Claude (opens in new tab)

Lovable

Auto-connect

Build, iterate, inspect, and deploy Lovable apps

By Lovable

Add Lovable in Claude (opens in new tab)