Tinyphone

Tinyphone keeps only the apps you choose on a kid's or a parent's iPhone. Ask Claude to see or change any phone's mode, apps, websites and Apple settings, and to find a lost phone. Claude asks you before it deletes, erases, restarts or updates a phone, removes a passcode, turns on Lost Mode or invites someone. One phone is free; more phones and your own modes need Tinyphone Pro, a single payment. You need Tinyphone for Mac on macOS 27.

Add to Claude
(opens in new tab)

What’s included

  • TinyphoneConnects to mcp.tinyphone.app

  • tinyphone-cannot-doWhat Tinyphone cannot do, so an assistant says so instead of pretending. Use when the person asks Tinyphone to set up a phone from the chat, read messages, photos or where someone is, arrange the Home…
  • tinyphone-compareTinyphone compared with Screen Time, Assistive Access, kid phones (Gabb, Bark Phone, Pinwheel, Troomi), Jitterbug for an older parent, and dumb phones (Light Phone, Wisephone, Punkt): where each works…
  • tinyphone-family-membersThe people who manage a family's phones in Tinyphone: a second parent, a grandparent or a sitter helping, their roles, and inviting someone. Use when the person wants someone else to manage or help wi…
  • tinyphone-focus-phoneYour own iPhone, or an old one from a drawer, as a phone with fewer apps through Tinyphone: Essentials, Dumbphone or iPod, and another mode for a while when you need it. Use when someone wants a dumb…
  • tinyphone-guided-accessGuided Access on iPhone and iPad when it fails: why it will not start (outside an app, the Accessibility Shortcut, the iOS 26 "Guided Access Unavailable" reports), will not end, or lets go after a res…
  • tinyphone-lost-phoneA lost or stolen iPhone that Tinyphone manages: locking it with a message, making it ring, seeing where it is, unlocking it when found, or erasing it. Use when a phone is lost, left somewhere, stolen,…
View all plugins

Supabase

Auto-connect

Manage databases, authentication, and storage

Add Supabase in Claude (opens in new tab)

Vercel

Auto-connect

Analyze, debug, and manage projects and deployments

Add Vercel in Claude (opens in new tab)

Cloudflare

Build websites and applications, and manage your Cloudflare account

Add Cloudflare in Claude (opens in new tab)

Netlify

Create, deploy, manage, and secure websites on Netlify.

Add Netlify in Claude (opens in new tab)

Datadog

Auto-connect

Debug and resolve issues using Datadog telemetry

Add Datadog in Claude (opens in new tab)

Desktop Commander

MCP server for terminal commands, process management, and file operations across text, code, PDF, DOCX, Excel, images, and structured data.

Add Desktop Commander in Claude (opens in new tab)