Tinysend

Write, send and follow your tinysend newsletters.

Add to Claude
(opens in new tab)
  • Developer tierVerified plugins come from developers whose identity Anthropic has verified. Learn more. Verified
  • Made by system operator

What’s included

  • TinysendConnects to mcp.tinysend.com

  • tinysend-newslettersRead how tinysend newsletters and issues did, start a newsletter, write and edit drafts, send an issue, and add, import or remove subscribers. Use when the person asks about their newsletters, their i…
  • tinysend-onboardingStart with tinysend: find the newsletters this connection may use, offer to start one when there are none, and say what sending does. Use when the person first connects tinysend, asks what it can do,…
View all plugins

Gmail

Draft replies, summarize threads, & search your inbox

Add Gmail in Claude (opens in new tab)

Microsoft 365

Access SharePoint, OneDrive, Outlook, and Teams directly in Claude

Add Microsoft 365 in Claude (opens in new tab)

Slack

Auto-connect

Send messages, create canvases, and fetch Slack data

Add Slack in Claude (opens in new tab)

ClickUp

Auto-connect

Project management & collaboration for teams & agents

Add ClickUp in Claude (opens in new tab)

Small Business

Pre-built small business workflows to help you run and grow your business. Supports a majority of the tools you already use. You approve every step that touches money or customers. Install and then ask Claude to help you get onboarded.

Add Small Business in Claude (opens in new tab)

Marketing

Create content, plan campaigns, and analyze performance across marketing channels. Maintain brand voice consistency, track competitors, and report on what's working.

Add Marketing in Claude (opens in new tab)