Titan Email

Your email, calendar, tasks, and contacts — all accessible to Claude through Titan's secure MCP integration.

Add to Claude
(opens in new tab)

Titan MCP connects Claude to your Titan business email account. Claude can search and read your mail, reply and send on your behalf, check availability and book meetings, manage your to-do list, and organize your inbox with labels.

What Titan MCP can access: Claude can read your email (search, open messages and threads, browse folders and labels), your calendar availability, your tasks, and your contacts. Claude can also make changes: send and reply to email, create calendar events with invites, create and complete tasks, create folders and labels, set up mail filter rules, and apply labels to messages. Sending email and creating events notify other people, so review these before approving them. Availability depends on your Titan plan, which varies by provider. See the documentation for details.

Titan MCP uses OAuth 2.0. Claude never receives your Titan password, and you can set each tool to Always allow, Needs approval, or Blocked in Claude's connector settings.

Tools

  • completeTask
  • createFolder
  • createLabel
  • createRule
  • createTask
  • getBusySlots
  • getCalendarList
  • getCompletedTasks
  • getCurrentTime
  • getFolderMsgs
  • getFolders
  • getLabelMsgs
  • getLabelThreads
  • getLabels
  • getMsgBody
  • getRecurringRules
  • getRules
  • getTaskList
  • getThreadMsgs
  • getThreads
  • insertEvent
  • lookupContacts
  • searchMsgs
  • searchThreads

Only use plugins from developers you trust. Anthropic does not control which tools developers make available and cannot verify that they will work as intended or that they won’t change.

View all plugins

ClickUp

Auto-connect

Project management & collaboration for teams & agents

By ClickUp

Add ClickUp in Claude (opens in new tab)

Wispr Flow

Auto-connect

Your meetings, notes, and tasks from Wispr Flow — now native context for Claude.

By Wispr Flow

Add Wispr Flow in Claude (opens in new tab)

Gmail

Draft replies, summarize threads, & search your inbox

By Google

Add Gmail in Claude (opens in new tab)

Microsoft 365

Access SharePoint, OneDrive, Outlook, and Teams directly in Claude

By Anthropic

Add Microsoft 365 in Claude (opens in new tab)

Slack

Auto-connect

Send messages, create canvases, and fetch Slack data

By Slack

Add Slack in Claude (opens in new tab)

Notion

Auto-connect

Connect your Notion workspace to search, update, and power workflows across tools

By Notion

Add Notion in Claude (opens in new tab)