tldraw

Let Claude sketch, draw, and diagram with you

Add to Claude
(opens in new tab)

Draw and diagram while you work with tldraw + Claude. Ask for a flowchart, architecture diagram, wireframe, or mind map and it appears. Edit it, and the AI sees your changes in real time, building on them, refining them, or using them as a starting point for other tasks.

Tools

  • diagram_drawing_read_me
  • create_shapes
  • update_shapes
  • delete_shapes
  • read_checkpoint
  • save_checkpoint

Only use plugins from developers you trust. Anthropic does not control which tools developers make available and cannot verify that they will work as intended or that they won’t change.

View all plugins

Canva

Auto-connect

Search, create, autofill, and export Canva designs

By Canva

Add Canva in Claude (opens in new tab)

Figma

Auto-connect

Generate diagrams and better code from Figma context

By Figma

Add Figma in Claude (opens in new tab)

vidIQ

Research and create for YouTube, Instagram & TikTok

By vidIQ

Add vidIQ in Claude (opens in new tab)

Adobe

Design, combine, and edit with Adobe pro tools

By Adobe Inc.

Add Adobe in Claude (opens in new tab)

Miro

Access and create new content on Miro boards

By Miro

Add Miro in Claude (opens in new tab)

HyperFrames by HeyGen

Edit videos, build motion effects, hooks and captions with Claude.

By HeyGen Technologies

Add HyperFrames by HeyGen in Claude (opens in new tab)