tl;dv - AI Note Taker & Meeting Recorder: Transcripts, Summaries & Meeting Minutes

Meeting transcripts, notes & action items in Claude

Add to Claude
(opens in new tab)

Ask Claude about any meeting tl;dv has recorded. tl;dv is the AI notetaker and meeting recorder for Google Meet, Zoom and Microsoft Teams. This connector gives Claude read access to what tl;dv has already captured: meeting transcripts, AI notes, summaries and highlights, from your own calls and those shared across your team and company.

Ask Claude to pull meeting minutes, extract action items and decisions, draft follow-ups, or search your meeting history by topic, client or speaker.

You can use tl;dv to:

Pull a meeting transcript:

"Get the transcript from yesterday's product sync."

Summarize a meeting:

"What were the action items from the Acme kickoff call?"

Search across meetings:

"Find every meeting where we discussed the pricing change."

Catch up on calls you missed:

"Give me the notes from the three calls I missed while I was out."

Write meeting minutes:

"Turn Monday's steering committee call into formatted minutes."

Jump to the highlights:

"What were the key moments in the Northwind demo?"

Draft a follow-up email:

"Draft a follow-up to Northwind based on the demo call."

Review sales calls:

"What objections came up across our discovery calls this quarter?"

Track customer requests:

"Which customers asked for SSO in the last 60 days?"

Prep for your next meeting:

"What did we promise Acme on the last two calls?"

Follow a deal end to end:

"Summarize every call in the Contoso deal from first touch to now."

Write up user interviews:

"Pull the themes from this month's customer interviews."

Recap a standup or team meeting:

"What did the team commit to in Tuesday's standup?"

Prep a 1:1 or performance review:

"Summarize my 1:1s with Dani over the last quarter."

Turn a webinar or training call into notes:

"Key points from Thursday's onboarding session."

Screen recruiting interviews:

"Compare how each candidate answered the design question."

Tools

  • get-meeting-metadata
  • get-meeting-notes
  • get-meeting-transcript
  • get-user-profile
  • search-meetings

Only use plugins from developers you trust. Anthropic does not control which tools developers make available and cannot verify that they will work as intended or that they won’t change.

View all plugins

Notion

Auto-connect

Connect your Notion workspace to search, update, and power workflows across tools

Add Notion in Claude (opens in new tab)

Granola

Auto-connect

The AI notepad for meetings, now in Claude. Ask about your notes, transcripts and meeting context.

Add Granola in Claude (opens in new tab)

Zoom for Claude

Auto-connect

Search, recap, and act on your Zoom meetings

Add Zoom for Claude in Claude (opens in new tab)

Wispr Flow

Auto-connect

Your meetings, notes, and tasks from Wispr Flow — now native context for Claude.

Add Wispr Flow in Claude (opens in new tab)

Your meeting notes, transcripts, and context – now part of every Claude conversation

Add Fathom – Your Meeting Intelligence Layer in Claude (opens in new tab)

Plaud

Search and extract insights from your Plaud recordings.

Add Plaud in Claude (opens in new tab)