Todoist

Search, complete, and manage your tasks in Todoist

Add to Claude
(opens in new tab)

Allow Claude to assist you in managing your productivity and time blocking, by searching your current tasks, completing them, and general management of tasks in Todoist.

Tools

  • add-comments
  • add-projects
  • add-sections
  • add-tasks
  • complete-tasks
  • delete-object
  • fetch
  • fetch-object
  • find-activity
  • find-comments
  • find-completed-tasks
  • find-project-collaborators
  • find-projects
  • find-sections
  • find-tasks
  • find-tasks-by-date
  • get-overview
  • list-workspaces
  • manage-assignments
  • project-management
  • project-move
  • search
  • update-comments
  • update-projects

Only use plugins from developers you trust. Anthropic does not control which tools developers make available and cannot verify that they will work as intended or that they won’t change.

View all plugins

Atlassian

Auto-connect

Search, read and update Jira, Confluence, Bitbucket, Loom and other Atlassian apps with your existing Atlassian permissions.

By Atlassian

Add Atlassian in Claude (opens in new tab)

HubSpot

Auto-connect

CRM context for every answer, insight, and action

By HubSpot

Add HubSpot in Claude (opens in new tab)

Linear

Auto-connect

Manage issues, projects & team workflows in Linear

By Linear (Linear Orbit, Inc.)

Add Linear in Claude (opens in new tab)

Asana

Auto-connect

Connect to Asana to coordinate tasks, projects, and goals

By Asana

Add Asana in Claude (opens in new tab)

ClickUp

Auto-connect

Project management & collaboration for teams & agents

By ClickUp

Add ClickUp in Claude (opens in new tab)

monday.com

Auto-connect

monday.com project management & CRM for projects, tasks, portfolios, boards, workflows, milestones, dependencies, forms, dashboards, cross-project portfolio status, and critical paths.

By monday.com

Add monday.com in Claude (opens in new tab)