Toffu

Your AI marketing teammate — pulls analytics and runs ad campaigns across Google, Meta, LinkedIn, and more.

Add to Claude
(opens in new tab)

Toffu connects Claude to a company's marketing stack: ad accounts (Google Ads, Meta Ads, LinkedIn Ads and others), analytics, content channels and marketing memory.

Read-only tools: get_account_context, query_campaign_performance, list_entities, list_campaigns / list_ad_sets / list_ads, api_request (reads only, writes are refused), creative_report, account_health, get_task_result.

Tools that can make changes, and how each is confirmed:

- propose_* tools (propose_change, propose_create_campaign, propose_update_ad_set, propose_write, ...) store the change and return a preview. Nothing reaches the ad account.

- apply_change and apply_write run one stored proposal. The apply call is the confirmation: the client makes it after showing the user the preview, and the server runs nothing it was not asked to apply. undo_change reverts an applied change within 24 hours.

- All writes are off until a workspace owner or admin turns on MCP write access in Toffu, and server-side budget limits apply to every apply.

- send_message hands a task to the Toffu agent for analysis, reports and drafts. It cannot change ad accounts, publish content, send messages or edit Toffu settings; it returns any proposed change as a draft for the user to apply with propose_* and apply_change.

Tools

  • apply_change
  • creative_report
  • get_account_context
  • get_task_result
  • propose_change
  • query_campaign_performance
  • send_message
  • undo_change

Only use plugins from developers you trust. Anthropic does not control which tools developers make available and cannot verify that they will work as intended or that they won’t change.

View all plugins

Notion

Auto-connect

Connect your Notion workspace to search, update, and power workflows across tools

Add Notion in Claude (opens in new tab)

Supabase

Auto-connect

Manage databases, authentication, and storage

Add Supabase in Claude (opens in new tab)

HubSpot

Auto-connect

CRM context for every answer, insight, and action

Add HubSpot in Claude (opens in new tab)

Schedule posts, analyze, and manage social media with AI

Add Metricool Social Media Management in Claude (opens in new tab)

Windsor.ai

Instagram, Meta Ads, Google Ads, Google Analytics, Google Search Console, Google Business Profile, YouTube, TikTok, LinkedIn & 350+ sources. Report on them and manage ads and posts.

Add Windsor.ai in Claude (opens in new tab)

Small Business

Pre-built small business workflows to help you run and grow your business. Supports a majority of the tools you already use. You approve every step that touches money or customers. Install and then ask Claude to help you get onboarded.

Add Small Business in Claude (opens in new tab)