Together AI Skills

Agent Skills for Together AI platform — inference, training, embeddings, audio, video, images, function calling, and infrastructure

  • Install in
  • Plugin source View source
  • Installs 568

Agent Skills for Together AI platform — inference, training, embeddings, audio, video, images, function calling, and infrastructure. Covers serverless chat completions, image/video generation, fine-tuning, batch inference, evaluations, sandboxes, dedicated endpoints, and GPU clusters.

Other plugins

Frontend Design

Frontend design skill for UI/UX implementation

Superpowers

Core skills library for Claude Code: TDD, debugging, collaboration patterns, and proven techniques

Code Review

Automated code review for pull requests using multiple specialized agents with confidence-based scoring

Context7

Upstash Context7 MCP server for up-to-date documentation lookup. Connects to Context7's hosted remote MCP server (https://mcp.context7.com/mcp) — no local Node.js or npx required — to pull version-specific documentation and code examples directly from source repositories into your LLM context. Authenticate with Context7 when prompted.

Code Simplifier

Agent that simplifies and refines code for clarity, consistency, and maintainability while preserving functionality

Playwright

Browser automation and end-to-end testing MCP server by Microsoft. Enables Claude to interact with web pages, take screenshots, fill forms, click elements, and perform automated browser testing workflows.