Toggl Time Tracker

Track time and pull reports from Toggl Track — start/stop timers, log hours, weekly summaries

Add to Claude
(opens in new tab)
  • Developer tierVerified plugins come from developers whose identity Anthropic has verified. Learn more. Verified

What’s included

togglTrack time and pull reports from Toggl Track. Use this skill whenever the user wants to start a timer, stop a timer, log time, check what's running, see time reports, or anything related to time track…Skill
View all plugins

Atlassian

Auto-connect

Search, read and update Jira, Confluence, Bitbucket, Loom and other Atlassian apps with your existing Atlassian permissions.

Add Atlassian in Claude (opens in new tab)

HubSpot

Auto-connect

CRM context for every answer, insight, and action

Add HubSpot in Claude (opens in new tab)

Linear

Auto-connect

Manage issues, projects & team workflows in Linear

Add Linear in Claude (opens in new tab)

Asana

Auto-connect

Connect to Asana to coordinate tasks, projects, and goals

Add Asana in Claude (opens in new tab)

ClickUp

Auto-connect

Project management & collaboration for teams & agents

Add ClickUp in Claude (opens in new tab)

monday.com

Auto-connect

monday.com project management & CRM for projects, tasks, portfolios, boards, workflows, milestones, dependencies, forms, dashboards, cross-project portfolio status, and critical paths.

Add monday.com in Claude (opens in new tab)