Token Efficiency Audit

SOSA Level 3 plugin that audits and optimizes token usage across skills, scheduled tasks, plugins, and MCP connectors. Enforces the Orchestrated pillar's efficiency requirements (O6).

Add to Claude
(opens in new tab)

What’s included

  • token-efficiency-auditRun a comprehensive token-efficiency audit on Claude usage patterns — identify input/output token waste, context-window inefficiency, low cache-hit rates, and surface 11 standard optimization patterns…
  • token-efficiency-expert
View all plugins

Supabase

Auto-connect

Manage databases, authentication, and storage

Add Supabase in Claude (opens in new tab)

Vercel

Auto-connect

Analyze, debug, and manage projects and deployments

Add Vercel in Claude (opens in new tab)

Netlify

Create, deploy, manage, and secure websites on Netlify.

Add Netlify in Claude (opens in new tab)

Atlassian

Auto-connect

Search, read and update Jira, Confluence, Bitbucket, Loom and other Atlassian apps with your existing Atlassian permissions.

Add Atlassian in Claude (opens in new tab)

Superpowers

Core skills library for Claude Code: TDD, debugging, collaboration patterns, and proven techniques

Add Superpowers in Claude (opens in new tab)

Linear

Auto-connect

Manage issues, projects & team workflows in Linear

Add Linear in Claude (opens in new tab)