Tomba MCP Server

MCP server for Tomba email finder and verification API

Add to Claude
(opens in new tab)

This MCP server integrates with the Tomba.io API to provide tools for finding and verifying email addresses, enriching contact information, and discovering phone numbers. It offers a variety of tools, resources, and prompts to help users leverage Tomba's capabilities for lead generation, email verification, and contact enrichment.

Tools

  • domain_search
  • email_finder
  • email_verifier
  • email_enrichment
  • author_finder
  • linkedin_finder
  • phone_finder
  • phone_validator
  • email_count
  • similar_finder
  • technology_finder

Only use plugins from developers you trust. Anthropic does not control which tools developers make available and cannot verify that they will work as intended or that they won’t change.

View all plugins

Google Drive

Search, read, and upload files instantly

Add Google Drive in Claude (opens in new tab)

Gmail

Draft replies, summarize threads, & search your inbox

Add Gmail in Claude (opens in new tab)

Google Calendar

Manage your schedule and coordinate meetings effortlessly

Add Google Calendar in Claude (opens in new tab)

Microsoft 365

Access SharePoint, OneDrive, Outlook, and Teams directly in Claude

Add Microsoft 365 in Claude (opens in new tab)

Canva

Auto-connect

Search, create, autofill, and export Canva designs

Add Canva in Claude (opens in new tab)

Slack

Auto-connect

Send messages, create canvases, and fetch Slack data

Add Slack in Claude (opens in new tab)