Tomorrow.io Weather MCP App

Interactive weather, air quality, pollen, and wildfire-risk widgets powered by Tomorrow.io — live forecasts and conditions for any location, right inside Claude

Add to Claude
(opens in new tab)

Tomorrow.io Weather Widgets brings rich, interactive weather visualizations straight into your Claude conversations. Ask about the weather, air quality, pollen, or wildfire risk for anywhere in the world and get a live, at-a-glance widget instead of a wall of text.

Available widgets:

• Weather Forecast — current conditions plus a 6-day outlook for any location

• Weather Summary — a quick snapshot with a 24-hour natural-language forecast and a today-vs-yesterday comparison

• Multi-Location Weather — compare current conditions across up to 6 cities side by side

• Air Quality Index (AQI) — current air quality alongside weather, ideal for deciding whether to head outside

• Multi-Location Air Quality — compare AQI across up to 6 locations

• Pollen Forecast — tree, grass, and weed pollen levels for allergy planning

• Pollutant Breakdown — detailed concentrations of PM2.5, PM10, O₃, NO₂, CO, and SO₂

• Fire Risk Index — wildfire danger (Fire Weather Index) and wind conditions across up to 6 locations

Powered by Tomorrow.io's global weather intelligence platform, every widget uses real-time data and works for any location you name. Just ask — "What's the weather in Tokyo?", "Compare air quality in LA and Beijing", or "Is there wildfire risk near me?" — and Claude renders the right widget automatically.

Tools

  • tio_mcp_apps_list_widgets
  • tio_mcp_apps_show_aqi_6
  • tio_mcp_apps_show_aqi_mini
  • tio_mcp_apps_show_aqi_pollen
  • tio_mcp_apps_show_aqi_pollutant
  • tio_mcp_apps_show_current_6
  • tio_mcp_apps_show_fire
  • tio_mcp_apps_show_summary
  • tio_mcp_apps_show_upcoming

Only use plugins from developers you trust. Anthropic does not control which tools developers make available and cannot verify that they will work as intended or that they won’t change.

View all plugins

PubMed

Search biomedical literature from PubMed

Add PubMed in Claude (opens in new tab)

Yelp

Discover and connect with local services, restaurants, and nearby businesses

Add Yelp in Claude (opens in new tab)

AccuWeather®

Hyper-local forecasts & alerts

Add AccuWeather® in Claude (opens in new tab)

SlickTrip

Search flights, hotels and seats, then get alerted the moment a price drops.

Add SlickTrip in Claude (opens in new tab)

eDreams

Find flights and hotels

Add eDreams in Claude (opens in new tab)

Mapbox

Location infrastructure for AI. Build maps, dashboards, and apps with live location data.

Add Mapbox in Claude (opens in new tab)