TomTom Maps

TomTom maps, routing, geocoding & traffic data

Add to Claude
(opens in new tab)

The TomTom Maps MCP Server simplifies geospatial development by providing seamless access to TomTom's location services, including search, routing, traffic, and dynamic map rendering with native modules bundled.

Tools

  • tomtom-geocode
  • tomtom-reverse-geocode
  • tomtom-fuzzy-search
  • tomtom-poi-search
  • tomtom-nearby
  • tomtom-poi-categories
  • tomtom-area-search
  • tomtom-ev-search
  • tomtom-search-along-route
  • tomtom-routing
  • tomtom-reachable-range
  • tomtom-ev-routing
  • tomtom-traffic
  • tomtom-dynamic-map
  • tomtom-data-viz

Only use plugins from developers you trust. Anthropic does not control which tools developers make available and cannot verify that they will work as intended or that they won’t change.

View all plugins

Atlassian

Auto-connect

Search, read and update Jira, Confluence, Bitbucket, Loom and other Atlassian apps with your existing Atlassian permissions.

By Atlassian

Add Atlassian in Claude (opens in new tab)

Supabase

Auto-connect

Manage databases, authentication, and storage

By Supabase

Add Supabase in Claude (opens in new tab)

Vercel

Auto-connect

Analyze, debug, and manage projects and deployments

By Vercel

Add Vercel in Claude (opens in new tab)

Linear

Auto-connect

Manage issues, projects & team workflows in Linear

By Linear (Linear Orbit, Inc.)

Add Linear in Claude (opens in new tab)

Context7

Up-to-date docs for LLMs and AI code editors

By Context7

Add Context7 in Claude (opens in new tab)

Cloudflare

Build websites and applications, and manage your Cloudflare account

By Cloudflare

Add Cloudflare in Claude (opens in new tab)