ToolUniverse

Democratizing AI scientists with ToolUniverse

  • Developer tierVerified plugins come from developers whose identity Anthropic has verified. Learn more. Verified

What’s included

Github.comRuns on your computerConnector
View all plugins

Google Drive

Search, read, and upload files instantly

Add Google Drive in Claude (opens in new tab)

Gmail

Draft replies, summarize threads, & search your inbox

Add Gmail in Claude (opens in new tab)

Google Calendar

Manage your schedule and coordinate meetings effortlessly

Add Google Calendar in Claude (opens in new tab)

Microsoft 365

Access SharePoint, OneDrive, Outlook, and Teams directly in Claude

Add Microsoft 365 in Claude (opens in new tab)

Canva

Auto-connect

Search, create, autofill, and export Canva designs

Add Canva in Claude (opens in new tab)

Slack

Auto-connect

Send messages, create canvases, and fetch Slack data

Add Slack in Claude (opens in new tab)