ToolUniverse

ToolUniverse: An ecosystem for democratizing AI scientists with 600+ scientific tools.

Add to Claude
(opens in new tab)

ToolUniverse is an ecosystem for creating AI scientist systems from any large language model (LLM). It standardizes how LLMs interact with tools, integrating more than 600 machine learning models, datasets, APIs, and scientific packages for data analysis, knowledge retrieval, and experimental design. This bundle exposes ToolUniverse capability via the Model Context Protocol (MCP), enabling AI assistants to perform complex scientific tasks.

View all plugins

Google Drive

Search, read, and upload files instantly

Add Google Drive in Claude (opens in new tab)

Gmail

Draft replies, summarize threads, & search your inbox

Add Gmail in Claude (opens in new tab)

Google Calendar

Manage your schedule and coordinate meetings effortlessly

Add Google Calendar in Claude (opens in new tab)

Microsoft 365

Access SharePoint, OneDrive, Outlook, and Teams directly in Claude

Add Microsoft 365 in Claude (opens in new tab)

Canva

Auto-connect

Search, create, autofill, and export Canva designs

Add Canva in Claude (opens in new tab)

Slack

Auto-connect

Send messages, create canvases, and fetch Slack data

Add Slack in Claude (opens in new tab)