TopCounsel by The L Suite

Outside Counsel recommendations from Inhouse Counsel

Add to Claude
(opens in new tab)

Find the right outside counsel for your specific matter based on insights and rankings from The L Suite -- the leading community of 5000+ inhouse counsel. Our proprietary ranking algorithm is driven by overall aggregated member sentiment, speaking engagements and content of each outside counsel, evidence of expertise provided by outside counsel, outside counsel interviews and other internal datasets. Learn more at topcounsel.ai and lsuite.co.

Tools

  • find_outside_counsel

Only use plugins from developers you trust. Anthropic does not control which tools developers make available and cannot verify that they will work as intended or that they won’t change.

View all plugins

Docusign

Intelligent, secure contract management by Docusign

By Docusign

Add Docusign in Claude (opens in new tab)

Legal Data Hunter

Search 23M+ legal docs in 160+ jurisdictions.

By GoodLegal

Add Legal Data Hunter in Claude (opens in new tab)

CourtListener

Legal research across millions of court records

By Free Law Project

Add CourtListener in Claude (opens in new tab)

iManage Work

Governed knowledge. AI ready.

By iManage LLC

Add iManage Work in Claude (opens in new tab)

Ironclad Contracts

Plain language search for faster contract answers and manage your contractual obligations

By Ironclad, Inc

Add Ironclad Contracts in Claude (opens in new tab)

CoCounsel Legal

Thomson Reuters CoCounsel Legal, in Claude

By Thomson Reuters

Add CoCounsel Legal in Claude (opens in new tab)