TouchDesigner

Build and refine TouchDesigner projects with Claude. TouchDesigner must be installed, with the tdmcp.tox component running in it. Claude gets full control of the project you allow: it writes and runs Python inside TouchDesigner on your computer, which can reach your files, the network and other programs.

Add to Claude
(opens in new tab)

What’s included

  • TdmcpRuns on your computer

  • td-build-planningPlan TouchDesigner builds — scout networks, decide operators, allocate positions, phase work. Use before any multi-operator build.
  • td-chop-familyBuild CHOP chains for audio, LFOs, animation, and data-driven control. Use when creating CHOPs or driving parameters from CHOPs.
  • td-colabCollaborative mode — you're a thinking partner in TouchDesigner, not a builder. Load when you're sliding into auto-building or need to reset the collaborative frame.
  • td-comp-architectureComponent design — baseCOMPs, extensions, custom parameters, parent shortcuts, modularity. Use when creating COMPs or structuring projects.
  • td-dat-familyDAT operations — table data, Python callbacks, parameter execute, CHOP execute. Use when creating or populating any DAT.
  • td-generalCore TouchDesigner conventions and the skill map — workflow phases, naming, paths, tool preferences, universal pitfalls. Load FIRST on any TouchDesigner task, before any other td- skill.
View all plugins

Figma

Auto-connect

Generate diagrams and better code from Figma context

Add Figma in Claude (opens in new tab)

Adobe

Design, combine, and edit with Adobe pro tools

Add Adobe in Claude (opens in new tab)

Design

Accelerate design workflows — critique, design system management, UX writing, accessibility audits, research synthesis, and dev handoff. From exploration to pixel-perfect specs.

Add Design in Claude (opens in new tab)

Small Business

Pre-built small business workflows to help you run and grow your business. Supports a majority of the tools you already use. You approve every step that touches money or customers. Install and then ask Claude to help you get onboarded.

Add Small Business in Claude (opens in new tab)

Miro

Access and create new content on Miro boards

Add Miro in Claude (opens in new tab)

Google Drive

Search, read, and upload files instantly

Add Google Drive in Claude (opens in new tab)