Tournament Bracket Maker

Give Claude the teams or players and get a tournament bracket to print: a knockout, or a group stage with tables before it. Empty to fill in by hand, or with byes, times, courts and the results so far.

Add to Claude
(opens in new tab)

What’s included

  • Pagespool for GraphvizConnects to api.pagespool.com

  • tournament-bracket-makerUse when someone organizes a tournament, cup, playoff or game night and wants the bracket, the knockout or elimination draw, or the plan of who plays whom, for 2 to 64 teams or players in any sport or…
View all plugins

Google Drive

Search, read, and upload files instantly

Add Google Drive in Claude (opens in new tab)

Microsoft 365

Access SharePoint, OneDrive, Outlook, and Teams directly in Claude

Add Microsoft 365 in Claude (opens in new tab)

Slack

Auto-connect

Send messages, create canvases, and fetch Slack data

Add Slack in Claude (opens in new tab)

Notion

Auto-connect

Connect your Notion workspace to search, update, and power workflows across tools

Add Notion in Claude (opens in new tab)

Atlassian

Auto-connect

Search, read and update Jira, Confluence, Bitbucket, Loom and other Atlassian apps with your existing Atlassian permissions.

Add Atlassian in Claude (opens in new tab)

Linear

Auto-connect

Manage issues, projects & team workflows in Linear

Add Linear in Claude (opens in new tab)