HighQ

Securely search your HighQ matter data

Add to Claude
(opens in new tab)

Connect Claude to the matters your team already manages in HighQ. Retrieve data from files, folders, and iSheets, whether that’s a matter tracker, a due diligence review, client documentation, or a contract register. Seamlessly incorporate legal matter context directly into your Claude workflows. Administrators can also review audit history across sites and iSheets. Access is read-only and always follows your existing HighQ permissions.

Tools

  • get_file_metadata
  • get_file_text
  • get_site
  • list_favourites
  • list_files
  • list_folders
  • list_isheet_audit_events
  • list_isheet_columns
  • list_isheet_views
  • list_isheets
  • list_isheets_with_configuration
  • list_site_users
  • list_sitepurposes
  • list_sites
  • list_system_audit_events
  • list_users
  • search_content
  • search_isheet_items

Only use plugins from developers you trust. Anthropic does not control which tools developers make available and cannot verify that they will work as intended or that they won’t change.

View all plugins

Wispr Flow

Auto-connect

Your meetings, notes, and tasks from Wispr Flow — now native context for Claude.

By Wispr Flow

Add Wispr Flow in Claude (opens in new tab)

Notion

Auto-connect

Connect your Notion workspace to search, update, and power workflows across tools

By Notion

Add Notion in Claude (opens in new tab)

Atlassian

Auto-connect

Search, read and update Jira, Confluence, Bitbucket, Loom and other Atlassian apps with your existing Atlassian permissions.

By Atlassian

Add Atlassian in Claude (opens in new tab)

HubSpot

Auto-connect

CRM context for every answer, insight, and action

By HubSpot

Add HubSpot in Claude (opens in new tab)

Linear

Auto-connect

Manage issues, projects & team workflows in Linear

By Linear (Linear Orbit, Inc.)

Add Linear in Claude (opens in new tab)

Granola

Auto-connect

The AI notepad for meetings, now in Claude. Ask about your notes, transcripts and meeting context.

By Granola

Add Granola in Claude (opens in new tab)