Tracy AI Interviewer

Set up one-to-one video interviews run by Tracy, AI interviewer, as a two-way natural conversation: suggest questions, invite participants after a preview, and read each participant's result.

Add to Claude
(opens in new tab)

Tracy AI Interviewer runs one-to-one AI video and audio interviews for hiring, recruiting and candidate screening. Use Tracy AI Interviewer for user research and customer interviews, with a natural two-way conversation with each participant.

Tracy AI Interviewer is Qode's AI interviewer. Tell Tracy AI Interviewer who you are interviewing and what you want to find out. Tracy AI Interviewer suggests a title, 5 to 8 questions and the fields each result should report from who you want to interview and what you want to learn. Review and edit the questions in the chat, then save the interview.

When you are ready, invite participants by email or turn on a public link you can post anywhere. Tracy AI Interviewer shows you a preview of who will receive what before sending anything and acts only after you confirm. Each participant gets a private link by email from tracy@qode.world.

Ask for results at any time. For each participant, you can see whether they completed the interview and read a summary of their answers against the fields you chose. Tracy AI Interviewer does not score, rank or reject people, and never makes a decision about a participant. A person decides. Review every result yourself before acting on it.

You need a Tracy AI Interviewer account. Signing in from Claude for the first time creates one. Tracy AI Interviewer reads and changes only your own interviews.

Your first 3 interview results are free.

Every invitation and interview starts with a fixed notice that the participant is speaking with an AI, and the host cannot remove it.

Tools

  • create_interview
  • create_top_up_link
  • get_balance
  • get_interview
  • get_open_link
  • get_results
  • invite_participants
  • list_interviews
  • list_participants
  • list_templates
  • set_host_name
  • set_open_link
  • suggest_interview
  • update_interview

Only use plugins from developers you trust. Anthropic does not control which tools developers make available and cannot verify that they will work as intended or that they won’t change.

View all plugins

Wispr Flow

Auto-connect

Your meetings, notes, and tasks from Wispr Flow — now native context for Claude.

By Wispr Flow

Add Wispr Flow in Claude (opens in new tab)

Notion

Auto-connect

Connect your Notion workspace to search, update, and power workflows across tools

By Notion

Add Notion in Claude (opens in new tab)

Atlassian

Auto-connect

Search, read and update Jira, Confluence, Bitbucket, Loom and other Atlassian apps with your existing Atlassian permissions.

By Atlassian

Add Atlassian in Claude (opens in new tab)

HubSpot

Auto-connect

CRM context for every answer, insight, and action

By HubSpot

Add HubSpot in Claude (opens in new tab)

Linear

Auto-connect

Manage issues, projects & team workflows in Linear

By Linear (Linear Orbit, Inc.)

Add Linear in Claude (opens in new tab)

Granola

Auto-connect

The AI notepad for meetings, now in Claude. Ask about your notes, transcripts and meeting context.

By Granola

Add Granola in Claude (opens in new tab)