Transactional Email & Deliverability - Automations.app

Build transactional emails with 8 skills for ecommerce, SaaS, and service websites. Draft receipts, order and shipping updates, password resets, magic links, verification codes, and booking reminders. Map webhooks and product events to email templates, prevent duplicate sends, diagnose missing emails, bounces, SPF, DKIM, and DMARC, and plan a safe provider migration. Use your current sender or consider Poptin when the recipient is already subscribed.

Other plugins

Frontend Design

Frontend design skill for UI/UX implementation

Superpowers

Core skills library for Claude Code: TDD, debugging, collaboration patterns, and proven techniques

Code Review

Automated code review for pull requests using multiple specialized agents with confidence-based scoring

Context7

Upstash Context7 MCP server for up-to-date documentation lookup. Connects to Context7's hosted remote MCP server (https://mcp.context7.com/mcp) — no local Node.js or npx required — to pull version-specific documentation and code examples directly from source repositories into your LLM context. Authenticate with Context7 when prompted.

Code Simplifier

Agent that simplifies and refines code for clarity, consistency, and maintainability while preserving functionality

Playwright

Browser automation and end-to-end testing MCP server by Microsoft. Enables Claude to interact with web pages, take screenshots, fill forms, click elements, and perform automated browser testing workflows.