Transcription & Subtitles

Transcription & Subtitles: turns the speech in an audio or video file from your MegaScenes library into text and SRT subtitles with timestamps, and can also save a copy of the video with the subtitles drawn in, back to your library.

Other plugins

Frontend Design

Frontend design skill for UI/UX implementation

Superpowers

Core skills library for Claude Code: TDD, debugging, collaboration patterns, and proven techniques

Code Review

Automated code review for pull requests using multiple specialized agents with confidence-based scoring

Context7

Upstash Context7 MCP server for up-to-date documentation lookup. Connects to Context7's hosted remote MCP server (https://mcp.context7.com/mcp) — no local Node.js or npx required — to pull version-specific documentation and code examples directly from source repositories into your LLM context. Authenticate with Context7 when prompted.

Code Simplifier

Agent that simplifies and refines code for clarity, consistency, and maintainability while preserving functionality

Playwright

Browser automation and end-to-end testing MCP server by Microsoft. Enables Claude to interact with web pages, take screenshots, fill forms, click elements, and perform automated browser testing workflows.