Translate Listings for Etsy

Translate Etsy listings for buyers abroad: title, description and 13 tags side by side in German, French, Spanish and other languages, one listing or many. Translate buyer messages too. You approve what goes to your shop.

Add to Claude
(opens in new tab)

What’s included

  • MakeboxConnects to mcp.makebox.ai

  • choose-languagesShow which languages an Etsy shop has turned on and help choose which to translate into first. Use when a seller asks about Etsy languages, selling abroad, or where to start with translations.
  • review-translationCheck an existing translation of an Etsy listing for lost facts, tags over 20 characters, wrong words and unnatural phrases. Use when a seller pastes a translation, asks if it is good, or wants to che…
  • translate-buyer-messagesTranslate an Etsy buyer's message or order note and write a reply in the buyer's language. Use when a seller gets a message, question, personalization text or complaint in another language.
  • translate-listingTranslate an Etsy listing into one or more languages, with title, description and 13 tags written the way buyers in that language search. Use when a seller asks to translate a listing or wants German,…
  • translate-many-listingsTranslate several Etsy listings into one language, with the same words used throughout, and send each after approval. Use when a seller wants to translate a section, a list of listings or the whole sh…
View all plugins

Microsoft 365

Access SharePoint, OneDrive, Outlook, and Teams directly in Claude

Add Microsoft 365 in Claude (opens in new tab)

Slack

Auto-connect

Send messages, create canvases, and fetch Slack data

Add Slack in Claude (opens in new tab)

ClickUp

Auto-connect

Project management & collaboration for teams & agents

Add ClickUp in Claude (opens in new tab)

Small Business

Pre-built small business workflows to help you run and grow your business. Supports a majority of the tools you already use. You approve every step that touches money or customers. Install and then ask Claude to help you get onboarded.

Add Small Business in Claude (opens in new tab)

Google Drive

Search, read, and upload files instantly

Add Google Drive in Claude (opens in new tab)

Gmail

Draft replies, summarize threads, & search your inbox

Add Gmail in Claude (opens in new tab)