TravExp

Create rich, interactive travel itineraries

Add to Claude
(opens in new tab)

Realize the trips that matter with TravExp. Plan your next adventure directly in Claude — get rich, interactive itineraries tailored to your preferences, destination, and time of year. Start fresh with a new trip plan or instantly transform any Claude-generated itinerary into a beautiful TravExp experience. Then continue refining your journey on TravExp with just one click.

Tools

  • generate_itinerary
  • text_to_itinerary

Only use plugins from developers you trust. Anthropic does not control which tools developers make available and cannot verify that they will work as intended or that they won’t change.

View all plugins

Booking.com

Find hotels, homes and more

By Booking BV

Add Booking.com in Claude (opens in new tab)

Expedia

Plan travel: search flights and hotels with real-time prices and maps

By Expedia Group

Add Expedia in Claude (opens in new tab)

Kiwi.com

Search flights in Claude

By Kiwi.com

Add Kiwi.com in Claude (opens in new tab)

AccuWeather®

Hyper-local forecasts & alerts

By AccuWeather Inc.

Add AccuWeather® in Claude (opens in new tab)

lastminute.com

Search, compare and book flights, dynamic packages (flight + hotel) and hotels across global airlines and hotel suppliers.

By lastminute.com

Add lastminute.com in Claude (opens in new tab)

SlickTrip

Search flights, hotels and seats, then get alerted the moment a price drops.

By SlickTrip

Add SlickTrip in Claude (opens in new tab)