Tray.ai

Automate 700+ apps & workflows with governance

Add to Claude
(opens in new tab)

Tray.ai connects Claude to your applications and lets you build and automate workflows across marketing leads, sales opportunities, orders, renewals, reporting, and more. With 700+ connectors and support for complex, multi-step workflows, it can handle virtually any automation your business needs. Centralized management, audit trails, and governance controls give your team visibility and oversight across all automations.

Tools

  • ct_log_activity_df0b4e00
  • ct_log_activity_write_c959ec6c

Only use plugins from developers you trust. Anthropic does not control which tools developers make available and cannot verify that they will work as intended or that they won’t change.

View all plugins

Wispr Flow

Auto-connect

Your meetings, notes, and tasks from Wispr Flow — now native context for Claude.

Add Wispr Flow in Claude (opens in new tab)

Notion

Auto-connect

Connect your Notion workspace to search, update, and power workflows across tools

Add Notion in Claude (opens in new tab)

Atlassian

Auto-connect

Search, read and update Jira, Confluence, Bitbucket, Loom and other Atlassian apps with your existing Atlassian permissions.

Add Atlassian in Claude (opens in new tab)

HubSpot

Auto-connect

CRM context for every answer, insight, and action

Add HubSpot in Claude (opens in new tab)

Linear

Auto-connect

Manage issues, projects & team workflows in Linear

Add Linear in Claude (opens in new tab)

Granola

Auto-connect

The AI notepad for meetings, now in Claude. Ask about your notes, transcripts and meeting context.

Add Granola in Claude (opens in new tab)