Tray iPaaS

Build, run, and validate Tray workflows in natural language. Research connectors, configure authentication, and test integrations without leaving your AI IDE. For Tray workspaces in the US region.

Other plugins

Frontend Design

Frontend design skill for UI/UX implementation

Superpowers

Core skills library for Claude Code: TDD, debugging, collaboration patterns, and proven techniques

Code Review

Automated code review for pull requests using multiple specialized agents with confidence-based scoring

Context7

Upstash Context7 MCP server for up-to-date documentation lookup. Connects to Context7's hosted remote MCP server (https://mcp.context7.com/mcp) — no local Node.js or npx required — to pull version-specific documentation and code examples directly from source repositories into your LLM context. Authenticate with Context7 when prompted.

Code Simplifier

Agent that simplifies and refines code for clarity, consistency, and maintainability while preserving functionality

Playwright

Browser automation and end-to-end testing MCP server by Microsoft. Enables Claude to interact with web pages, take screenshots, fill forms, click elements, and perform automated browser testing workflows.