Treblle

Read-only access to your Treblle APIs, requests, endpoints, customers, incidents, specifications, and governance reports.

Add to Claude
(opens in new tab)
  • Developer tierVerified plugins come from developers whose identity Anthropic has verified. Learn more. Verified
  • Categories Engineering, APIs

What’s included

  • TreblleRuns on your computer

  • api-discoveryCheck Treblle for APIs and endpoints that already exist before building new ones, and discover what APIs an organization already has. Use when the user is about to build, add, design, scaffold, or spe…
View all plugins

Atlassian

Auto-connect

Search, read and update Jira, Confluence, Bitbucket, Loom and other Atlassian apps with your existing Atlassian permissions.

Add Atlassian in Claude (opens in new tab)

Superpowers

Core skills library for Claude Code: TDD, debugging, collaboration patterns, and proven techniques

Add Superpowers in Claude (opens in new tab)

Supabase

Auto-connect

Manage databases, authentication, and storage

Add Supabase in Claude (opens in new tab)

Vercel

Auto-connect

Analyze, debug, and manage projects and deployments

Add Vercel in Claude (opens in new tab)

Linear

Auto-connect

Manage issues, projects & team workflows in Linear

Add Linear in Claude (opens in new tab)

Context7

Up-to-date docs for LLMs and AI code editors

Add Context7 in Claude (opens in new tab)