Tree-Structured Planning

Tree-Structured Planning integration for coding agents. Read TSP plans, route implementation work, record progress back to the canvas, and reverse-map code to governing nodes. Learn more at https://treestructuredplanning.com.

  • Made by Tree-Structured Planning
  • Plugin source View source

Other plugins

Frontend Design

Frontend design skill for UI/UX implementation

Superpowers

Core skills library for Claude Code: TDD, debugging, collaboration patterns, and proven techniques

Code Review

Automated code review for pull requests using multiple specialized agents with confidence-based scoring

Context7

Upstash Context7 MCP server for up-to-date documentation lookup. Connects to Context7's hosted remote MCP server (https://mcp.context7.com/mcp) — no local Node.js or npx required — to pull version-specific documentation and code examples directly from source repositories into your LLM context. Authenticate with Context7 when prompted.

Code Simplifier

Agent that simplifies and refines code for clarity, consistency, and maintainability while preserving functionality

Playwright

Browser automation and end-to-end testing MCP server by Microsoft. Enables Claude to interact with web pages, take screenshots, fill forms, click elements, and perform automated browser testing workflows.