Trellis

Claude for Trial Court Litigators

Add to Claude
(opens in new tab)

Trellis - Claude for Trial Court Litigators gives Claude direct access to the largest state trial court dataset in the U.S. — including dockets, rulings, verdicts, and filings — enabling legal research, judge and opposing counsel analytics, expert witness vetting, and motion drafting grounded in real precedent.

Tools

  • get_server_instructions
  • list_skills
  • get_skill
  • Search-get_server_instructions
  • Analytics-get_server_instructions
  • Search-search_cases
  • Search-get_case
  • Search-get_case_complaints
  • Search-search_documents
  • Search-get_document
  • Search-search_rulings
  • Search-get_ruling
  • Search-search_verdicts
  • Search-search_judges
  • Search-get_judge_profile
  • Search-search_experts
  • Search-get_specialties
  • Search-get_matter_types
  • Search-search_parties
  • Search-search_attorneys
  • Analytics-get_judge_analytics
  • Analytics-get_lawfirm_analytics
  • Analytics-get_verdict_stats
  • Analytics-get_verdict_stats_by_attorney

Only use plugins from developers you trust. Anthropic does not control which tools developers make available and cannot verify that they will work as intended or that they won’t change.

View all plugins

Vercel

Auto-connect

Analyze, debug, and manage projects and deployments

By Vercel

Add Vercel in Claude (opens in new tab)

Context7

Up-to-date docs for LLMs and AI code editors

By Context7

Add Context7 in Claude (opens in new tab)

Stripe

Payment processing and financial infrastructure tools

By Stripe

Add Stripe in Claude (opens in new tab)

Microsoft Learn

Search trusted Microsoft docs to power your development

By Microsoft

Add Microsoft Learn in Claude (opens in new tab)

CoCounsel Legal

Thomson Reuters CoCounsel Legal, in Claude

By Thomson Reuters

Add CoCounsel Legal in Claude (opens in new tab)

Midpage Legal Research

Research US case law, statutes, and regulations, plus live dockets from federal and state courts.

By Midpage

Add Midpage Legal Research in Claude (opens in new tab)