Trello

Get things done in Trello

Add to Claude
(opens in new tab)

The Trello MCP server lets Claude interact with your Trello boards, cards, and tasks using natural language. All communication between Claude and Trello is encrypted for privacy and authenticated using security best practices. Once configured, you can manage your to-do’s without having to switch between tabs.

You can use the Trello connector on Claude to:

• Capture and organize new ideas into an actionable plan

“Create a Trello board for the Italy travel plan we just discussed.”

• Get a clear view of what's on your plate and schedule time to get things done

“Show me any Trello cards due this week and book focus time on my calendar to get them done.”

• Enrich your Trello content without having to open the app

“Review the tasks I have on my wedding planning board and add anything missing.”

• Clean up and triage your to-do's automatically

“Move everything in my Trello Inbox onto boards.”

Tools

  • trelloReadBoard
  • trelloReadCard
  • trelloReadChecklist
  • trelloReadInbox
  • trelloReadList
  • trelloReadMember
  • trelloReadPlanner
  • trelloReadWorkspace
  • trelloSearch
  • trelloWriteBoard
  • trelloWriteCard
  • trelloWriteChecklist
  • trelloWriteInbox
  • trelloWriteList
  • trelloWritePlanner

Only use plugins from developers you trust. Anthropic does not control which tools developers make available and cannot verify that they will work as intended or that they won’t change.

View all plugins

Atlassian

Auto-connect

Search, read and update Jira, Confluence, Bitbucket, Loom and other Atlassian apps with your existing Atlassian permissions.

By Atlassian

Add Atlassian in Claude (opens in new tab)

HubSpot

Auto-connect

CRM context for every answer, insight, and action

By HubSpot

Add HubSpot in Claude (opens in new tab)

Linear

Auto-connect

Manage issues, projects & team workflows in Linear

By Linear (Linear Orbit, Inc.)

Add Linear in Claude (opens in new tab)

Asana

Auto-connect

Connect to Asana to coordinate tasks, projects, and goals

By Asana

Add Asana in Claude (opens in new tab)

ClickUp

Auto-connect

Project management & collaboration for teams & agents

By ClickUp

Add ClickUp in Claude (opens in new tab)

monday.com

Auto-connect

monday.com project management & CRM for projects, tasks, portfolios, boards, workflows, milestones, dependencies, forms, dashboards, cross-project portfolio status, and critical paths.

By monday.com

Add monday.com in Claude (opens in new tab)