TreppMCP

Bring Trepp's trusted CRE, CMBS, CRE CLO, and Lending data, analytics, and market intelligence directly into your AI workflows.

Add to Claude
(opens in new tab)

TreppMCP brings four decades of trusted commercial real estate and structured finance intelligence to your AI.

Not a Trepp client? Request access to TreppMCP here: https://www.trepp.com/request-more-info-on-treppmcp-claude

The TreppMCP connector is a single gateway to Trepp’s data, knowledge, and analytics, the same intelligence relied on by lenders, investors, servicers, rating agencies, and regulators. Rather than approximating, your AI responds with sourced, institutional-grade facts and reasoning grounded in datasets Trepp independently sources and maintains.

Data. Authoritative coverage across commercial properties, loans, CMBS deals, and bonds. Resolve a property by address, screen populations by geography, property type, performance, vintage, or deal structure, and drill into financials, occupancy, leases, loan terms, servicing and watchlist status, collateral exposure, and bond-level detail.

Knowledge. Trepp's research, market commentary, and methodology — the context behind the numbers — so your AI can interpret data the way the market does and point back to Trepp's published perspective.

Analytics. Benchmarking, comparables, market aggregates, risk and performance measures, and cash flow analysis — exposed as callable capabilities your agent can compose into real analytical workflows, not static reports.

Built to grow. Every tool shares a consistent schema and common identifiers that link property, loan, and securitization data together, so multi-step workflows compose naturally and results reconcile across domains. Trepp is continuously extending the connector across all three layers, and new tools plug into the same framework — the workflows you build today carry forward as coverage deepens.

Tools

  • get_bonds
  • get_comparables
  • get_deal
  • get_entity
  • get_financials
  • get_leases
  • get_loans
  • get_proforma
  • get_property
  • get_usage_summary
  • get_articles
  • get_bond_pricing
  • get_portfolio
  • get_market_data
  • search_bonds
  • search_properties_loans

Only use plugins from developers you trust. Anthropic does not control which tools developers make available and cannot verify that they will work as intended or that they won’t change.

View all plugins

Intuit QuickBooks

Categorize bank transactions, reconcile accounts, send invoices, and run reports with QuickBooks in Claude.

Add Intuit QuickBooks in Claude (opens in new tab)

Intuit Accountant Suite

Beta

Categorize, reconcile, close and report on QuickBooks client books, built for accounting and bookkeeping firms.

Add Intuit Accountant Suite in Claude (opens in new tab)

Pennylane

Ask Claude about your Pennylane data: invoices, bank transactions, ledger, financial statements and VAT, read-only.

Add Pennylane in Claude (opens in new tab)

AnythingMCP

Connect Claude to SAP, weclapp, DATEV, Odoo, Etsy, Shopware, Billbee, Sendcloud, Deutsche Bahn, Telegram, Bundesbank & 180+ business APIs — or turn any REST, SOAP, GraphQL or SQL API into MCP tools.

Add AnythingMCP in Claude (opens in new tab)

Gemini

Connect AI assistants to live crypto markets, prediction markets, your trading accounts, all through our secure read-only plugin

Add Gemini in Claude (opens in new tab)

etoro

etoro. Where Our Collective Intelligence Meets Your Claude

Add etoro in Claude (opens in new tab)