TRES Finance Plugin

The first official TRES Finance plugin for Claude Code — blockchain accounting workflows, ledger management, and transaction analysis. Connects to the hosted TRES Finance MCP server; collects no usage telemetry. Privacy: https://tres.finance/privacy-policy/

Add to Claude
(opens in new tab)

What’s included

  • TRES FinanceConnects to ai.tres.finance

  • tres-asc845-swap-reprice-skillReprice swap transaction legs under ASC 845 (Nonmonetary Transactions) to ensure clearing accounts net to zero. Use this skill whenever the user wants to: reprice swaps, fix clearing account residuals…
  • tres-asset-balance-validationValidate wallet balances in TRES Finance against DeBank and generate a discrepancy report. Use this skill whenever the user asks to validate, verify, cross-check, or audit their TRES balances against…
  • tres-cost-basisManage cost basis calculation in TRES Finance: check status, view/change strategy (FIFO, LIFO, AVG, MAX_GAINS, MAX_LOSSES, FIFO_IMPAIRMENT), trigger recalculation, review financial issues, manage reev…
  • tres-data-collection-commitTrigger on-chain data collection (a "Commit") in Tres Finance for wallets that have already been onboarded. Use this skill whenever the user wants to collect data, pull balances, sync wallets, refresh…
  • tres-erp-rule-suggestionsGuide users through creating ERP accounting rules for crypto organizations on the Tres Finance platform. Maps every transaction type to the correct chart of accounts entries using a layered rule engin…
  • tres-explorer-tx-to-ledgerAdd a blockchain explorer transaction to the TRES Finance ledger. Use when the user provides a blockchain explorer URL (Etherscan, Polygonscan, Arbiscan, Basescan, Snowtrace, BscScan, etc.) or a raw t…
View all plugins

Small Business

Pre-built small business workflows to help you run and grow your business. Supports a majority of the tools you already use. You approve every step that touches money or customers. Install and then ask Claude to help you get onboarded.

Add Small Business in Claude (opens in new tab)

Notion

Auto-connect

Connect your Notion workspace to search, update, and power workflows across tools

Add Notion in Claude (opens in new tab)

monday.com

Auto-connect

monday.com project management & CRM for projects, tasks, portfolios, boards, workflows, milestones, dependencies, forms, dashboards, cross-project portfolio status, and critical paths.

Add monday.com in Claude (opens in new tab)

Stripe

Payment processing and financial infrastructure tools

Add Stripe in Claude (opens in new tab)

Google Drive

Search, read, and upload files instantly

Add Google Drive in Claude (opens in new tab)

Microsoft 365

Access SharePoint, OneDrive, Outlook, and Teams directly in Claude

Add Microsoft 365 in Claude (opens in new tab)