Tripadvisor

Find your perfect hotel based on Tripadvisor reviews

Add to Claude
(opens in new tab)

This server provides tools to query the Tripadvisor hotels data, with functions to search for hotels in an area and to retrieve hotel details, photos, reviews, review ratings, availability, pricing, and nearby points of interest. It should be invoked for user queries involving hotel research, comparison, rating checks, or gathering contextual data about a hotel's surroundings (e.g., attractions, amenities). The tools operate on specific Tripadvisor location or hotel IDs; follow-up requests should re-use these identifiers to refine results accurately. The model must handle edge cases like ambiguous location names (e.g., "Springfield") by seeking clarification before executing a search. This tool's primary function is to ground accommodation planning in factual, real-time data along with opinions from other travelers.

Tools

  • compare_hotels
  • hotel_details
  • search_hotels

Only use plugins from developers you trust. Anthropic does not control which tools developers make available and cannot verify that they will work as intended or that they won’t change.

View all plugins

Booking.com

Find hotels, homes and more

By Booking BV

Add Booking.com in Claude (opens in new tab)

Expedia

Plan travel: search flights and hotels with real-time prices and maps

By Expedia Group

Add Expedia in Claude (opens in new tab)

Kiwi.com

Search flights in Claude

By Kiwi.com

Add Kiwi.com in Claude (opens in new tab)

AccuWeather®

Hyper-local forecasts & alerts

By AccuWeather Inc.

Add AccuWeather® in Claude (opens in new tab)

lastminute.com

Search, compare and book flights, dynamic packages (flight + hotel) and hotels across global airlines and hotel suppliers.

By lastminute.com

Add lastminute.com in Claude (opens in new tab)

SlickTrip

Search flights, hotels and seats, then get alerted the moment a price drops.

By SlickTrip

Add SlickTrip in Claude (opens in new tab)