Triple Whale

Analyze your real-time data across every channel

Add to Claude
(opens in new tab)

Connect Claude to Triple Whale and ask questions about your business across every channel in plain language. Pull KPIs, compare channels, break down performance, and understand what changed and what's driving results, all without writing SQL or switching dashboards. Every answer is grounded in your Triple Whale data and scoped to your store, timezone, and currency, so Claude works from the same source of truth your team already trusts.

Tools

  • explain-metric-change
  • find-sql-examples
  • get-available-tables
  • get-date-range
  • get-shop-info
  • get-summary-kpis
  • get-table-schemas
  • pixel-attribution
  • run-sql
  • search-knowledge-base

Only use plugins from developers you trust. Anthropic does not control which tools developers make available and cannot verify that they will work as intended or that they won’t change.

View all plugins

Shopify

Build, manage, and analyze your Shopify store

By Shopify

Add Shopify in Claude (opens in new tab)

Shopping by Supraise

Shop Amazon, Walmart, Target, Best Buy and more in one place: compare prices, find gifts, and pay on Supraise.

By Supraise

Add Shopping by Supraise in Claude (opens in new tab)

Subtotal: For Shoppers

Link your retail accounts, ask about your own purchases at Walmart, Target, Amazon and more, and choose which brands receive them.

By Subtotal, Inc.

Add Subtotal: For Shoppers in Claude (opens in new tab)

Zillow

Search homes, rentals, neighborhoods, and affordability

By Zillow Inc.

Add Zillow in Claude (opens in new tab)

Merch Maker

Turn an idea into merch

By Merch Maker

Add Merch Maker in Claude (opens in new tab)

Squarespace

Find a domain name for your next idea, and run your Squarespace store's orders, products and customers, all from Claude.

By Squarespace

Add Squarespace in Claude (opens in new tab)