Trivago

Use trivago's powerful metasearch to find your ideal hotel and compare prices from multiple providers.

Add to Claude
(opens in new tab)

The trivago MCP server lets users search for hotels and other accommodations by travel dates and location, from countries and cities to specific venues, landmarks, or other points of interest. Using the details provided, it returns tailored hotel options with prices from multiple booking sites, plus photos, key accommodation details, and helpful links to learn more. In simple terms, it gives AI assistants an efficient way to help users find the right stay at the right price.

Tools

  • trivago-accommodation-radius-search
  • trivago-accommodation-search
  • trivago-destination-price-trends

Only use plugins from developers you trust. Anthropic does not control which tools developers make available and cannot verify that they will work as intended or that they won’t change.

View all plugins

Booking.com

Find hotels, homes and more

By Booking BV

Add Booking.com in Claude (opens in new tab)

Expedia

Plan travel: search flights and hotels with real-time prices and maps

By Expedia Group

Add Expedia in Claude (opens in new tab)

Kiwi.com

Search flights in Claude

By Kiwi.com

Add Kiwi.com in Claude (opens in new tab)

AccuWeather®

Hyper-local forecasts & alerts

By AccuWeather Inc.

Add AccuWeather® in Claude (opens in new tab)

lastminute.com

Search, compare and book flights, dynamic packages (flight + hotel) and hotels across global airlines and hotel suppliers.

By lastminute.com

Add lastminute.com in Claude (opens in new tab)

SlickTrip

Search flights, hotels and seats, then get alerted the moment a price drops.

By SlickTrip

Add SlickTrip in Claude (opens in new tab)