TrueGradient Planning Analysis

TrueGradient Planning Analysis — five skills that make Claude answer demand, supply and inventory questions from final, approved TrueGradient data only: forecast lookup with uncertainty intervals, accuracy and bias measurement, forecast-risk ranking, forecast-family change comparison, and supply/inventory analysis covering stock position, coverage, stockout timing, reorder plans and excess. Requires the TrueGradient connector, published in Claude's connector directory.

Add to Claude
(opens in new tab)

What’s included

  • TruegradientConnects to mcp-server.truegradient.ai

  • truegradient-forecast-accuracyMeasure TrueGradient forecast accuracy, bias, or error trend over past months — accuracy percentages computed as 1 − WMAPE, whether the forecast systematically over- or under-forecasts, and which prod…
  • truegradient-forecast-changeCompare two TrueGradient forecast families within one experiment and report exactly what changed — for example the frozen baseline versus the current operational forecast, the model output versus a pl…
  • truegradient-forecast-lookupLook up the final forecast, actual sales, or forecast uncertainty interval for a specific product, SKU, variant, category, brand, channel, customer, region, or time period from TrueGradient demand pla…
  • truegradient-forecast-riskRank which products, SKUs, variants, categories, brands, channels or regions carry the most forecast risk in TrueGradient, combining the stored accuracy, bias, volume-contribution and trust_zone colum…
  • truegradient-supply-inventoryAnswer supply and inventory questions from TrueGradient inventory-optimization data — stock on hand, total inventory, days of cover, stockout timing, reorder plans, points and quantities, safety stock…
View all plugins

Small Business

Pre-built small business workflows to help you run and grow your business. Supports a majority of the tools you already use. You approve every step that touches money or customers. Install and then ask Claude to help you get onboarded.

Add Small Business in Claude (opens in new tab)

Notion

Auto-connect

Connect your Notion workspace to search, update, and power workflows across tools

Add Notion in Claude (opens in new tab)

Supabase

Auto-connect

Manage databases, authentication, and storage

Add Supabase in Claude (opens in new tab)

Cloudflare

Build websites and applications, and manage your Cloudflare account

Add Cloudflare in Claude (opens in new tab)

Airtable

Bring your structured data to Claude

Add Airtable in Claude (opens in new tab)

Lovable

Auto-connect

Build, iterate, inspect, and deploy Lovable apps

Add Lovable in Claude (opens in new tab)