Trussi AI
Bring your Trussi roofing CRM into Claude - find projects and customers, track pipeline and schedules, pull dashboards and reports, and log updates without leaving the chat.
Add to Claude (opens in new tab)Trussi AI connects your Trussi roofing CRM to Claude so your team can run the business in plain language.
Ask about your work:
- Find and open projects and customers, with full job detail (status, quotes, files, measurements)
- Check your sales pipeline, dashboard, and leaderboard
- Pull month-by-month revenue, AR/collections, and marketing-channel performance
- See calendar, labor, and delivery schedules for any day or date range
- Review profit analysis, worksheets (signed value / collected / balance due), and insurance supplements
- Read project and per-user activity timelines, and run your saved reports
Take action (with your permissions):
- Add comments, create calendar events and quotes, and move projects through the pipeline
Built for security:
- OAuth 2.0 sign-in with PKCE - Claude only sees data your account already allows
- Every request is account-scoped and capability-checked, exactly like the Trussi app
- Read and write are separate scopes you approve when connecting
Scoped automatically by role and branch, so reps, production, and owners each see the right data.
Tools
- trussi_create_calendar_event
- trussi_create_comment
- trussi_create_quote
- trussi_get_activity
- trussi_get_collections
- trussi_get_dashboard
- trussi_get_leaderboard
- trussi_get_marketing_channels
- trussi_get_pipeline
- trussi_get_profit_analysis
- trussi_get_project
- trussi_get_project_worksheets
- trussi_get_revenue_trend
- trussi_list_calendar_events
- trussi_list_company_documents
- trussi_list_customers
- trussi_list_dead_lead_reasons
- trussi_list_job_catalog
- trussi_list_locations
- trussi_list_production_orders
- trussi_list_project_activity
- trussi_list_project_comments
- trussi_list_project_files
- trussi_list_project_supplements
Only use plugins from developers you trust. Anthropic does not control which tools developers make available and cannot verify that they will work as intended or that they won’t change.