Trustfull

Bring Trustfull fraud intelligence and risk assessments into Claude.

Add to Claude
(opens in new tab)

Trustfull is a fraud intelligence platform that helps organizations detect and investigate fraud using signals from phone numbers, email addresses and IP addresses.

Fraud teams use this intelligence across account creation, account takeover, payments, merchant risk and ongoing investigations.

The Trustfull connector brings this intelligence into Claude. Users can retrieve risk signals and reason codes, investigate multiple identifiers together, and ask Claude to analyze and explain the findings.

Where a custom risk model is configured, Claude can retrieve its rules and apply them to Trustfull results, providing a clear assessment of the risk and which rules were triggered.

Tools

  • get_product_fields_catalog
  • get_reason_codes_catalog
  • score_email
  • score_ip
  • score_phone

Only use plugins from developers you trust. Anthropic does not control which tools developers make available and cannot verify that they will work as intended or that they won’t change.

View all plugins

Picsart Media Studio

Turn your clips and photos into finished videos

By PicsArt, Inc.

Add Picsart Media Studio in Claude (opens in new tab)

Zillow

Search homes, rentals, neighborhoods, and affordability

By Zillow Inc.

Add Zillow in Claude (opens in new tab)

Bling MCP

Access and manage your Bling directly in Claude.

By Bling

Add Bling MCP in Claude (opens in new tab)

Copilot Money

Your money, organized.

By Copilot Money

Add Copilot Money in Claude (opens in new tab)

Yelp

Discover and connect with local services, restaurants, and nearby businesses

By Yelp Inc.

Add Yelp in Claude (opens in new tab)

Samsara

Ask Claude about your fleet and get answers from live Samsara data

By Samsara

Add Samsara in Claude (opens in new tab)