Tseha.io

Your coding standards, live in Claude

Add to Claude
(opens in new tab)

Tseha is the authoritative source of truth for your organization's development standards - delivered directly to Claude so generated code matches how your team actually builds.

Instead of guessing component names, props, or design values from training data, Claude queries Tseha for live, organization-specific information before writing any code.

What Tseha provides:

• Components - the full list of UI components in your design system, with import paths and usage context, plus complete per-component specs (props, variants, examples, anti-patterns).

• Design tokens - colors, typography, spacing, radius, and shadows, so styling uses your real theme values instead of hardcoded ones.

• Development standards - your organization's coding conventions, project structure, and framework-specific rules.

• Package definitions - which component packages are assigned to a project, so imports always come from approved sources.

• Component updates - breaking changes and migration guidance between package versions.

Tseha is read-only and scoped per project. Connect it, sign in, and Claude automatically pulls your standards, components, and tokens whenever it helps with design or front-end work - keeping AI-generated code consistent with your system.

Tools

  • get_component
  • get_component_updates
  • get_standards
  • get_style
  • get_style_tokens
  • list_components
  • list_packages
  • list_projects
  • search_components

Only use plugins from developers you trust. Anthropic does not control which tools developers make available and cannot verify that they will work as intended or that they won’t change.

View all plugins

Vercel

Auto-connect

Analyze, debug, and manage projects and deployments

By Vercel

Add Vercel in Claude (opens in new tab)

Context7

Up-to-date docs for LLMs and AI code editors

By Context7

Add Context7 in Claude (opens in new tab)

Microsoft Learn

Search trusted Microsoft docs to power your development

By Microsoft

Add Microsoft Learn in Claude (opens in new tab)

Atlassian

Auto-connect

Search, read and update Jira, Confluence, Bitbucket, Loom and other Atlassian apps with your existing Atlassian permissions.

By Atlassian

Add Atlassian in Claude (opens in new tab)

Supabase

Auto-connect

Manage databases, authentication, and storage

By Supabase

Add Supabase in Claude (opens in new tab)

Linear

Auto-connect

Manage issues, projects & team workflows in Linear

By Linear (Linear Orbit, Inc.)

Add Linear in Claude (opens in new tab)