Tumblr Posts Skills - Automations.app

14 practical Agent Skills for writing, formatting, tagging, planning and reviewing Tumblr posts, media, reblogs, community discussions and queue-ready editorial calendars.

Add to Claude
(opens in new tab)

What’s included

  • tumblr-accessibility-reviewReview Tumblr text and media for accessible structure, alt text, transcripts, contextual tags and applicable mature-content labels.
  • tumblr-blog-post-briefPlan a Tumblr-specific post around one audience, creative purpose, blog identity, format, community context and evidence.
  • tumblr-campaign-announcementWrite Tumblr-native launch posts, product announcements, creator drops and clearly disclosed commercial offers.
  • tumblr-community-conversationDraft useful community prompts, discussion starters and responses to authorized Tumblr asks with respectful boundaries.
  • tumblr-correction-reviewDraft accurate Tumblr corrections, clarification posts and community notices with transparent attribution, dates and next actions.
  • tumblr-editorial-calendarPlan an achievable Tumblr publishing calendar, distinguish regular queue slots from fixed-time scheduling and preserve draft states.
View all plugins

Canva

Auto-connect

Search, create, autofill, and export Canva designs

Add Canva in Claude (opens in new tab)

Notion

Auto-connect

Connect your Notion workspace to search, update, and power workflows across tools

Add Notion in Claude (opens in new tab)

Figma

Auto-connect

Generate diagrams and better code from Figma context

Add Figma in Claude (opens in new tab)

Frontend Design

Frontend design skill for UI/UX implementation

Add Frontend Design in Claude (opens in new tab)

vidIQ

Research and create for YouTube, Instagram & TikTok

Add vidIQ in Claude (opens in new tab)

Granola

Auto-connect

The AI notepad for meetings, now in Claude. Ask about your notes, transcripts and meeting context.

Add Granola in Claude (opens in new tab)