Turbooffice

Work your real estate deals in TurboOffice from Claude: offers, contracts, documents, tasks and what each deal still needs. Its tools read and change your deals, and can email your clients and teammates. Sending paper for signatures, voiding paper that is out for signatures, ending an offer and recording a contract wait for your approval.

Add to Claude
(opens in new tab)

What’s included

  • TurboofficeConnects to turbooffice.ai

  • accountIn TurboOffice, your own account, not a deal: the plan, the trial and what it costs, who pays for it, what is limited, the setup still open (association forms such as GAR, a license, the AI assistant)…
  • agreement-termsIn TurboOffice, a deal's pricing and its agreement's period: move a listing or a buy deal to another pricing plan, adjust its commission or a fee, extend or shorten the listing or engagement period, o…
  • cmaIn TurboOffice, a CMA — pricing a home from the sales around it — "run a CMA on 117 Terrace Dr", "what should we list the Loridans house at?"
  • contractIn TurboOffice, an offer that already exists, ours or theirs, and everything done to it after: a change to its terms whatever the request calls it — "move closing on the Brooks contract to Aug 19", "d…
  • dealIn TurboOffice, the deal itself, its clients or its photos: archive a deal or take it out of the archive, move it between stages, under contract too, change a listing's list price, add, reorder, capti…
  • formsIn TurboOffice, a form from the brokerage's library that no other skill composes — a disclosure, an addendum, a repair request, a touring or agency agreement, the brokerage's own form — the paper a de…
View all plugins

Small Business

Pre-built small business workflows to help you run and grow your business. Supports a majority of the tools you already use. You approve every step that touches money or customers. Install and then ask Claude to help you get onboarded.

Add Small Business in Claude (opens in new tab)

HubSpot

Auto-connect

CRM context for every answer, insight, and action

Add HubSpot in Claude (opens in new tab)

ClickUp

Auto-connect

Project management & collaboration for teams & agents

Add ClickUp in Claude (opens in new tab)

monday.com

Auto-connect

monday.com project management & CRM for projects, tasks, portfolios, boards, workflows, milestones, dependencies, forms, dashboards, cross-project portfolio status, and critical paths.

Add monday.com in Claude (opens in new tab)

Microsoft 365

Access SharePoint, OneDrive, Outlook, and Teams directly in Claude

Add Microsoft 365 in Claude (opens in new tab)

Slack

Auto-connect

Send messages, create canvases, and fetch Slack data

Add Slack in Claude (opens in new tab)