Turf

Self-hosted, autonomous infrastructure-as-code tool, built on OpenTofu. Plan, apply and destroy your Terraform-compatible configurations from Claude Code. By default Claude applies a low-risk plan itself and asks you before any other plan or a destroy; your AGENTS.md or CLAUDE.md can change that. Needs Node 18+ on macOS or Linux, and nothing else: the first start downloads Turf, and the engine starts on demand.

Add to Claude
(opens in new tab)

What’s included

  • TurfRuns on your computer

  • destroyTear down all infrastructure a configuration directory manages, with Turf. Runs only when the user types /turf:destroy.
  • guideA hands-on walkthrough of Turf on real examples, one use case at a time. Runs only when the user types /turf:guide.
  • upDeploy or update the infrastructure in a configuration directory with Turf. Runs only when the user types /turf:up.
View all plugins

Supabase

Auto-connect

Manage databases, authentication, and storage

Add Supabase in Claude (opens in new tab)

Vercel

Auto-connect

Analyze, debug, and manage projects and deployments

Add Vercel in Claude (opens in new tab)

Cloudflare

Build websites and applications, and manage your Cloudflare account

Add Cloudflare in Claude (opens in new tab)

Netlify

Create, deploy, manage, and secure websites on Netlify.

Add Netlify in Claude (opens in new tab)

Superpowers

Core skills library for Claude Code: TDD, debugging, collaboration patterns, and proven techniques

Add Superpowers in Claude (opens in new tab)

Playwright

Browser automation and end-to-end testing MCP server by Microsoft. Enables Claude to interact with web pages, take screenshots, fill forms, click elements, and perform automated browser testing workflows.

Add Playwright in Claude (opens in new tab)