Turkish Airlines

Search flights, plan trips, and manage bookings

Add to Claude
(opens in new tab)

The official Turkish Airlines MCP App. Search and compare flights, check live status, look up booking details and baggage allowance, browse city guides, and discover promotions — all directly inside Claude.

Tools

  • flight-status
  • flight-status-by-route
  • search_flights
  • search_inbound_flights
  • get_city_guide
  • get_airline_promotions
  • get_booking_details
  • get_booking_baggage_allowance

Only use plugins from developers you trust. Anthropic does not control which tools developers make available and cannot verify that they will work as intended or that they won’t change.

View all plugins

Booking.com

Find hotels, homes and more

Add Booking.com in Claude (opens in new tab)

Expedia

Plan travel: search flights and hotels with real-time prices and maps

Add Expedia in Claude (opens in new tab)

Kiwi.com

Search flights in Claude

Add Kiwi.com in Claude (opens in new tab)

AccuWeather®

Hyper-local forecasts & alerts

Add AccuWeather® in Claude (opens in new tab)

lastminute.com

Search, compare and book flights, dynamic packages (flight + hotel) and hotels across global airlines and hotel suppliers.

Add lastminute.com in Claude (opens in new tab)

SlickTrip

Search flights, hotels and seats, then get alerted the moment a price drops.

Add SlickTrip in Claude (opens in new tab)