Turo

Search Turo car rentals

Add to Claude
(opens in new tab)

Search Turo's inventory with Claude to find any car you want, wherever you want it, from a vibrant community of trusted hosts.

Whether you need an SUV for Tahoe or a convertible for the coast, just describe your plans and get tailored recommendations in seconds to ensure you find the perfect vehicle for your trip.

Tools

  • search_vehicles

Only use plugins from developers you trust. Anthropic does not control which tools developers make available and cannot verify that they will work as intended or that they won’t change.

View all plugins

Booking.com

Find hotels, homes and more

By Booking BV

Add Booking.com in Claude (opens in new tab)

Expedia

Plan travel: search flights and hotels with real-time prices and maps

By Expedia Group

Add Expedia in Claude (opens in new tab)

Kiwi.com

Search flights in Claude

By Kiwi.com

Add Kiwi.com in Claude (opens in new tab)

AccuWeather®

Hyper-local forecasts & alerts

By AccuWeather Inc.

Add AccuWeather® in Claude (opens in new tab)

lastminute.com

Search, compare and book flights, dynamic packages (flight + hotel) and hotels across global airlines and hotel suppliers.

By lastminute.com

Add lastminute.com in Claude (opens in new tab)

SlickTrip

Search flights, hotels and seats, then get alerted the moment a price drops.

By SlickTrip

Add SlickTrip in Claude (opens in new tab)