Turquoise

Query Turquoise's proprietary healthcare pricing data

Add to Claude
(opens in new tab)

Connect Turquoise to Claude to explore Turquoise Health's healthcare pricing data. You can search across healthcare entities, explore how they relate to each other, and analyze in-network rates across service categories. Useful for benchmarking reimbursement rates, sizing markets, understanding what a payer pays in a given geography, or comparing rates across providers and plans.

Tools

  • explore_knowledge_graph
  • analyze_medical_rates
  • analyze_drug_rates
  • analyze_professional_rates
  • analyze_lab_rates
  • analyze_devices_rates

Only use plugins from developers you trust. Anthropic does not control which tools developers make available and cannot verify that they will work as intended or that they won’t change.

View all plugins

PubMed

Search biomedical literature from PubMed

By Anthropic

Add PubMed in Claude (opens in new tab)

athletedata

Connect Garmin, WHOOP, Oura, Apple Health and 40+ apps so Claude can analyse your training, sleep and HRV and send workouts straight to your watch.

By HealthspanOS AG

Add athletedata in Claude (opens in new tab)

Clinical Trials

Access ClinicalTrials.gov data

By Anthropic

Add Clinical Trials in Claude (opens in new tab)

OpenAlex

Search 250M+ research papers, citations and authors

By OurResearch

Add OpenAlex in Claude (opens in new tab)

Hevy

Hevy is a mobile app for tracking gym workouts. Analyse your workouts, build programs and save them to Hevy.

By Hevy Studios S.L.

Add Hevy in Claude (opens in new tab)

bioRxiv

Access bioRxiv and medRxiv preprint data

By Anthropic

Add bioRxiv in Claude (opens in new tab)