Twelve Data

Real-time prices, 100+ technical indicators, and fundamentals for stocks, forex, crypto, and ETFs — ask in plain English, no API knowledge needed.

Add to Claude
(opens in new tab)

Twelve Data gives Claude instant access to global financial market data through a single, AI-powered interface. Describe what you need in plain English and the connector automatically selects the right endpoint, builds the parameters, and returns clean results.

What you can do:

- Get real-time and historical OHLCV prices for stocks, forex pairs, cryptocurrencies, ETFs, commodities, and bonds across 50+ global exchanges

- Calculate 100+ technical indicators: RSI, MACD, Bollinger Bands, EMA, SMA, ATR, Stochastic, Ichimoku, SuperTrend, VWAP, and more

- Access company fundamentals: income statements, balance sheets, cash flow, earnings history, analyst ratings, insider transactions, and key executives

- Monitor earnings calendars, IPO calendars, dividends, splits, and market movers

- Search and filter instruments by exchange, type, or country

Getting started:

A free API key is available at twelvedata.com. Paid plans unlock higher rate limits, real-time data, and premium datasets including extended fundamentals and global exchange coverage.

Twelve Data is used by thousands of developers, quant researchers, and financial professionals worldwide.

Tools

  • auth_status
  • currency_conversion
  • get_analyst_data
  • get_api_usage
  • get_company_info
  • get_company_news
  • get_dividends
  • get_earliest_timestamp
  • get_earnings
  • get_etf_data
  • get_financials
  • get_ipo_calendar
  • get_market_cap
  • get_market_movers
  • get_market_state
  • get_mutual_fund_data
  • get_price
  • get_quote
  • get_reference_data
  • get_regulatory_data
  • get_splits
  • get_statistics
  • get_technical_indicator
  • get_time_series

Only use plugins from developers you trust. Anthropic does not control which tools developers make available and cannot verify that they will work as intended or that they won’t change.

View all plugins

Stripe

Payment processing and financial infrastructure tools

By Stripe

Add Stripe in Claude (opens in new tab)

Retiring January 2027. Send QuickBooks invoices, estimates, payment links; get reports, bills, customers, leads, payroll, benchmarks and loans. Move to Intuit QuickBooks to keep working in Claude.

By Intuit QuickBooks

Add [Retiring] Intuit QuickBooks in Claude (opens in new tab)

Xero

Access your Xero financials from any conversation

By Xero Limited

Add Xero in Claude (opens in new tab)

Hostinger Connector

Manage your Hostinger services via Claude — deploy websites, launch eCommerce stores, configure domains and DNS, control VPS servers, run email marketing campaigns, and manage your subscriptions.

By Hostinger

Add Hostinger Connector in Claude (opens in new tab)

Interactive Brokers (IBKR)

Trade, invest, analyze, and manage global markets

By Interactive Brokers

Add Interactive Brokers (IBKR) in Claude (opens in new tab)

NetSuite

Connect Claude to NetSuite data for analysis & insights

By Oracle NetSuite

Add NetSuite in Claude (opens in new tab)