TwelveLabs
Anthropic verifiedTwelveLabs video AI integration. Index, search, and analyze videos using TwelveLabs' multimodal AI platform.
Other plugins
Frontend Design
Anthropic verifiedFrontend design skill for UI/UX implementation
Superpowers
Anthropic verifiedCore skills library for Claude Code: TDD, debugging, collaboration patterns, and proven techniques
Code Review
Anthropic verifiedAutomated code review for pull requests using multiple specialized agents with confidence-based scoring
Context7
Anthropic verifiedUpstash Context7 MCP server for up-to-date documentation lookup. Connects to Context7's hosted remote MCP server (https://mcp.context7.com/mcp) — no local Node.js or npx required — to pull version-specific documentation and code examples directly from source repositories into your LLM context. Authenticate with Context7 when prompted.
Code Simplifier
Anthropic verifiedAgent that simplifies and refines code for clarity, consistency, and maintainability while preserving functionality
Playwright
Anthropic verifiedBrowser automation and end-to-end testing MCP server by Microsoft. Enables Claude to interact with web pages, take screenshots, fill forms, click elements, and perform automated browser testing workflows.