Twilio

Find the right Twilio API for SMS, voice AI agents, email and OTP

Add to Claude
(opens in new tab)

Build SMS, voice, email and AI agent features with Twilio's docs and API specs, right inside Claude and Claude Code. Ask how to send SMS, WhatsApp, RCS or Twilio Email, make and receive calls, build voice AI agents, verify users with OTP, or register for A2P 10DLC and toll-free messaging, and Claude finds the right API, parameters and code samples across 1,800+ endpoints. Also covers Lookup, phone numbers, Flex, TaskRouter and Studio. No sign-in needed, and it only reads documentation.

Tools

  • twilio__search
  • twilio__retrieve

Only use plugins from developers you trust. Anthropic does not control which tools developers make available and cannot verify that they will work as intended or that they won’t change.

View all plugins

Vercel

Auto-connect

Analyze, debug, and manage projects and deployments

By Vercel

Add Vercel in Claude (opens in new tab)

Context7

Up-to-date docs for LLMs and AI code editors

By Context7

Add Context7 in Claude (opens in new tab)

Microsoft Learn

Search trusted Microsoft docs to power your development

By Microsoft

Add Microsoft Learn in Claude (opens in new tab)

Atlassian

Auto-connect

Search, read and update Jira, Confluence, Bitbucket, Loom and other Atlassian apps with your existing Atlassian permissions.

By Atlassian

Add Atlassian in Claude (opens in new tab)

Supabase

Auto-connect

Manage databases, authentication, and storage

By Supabase

Add Supabase in Claude (opens in new tab)

Linear

Auto-connect

Manage issues, projects & team workflows in Linear

By Linear (Linear Orbit, Inc.)

Add Linear in Claude (opens in new tab)