Twilio

Build on Twilio from Claude Code. Send SMS, WhatsApp, RCS and Twilio Email, make and receive calls, build voice AI agents, verify users with OTP, and get through A2P 10DLC and toll-free registration. Includes Twilio's skills and the Twilio docs MCP server.

  • Install in
  • Plugin source View source
  • Installs 1,776

Twilio Skills provide procedural knowledge for AI coding agents — which APIs to use, in what order, and what to avoid. Covers SMS, Voice, WhatsApp, Verify, SendGrid, Compliance, and 30+ products.

Other plugins

Frontend Design

Frontend design skill for UI/UX implementation

Superpowers

Core skills library for Claude Code: TDD, debugging, collaboration patterns, and proven techniques

Code Review

Automated code review for pull requests using multiple specialized agents with confidence-based scoring

Context7

Upstash Context7 MCP server for up-to-date documentation lookup. Connects to Context7's hosted remote MCP server (https://mcp.context7.com/mcp) — no local Node.js or npx required — to pull version-specific documentation and code examples directly from source repositories into your LLM context. Authenticate with Context7 when prompted.

Code Simplifier

Agent that simplifies and refines code for clarity, consistency, and maintainability while preserving functionality

Playwright

Browser automation and end-to-end testing MCP server by Microsoft. Enables Claude to interact with web pages, take screenshots, fill forms, click elements, and perform automated browser testing workflows.