Twinkle Hub

Government and parliamentary open data from seven jurisdictions — legislation, court rulings, parliamentary records, procurement — in one queryable interface, with source and licence on every result.

Add to Claude
(opens in new tab)

Official open data, made queryable. Public records are scattered across hundreds of agencies in inconsistent formats, often only as bulk downloads. We fetch, normalise and index them behind one consistent interface.

United States — Federal Register, Congress (bills, votes, members), SEC filings, Federal Reserve data, Census, federal spending, the US Code.

United Kingdom — Parliamentary bills, members, food hygiene ratings, national data catalogue.

Taiwan — Statute law with full amendment history and the legislature's stated reasoning for each change; court judgments, constitutional interpretations and precedents; parliamentary bills, interpellations, floor votes and attendance; full-text gazette search down to a single motion with its proposers and co-signers; procurement tenders and awards since 2015; real-estate transaction, pre-sale and rental registries.

Hong Kong — Legislative Council Hansard and bills, Monetary Authority data, spatial layers.

South Korea — Statutes and court precedents.

Japan and Singapore — National open data catalogues.

Every response states its source and licence. Content we generate ourselves is labelled and never presented as an official record.

Coverage is reported honestly: results carry the date range actually held, and when nothing matches we say the query found nothing within the collected range — rather than letting a user conclude the event never happened.

Data refreshes daily behind automated quality gates: if an upstream source breaks, returns an implausible row count, or changes structure, the pipeline stops rather than publish bad data.

Typical uses: legal and regulatory research, policy analysis, tracking what an elected representative has said and proposed, procurement and property research, fact-checking.

This is an independent service, not an official government one. For anything with legal effect, the originating agency's published document governs.

Tools

  • discover_tools
  • execute_tool
  • inspect_tool

Only use plugins from developers you trust. Anthropic does not control which tools developers make available and cannot verify that they will work as intended or that they won’t change.

View all plugins

Google Cloud BigQuery

BigQuery: Advanced analytical insights for agents

By Google

Add Google Cloud BigQuery in Claude (opens in new tab)

Notion

Auto-connect

Connect your Notion workspace to search, update, and power workflows across tools

By Notion

Add Notion in Claude (opens in new tab)

Supabase

Auto-connect

Manage databases, authentication, and storage

By Supabase

Add Supabase in Claude (opens in new tab)

Airtable

Bring your structured data to Claude

By Airtable

Add Airtable in Claude (opens in new tab)

Cloudflare

Build websites and applications, and manage your Cloudflare account

By Cloudflare

Add Cloudflare in Claude (opens in new tab)

Lovable

Auto-connect

Build, iterate, inspect, and deploy Lovable apps

By Lovable

Add Lovable in Claude (opens in new tab)