TwinMind

AI notes & Memory

Add to Claude
(opens in new tab)

TwinMind is your AI meeting memory. It automatically captures and transcribes your meetings, then makes everything searchable and retrievable directly from Claude.

With the TwinMind connector, Claude can:

Search your meeting notes and summaries — ask "What did we decide about the Q4 launch?" and get answers grounded in your actual conversations

Retrieve tasks and action items — surface what was assigned to you across all your meetings

Pull full meeting context — fetch complete summaries and transcripts so Claude can draft follow-ups, recap decisions, or prepare you for your next call

Unlike reactive AI tools, TwinMind builds a persistent memory of your work conversations, so Claude always has the context of what was said, decided, and promised — without you re-explaining anything.

Works with your existing TwinMind account.

Tools

  • fetch
  • search
  • summary_search
  • todo_search

Only use plugins from developers you trust. Anthropic does not control which tools developers make available and cannot verify that they will work as intended or that they won’t change.

View all plugins

Wispr Flow

Auto-connect

Your meetings, notes, and tasks from Wispr Flow — now native context for Claude.

By Wispr Flow

Add Wispr Flow in Claude (opens in new tab)

Notion

Auto-connect

Connect your Notion workspace to search, update, and power workflows across tools

By Notion

Add Notion in Claude (opens in new tab)

Atlassian

Auto-connect

Search, read and update Jira, Confluence, Bitbucket, Loom and other Atlassian apps with your existing Atlassian permissions.

By Atlassian

Add Atlassian in Claude (opens in new tab)

HubSpot

Auto-connect

CRM context for every answer, insight, and action

By HubSpot

Add HubSpot in Claude (opens in new tab)

Linear

Auto-connect

Manage issues, projects & team workflows in Linear

By Linear (Linear Orbit, Inc.)

Add Linear in Claude (opens in new tab)

Granola

Auto-connect

The AI notepad for meetings, now in Claude. Ask about your notes, transcripts and meeting context.

By Granola

Add Granola in Claude (opens in new tab)