Type

Bring your team's context, tools, and work to Claude

Add to Claude
(opens in new tab)

Type is a shared workspace where teams build on each other's AI work. Connect Claude to your team's conversations, documents, skills, and business tools so you can move from understanding the work to getting it done.

Search discussions and catch up on decisions with links to the original threads. Bring together data from connected tools for campaign analysis and weekly business reviews. Create and update shared documents, build apps and dashboards, and set up recurring workflows in your Type workspace.

Your work stays organized in Spaces and Channels, where your team can find it and build on it. Access follows the Type organization you select during sign-in and your existing permissions.

Tools

  • type_apps_checkout
  • type_apps_deploy_development
  • type_apps_get_access
  • type_apps_get_build
  • type_apps_get_publish_approval
  • type_apps_list
  • type_apps_logs
  • type_apps_prepare
  • type_apps_publish
  • type_apps_publish_first
  • type_apps_resolve
  • type_apps_resolve_session
  • type_apps_save_source
  • type_apps_scaffold
  • type_apps_set_access
  • type_apps_share
  • type_auth_status
  • type_automations_history
  • type_automations_status
  • type_automations_test
  • type_channels_archive
  • type_channels_create
  • type_channels_list
  • type_channels_merge

Only use plugins from developers you trust. Anthropic does not control which tools developers make available and cannot verify that they will work as intended or that they won’t change.

View all plugins

Notion

Auto-connect

Connect your Notion workspace to search, update, and power workflows across tools

Add Notion in Claude (opens in new tab)

HubSpot

Auto-connect

CRM context for every answer, insight, and action

Add HubSpot in Claude (opens in new tab)

Small Business

Pre-built small business workflows to help you run and grow your business. Supports a majority of the tools you already use. You approve every step that touches money or customers. Install and then ask Claude to help you get onboarded.

Add Small Business in Claude (opens in new tab)

Wispr Flow

Auto-connect

Your meetings, notes, and tasks from Wispr Flow — now native context for Claude.

Add Wispr Flow in Claude (opens in new tab)

Atlassian

Auto-connect

Search, read and update Jira, Confluence, Bitbucket, Loom and other Atlassian apps with your existing Atlassian permissions.

Add Atlassian in Claude (opens in new tab)

Supabase

Auto-connect

Manage databases, authentication, and storage

Add Supabase in Claude (opens in new tab)