Typefully - Social Media Scheduler

Social media scheduler for great writing on X (Twitter), LinkedIn, Substack, Threads, Bluesky, and Mastodon.

Add to Claude
(opens in new tab)

Typefully is the social media scheduler top creators and brands use to write, schedule, and publish tweets, threads, and posts across X (Twitter), LinkedIn, Substack, Threads, Bluesky, and Mastodon.

Connect once and Claude can manage every social media account in your Typefully workspace.

Ask Claude to:

• Draft tweets, threads, and posts, then cross-post them on each platform

• Turn ideas, docs, voice notes, and meeting transcripts into drafts

• Schedule posts at your best times, or publish right away

• Plan your week ahead on your content calendar

• Collaborate with your team: add, reply to, and resolve comments on drafts

Every draft lands in Typefully with a realistic preview of exactly how it will look live, ready for you to review, polish, and publish. Nothing goes live immediately unless you explicitly confirm it.

Purpose-built for founders building an audience, creators trying to post consistently, and marketers running brand accounts.

Tools

  • comments_add_comment_to_thread
  • comments_resolve_thread
  • create_comment
  • create_draft
  • create_engagement
  • create_media_upload
  • create_tag
  • delete_comment
  • delete_draft
  • delete_thread
  • edit_draft
  • engagements_detach_engagement
  • get_draft
  • get_engagement_parent
  • get_me
  • get_media_status
  • get_queue
  • get_queue_schedule
  • get_social_set_details
  • linkedin_resolve_linkedin_organization_from_url
  • list_comments
  • list_drafts
  • list_engagements
  • list_social_sets

Only use plugins from developers you trust. Anthropic does not control which tools developers make available and cannot verify that they will work as intended or that they won’t change.

View all plugins

OpusClip

Turn long videos into viral short clips

By Opusclip Inc.

Add OpusClip in Claude (opens in new tab)

Buffer

Plan, schedule and analyze your social media posts

By Buffer

Add Buffer in Claude (opens in new tab)

Google Drive

Search, read, and upload files instantly

By Google

Add Google Drive in Claude (opens in new tab)

Gmail

Draft replies, summarize threads, & search your inbox

By Google

Add Gmail in Claude (opens in new tab)

Google Calendar

Manage your schedule and coordinate meetings effortlessly

By Google

Add Google Calendar in Claude (opens in new tab)

Microsoft 365

Access SharePoint, OneDrive, Outlook, and Teams directly in Claude

By Anthropic

Add Microsoft 365 in Claude (opens in new tab)