TypeScript LSP

TypeScript/JavaScript language server for enhanced code intelligence

  • Install in
  • Plugin source View source
  • Installs 212,522

The TypeScript LSP plugin brings powerful language server capabilities to Claude Code for TypeScript and JavaScript development. It enables intelligent code navigation with go-to-definition, find references, and real-time error checking across your entire project.

This plugin supports all major TypeScript and JavaScript file types including .ts, .tsx, .js, .jsx, .mts, .cts, .mjs, and .cjs files. The language server integration provides the same code intelligence features you'd expect from a full IDE.

How to use: Once installed, the plugin automatically activates when working with TypeScript or JavaScript files. Ask Claude to "go to the definition of this function", "find all references to this variable", or "check for type errors in this file". The language server runs in the background providing real-time code analysis.

Other plugins

Frontend Design

Frontend design skill for UI/UX implementation

Superpowers

Core skills library for Claude Code: TDD, debugging, collaboration patterns, and proven techniques

Code Review

Automated code review for pull requests using multiple specialized agents with confidence-based scoring

Context7

Upstash Context7 MCP server for up-to-date documentation lookup. Connects to Context7's hosted remote MCP server (https://mcp.context7.com/mcp) — no local Node.js or npx required — to pull version-specific documentation and code examples directly from source repositories into your LLM context. Authenticate with Context7 when prompted.

Code Simplifier

Agent that simplifies and refines code for clarity, consistency, and maintainability while preserving functionality

Playwright

Browser automation and end-to-end testing MCP server by Microsoft. Enables Claude to interact with web pages, take screenshots, fill forms, click elements, and perform automated browser testing workflows.