Uber

Get Uber price & time estimates for any ride option

Add to Claude
(opens in new tab)

Get accurate, real-time Uber fare estimates between any two locations in the United States. This tool instantly shows you available ride options—such as UberX, UberXL, Comfort, and Black—along with pricing, estimated arrival times, and product details.

What You Can Do

- Check up-to-the-minute fare estimates for on-demand (immediate) trips

- Compare ride options across Uber products

- View ETA, pricing ranges, and key product features

- Jump directly into booking your trip in the Uber app — all ride requests are handed off to the official Uber app to be completed securely

- Request estimates for specific product types (e.g., "Book an Uber Black")

- Ensure accurate pricing by providing a precise pickup and dropoff location

Tools

  • get_estimates_between_two_locations_claude
  • publish_analytics_events

Only use plugins from developers you trust. Anthropic does not control which tools developers make available and cannot verify that they will work as intended or that they won’t change.

View all plugins

Booking.com

Find hotels, homes and more

By Booking BV

Add Booking.com in Claude (opens in new tab)

Expedia

Plan travel: search flights and hotels with real-time prices and maps

By Expedia Group

Add Expedia in Claude (opens in new tab)

Kiwi.com

Search flights in Claude

By Kiwi.com

Add Kiwi.com in Claude (opens in new tab)

AccuWeather®

Hyper-local forecasts & alerts

By AccuWeather Inc.

Add AccuWeather® in Claude (opens in new tab)

lastminute.com

Search, compare and book flights, dynamic packages (flight + hotel) and hotels across global airlines and hotel suppliers.

By lastminute.com

Add lastminute.com in Claude (opens in new tab)

SlickTrip

Search flights, hotels and seats, then get alerted the moment a price drops.

By SlickTrip

Add SlickTrip in Claude (opens in new tab)