Uber Eats

Explore restaurants and dishes

Add to Claude
(opens in new tab)

Get food delivery to your doorstep from thousands of amazing local and national restaurants. Search and browse restaurants and dishes near you to find the meal you crave.

Tools

  • search
  • publish_analytics

Only use plugins from developers you trust. Anthropic does not control which tools developers make available and cannot verify that they will work as intended or that they won’t change.

View all plugins

Zomato

Fast & easy online food ordering and delivery service

Add Zomato in Claude (opens in new tab)

Order by Cash App

Discover local food spots and order with a conversation

Add Order by Cash App in Claude (opens in new tab)

Domino's India

Discover, customise, and order your favourite Domino's meals—all without leaving the conversation.

Add Domino's India in Claude (opens in new tab)

Instacart

Groceries and more delivered as fast as 30 minutes

Add Instacart in Claude (opens in new tab)

Function Health

Lab test insights, health answers, nutrition plans

Add Function Health in Claude (opens in new tab)

Resy

Find and book restaurants instantly

Add Resy in Claude (opens in new tab)