Ubersuggest

Keyword research, competitor analysis, backlinks, site audits and AI search visibility — powered by Ubersuggest.

Add to Claude
(opens in new tab)

Ubersuggest brings SEO research directly into Claude. Ask questions in plain language and get real search data from the same dataset that powers ubersuggest.com — no dashboards, no exports.

What you can do:

• Keyword research — search volume, CPC, SEO and paid difficulty, related keyword suggestions, Google autocomplete ideas, search intent and content ideas.

• Domain analysis — traffic estimates, domain authority, ranking keywords (organic and paid), top pages, top countries and estimated traffic value.

• Competitor research — find organic competitors, compare keyword overlap and uncover the pages driving their traffic.

• Backlinks — backlink and referring-domain data, anchor texts, backlink overview metrics and backlink opportunities from competitors.

• SERP analysis — see who ranks for a keyword, with page-level metrics and estimated click distribution.

• Site audits — run a crawl of your site, track its progress and get the list of technical issues and affected URLs, plus PageSpeed performance audits.

• Projects and rank tracking — create projects, add tracked keywords and competitors, check ranking positions over time and review suggested SEO opportunities.

• AI Search Visibility — see how your brand appears in AI assistant answers, with per-prompt visibility reports.

Connect your Ubersuggest account to get started. Data access follows your Ubersuggest plan limits, and the connector never deletes projects or publishes anything on your behalf.

Tools

  • add_project_competitors
  • add_project_keywords
  • anchor_texts
  • auth_status
  • backlink_opportunity
  • backlinks
  • backlinks_overview
  • brand_config
  • brand_prompts
  • brand_visibility_overview
  • competitors
  • content_ideas
  • create_project
  • domain_keywords
  • domain_overview
  • domain_top_countries
  • domain_top_pages
  • estimate_serp_clicks
  • get_project
  • google_suggestions
  • keyword_metrics
  • keyword_overview
  • keyword_suggestions
  • linking_domains

Only use plugins from developers you trust. Anthropic does not control which tools developers make available and cannot verify that they will work as intended or that they won’t change.

View all plugins

Shopify

Build, manage, and analyze your Shopify store

Add Shopify in Claude (opens in new tab)

HubSpot

Auto-connect

CRM context for every answer, insight, and action

Add HubSpot in Claude (opens in new tab)

Firecrawl

Search and extract web data

Add Firecrawl in Claude (opens in new tab)

Schedule posts, analyze, and manage social media with AI

Add Metricool Social Media Management in Claude (opens in new tab)

Windsor.ai

Instagram, Meta Ads, Google Ads, Google Analytics, Google Search Console, Google Business Profile, YouTube, TikTok, LinkedIn & 350+ sources. Report on them and manage ads and posts.

Add Windsor.ai in Claude (opens in new tab)

Playwright

Browser automation and end-to-end testing MCP server by Microsoft. Enables Claude to interact with web pages, take screenshots, fill forms, click elements, and perform automated browser testing workflows.

Add Playwright in Claude (opens in new tab)