Udemy Business

Search and explore skill-building resources

Add to Claude
(opens in new tab)

Udemy Business MCP brings our comprehensive AI-powered skills development platform directly into your AI tools. Employees discover and access expertly curated courses via personalized search and recommendations. This enables just-in-time learning in the flow of work with enterprise-grade security and scalability.

Tools

  • search_courses
  • search_learning_paths
  • search_lectures
  • search_labs
  • get_course_curriculum

Only use plugins from developers you trust. Anthropic does not control which tools developers make available and cannot verify that they will work as intended or that they won’t change.

View all plugins

Coursera

Transform your prompts into active skill-building

By Coursera

Add Coursera in Claude (opens in new tab)

Articulate

Build interactive training right from Claude

By Articulate

Add Articulate in Claude (opens in new tab)

Brisk Teaching

Turn your ideas into interactive student activities, standards-aligned materials, and teaching resources

By Brisk Teaching

Add Brisk Teaching in Claude (opens in new tab)

ClickFunnels

Connect Claude to ClickFunnels to view, create, and update your funnels, contacts, courses, and store data.

By ClickFunnels

Add ClickFunnels in Claude (opens in new tab)

O’Reilly

Discover O'Reilly's expert learning content

By O’Reilly Media

Add O’Reilly in Claude (opens in new tab)

DataCamp

DataCamp catalog and team admin for your AI assistant

By DataCamp

Add DataCamp in Claude (opens in new tab)