UGC Video Ads Skills - Automations.app

17 practical skills for authentic user-generated content (UGC) video ads, creator briefs, first-three-second hooks, scripts, product demonstrations, testimonials, vertical 9:16 production, captions, editing, creative variants, testing, measurement, localization and compliance. Instruction-only; no built-in publishing, recording, or media generation.

Add to Claude
(opens in new tab)

What’s included

  • ugc-attribution-testingBuild a measurement plan for UGC video ad experiments with clear metrics, attribution windows, conversion definitions and honest causal limits.
  • ugc-caption-overlaysWrite caption and text-overlay plans for UGC video ads, including readable subtitles, accessibility, disclosure visibility and synchronized proof.
  • ugc-compliance-qaReview a UGC video ad script, storyboard, footage or edit for truthful claims, endorsements, disclosure, user consent, policy-fit and production readiness.
  • ugc-creative-variantsDesign controlled UGC ad variations for hooks, creative angles, proof, CTA, length or format while preserving production feasibility and experimental clarity.
  • ugc-creator-briefPrepare a clear UGC creator production brief including deliverables, proof, talking points, filming instructions, review and usage rights without contacting or booking creators.
  • ugc-creator-scriptPlan or draft conversational UGC video ad scripts using a supplied product brief, authentic creator voice, timed beats, evidence and a clear CTA.
View all plugins

Canva

Auto-connect

Search, create, autofill, and export Canva designs

Add Canva in Claude (opens in new tab)

Figma

Auto-connect

Generate diagrams and better code from Figma context

Add Figma in Claude (opens in new tab)

Frontend Design

Frontend design skill for UI/UX implementation

Add Frontend Design in Claude (opens in new tab)

vidIQ

Research and create for YouTube, Instagram & TikTok

Add vidIQ in Claude (opens in new tab)

Schedule posts, analyze, and manage social media with AI

Add Metricool Social Media Management in Claude (opens in new tab)

Adobe

Design, combine, and edit with Adobe pro tools

Add Adobe in Claude (opens in new tab)