UI Theme Designer

General plugin for coding agents working with the UI theme designer SAP Help pages and the SAP Design System — including SAP Fiori design tokens.

  • Install in
  • Plugin sourceView source
  • Installs614

Plugin for coding agents working with UI theme designer. Bundles two skills: how-to and conceptual answers about UI theme designer on BTP, and questions about the SAP Design System and SAP Fiori design tokens — theme parameters and component-level parameter usage in UI5, UI5 Web Components, and Fundamental Styles.

Other plugins

Frontend Design

Frontend design skill for UI/UX implementation

Superpowers

Core skills library for Claude Code: TDD, debugging, collaboration patterns, and proven techniques

Code Review

Automated code review for pull requests using multiple specialized agents with confidence-based scoring

Context7

Upstash Context7 MCP server for up-to-date documentation lookup. Connects to Context7's hosted remote MCP server (https://mcp.context7.com/mcp) — no local Node.js or npx required — to pull version-specific documentation and code examples directly from source repositories into your LLM context. Authenticate with Context7 when prompted.

Code Simplifier

Agent that simplifies and refines code for clarity, consistency, and maintainability while preserving functionality

Playwright

Browser automation and end-to-end testing MCP server by Microsoft. Enables Claude to interact with web pages, take screenshots, fill forms, click elements, and perform automated browser testing workflows.