UI5

SAPUI5 / OpenUI5 plugin for coding agents. Creates and validates UI5 projects, accesses API documentation, runs UI5 linter, retrieves development guidelines and best practices for UI5 development.

  • Install in
  • Plugin source View source
  • Installs 1,853

SAPUI5 / OpenUI5 plugin for Claude. Create and validate UI5 projects, access API documentation, run UI5 linter, get development guidelines and best practices for UI5 development.

Other plugins

Frontend Design

Frontend design skill for UI/UX implementation

Superpowers

Core skills library for Claude Code: TDD, debugging, collaboration patterns, and proven techniques

Code Review

Automated code review for pull requests using multiple specialized agents with confidence-based scoring

Context7

Upstash Context7 MCP server for up-to-date documentation lookup. Connects to Context7's hosted remote MCP server (https://mcp.context7.com/mcp) — no local Node.js or npx required — to pull version-specific documentation and code examples directly from source repositories into your LLM context. Authenticate with Context7 when prompted.

Code Simplifier

Agent that simplifies and refines code for clarity, consistency, and maintainability while preserving functionality

Playwright

Browser automation and end-to-end testing MCP server by Microsoft. Enables Claude to interact with web pages, take screenshots, fill forms, click elements, and perform automated browser testing workflows.