UI5 Modernization

A comprehensive plugin providing a complete toolkit for modernizing SAPUI5/OpenUI5 applications.

  • Install in
  • Plugin source View source
  • Installs 381

A complete toolkit for modernizing SAPUI5 and OpenUI5 applications. The plugin provides a structured five-phase workflow that upgrades your UI5 app to manifest version 2.0.0 with a minimum framework version of 1.136.0 — covering test infrastructure, manifest and component configuration, module system globals, deprecated API replacements, and CSP compliance. Each phase commits separately for easy rollback, and a final report documents any issues requiring manual attention.

Includes 19 specialized fix skills that target specific UI5 linter rule categories: global namespace elimination (/fix-js-globals, /fix-xml-globals), deprecated control replacement (/fix-deprecated-controls), module dependency resolution (/fix-cyclic-deps, /fix-pseudo-modules), manifest and component modernization (/fix-manifest-json, /fix-component-async), CSP compliance (/fix-csp-compliance), bootstrap parameter updates (/fix-bootstrap-params), and more. Each skill uses the UI5 linter for both detection and verification.

Supports three verification modes — full autonomous (automated build/test with up to three self-remediation retries), half autonomous (build/test with user decision points), and manual (summary-only for external verification). Optionally integrates Chrome DevTools MCP for automated browser testing.

How to use: Run /modernize-ui5-app to launch the full end-to-end modernization workflow across all five phases. For targeted fixes, invoke individual skills like /fix-deprecated-controls, /fix-js-globals, /fix-csp-compliance, or /modernize-test-starter. Use /modernize-flp-sandbox to modernize FLP Sandbox configurations separately. Requires a UI5 project with ui5.yaml and a clean git working directory.

Other plugins

Frontend Design

Frontend design skill for UI/UX implementation

Superpowers

Core skills library for Claude Code: TDD, debugging, collaboration patterns, and proven techniques

Code Review

Automated code review for pull requests using multiple specialized agents with confidence-based scoring

Context7

Upstash Context7 MCP server for up-to-date documentation lookup. Connects to Context7's hosted remote MCP server (https://mcp.context7.com/mcp) — no local Node.js or npx required — to pull version-specific documentation and code examples directly from source repositories into your LLM context. Authenticate with Context7 when prompted.

Code Simplifier

Agent that simplifies and refines code for clarity, consistency, and maintainability while preserving functionality

Playwright

Browser automation and end-to-end testing MCP server by Microsoft. Enables Claude to interact with web pages, take screenshots, fill forms, click elements, and perform automated browser testing workflows.