UI5 TypeScript Conversion

SAPUI5 / OpenUI5 plugin for coding agents. Converts JavaScript-based UI5 projects to TypeScript.

  • Install in
  • Plugin source View source
  • Installs 2,089

SAPUI5 / OpenUI5 plugin for Claude. Convert JavaScript based UI5 projects to TypeScript.

Other plugins

Frontend Design

Frontend design skill for UI/UX implementation

Superpowers

Core skills library for Claude Code: TDD, debugging, collaboration patterns, and proven techniques

Code Review

Automated code review for pull requests using multiple specialized agents with confidence-based scoring

Context7

Upstash Context7 MCP server for up-to-date documentation lookup. Connects to Context7's hosted remote MCP server (https://mcp.context7.com/mcp) — no local Node.js or npx required — to pull version-specific documentation and code examples directly from source repositories into your LLM context. Authenticate with Context7 when prompted.

Code Simplifier

Agent that simplifies and refines code for clarity, consistency, and maintainability while preserving functionality

Playwright

Browser automation and end-to-end testing MCP server by Microsoft. Enables Claude to interact with web pages, take screenshots, fill forms, click elements, and perform automated browser testing workflows.