UKG Anywhere

UKG Anywhere for Claude — Bring your HR and workforce data into Claude via the UKG MCP server. Skills: UKG Directory (employee directory, employment details, work location, and org charts), Time Off & Accruals (balances, time-off requests, and accrual history), Employee Pay Statement (pay statements, earnings, deductions, and taxes), and Search Documents (answers from your company's policies and published documents). To purchase UKG Anywhere, UKG customer administrators can request purchase

Add to Claude
(opens in new tab)

What’s included

  • employee-pay-statement-skillShows the signed-in employee's pay statements in UKG: the latest or last N statements, pay for a month, quarter, year, or date range, and totals. Explains earnings, deductions, taxes, taxable wages, r…
  • search-documents-skillAnswers questions about the user's own company policies, procedures and workplace guidance in UKG — leave and PTO rules, benefits, holidays, expenses, travel, onboarding, IT how-to and anything else t…
  • time-off-skillRequests time off and answers leave questions in UKG: submit PTO, vacation, or sick requests, check balances and request status, and review how leave was earned or used. Use for any request to take or…
  • ukg-directory-skillAnswers read-only UKG directory questions: who someone is, their employment details, work location, work email, and who reports to whom, including team rosters and org charts. Use for questions about…
View all plugins

Small Business

Pre-built small business workflows to help you run and grow your business. Supports a majority of the tools you already use. You approve every step that touches money or customers. Install and then ask Claude to help you get onboarded.

Add Small Business in Claude (opens in new tab)

HubSpot

Auto-connect

CRM context for every answer, insight, and action

Add HubSpot in Claude (opens in new tab)

monday.com

Auto-connect

monday.com project management & CRM for projects, tasks, portfolios, boards, workflows, milestones, dependencies, forms, dashboards, cross-project portfolio status, and critical paths.

Add monday.com in Claude (opens in new tab)

Stripe

Payment processing and financial infrastructure tools

Add Stripe in Claude (opens in new tab)

Atlassian

Auto-connect

Search, read and update Jira, Confluence, Bitbucket, Loom and other Atlassian apps with your existing Atlassian permissions.

Add Atlassian in Claude (opens in new tab)

Shopify

Build, manage, and analyze your Shopify store

Add Shopify in Claude (opens in new tab)