UKG Bryte

Bring your UKG HR and workforce data into Claude: find people and org charts, check time-off balances, and request and track time off.

Add to Claude
(opens in new tab)

UKG Bryte brings your organization's UKG HR and workforce data into Claude, using your own UKG sign-in. Read: employee directory, employment details, work locations, work email, reporting lines, team rosters and org charts; time-off balances, accrual history and request status; for managers, team balances, requests and time-off schedules. Write: submit time-off requests, only after you confirm the details. You see only what your UKG permissions allow. UKG Bryte is in Beta Early Access: UKG customer administrators can apply for access.

Tools

  • run_read_tool
  • run_write_tool
  • search_tool

Only use plugins from developers you trust. Anthropic does not control which tools developers make available and cannot verify that they will work as intended or that they won’t change.

View all plugins

Wispr Flow

Auto-connect

Your meetings, notes, and tasks from Wispr Flow — now native context for Claude.

By Wispr Flow

Add Wispr Flow in Claude (opens in new tab)

Notion

Auto-connect

Connect your Notion workspace to search, update, and power workflows across tools

By Notion

Add Notion in Claude (opens in new tab)

Atlassian

Auto-connect

Search, read and update Jira, Confluence, Bitbucket, Loom and other Atlassian apps with your existing Atlassian permissions.

By Atlassian

Add Atlassian in Claude (opens in new tab)

HubSpot

Auto-connect

CRM context for every answer, insight, and action

By HubSpot

Add HubSpot in Claude (opens in new tab)

Linear

Auto-connect

Manage issues, projects & team workflows in Linear

By Linear (Linear Orbit, Inc.)

Add Linear in Claude (opens in new tab)

Granola

Auto-connect

The AI notepad for meetings, now in Claude. Ask about your notes, transcripts and meeting context.

By Granola

Add Granola in Claude (opens in new tab)