Ultipa

Manage Ultipa Cloud instances and run GQL graph queries, algorithms, backups, and metrics from Claude.

Add to Claude
(opens in new tab)

Model Context Protocol server for Ultipa Cloud and any self-managed Ultipa GQLDB instance. Provision and operate instances, run GQL queries and graph algorithms, manage backups and firewall rules, and view metrics and billing — all through natural language.

Tools

  • get_account
  • list_instances
  • list_deleted_instances
  • get_instance
  • get_instance_credentials
  • list_regions
  • list_instance_sizes
  • get_enterprise_status
  • get_operations_lock
  • get_trial_status
  • get_latest_version
  • create_instance
  • rename_instance
  • pause_instance
  • resume_instance
  • restart_instance
  • upgrade_version
  • delete_instance
  • reset_admin_password
  • set_log_level
  • wait_for_instance_status
  • get_live_metrics
  • get_metrics_history
  • get_instance_logs

Only use plugins from developers you trust. Anthropic does not control which tools developers make available and cannot verify that they will work as intended or that they won’t change.

View all plugins

Google Drive

Search, read, and upload files instantly

By Google

Add Google Drive in Claude (opens in new tab)

Gmail

Draft replies, summarize threads, & search your inbox

By Google

Add Gmail in Claude (opens in new tab)

Google Calendar

Manage your schedule and coordinate meetings effortlessly

By Google

Add Google Calendar in Claude (opens in new tab)

Microsoft 365

Access SharePoint, OneDrive, Outlook, and Teams directly in Claude

By Anthropic

Add Microsoft 365 in Claude (opens in new tab)

Canva

Auto-connect

Search, create, autofill, and export Canva designs

By Canva

Add Canva in Claude (opens in new tab)

Slack

Auto-connect

Send messages, create canvases, and fetch Slack data

By Slack

Add Slack in Claude (opens in new tab)