Ultralytics YOLO

Agent skills for Ultralytics YOLO and Platform: model selection, dataset annotation, training, tuning, inference, export, and deployment through the Platform web UI, the Python package, and the yolo and ul CLIs.

Add to Claude
(opens in new tab)

What’s included

  • platform-cliUse when operating Ultralytics Platform from a terminal, script, or app code with the ul cloud CLI (ul cloud RESOURCE OPERATION key=value), the Python SDK (PyPI package ultralytics-platform, ultralyti…
  • yoloUse for ANY task involving Ultralytics Platform, the ultralytics Python package, yolo CLI, YOLO model weights (.pt), dataset annotation, training, validation, prediction, tracking, export, deployment,…
  • yolo-datasetsUse when uploading, annotating, building, converting, analyzing, or debugging datasets in Ultralytics Platform or local YOLO — Platform dataset management, Smart and Batch Annotation with Ultralytics…
  • yolo-exportUse when exporting or deploying Ultralytics YOLO models in Platform or code — the Platform Export tab and yolo export/model.export() for ONNX, TensorRT, CoreML, Core AI, OpenVINO, LiteRT, NCNN, ExecuT…
  • yolo-inferenceUse when testing, running, or deploying Ultralytics YOLO inference in Platform or code on images, video, webcams, or streams — Platform Predict and dedicated endpoints, model.predict()/yolo predict, R…
  • yolo-modelsUse when choosing or comparing Ultralytics models in Platform or code — picking a model family (YOLO26/YOLO11/YOLOv8, YOLO-World, YOLOE, SAM/SAM2/FastSAM, RT-DETR, YOLO-NAS), size (n/s/m/l/x), task va…
  • yolo-trainingUse when training, fine-tuning, or validating Ultralytics YOLO models in Platform, cloud GPUs, or local code — model.train(), yolo train/val, remote metric streaming, epochs, batch, imgsz, devices, au…
  • yolo-tuningUse when improving or comparing Ultralytics YOLO models in Platform or code, or running hyperparameter search/autotraining — Platform experiment comparison, the systematic improvement playbook, model.…
View all plugins

Superpowers

Core skills library for Claude Code: TDD, debugging, collaboration patterns, and proven techniques

Add Superpowers in Claude (opens in new tab)

Supabase

Auto-connect

Manage databases, authentication, and storage

Add Supabase in Claude (opens in new tab)

Cloudflare

Build websites and applications, and manage your Cloudflare account

Add Cloudflare in Claude (opens in new tab)

Notion

Auto-connect

Connect your Notion workspace to search, update, and power workflows across tools

Add Notion in Claude (opens in new tab)

Atlassian

Auto-connect

Search, read and update Jira, Confluence, Bitbucket, Loom and other Atlassian apps with your existing Atlassian permissions.

Add Atlassian in Claude (opens in new tab)

Linear

Auto-connect

Manage issues, projects & team workflows in Linear

Add Linear in Claude (opens in new tab)