Unblocked

Bring full context to every agent and AI tools

Add to Claude
(opens in new tab)

Unblocked is the context layer for agentic software development. It reasons across your code, conversations, issues, docs, product, and production systems so agents can complete work correctly with less human intervention.

Coding agents know the code. They do not know why it was written that way, which of two conflicting docs is current, what a ticket decided, or what production is doing right now. Unblocked gives them that organizational understanding by connecting the context scattered across your code, messaging platforms, issue trackers, documentation, and product and production data, reconciling conflicts between sources, and enforcing the permissions you already set in each tool.

One MCP server replaces a dozen. Context is ranked, compressed, and assembled server-side before it reaches the agent, so the agent reasons over higher-quality input. The result: reliable code that reflects how your team actually builds software, generated with fewer tokens and less back-and-forth.

Works with Claude Code, Cursor, Windsurf, GitHub Copilot, and Codex over MCP, or through the Unblocked CLI and API. Connects to GitHub, GitLab, Slack, Microsoft Teams, Jira, Linear, Confluence, Notion, Google Drive, Sentry, Datadog, and more.

Tools

  • context_research
  • context_get_urls

Only use plugins from developers you trust. Anthropic does not control which tools developers make available and cannot verify that they will work as intended or that they won’t change.

View all plugins

Supabase

Auto-connect

Manage databases, authentication, and storage

By Supabase

Add Supabase in Claude (opens in new tab)

Vercel

Auto-connect

Analyze, debug, and manage projects and deployments

By Vercel

Add Vercel in Claude (opens in new tab)

Atlassian

Auto-connect

Search, read and update Jira, Confluence, Bitbucket, Loom and other Atlassian apps with your existing Atlassian permissions.

By Atlassian

Add Atlassian in Claude (opens in new tab)

Linear

Auto-connect

Manage issues, projects & team workflows in Linear

By Linear (Linear Orbit, Inc.)

Add Linear in Claude (opens in new tab)

Context7

Up-to-date docs for LLMs and AI code editors

By Context7

Add Context7 in Claude (opens in new tab)

ClickUp

Auto-connect

Project management & collaboration for teams & agents

By ClickUp

Add ClickUp in Claude (opens in new tab)