Unbounce Landing Page Builder

Author and manage Unbounce landing pages through Unbounce MCP.

Add to Claude
(opens in new tab)

What’s included

  • UnbounceConnects to mcp.unbounce.com

  • mcp-ai-builder-authoringHow to build or edit an Unbounce AI Builder v1 page through Unbounce MCP — get_ai_builder_catalog, create_ai_builder_page, get_ai_builder_document, edit_ai_builder_page, create_ai_builder_variant for…
  • mcp-feedbackRecord a user's feedback about the Unbounce MCP tools — a bug, praise, a feature request, confusion, or anything else — straight to the team via the submit_feedback tool, with no copy/paste. Use when…
  • mcp-modernizeRewrite an imported (absolutely-positioned) Unbounce Classic page variant as clean responsive HTML through Unbounce MCP. Use when the user asks to modernize a page, make a page responsive, get rid of…
  • mcp-page-authoringBest practices for authoring a Classic Unbounce landing page from HTML/CSS/JS through Unbounce MCP — create_page_from_html, create_variant_from_html, and update_variant_from_html. Use when the user as…
View all plugins

Figma

Auto-connect

Generate diagrams and better code from Figma context

Add Figma in Claude (opens in new tab)

Design

Accelerate design workflows — critique, design system management, UX writing, accessibility audits, research synthesis, and dev handoff. From exploration to pixel-perfect specs.

Add Design in Claude (opens in new tab)

Playwright

Browser automation and end-to-end testing MCP server by Microsoft. Enables Claude to interact with web pages, take screenshots, fill forms, click elements, and perform automated browser testing workflows.

Add Playwright in Claude (opens in new tab)

Lovable

Auto-connect

Build, iterate, inspect, and deploy Lovable apps

Add Lovable in Claude (opens in new tab)

Canva

Auto-connect

Search, create, autofill, and export Canva designs

Add Canva in Claude (opens in new tab)

Superpowers

Core skills library for Claude Code: TDD, debugging, collaboration patterns, and proven techniques

Add Superpowers in Claude (opens in new tab)