Unify

Find, enrich, and sequence prospects from 40+ data sources.

Add to Claude
(opens in new tab)

Connect Unify to Claude to run your outbound end to end: build target lists, enrich contacts with verified emails and phone numbers, draft personalized sequences, and sync it all back to your CRM. Then ask what's working: reply rates by sequence, rep activity, and conversion. Try asking "Find champions from my customer accounts who recently started new roles, get their verified emails and mobile numbers, and draft a sequence," or "Show me the breakdown of tasks completed by reps over the last 30 days." Unify searches 1.1B+ people and 65M+ companies across 40+ data providers. Find, enrich, and sequence prospects in one chat.

Tools

  • answer_question
  • cancel_agent
  • complete_task
  • create_object
  • create_object_attribute
  • create_object_attribute_option
  • create_object_record
  • create_sequence_enrollment
  • create_task
  • delete_object
  • delete_object_attribute
  • delete_object_attribute_option
  • delete_object_record
  • delete_sequence
  • delete_sequence_enrollment
  • delete_task
  • find_unique_object_record
  • get_me
  • get_object
  • get_object_attribute
  • get_object_attribute_option
  • get_object_record
  • get_sequence_enrollment
  • list_agent_runs

Only use plugins from developers you trust. Anthropic does not control which tools developers make available and cannot verify that they will work as intended or that they won’t change.

View all plugins

HubSpot

Auto-connect

CRM context for every answer, insight, and action

By HubSpot

Add HubSpot in Claude (opens in new tab)

ClickUp

Auto-connect

Project management & collaboration for teams & agents

By ClickUp

Add ClickUp in Claude (opens in new tab)

monday.com

Auto-connect

monday.com project management & CRM for projects, tasks, portfolios, boards, workflows, milestones, dependencies, forms, dashboards, cross-project portfolio status, and critical paths.

By monday.com

Add monday.com in Claude (opens in new tab)

Apollo.io

Auto-connect

Find leads by hiring and funding signals, enrich contacts, and manage outreach sequences

By Apollo.io

Add Apollo.io in Claude (opens in new tab)

Gmail

Draft replies, summarize threads, & search your inbox

By Google

Add Gmail in Claude (opens in new tab)

Microsoft 365

Access SharePoint, OneDrive, Outlook, and Teams directly in Claude

By Anthropic

Add Microsoft 365 in Claude (opens in new tab)