Unity

Unity's official plugin for Claude Code, with curated skills for game development, monetization, and performance optimization.

Unity's official plugin for Claude Code. It ships curated skills for game development, monetization, and performance optimization, covering UI (uGUI and UI Toolkit), 2D and tilemaps, in-app purchases, localization, multiplayer, and Shader Graph. Skills load automatically when you work on a Unity project in Claude Code.

Other plugins

Frontend Design

Frontend design skill for UI/UX implementation

Superpowers

Core skills library for Claude Code: TDD, debugging, collaboration patterns, and proven techniques

Code Review

Automated code review for pull requests using multiple specialized agents with confidence-based scoring

Context7

Upstash Context7 MCP server for up-to-date documentation lookup. Connects to Context7's hosted remote MCP server (https://mcp.context7.com/mcp) — no local Node.js or npx required — to pull version-specific documentation and code examples directly from source repositories into your LLM context. Authenticate with Context7 when prompted.

Code Simplifier

Agent that simplifies and refines code for clarity, consistency, and maintainability while preserving functionality

Playwright

Browser automation and end-to-end testing MCP server by Microsoft. Enables Claude to interact with web pages, take screenshots, fill forms, click elements, and perform automated browser testing workflows.