Unleash Feature Flags

Unleash feature management for Claude Code: skills for the full flag lifecycle — evaluate risk, create and wrap flags, plan rollouts, clean up stale flags, and migrate flags from GitLab — backed by the bundled Unleash MCP server.

Add to Claude
(opens in new tab)

What’s included

  • MCPRuns on your computer

  • featureopsManage feature flags with Unleash — evaluate whether a code change needs a flag, create flags with consistent naming, wrap code behind flags, plan progressive rollouts, and clean up stale flags. Use w…
  • migrate-gitlab-flagsMigrates a codebase from GitLab Feature Flags (the Unleash-compatible legacy API authenticated with UNLEASH-INSTANCEID) to a modern Unleash v8 server. Inventories flags and strategies, maps GitLab con…
View all plugins

Supabase

Auto-connect

Manage databases, authentication, and storage

Add Supabase in Claude (opens in new tab)

Superpowers

Core skills library for Claude Code: TDD, debugging, collaboration patterns, and proven techniques

Add Superpowers in Claude (opens in new tab)

Vercel

Auto-connect

Analyze, debug, and manage projects and deployments

Add Vercel in Claude (opens in new tab)

Cloudflare

Build websites and applications, and manage your Cloudflare account

Add Cloudflare in Claude (opens in new tab)

Playwright

Browser automation and end-to-end testing MCP server by Microsoft. Enables Claude to interact with web pages, take screenshots, fill forms, click elements, and perform automated browser testing workflows.

Add Playwright in Claude (opens in new tab)

Netlify

Create, deploy, manage, and secure websites on Netlify.

Add Netlify in Claude (opens in new tab)