Unpaid Intern

A free second brain for work. Turns your meeting transcripts, docs, tickets, and email into a morning briefing, meeting prep, status updates, and follow-ups with owners and dates, all in plain files you own. Guided setup, and it works with as much or as little as your company allows, from fully connected to chat only.

Add to Claude
(opens in new tab)

What’s included

  • unpaid-internUnpaid Intern runs a portable second brain for knowledge work: a plain-file workspace for projects, decisions, follow-ups, and meeting notes, plus optional live reads of mail, chat, calendar, tracker,…

  • /briefingThe day: what needs you, the calendar, what you are waiting on, prep for tomorrow
  • /broRe-explain the last answer like I got lost
  • /captureLog one commitment with owner, date, deliverable, and source
  • /closeDay log, live threads, unfinished work, first move next session
  • /connectConnect another work tool, pick up where setup left off, or fix one that won't connect
  • /debriefTurn a transcript or notes into decisions, follow-ups, a meeting row, and sources
View all plugins

Small Business

Pre-built small business workflows to help you run and grow your business. Supports a majority of the tools you already use. You approve every step that touches money or customers. Install and then ask Claude to help you get onboarded.

Add Small Business in Claude (opens in new tab)

ClickUp

Auto-connect

Project management & collaboration for teams & agents

Add ClickUp in Claude (opens in new tab)

Microsoft 365

Access SharePoint, OneDrive, Outlook, and Teams directly in Claude

Add Microsoft 365 in Claude (opens in new tab)

Slack

Auto-connect

Send messages, create canvases, and fetch Slack data

Add Slack in Claude (opens in new tab)

Notion

Auto-connect

Connect your Notion workspace to search, update, and power workflows across tools

Add Notion in Claude (opens in new tab)

Atlassian

Auto-connect

Search, read and update Jira, Confluence, Bitbucket, Loom and other Atlassian apps with your existing Atlassian permissions.

Add Atlassian in Claude (opens in new tab)