Unreal Engine Skills

Control Unreal Editor directly from Claude Code via MCP. Hundreds of tools exposed via Unreal's ToolsetRegistry across 30+ toolsets: actors, blueprints, materials, Niagara, Control Rigs, Sequencer, State Trees, widgets, Gameplay Ability System, automation testing, and more.

  • Install in
  • Plugin source View source
  • Installs 871

Control Unreal Editor directly from Claude Code through the Model Context Protocol. This plugin exposes hundreds of tools across 30+ toolsets via Unreal's ToolsetRegistry, letting you spawn actors, edit blueprints, author materials, build UI widgets, script Sequencer animations, configure Niagara VFX, set up Control Rigs, wire up Gameplay Ability System logic, run automation tests, and much more — all without leaving your terminal.

The plugin uses a three-step discover-and-dispatch workflow: it lists available toolsets, describes their schemas, then invokes tools with validated arguments. A SessionStart hook auto-detects Unreal projects (including engine source trees) and injects the right context so Claude defaults to UE conventions like UObject patterns, Slate UI, and UHT reflection. Built-in safety rules enforce save-before-and-after for bulk changes, serial execution to avoid game-thread deadlocks, and compilation wait guards.

How to use: Make sure the ModelContextProtocol and AllToolsets plugins are enabled in Unreal Editor, then start the MCP server with ModelContextProtocol.StartServer in the console. Once connected, ask Claude to work on your Unreal project naturally — for example: "Spawn a BP_Enemy at the player start location," "Create a new material instance from M_Base with roughness set to 0.3," "Add a Niagara emitter to the campfire actor," "Set up a montage in Sequencer for the intro cutscene," or "Run the automation tests for the inventory system." The plugin also supports project-specific Agent Skills that override defaults for custom studio workflows.

Other plugins

Frontend Design

Frontend design skill for UI/UX implementation

Superpowers

Core skills library for Claude Code: TDD, debugging, collaboration patterns, and proven techniques

Code Review

Automated code review for pull requests using multiple specialized agents with confidence-based scoring

Context7

Upstash Context7 MCP server for up-to-date documentation lookup. Connects to Context7's hosted remote MCP server (https://mcp.context7.com/mcp) — no local Node.js or npx required — to pull version-specific documentation and code examples directly from source repositories into your LLM context. Authenticate with Context7 when prompted.

Code Simplifier

Agent that simplifies and refines code for clarity, consistency, and maintainability while preserving functionality

Playwright

Browser automation and end-to-end testing MCP server by Microsoft. Enables Claude to interact with web pages, take screenshots, fill forms, click elements, and perform automated browser testing workflows.