Unsplash

Find and use free HD images

Add to Claude
(opens in new tab)

Find and use high-quality, free images from Unsplash. Your visual companion for creating websites, blog posts, presentations, and more.

Tools

  • add_asset_to_bookmarks
  • add_asset_to_collection
  • create_collection
  • create_collection_from_bookmarks
  • delete_asset_from_bookmarks
  • delete_asset_from_collection
  • delete_bookmarks
  • delete_collection
  • get_assets_from_collection
  • get_bookmarks
  • get_collection
  • get_current_user
  • get_featured_collections
  • get_related_collections
  • get_user_collections
  • search_by_image
  • search_collections
  • search_illustrations
  • search_photos
  • search_related
  • search_users
  • update_collection
  • upload_image_for_search

Only use plugins from developers you trust. Anthropic does not control which tools developers make available and cannot verify that they will work as intended or that they won’t change.

View all plugins

Canva

Auto-connect

Search, create, autofill, and export Canva designs

By Canva

Add Canva in Claude (opens in new tab)

Figma

Auto-connect

Generate diagrams and better code from Figma context

By Figma

Add Figma in Claude (opens in new tab)

vidIQ

Research and create for YouTube, Instagram & TikTok

By vidIQ

Add vidIQ in Claude (opens in new tab)

Adobe

Design, combine, and edit with Adobe pro tools

By Adobe Inc.

Add Adobe in Claude (opens in new tab)

Miro

Access and create new content on Miro boards

By Miro

Add Miro in Claude (opens in new tab)

HyperFrames by HeyGen

Edit videos, build motion effects, hooks and captions with Claude.

By HeyGen Technologies

Add HyperFrames by HeyGen in Claude (opens in new tab)