Unstructured Foundation

Connect sources and search processed documents with Unstructured Foundation. Provides MCP access to source setup, processing status, document search, and document retrieval.

Other plugins

Frontend Design

Frontend design skill for UI/UX implementation

Superpowers

Core skills library for Claude Code: TDD, debugging, collaboration patterns, and proven techniques

Code Review

Automated code review for pull requests using multiple specialized agents with confidence-based scoring

Context7

Upstash Context7 MCP server for up-to-date documentation lookup. Connects to Context7's hosted remote MCP server (https://mcp.context7.com/mcp) — no local Node.js or npx required — to pull version-specific documentation and code examples directly from source repositories into your LLM context. Authenticate with Context7 when prompted.

Code Simplifier

Agent that simplifies and refines code for clarity, consistency, and maintainability while preserving functionality

Playwright

Browser automation and end-to-end testing MCP server by Microsoft. Enables Claude to interact with web pages, take screenshots, fill forms, click elements, and perform automated browser testing workflows.