Unstructured Transform

Turn any document into AI-ready structured data

Add to Claude
(opens in new tab)

Unstructured Transform turns real-world documents into clean, structured, AI-ready data. Point it at a file — PDF, Word, PowerPoint, Excel, HTML, email, scanned images, and ~70 other formats — and it returns the content as Markdown, element-level JSON, HTML, or plain text that an agent can act on immediately.

Under the hood it runs a configurable pipeline: partition documents into structured elements (titles, paragraphs, tables, lists, images) with layout and page metadata; optionally enrich them with vision-language passes (image and table descriptions, table-to-HTML, named-entity recognition, generative OCR); chunk the content for retrieval; and generate embeddings for a vector store. It can also extract structured JSON from a document against a schema you provide — or draft that schema for you.

Work is submitted as an asynchronous job, and results are delivered out of band through a short-lived download link, so even large documents never overwhelm the conversation. Each request handles up to 10 files, 50 MB per file.

Common uses: feed specification PDFs into a coding task, ground answers in policy or contract documents, build a searchable Q&A corpus over enterprise files, pull structured fields from forms, invoices, or contracts against a JSON schema, or prepare large document sets for a RAG pipeline.

Requires a free Unstructured account. Learn more at docs.unstructured.io/transform.

Tools

  • check_job_status
  • get_job_results
  • request_file_upload_url
  • start_extraction_job
  • start_transform_job
  • suggest_extraction_schema_for_file

Only use plugins from developers you trust. Anthropic does not control which tools developers make available and cannot verify that they will work as intended or that they won’t change.

View all plugins

Google Drive

Search, read, and upload files instantly

By Google

Add Google Drive in Claude (opens in new tab)

Microsoft 365

Access SharePoint, OneDrive, Outlook, and Teams directly in Claude

By Anthropic

Add Microsoft 365 in Claude (opens in new tab)

Slack

Auto-connect

Send messages, create canvases, and fetch Slack data

By Slack

Add Slack in Claude (opens in new tab)

Notion

Auto-connect

Connect your Notion workspace to search, update, and power workflows across tools

By Notion

Add Notion in Claude (opens in new tab)

Atlassian

Auto-connect

Search, read and update Jira, Confluence, Bitbucket, Loom and other Atlassian apps with your existing Atlassian permissions.

By Atlassian

Add Atlassian in Claude (opens in new tab)

Linear

Auto-connect

Manage issues, projects & team workflows in Linear

By Linear (Linear Orbit, Inc.)

Add Linear in Claude (opens in new tab)