Unthread

Manage and automate your support tickets

Add to Claude
(opens in new tab)

Search conversations, monitor SLAs, and analyze support metrics directly from Claude. Make Unthread a native part of your AI workflow—a support intelligence layer that helps you stay on top of your helpdesk's performance.

Tools

  • get_current_user
  • list_conversations
  • get_conversation_by_id
  • get_time_series_analytics
  • list_custom_fields
  • get_custom_field

Only use plugins from developers you trust. Anthropic does not control which tools developers make available and cannot verify that they will work as intended or that they won’t change.

View all plugins

Atlassian

Auto-connect

Search, read and update Jira, Confluence, Bitbucket, Loom and other Atlassian apps with your existing Atlassian permissions.

By Atlassian

Add Atlassian in Claude (opens in new tab)

HubSpot

Auto-connect

CRM context for every answer, insight, and action

By HubSpot

Add HubSpot in Claude (opens in new tab)

Linear

Auto-connect

Manage issues, projects & team workflows in Linear

By Linear (Linear Orbit, Inc.)

Add Linear in Claude (opens in new tab)

Asana

Auto-connect

Connect to Asana to coordinate tasks, projects, and goals

By Asana

Add Asana in Claude (opens in new tab)

ClickUp

Auto-connect

Project management & collaboration for teams & agents

By ClickUp

Add ClickUp in Claude (opens in new tab)

monday.com

Auto-connect

monday.com project management & CRM for projects, tasks, portfolios, boards, workflows, milestones, dependencies, forms, dashboards, cross-project portfolio status, and critical paths.

By monday.com

Add monday.com in Claude (opens in new tab)