Unwrap

Search and analyze customer feedback

Add to Claude
(opens in new tab)

Search and analyze your customer feedback with Unwrap. Pull in customer feedback themes and anecdotes, filter by metadata and analyze trends with issues over time. Use your customers feedback to build data backed roadmaps, PRD's, and more!

Tools

  • list_views
  • get_started
  • list_feedback_integrations
  • search_segments
  • list_segment_field_values
  • discover_filter_schema
  • search_groups
  • search_actionable_groups
  • plot_chart
  • sample_feedback_entries
  • analyze_entry_text
  • classify_feedback_entries
  • search_documentation
  • read_documentation_article
  • leave_feedback
  • query_feedback_data
  • get_group_insights_playbook
  • prepare_group_build
  • confirm_group_build
  • get_group_build_status
  • query_support_iq
  • query_manual_qa
  • review_focus_area
  • find_focus_areas

Only use plugins from developers you trust. Anthropic does not control which tools developers make available and cannot verify that they will work as intended or that they won’t change.

View all plugins

PostHog

Auto-connect

Query, analyze, and manage your PostHog insights

By PostHog

Add PostHog in Claude (opens in new tab)

Amplitude

Auto-connect

Search, access, and get insights on your Amplitude data

By Amplitude

Add Amplitude in Claude (opens in new tab)

Mixpanel

Auto-connect

Analyze, query, and manage your Mixpanel data

By Mixpanel

Add Mixpanel in Claude (opens in new tab)

Pendo

Auto-connect

Connect to Pendo for product and user insights

By Pendo

Add Pendo in Claude (opens in new tab)

Fullstory

Product analytics with receipts. Build segments, compute metrics, and analyze conversions from your Fullstory behavioral data. Then pull the real sessions to back it up.

By Fullstory

Add Fullstory in Claude (opens in new tab)

Enterpret

Get answers from unified feedback of your customers.

By Enterpret Inc

Add Enterpret in Claude (opens in new tab)