Upbound

Skills for working with the Upbound Platform: control planes, spaces, realms, packages, and fleet-wide resource queries.

Add to Claude
(opens in new tab)

What’s included

upbound-hubQuery and mutate Upbound Hub, the central API for an Upbound Platform deployment, which gives one cross-fleet view of control planes, spaces, realms, types, packages, resources, identity providers, an…Skill
View all plugins

Supabase

Auto-connect

Manage databases, authentication, and storage

Add Supabase in Claude (opens in new tab)

Vercel

Auto-connect

Analyze, debug, and manage projects and deployments

Add Vercel in Claude (opens in new tab)

Netlify

Create, deploy, manage, and secure websites on Netlify.

Add Netlify in Claude (opens in new tab)

Cloudflare

Build websites and applications, and manage your Cloudflare account

Add Cloudflare in Claude (opens in new tab)

Datadog

Auto-connect

Debug and resolve issues using Datadog telemetry

Add Datadog in Claude (opens in new tab)

Atlassian

Auto-connect

Search, read and update Jira, Confluence, Bitbucket, Loom and other Atlassian apps with your existing Atlassian permissions.

Add Atlassian in Claude (opens in new tab)