UpHome Control

UpHome Control for Claude: ask about the buildings, apartments and controllers you manage in UpHome Admin. Read-only. For UpHome customers in the European Union.

Add to Claude
(opens in new tab)

What’s included

  • Uphome ControlConnects to ai.up.homes

  • controlHow to answer questions about UpHome projects, buildings, apartments, controllers, heating zones and meters with the UpHome Control connector, and how to connect it. Use whenever the user mentions UpH…

  • /project-healthWeekly health report for one UpHome project
View all plugins

Supabase

Auto-connect

Manage databases, authentication, and storage

Add Supabase in Claude (opens in new tab)

Vercel

Auto-connect

Analyze, debug, and manage projects and deployments

Add Vercel in Claude (opens in new tab)

Small Business

Pre-built small business workflows to help you run and grow your business. Supports a majority of the tools you already use. You approve every step that touches money or customers. Install and then ask Claude to help you get onboarded.

Add Small Business in Claude (opens in new tab)

Cloudflare

Build websites and applications, and manage your Cloudflare account

Add Cloudflare in Claude (opens in new tab)

Datadog

Auto-connect

Debug and resolve issues using Datadog telemetry

Add Datadog in Claude (opens in new tab)

Netlify

Create, deploy, manage, and secure websites on Netlify.

Add Netlify in Claude (opens in new tab)