Upwork

Post jobs, hire talent, or find work

Add to Claude
(opens in new tab)

Connect Claude directly to Upwork. Search and hire talent, post jobs, and manage contracts as a client, or find work, submit proposals, and track jobs as a freelancer. Claude handles the drafting and matching, while hiring, contracts, and payments stay on Upwork.

Tools

  • upwork__boost_profile
  • upwork__confirm_attachment_upload
  • upwork__confirm_draft
  • upwork__end_contract
  • upwork__find_freelancers
  • upwork__find_jobs
  • upwork__find_saved_jobs
  • upwork__get_account
  • upwork__get_agency
  • upwork__get_agency_dashboard
  • upwork__get_client_dashboard
  • upwork__get_client_financials
  • upwork__get_draft
  • upwork__get_freelancer_dashboard
  • upwork__get_freelancer_financials
  • upwork__get_job_posting
  • upwork__get_messages
  • upwork__get_profile
  • upwork__get_rate_insights
  • upwork__get_tool_help
  • upwork__get_upload_status
  • upwork__invite_freelancer
  • upwork__list_accounts
  • upwork__list_client_invitations

Only use plugins from developers you trust. Anthropic does not control which tools developers make available and cannot verify that they will work as intended or that they won’t change.

View all plugins

Gmail

Draft replies, summarize threads, & search your inbox

By Google

Add Gmail in Claude (opens in new tab)

Microsoft 365

Access SharePoint, OneDrive, Outlook, and Teams directly in Claude

By Anthropic

Add Microsoft 365 in Claude (opens in new tab)

Slack

Auto-connect

Send messages, create canvases, and fetch Slack data

By Slack

Add Slack in Claude (opens in new tab)

ClickUp

Auto-connect

Project management & collaboration for teams & agents

By ClickUp

Add ClickUp in Claude (opens in new tab)

Indeed

Search for jobs on Indeed

By Indeed

Add Indeed in Claude (opens in new tab)

Hostinger Connector

Manage your Hostinger services via Claude — deploy websites, launch eCommerce stores, configure domains and DNS, control VPS servers, run email marketing campaigns, and manage your subscriptions.

By Hostinger

Add Hostinger Connector in Claude (opens in new tab)