USAFacts Government Data Connector

Give Claude a better source for government data

Add to Claude
(opens in new tab)

Connect Claude to government data organized and maintained by USAFacts. Ask questions about the state of the nation and get answers centered in real data from dozens of federal sources like the Census Bureau, BLS, and Treasury, with added context to help Claude interpret and explain the numbers.

Start any prompt with "use usafacts" to use the connector. Then ask about topics like unemployment, housing, inflation, federal spending, and the national debt.

Not sure where to start? Try these prompts:

- What's the national debt, and how fast is it growing?

- How does unemployment in my state compare to the national rate?

- What's actually driving inflation right now... rent, groceries, or something else?

- Where does federal spending go, and which agencies spend the most?

- How is the population in my state changing?

We're starting with economic data and adding more government datasets over time. Learn more about this connector and see what data is currently available: https://usafacts.org/claude-connector/

Tools

  • call_source_tool
  • get_source
  • get_source_tools
  • list_sources

Only use plugins from developers you trust. Anthropic does not control which tools developers make available and cannot verify that they will work as intended or that they won’t change.

View all plugins

Notion

Auto-connect

Connect your Notion workspace to search, update, and power workflows across tools

By Notion

Add Notion in Claude (opens in new tab)

Wispr Flow

Auto-connect

Your meetings, notes, and tasks from Wispr Flow — now native context for Claude.

By Wispr Flow

Add Wispr Flow in Claude (opens in new tab)

Google Cloud BigQuery

BigQuery: Advanced analytical insights for agents

By Google

Add Google Cloud BigQuery in Claude (opens in new tab)

Atlassian

Auto-connect

Search, read and update Jira, Confluence, Bitbucket, Loom and other Atlassian apps with your existing Atlassian permissions.

By Atlassian

Add Atlassian in Claude (opens in new tab)

Supabase

Auto-connect

Manage databases, authentication, and storage

By Supabase

Add Supabase in Claude (opens in new tab)

HubSpot

Auto-connect

CRM context for every answer, insight, and action

By HubSpot

Add HubSpot in Claude (opens in new tab)