UserTesting

Real customer insight in your AI workflow.

Add to Claude
(opens in new tab)

Connect UserTesting to your AI workflow to build and launch tests, and access customer insights without leaving your tools. Use natural language to generate a test plan, configure and launch a test, and retrieve results from your AI chat interface. Built for designers, product managers, marketers, and researchers who need real customer understanding at AI speed.

Tools

  • ut___accounts
  • ut___audiences
  • ut___check_approval_status
  • ut___create_test
  • ut___launch_test
  • ut___test
  • ut___test_plan
  • ut___test_summary
  • ut___workspaces
  • x_amz_bedrock_agentcore_search

Only use plugins from developers you trust. Anthropic does not control which tools developers make available and cannot verify that they will work as intended or that they won’t change.

View all plugins

Notion

Auto-connect

Connect your Notion workspace to search, update, and power workflows across tools

By Notion

Add Notion in Claude (opens in new tab)

Wispr Flow

Auto-connect

Your meetings, notes, and tasks from Wispr Flow — now native context for Claude.

By Wispr Flow

Add Wispr Flow in Claude (opens in new tab)

Google Cloud BigQuery

BigQuery: Advanced analytical insights for agents

By Google

Add Google Cloud BigQuery in Claude (opens in new tab)

Atlassian

Auto-connect

Search, read and update Jira, Confluence, Bitbucket, Loom and other Atlassian apps with your existing Atlassian permissions.

By Atlassian

Add Atlassian in Claude (opens in new tab)

Supabase

Auto-connect

Manage databases, authentication, and storage

By Supabase

Add Supabase in Claude (opens in new tab)

HubSpot

Auto-connect

CRM context for every answer, insight, and action

By HubSpot

Add HubSpot in Claude (opens in new tab)