v0

Build Full-Stack Web Apps with AI

Add to Claude
(opens in new tab)

v0 MCP is Vercel's official MCP server for its AI app builder. Import designs, start and manage chats, send prompts, and get live previews of generated apps—all in one place.

Tools

  • createChat
  • getChat
  • getPreview
  • import-claude-design-from-url
  • listChats
  • listMessages
  • resolveTask
  • sendChatMessage

Only use plugins from developers you trust. Anthropic does not control which tools developers make available and cannot verify that they will work as intended or that they won’t change.

View all plugins

Figma

Auto-connect

Generate diagrams and better code from Figma context

By Figma

Add Figma in Claude (opens in new tab)

Lovable

Auto-connect

Build, iterate, inspect, and deploy Lovable apps

By Lovable

Add Lovable in Claude (opens in new tab)

Canva

Auto-connect

Search, create, autofill, and export Canva designs

By Canva

Add Canva in Claude (opens in new tab)

Supabase

Auto-connect

Manage databases, authentication, and storage

By Supabase

Add Supabase in Claude (opens in new tab)

Shopify

Build, manage, and analyze your Shopify store

By Shopify

Add Shopify in Claude (opens in new tab)

vidIQ

Research and create for YouTube, Instagram & TikTok

By vidIQ

Add vidIQ in Claude (opens in new tab)