Vaadin

Build Vaadin applications with current Vaadin documentation and Java API lookups, Vaadin Directory add-on search, and skills for project setup, Aura theming, visual design, form layouts, browserless UI tests, and reviewing code for workarounds where Vaadin already has an API. Checks theme usage automatically after styling edits.

Other plugins

Frontend Design

Frontend design skill for UI/UX implementation

Superpowers

Core skills library for Claude Code: TDD, debugging, collaboration patterns, and proven techniques

Code Review

Automated code review for pull requests using multiple specialized agents with confidence-based scoring

Context7

Upstash Context7 MCP server for up-to-date documentation lookup. Connects to Context7's hosted remote MCP server (https://mcp.context7.com/mcp) — no local Node.js or npx required — to pull version-specific documentation and code examples directly from source repositories into your LLM context. Authenticate with Context7 when prompted.

Code Simplifier

Agent that simplifies and refines code for clarity, consistency, and maintainability while preserving functionality

Playwright

Browser automation and end-to-end testing MCP server by Microsoft. Enables Claude to interact with web pages, take screenshots, fill forms, click elements, and perform automated browser testing workflows.