Vaadin Skills

Skills and tools for building high-quality Vaadin 25 applications with Java/Flow — theming, visual design, form layout, browserless UI testing, and reviewing code for workarounds where Vaadin already has an API. Includes the hosted Vaadin MCP server for current documentation and API lookup.

Add to Claude
(opens in new tab)

What’s included

  • VaadinConnects to mcp.vaadin.com

  • aura-themeGenerate and customize Vaadin Aura theme CSS configurations. Use when the user wants to create a new theme, adjust visual styles, customize a design system, pick colors, change typography, or configur…
  • vaadin-browserless-testingWrites browserless tests for Vaadin Flow (Java) applications: tests that verify use cases end to end inside the JVM, without a browser or a server, written so that a human can read the use case straig…
  • vaadin-form-layoutBuilds the visual structure and layout of a form, entity editor, or data-entry view in Vaadin Flow (Java) from any spec source — Figma URL, screenshot, text, or prompt — choosing the fields and compon…
  • vaadin-frontend-designGuide the agent on creating visually distinctive, polished Vaadin 25 interfaces that go beyond default theme styling. This skill should be used when the user asks to "make it look good", "improve the…
  • vaadin-usage-reviewReviews Vaadin code for custom workarounds where an official Vaadin API or component already exists, and reports them without editing anything. Use when asked to review, audit, or check whether Vaadin…
View all plugins

Figma

Auto-connect

Generate diagrams and better code from Figma context

Add Figma in Claude (opens in new tab)

Superpowers

Core skills library for Claude Code: TDD, debugging, collaboration patterns, and proven techniques

Add Superpowers in Claude (opens in new tab)

Supabase

Auto-connect

Manage databases, authentication, and storage

Add Supabase in Claude (opens in new tab)

Cloudflare

Build websites and applications, and manage your Cloudflare account

Add Cloudflare in Claude (opens in new tab)

Design

Accelerate design workflows — critique, design system management, UX writing, accessibility audits, research synthesis, and dev handoff. From exploration to pixel-perfect specs.

Add Design in Claude (opens in new tab)

Playwright

Browser automation and end-to-end testing MCP server by Microsoft. Enables Claude to interact with web pages, take screenshots, fill forms, click elements, and perform automated browser testing workflows.

Add Playwright in Claude (opens in new tab)