Vaisala Xweather

Access real-time, forecast, and historical weather.

Add to Claude
(opens in new tab)

Provides access to real-time, forecast, and historical weather intelligence for analysis and planning. Designed to support operational decisions outputs based on observed and forecast conditions.

Tools

  • xweather_get_aggregated_daily_weather_summaries
  • xweather_get_aggregated_weather_conditions
  • xweather_get_current_active_tropical_systems
  • xweather_get_current_active_weather_alerts
  • xweather_get_current_airquality
  • xweather_get_current_tropical_storms_near_location
  • xweather_get_current_weather
  • xweather_get_current_weather_impacts
  • xweather_get_daily_weather_summaries
  • xweather_get_forecast_airquality
  • xweather_get_forecast_hail_threats
  • xweather_get_forecast_precipitation_timing
  • xweather_get_forecast_weather
  • xweather_get_historical_hail
  • xweather_get_historical_lightning_strikes
  • xweather_get_historical_tropical_cyclones
  • xweather_get_raster_maps
  • xweather_get_roadweather
  • xweather_get_roadweather_routes
  • xweather_get_tropical_cyclone_detail
  • xweather_get_weather_conditions

Only use plugins from developers you trust. Anthropic does not control which tools developers make available and cannot verify that they will work as intended or that they won’t change.

View all plugins

Supabase

Auto-connect

Manage databases, authentication, and storage

Add Supabase in Claude (opens in new tab)

Cloudflare

Build websites and applications, and manage your Cloudflare account

Add Cloudflare in Claude (opens in new tab)

Notion

Auto-connect

Connect your Notion workspace to search, update, and power workflows across tools

Add Notion in Claude (opens in new tab)

Atlassian

Auto-connect

Search, read and update Jira, Confluence, Bitbucket, Loom and other Atlassian apps with your existing Atlassian permissions.

Add Atlassian in Claude (opens in new tab)

Superpowers

Core skills library for Claude Code: TDD, debugging, collaboration patterns, and proven techniques

Add Superpowers in Claude (opens in new tab)

Vercel

Auto-connect

Analyze, debug, and manage projects and deployments

Add Vercel in Claude (opens in new tab)