Validity Engage

Connects to Validity Engage to retrieve Inbox placement, Deliverability and Competitor Intelligence & Inspiration data

Add to Claude
(opens in new tab)

Connects to Validity Engage to retrieve Inbox placement, Deliverability and Competitor Intelligence & Inspiration data. Read-only; does not currently support Pre-send QA. Requires an authenticated Validity account (users sign in with their Litmus login). Data is pulled directly from Validity's API's and surfaced in Claude.

Tools

  • ask_ValidityEngage
  • engage_suggestions
  • get_user_profile
  • get_weekly_trends
  • show_email_preview

Only use plugins from developers you trust. Anthropic does not control which tools developers make available and cannot verify that they will work as intended or that they won’t change.

View all plugins

Notion

Auto-connect

Connect your Notion workspace to search, update, and power workflows across tools

By Notion

Add Notion in Claude (opens in new tab)

HubSpot

Auto-connect

CRM context for every answer, insight, and action

By HubSpot

Add HubSpot in Claude (opens in new tab)

Wispr Flow

Auto-connect

Your meetings, notes, and tasks from Wispr Flow — now native context for Claude.

By Wispr Flow

Add Wispr Flow in Claude (opens in new tab)

Google Cloud BigQuery

BigQuery: Advanced analytical insights for agents

By Google

Add Google Cloud BigQuery in Claude (opens in new tab)

Atlassian

Auto-connect

Search, read and update Jira, Confluence, Bitbucket, Loom and other Atlassian apps with your existing Atlassian permissions.

By Atlassian

Add Atlassian in Claude (opens in new tab)

Supabase

Auto-connect

Manage databases, authentication, and storage

By Supabase

Add Supabase in Claude (opens in new tab)