Vals

Build and deploy on Val Town. Bundles the Val Town MCP server and platform skills (HTTP vals, cron/intervals, SQLite,...

  • Install in
  • Made by Val Town

Build and deploy on Val Town. Bundles the Val Town MCP server and platform skills (HTTP vals, cron/intervals, SQLite, email, OAuth, React UI, third-party integrations, templates).

View all plugins

Google Drive

Search, read, and upload files instantly

Add Google Drive in Claude (opens in new tab)

Gmail

Draft replies, summarize threads, & search your inbox

Add Gmail in Claude (opens in new tab)

Google Calendar

Manage your schedule and coordinate meetings effortlessly

Add Google Calendar in Claude (opens in new tab)

Microsoft 365

Access SharePoint, OneDrive, Outlook, and Teams directly in Claude

Add Microsoft 365 in Claude (opens in new tab)

Canva

Auto-connect

Search, create, autofill, and export Canva designs

Add Canva in Claude (opens in new tab)

Slack

Auto-connect

Send messages, create canvases, and fetch Slack data

Add Slack in Claude (opens in new tab)