Val Town

Build and deploy on Val Town. Bundles the Val Town MCP server and platform skills (HTTP vals, cron/intervals, SQLite, email, OAuth, React UI, third-party integrations, templates).

  • Install in
  • Plugin source View source
  • Installs 255

Build and deploy on Val Town. Bundles the Val Town MCP server and platform skills (HTTP vals, cron/intervals, SQLite, email, OAuth, React UI, third-party integrations, templates).

Other plugins

Frontend Design

Frontend design skill for UI/UX implementation

Superpowers

Core skills library for Claude Code: TDD, debugging, collaboration patterns, and proven techniques

Code Review

Automated code review for pull requests using multiple specialized agents with confidence-based scoring

Context7

Upstash Context7 MCP server for up-to-date documentation lookup. Connects to Context7's hosted remote MCP server (https://mcp.context7.com/mcp) — no local Node.js or npx required — to pull version-specific documentation and code examples directly from source repositories into your LLM context. Authenticate with Context7 when prompted.

Code Simplifier

Agent that simplifies and refines code for clarity, consistency, and maintainability while preserving functionality

Playwright

Browser automation and end-to-end testing MCP server by Microsoft. Enables Claude to interact with web pages, take screenshots, fill forms, click elements, and perform automated browser testing workflows.