Valuation Reviewer

Ingests GP packages, runs valuation template, stages LP reporting

Add to Claude
(opens in new tab)

What’s included

  • ic-memoDraft a structured investment committee memo for PE deal approval. Synthesizes due diligence findings, financial analysis, and deal terms into a professional IC-ready document. Use when preparing for…
  • portfolio-monitoringTrack and analyze portfolio company performance against plan. Ingests monthly/quarterly financial packages (Excel, PDF), extracts KPIs, flags variances to budget, and produces summary dashboards. Use…
  • returns-analysisBuild quick IRR/MOIC sensitivity tables for PE deal evaluation. Models returns across entry multiple, leverage, exit multiple, growth, and hold period scenarios. Use when sizing up a deal, stress-test…
  • xlsx-authorProduce a .xlsx file on disk (headless) instead of driving a live Excel workbook — for managed-agent sessions with no open Office app.

  • valuation-reviewerIngests GP valuation packages for a fund, runs them through the valuation template, and stages LP reporting. Use for quarter-end portfolio valuation review — not for deal-time underwriting (use model-…
View all plugins

Small Business

Pre-built small business workflows to help you run and grow your business. Supports a majority of the tools you already use. You approve every step that touches money or customers. Install and then ask Claude to help you get onboarded.

Add Small Business in Claude (opens in new tab)

Stripe

Payment processing and financial infrastructure tools

Add Stripe in Claude (opens in new tab)

Google Drive

Search, read, and upload files instantly

Add Google Drive in Claude (opens in new tab)

Microsoft 365

Access SharePoint, OneDrive, Outlook, and Teams directly in Claude

Add Microsoft 365 in Claude (opens in new tab)

Slack

Auto-connect

Send messages, create canvases, and fetch Slack data

Add Slack in Claude (opens in new tab)

Notion

Auto-connect

Connect your Notion workspace to search, update, and power workflows across tools

Add Notion in Claude (opens in new tab)