Valuecase App

Create customer onboarding portals and digital sales rooms, update action plans, and track client onboarding progress

Add to Claude
(opens in new tab)

Valuecase MCP connects Claude to your Valuecase workspace, letting you create, manage, and monitor digital sales rooms and onboarding spaces directly from the conversation. Spin up personalised spaces from templates, set custom properties, and filter your Spaces – all without switching tools. Claude gets full context on your spaces, so you can review engagement, check progress, and keep customer-facing workflows moving from one place.

Tools

  • add_or_edit_content_items
  • add_space_stakeholder
  • archive_space
  • create_block
  • create_page
  • create_space
  • create_space_comment
  • delete_content_items
  • edit_content_item
  • get_block
  • get_block_types
  • get_content_editing_guide
  • get_content_outline
  • get_space_content_tree
  • get_space_summary
  • get_template
  • get_template_space_properties
  • get_visibility_options
  • insert_asset_library_item
  • list_space_action_plans
  • list_space_comments
  • list_space_form_submissions
  • list_space_owners
  • list_space_properties

Only use plugins from developers you trust. Anthropic does not control which tools developers make available and cannot verify that they will work as intended or that they won’t change.

View all plugins

HubSpot

Auto-connect

CRM context for every answer, insight, and action

By HubSpot

Add HubSpot in Claude (opens in new tab)

Apollo.io

Auto-connect

Find leads by hiring and funding signals, enrich contacts, and manage outreach sequences

By Apollo.io

Add Apollo.io in Claude (opens in new tab)

Salesforce - Beta

Sell, serve, and operate at scale with Salesforce.

By Salesforce

Add Salesforce - Beta in Claude (opens in new tab)

Pipedrive

Find deals, update records, manage activities and work with your live CRM data using natural language.

By Pipedrive

Add Pipedrive in Claude (opens in new tab)

Jotform

Create forms, surveys, quizzes & analyze submissions

By Jotform

Add Jotform in Claude (opens in new tab)

Tally

Create beautiful forms

By Tally Forms

Add Tally in Claude (opens in new tab)