Vanguard Advisor Tools

Access Vanguard models data and content from Claude

Add to Claude
(opens in new tab)

Vanguard Advisor Tools brings Vanguard’s model portfolio data into Claude. Given a need to solve for a target portfolio, the connector returns detailed, model portfolio data, including expense ratios, asset class, start date and portfolio characteristics so that advisors can research and compare solutions and move from analysis to implementation with conviction.

Data Scope: The connector is read-only and exposes only publicly available US model data. It does not access, return, or store any client, account, or personally identifiable information (PII).

Third-party tools are provided for informational purposes only and do not constitute investment advice.

Tools

  • get_model_portfolios

Only use plugins from developers you trust. Anthropic does not control which tools developers make available and cannot verify that they will work as intended or that they won’t change.

View all plugins

Intuit QuickBooks

Categorize bank transactions, reconcile accounts, send invoices, and run reports with QuickBooks in Claude.

By Intuit QuickBooks

Add Intuit QuickBooks in Claude (opens in new tab)

Intuit Accountant Suite

Beta

Categorize, reconcile, close and report on QuickBooks client books, built for accounting and bookkeeping firms.

By Intuit QuickBooks

Add Intuit Accountant Suite in Claude (opens in new tab)

Bigdata.com

Financial news, SEC filings, earnings call transcripts, fundamentals, sentiment, market data and stock research for AI, with every answer cited. The sources that move markets.

By RavenPack

Add Bigdata.com in Claude (opens in new tab)

PitchBook Premium

PitchBook data, embedded in the way you work.

By PitchBook

Add PitchBook Premium in Claude (opens in new tab)

Pennylane

Ask Claude about your Pennylane data: invoices, bank transactions, ledger, financial statements and VAT, read-only.

By Pennylane

Add Pennylane in Claude (opens in new tab)

AnythingMCP

Connect Claude to SAP, weclapp, DATEV, Odoo, Etsy, Shopware, Billbee, Sendcloud, Deutsche Bahn, Telegram, Bundesbank & 180+ business APIs — or turn any REST, SOAP, GraphQL or SQL API into MCP tools.

By helpcode.ai

Add AnythingMCP in Claude (opens in new tab)