Vani by Zoho

Create diagrams, visualize workflows, and manage Spaces in Vani.

Add to Claude
(opens in new tab)

Connect Vani to Claude and build your workspace by describing it. Say what you need and your Space takes shape - diagrams, shapes, text, connectors, Kanban boards, and more - without leaving the chat.

Tools

  • acceptSpaceRequest
  • acceptTeamRequest
  • applyTextStyle
  • batchUpdateData
  • createAudio
  • createConnection
  • createDatabaseTable
  • createDatabaseTableColumn
  • createDatabaseTableQuery
  • createDatabaseTableRecord
  • createEditionMember
  • createExternalShare
  • createFile
  • createFlowchart
  • createKanban
  • createMindmap
  • createPicture
  • createSpace
  • createSpaceMembers
  • createSpaceRequest
  • createStack
  • createTable
  • createTeamMember
  • createTeamRequest

Only use plugins from developers you trust. Anthropic does not control which tools developers make available and cannot verify that they will work as intended or that they won’t change.

View all plugins

Canva

Auto-connect

Search, create, autofill, and export Canva designs

By Canva

Add Canva in Claude (opens in new tab)

Figma

Auto-connect

Generate diagrams and better code from Figma context

By Figma

Add Figma in Claude (opens in new tab)

vidIQ

Research and create for YouTube, Instagram & TikTok

By vidIQ

Add vidIQ in Claude (opens in new tab)

Adobe

Design, combine, and edit with Adobe pro tools

By Adobe Inc.

Add Adobe in Claude (opens in new tab)

Miro

Access and create new content on Miro boards

By Miro

Add Miro in Claude (opens in new tab)

HyperFrames by HeyGen

Edit videos, build motion effects, hooks and captions with Claude.

By HeyGen Technologies

Add HyperFrames by HeyGen in Claude (opens in new tab)