Vanta

The Vanta plugin connects Claude to Vanta's security and compliance platform through the Vanta MCP server. List failing compliance tests, get test-specific remediation context, and fix failing tests with code changes — directly from your Claude session.

  • Install in
  • Plugin source View source
  • Installs 2,572

The Vanta plugin brings your trust program directly into Claude. You can ask questions about your compliance status, understand which tests need attention, and draft infrastructure fixes without leaving where you work. Vanta remains your source of truth, while Claude becomes a powerful orchestrator for your security and compliance workflows. The plugin includes two specialized skills to start. List Tests prioritizes failures by framework, cloud provider, or status so you know what to tackle first. Fix Test writes targeted IaC remediation against your local code and opens a pull request when you're ready.

How to use: After installation, ask questions in plain language. Try "What's my SOC 2 completion status?", "Show all my most important failing tests", "Draft a PR to fix my infrastructure misconfigurations within this repo", or "Summarize our gaps ahead of the audit". Go to the Vanta Help Center to learn more.

Other plugins

Frontend Design

Frontend design skill for UI/UX implementation

Superpowers

Core skills library for Claude Code: TDD, debugging, collaboration patterns, and proven techniques

Code Review

Automated code review for pull requests using multiple specialized agents with confidence-based scoring

Context7

Upstash Context7 MCP server for up-to-date documentation lookup. Connects to Context7's hosted remote MCP server (https://mcp.context7.com/mcp) — no local Node.js or npx required — to pull version-specific documentation and code examples directly from source repositories into your LLM context. Authenticate with Context7 when prompted.

Code Simplifier

Agent that simplifies and refines code for clarity, consistency, and maintainability while preserving functionality

Playwright

Browser automation and end-to-end testing MCP server by Microsoft. Enables Claude to interact with web pages, take screenshots, fill forms, click elements, and perform automated browser testing workflows.