Read from and manage your trust management program within Vanta. Available tools depend on the connected organization's enabled features and the user's permissions.
Tools
- addAnswerLibraryTags
- addDocumentsToEvidenceRequest
- addKnowledgeBaseResource
- addKnowledgeBaseTags
- addPendingAnswerLibraryQuestionAnswers
- addTagsToCategory
- approvePendingAnswerLibraryQuestionAnswers
- assignTestOwnership
- checkRemainingPolicyDrafts
- createControllerProcessingActivity
- createControls
- createCustomDocuments
- createDataController
- createDataInventoryCustomFields
- createDataSubjectRequest
- createPolicies
- createPolicyControlMappings
- createPrivacyAssessment
- createPrivacyAssessmentVersion
- createProcessorCategoryOfProcessing
- createRiskScenarios
- createTPRMVendorCustomFields
- createTagCategories
- createThirdPartyTicket
Only use plugins from developers you trust. Anthropic does not control which tools developers make available and cannot verify that they will work as intended or that they won’t change.
