Vapi

Build, test, and manage Vapi voice AI agents from Claude: the Vapi connector plus skills for assistants, prompts, tools, calls, squads, phone numbers, webhooks, structured outputs, and simulations. Calls through the connector need your approval and open by saying an AI assistant is calling on your behalf; the skills tell Claude to do the same for direct API calls and to tell people when a call is recorded.

Other plugins

Frontend Design

Frontend design skill for UI/UX implementation

Superpowers

Core skills library for Claude Code: TDD, debugging, collaboration patterns, and proven techniques

Code Review

Automated code review for pull requests using multiple specialized agents with confidence-based scoring

Context7

Upstash Context7 MCP server for up-to-date documentation lookup. Connects to Context7's hosted remote MCP server (https://mcp.context7.com/mcp) — no local Node.js or npx required — to pull version-specific documentation and code examples directly from source repositories into your LLM context. Authenticate with Context7 when prompted.

Code Simplifier

Agent that simplifies and refines code for clarity, consistency, and maintainability while preserving functionality

Playwright

Browser automation and end-to-end testing MCP server by Microsoft. Enables Claude to interact with web pages, take screenshots, fill forms, click elements, and perform automated browser testing workflows.