Vapi MCP

Build, test and manage Vapi voice AI agents from Claude.

Add to Claude
(opens in new tab)

Vapi is a platform for building voice AI agents that make and answer phone calls. This connector lets Claude work in your Vapi account, so you can build and run voice agents by describing what you want.

Build agents: create and update assistants, including prompts, voices, models and first messages.

Give agents tools: create and edit the tools your agents use during calls, such as booking, lookups and call transfers.

Test before going live: create simulations, run them against your agent and review the results.

Place calls: start outbound calls from your agents.

Review calls: list calls and read transcripts, summaries and outcomes to see what happened.

Manage phone numbers: see your numbers and which agent each one routes to.

Get answers: search Vapi’s documentation via our docs provider and load Vapi’s best-practice skills, so Claude builds agents the recommended way.

Tools

  • ask_vapi_docs
  • create_assistant
  • create_call
  • create_simulation
  • create_simulation_personality
  • create_simulation_scenario
  • create_simulation_suite
  • create_tool
  • get_api_schema
  • get_assistant
  • get_call
  • get_connection_info
  • get_phone_number
  • get_simulation_run
  • get_simulation_run_item
  • get_tool
  • list_assistants
  • list_calls
  • list_phone_numbers
  • list_simulation_personalities
  • list_simulation_runs
  • list_simulation_scenarios
  • list_simulation_suites
  • list_simulations

Only use plugins from developers you trust. Anthropic does not control which tools developers make available and cannot verify that they will work as intended or that they won’t change.

View all plugins

Atlassian

Auto-connect

Search, read and update Jira, Confluence, Bitbucket, Loom and other Atlassian apps with your existing Atlassian permissions.

By Atlassian

Add Atlassian in Claude (opens in new tab)

Supabase

Auto-connect

Manage databases, authentication, and storage

By Supabase

Add Supabase in Claude (opens in new tab)

Vercel

Auto-connect

Analyze, debug, and manage projects and deployments

By Vercel

Add Vercel in Claude (opens in new tab)

Linear

Auto-connect

Manage issues, projects & team workflows in Linear

By Linear (Linear Orbit, Inc.)

Add Linear in Claude (opens in new tab)

Context7

Up-to-date docs for LLMs and AI code editors

By Context7

Add Context7 in Claude (opens in new tab)

Cloudflare

Build websites and applications, and manage your Cloudflare account

By Cloudflare

Add Cloudflare in Claude (opens in new tab)