Variations & Personalization for Etsy

Set up Etsy variations and personalization: sizes, colours and styles with a price and stock for each combination, plus text, dropdown and photo upload fields for buyers. See the full grid before anything goes to your listing.

Add to Claude
(opens in new tab)

What’s included

  • MakeboxConnects to mcp.makebox.ai

  • add-personalizationSet up personalization on an Etsy listing: a text field, a dropdown or a photo upload, with clear instructions and an optional extra price. Use when a seller sells custom, engraved, printed or embroid…
  • add-variationsAdd variations such as size, colour, material or style to an Etsy listing, with a price and stock for each combination. Use when a seller wants to add options, sizes, colours or different prices to on…
  • change-option-pricesChange the price or stock of variations on an Etsy listing, for one option, one combination or the whole grid. Use when a seller wants a size to cost more, restocks a colour, turns off a sold-out opti…
  • check-optionsCheck the variations and personalization of an Etsy listing for mistakes such as sold-out options, odd prices, confusing names or unclear instructions. Use when a seller asks to review options, or buy…
  • option-photosLink listing photos to variations on Etsy, so the picture changes when the buyer chooses a colour or style. Use when a seller wants variation photos, or says the photo does not match the chosen option…
  • plan-optionsPlan how to set up product choices on Etsy: what should be a variation, what personalization, and what a separate listing. Use when a seller has many sizes, colours or custom choices, hits the variati…
View all plugins

Google Drive

Search, read, and upload files instantly

Add Google Drive in Claude (opens in new tab)

Microsoft 365

Access SharePoint, OneDrive, Outlook, and Teams directly in Claude

Add Microsoft 365 in Claude (opens in new tab)

Slack

Auto-connect

Send messages, create canvases, and fetch Slack data

Add Slack in Claude (opens in new tab)

Notion

Auto-connect

Connect your Notion workspace to search, update, and power workflows across tools

Add Notion in Claude (opens in new tab)

Atlassian

Auto-connect

Search, read and update Jira, Confluence, Bitbucket, Loom and other Atlassian apps with your existing Atlassian permissions.

Add Atlassian in Claude (opens in new tab)

Shopify

Build, manage, and analyze your Shopify store

Add Shopify in Claude (opens in new tab)