Vasara

Search case law and legislation across Lithuania and the EU, with verifiable citations.

Add to Claude
(opens in new tab)

Vasara gives Claude direct access to Lithuania's primary legal sources – with citations it can verify.

Search national legislation, EU regulations and directives, and case law from the Constitutional Court, Supreme Court, Supreme Administrative Court, the CJEU, and the ECtHR. Look up a decision by case number, search by topic, pull specific passages from long documents, or check guidance from state authorities and municipalities.

Read-only – doesn't create, edit, or submit anything. Requires a free or paid Vasara account.

Tools

  • get-court-case-by-case-number
  • get-legal-research-instructions
  • search-case-law
  • search-chunks-from-court-case-by-number
  • search-chunks-from-document-by-id
  • search-chunks-from-document-by-title
  • search-echr-judgments
  • search-laws
  • search-legal-acts
  • search-legal-sources
  • search-municipalities-documents
  • search-organization-documents
  • search-organization-websites
  • search-specific-court-case-law
  • get-insight-grid-snapshot
  • get-project-document-content
  • get-project-documents-list
  • list-project-insight-grids
  • calculate-insight-grid
  • query-insight-grid-cells
  • select-project-or-grid

Only use plugins from developers you trust. Anthropic does not control which tools developers make available and cannot verify that they will work as intended or that they won’t change.

View all plugins

Vercel

Auto-connect

Analyze, debug, and manage projects and deployments

By Vercel

Add Vercel in Claude (opens in new tab)

Context7

Up-to-date docs for LLMs and AI code editors

By Context7

Add Context7 in Claude (opens in new tab)

Stripe

Payment processing and financial infrastructure tools

By Stripe

Add Stripe in Claude (opens in new tab)

Microsoft Learn

Search trusted Microsoft docs to power your development

By Microsoft

Add Microsoft Learn in Claude (opens in new tab)

CoCounsel Legal

Thomson Reuters CoCounsel Legal, in Claude

By Thomson Reuters

Add CoCounsel Legal in Claude (opens in new tab)

Midpage Legal Research

Research US case law, statutes, and regulations, plus live dockets from federal and state courts.

By Midpage

Add Midpage Legal Research in Claude (opens in new tab)