Ideals

Search, manage, and update your Ideals project from Claude

Add to Claude
(opens in new tab)

Run your Ideals data room from Claude – build project structures, manage users, search and summarise documents, track project activity, and more – all through natural conversation, no compromises on security, and without switching tools

Tools

  • add_users_to_project
  • answer_question
  • ask_question
  • cancel_closure_schedule
  • close_project
  • copy_documents
  • create_folder
  • create_folders
  • create_group
  • create_project
  • delete_documents
  • delete_documents_from_recycle_bin
  • delete_groups
  • delete_users
  • download_file
  • export_activity_logs
  • export_document_index
  • get_activity_logs
  • get_attributes
  • get_corporate_accounts
  • get_current_user
  • get_document_summary
  • get_folder_documents
  • get_group_details

Only use plugins from developers you trust. Anthropic does not control which tools developers make available and cannot verify that they will work as intended or that they won’t change.

View all plugins

Google Drive

Search, read, and upload files instantly

By Google

Add Google Drive in Claude (opens in new tab)

Microsoft 365

Access SharePoint, OneDrive, Outlook, and Teams directly in Claude

By Anthropic

Add Microsoft 365 in Claude (opens in new tab)

Slack

Auto-connect

Send messages, create canvases, and fetch Slack data

By Slack

Add Slack in Claude (opens in new tab)

Notion

Auto-connect

Connect your Notion workspace to search, update, and power workflows across tools

By Notion

Add Notion in Claude (opens in new tab)

Atlassian

Auto-connect

Search, read and update Jira, Confluence, Bitbucket, Loom and other Atlassian apps with your existing Atlassian permissions.

By Atlassian

Add Atlassian in Claude (opens in new tab)

Linear

Auto-connect

Manage issues, projects & team workflows in Linear

By Linear (Linear Orbit, Inc.)

Add Linear in Claude (opens in new tab)