Vendr Software Pricing Tools

Model Context Protocol tools for Vendr software pricing insights. Get price estimates, company information, and product catalog data.

Add to Claude
(opens in new tab)

Model Context Protocol tools for Vendr software pricing insights. Get price estimates, company information, and product catalog data.

Tools

  • searchCompaniesAndProducts
  • getCustomPriceEstimate
  • getNegotiationInsights

Only use plugins from developers you trust. Anthropic does not control which tools developers make available and cannot verify that they will work as intended or that they won’t change.

View all plugins

Google Drive

Search, read, and upload files instantly

Add Google Drive in Claude (opens in new tab)

Gmail

Draft replies, summarize threads, & search your inbox

Add Gmail in Claude (opens in new tab)

Google Calendar

Manage your schedule and coordinate meetings effortlessly

Add Google Calendar in Claude (opens in new tab)

Microsoft 365

Access SharePoint, OneDrive, Outlook, and Teams directly in Claude

Add Microsoft 365 in Claude (opens in new tab)

Canva

Auto-connect

Search, create, autofill, and export Canva designs

Add Canva in Claude (opens in new tab)

Slack

Auto-connect

Send messages, create canvases, and fetch Slack data

Add Slack in Claude (opens in new tab)