Vercel

Build and deploy web apps and agents

  • Install in
  • Plugin sourceView source
  • Installs227,688

Deploy and manage your applications on Vercel directly from Claude Code. This plugin integrates Vercel's deployment platform into your development workflow, enabling production deployments, real-time log monitoring, and project configuration without leaving your coding environment.

Key features include one-command production deployments, live log streaming with the --follow flag for real-time debugging, and streamlined project setup with environment variable management. The plugin handles Vercel CLI authentication and project linking automatically.

How to use: Run /deploy to push your application to production, /vercel-logs to fetch and analyze deployment logs, or /vercel-setup to initialize Vercel CLI and link your project. You can also say "deploy my app to Vercel" or "check my deployment logs" to trigger these capabilities.

Other plugins

Frontend Design

Frontend design skill for UI/UX implementation

Superpowers

Core skills library for Claude Code: TDD, debugging, collaboration patterns, and proven techniques

Code Review

Automated code review for pull requests using multiple specialized agents with confidence-based scoring

Context7

Upstash Context7 MCP server for up-to-date documentation lookup. Connects to Context7's hosted remote MCP server (https://mcp.context7.com/mcp) — no local Node.js or npx required — to pull version-specific documentation and code examples directly from source repositories into your LLM context. Authenticate with Context7 when prompted.

Code Simplifier

Agent that simplifies and refines code for clarity, consistency, and maintainability while preserving functionality

Playwright

Browser automation and end-to-end testing MCP server by Microsoft. Enables Claude to interact with web pages, take screenshots, fill forms, click elements, and perform automated browser testing workflows.