Vercel

Analyze, debug, and manage projects and deployments

Add to Claude
(opens in new tab)

Vercel MCP is Vercel’s official MCP server, allowing you to search and navigate documentation, manage projects and deployments, and analyze deployment logs—all in one place.

Tools

  • search_vercel_documentation
  • list_projects
  • get_project
  • list_deployments
  • get_deployment
  • get_deployment_events
  • list_teams

Only use plugins from developers you trust. Anthropic does not control which tools developers make available and cannot verify that they will work as intended or that they won’t change.

View all plugins

Supabase

Auto-connect

Manage databases, authentication, and storage

By Supabase

Add Supabase in Claude (opens in new tab)

Datadog

Auto-connect

Debug and resolve issues using Datadog telemetry

By Datadog

Add Datadog in Claude (opens in new tab)

Netlify

Create, deploy, manage, and secure websites on Netlify.

By Netlify

Add Netlify in Claude (opens in new tab)

Context7

Up-to-date docs for LLMs and AI code editors

By Context7

Add Context7 in Claude (opens in new tab)

Cloudflare

Build websites and applications, and manage your Cloudflare account

By Cloudflare

Add Cloudflare in Claude (opens in new tab)

Sentry

Search, query, and debug errors intelligently

By Sentry.io

Add Sentry in Claude (opens in new tab)