VeriActa

Official EU and national law for AI assistants: cited provisions as in force on any date.

Add to Claude
(opens in new tab)

What’s included

  • VeriactaConnects to veriacta.ai

  • veriactaAnswer questions about the law of European countries and of the EU (today Poland, Spain, Germany, Denmark, the Netherlands, Ireland, Finland, France, Sweden, Italy, Czechia, Estonia, Slovakia, Luxembo…
View all plugins

Vercel

Auto-connect

Analyze, debug, and manage projects and deployments

Add Vercel in Claude (opens in new tab)

Context7

Up-to-date docs for LLMs and AI code editors

Add Context7 in Claude (opens in new tab)

Stripe

Payment processing and financial infrastructure tools

Add Stripe in Claude (opens in new tab)

Litigation Legal

Manages the litigation portfolio — matters, deadlines, holds, demands, outside counsel — and does the work: claim charts (patent and civil), chronologies, depo prep, privilege logs, brief drafting. Adapts to how you work litigation: in-house, firm, or solo.

Add Litigation Legal in Claude (opens in new tab)

CoCounsel Legal

CoCounsel Legal delivers comprehensive Westlaw Deep Research reports with inline, linked citations to Westlaw and Practical Law sources.

Add CoCounsel Legal in Claude (opens in new tab)

Regulatory Legal

Watches regulatory feeds, diffs new rules against your policy library, tracks comment deadlines and open gaps, and writes the digest your team reads Monday morning.

Add Regulatory Legal in Claude (opens in new tab)