Verisk Underwriting Intelligence

Ask questions. Get underwriting insights from Verisk.

Add to Claude
(opens in new tab)

Verisk Underwriting Intelligence brings select Verisk underwriting content, insights, workflows, and functionality into Claude for authorized customers through an intuitive, conversational experience. Designed for underwriters, actuaries, product teams, and other insurance professionals, it enables users to explore information, analyze risk, and support underwriting decisions through natural-language interactions.

Tools

  • iso_losscost_activity_get
  • iso_losscost_experienceindex_get
  • iso_losscost_indications_get
  • iso_visualizer_skill_include
  • iso_premium_audit_advisory_get

Only use plugins from developers you trust. Anthropic does not control which tools developers make available and cannot verify that they will work as intended or that they won’t change.

View all plugins

Intuit QuickBooks

Categorize bank transactions, reconcile accounts, send invoices, and run reports with QuickBooks in Claude.

By Intuit QuickBooks

Add Intuit QuickBooks in Claude (opens in new tab)

Intuit Accountant Suite

Beta

Categorize, reconcile, close and report on QuickBooks client books, built for accounting and bookkeeping firms.

By Intuit QuickBooks

Add Intuit Accountant Suite in Claude (opens in new tab)

Polywhaler

Whale trades, trade scores and Smart Money rankings for Polymarket and Kalshi, so Claude can research prediction market flow for you.

By Polywhaler

Add Polywhaler in Claude (opens in new tab)

Pennylane

Ask Claude about your Pennylane data: invoices, bank transactions, ledger, financial statements and VAT, read-only.

By Pennylane

Add Pennylane in Claude (opens in new tab)

AnythingMCP

Connect Claude to SAP, weclapp, DATEV, Odoo, Etsy, Shopware, Billbee, Sendcloud, Deutsche Bahn, Telegram, Bundesbank & 180+ business APIs — or turn any REST, SOAP, GraphQL or SQL API into MCP tools.

By helpcode.ai

Add AnythingMCP in Claude (opens in new tab)

Gemini

Connect AI assistants to live crypto markets, prediction markets, your trading accounts, all through our secure read-only plugin

By Gemini Space Station, LLC

Add Gemini in Claude (opens in new tab)