Verisk XactRestore

Natural-language estimating for XactRestore

Add to Claude
(opens in new tab)

Connect Claude to Verisk’s XactRestore so restoration and remodeling professionals can build and refine estimates by simply describing the work that needs to be done. Powered by Xactware’s pricing and material data, Claude can create rooms, add and adjust line items, apply Quick Estimates, and surface pricing details inside trusted XactRestore workflows, while keeping contractors in control of every change. Make estimating faster, more intuitive, and easier to review so teams spend less time wrestling with software and more time helping homeowners.

Tools

  • SearchRemodRestorationRoofingJobs
  • GetRemodRestorationRoofingJobDetails
  • GetRemodRestorationRoofingOptionDetails
  • SearchRemodRestorationProjects
  • CreateRemodRestorationProject
  • SearchEstimateGroupsRoomsAreas
  • CreateEstimateRoomOrArea
  • UpdateEstimateRoomOrArea
  • DuplicateEstimateRoomOrArea
  • ArchiveEstimateRoomsOrAreas
  • SearchConstructionLineItemsCatalog
  • GetConstructionLineItemPricing
  • SearchConstructionLineItemsInGroup
  • AddConstructionLineItemsToEstimate
  • UpdateConstructionEstimateLineItems
  • ArchiveConstructionEstimateLineItems
  • GetConstructionLineItemAvailableActivities
  • GetCompany

Only use plugins from developers you trust. Anthropic does not control which tools developers make available and cannot verify that they will work as intended or that they won’t change.

View all plugins

Trussi AI

Bring your Trussi roofing CRM into Claude - find projects and customers, track pipeline and schedules, pull dashboards and reports, and log updates without leaving the chat.

By Trussi AI

Add Trussi AI in Claude (opens in new tab)

Google Drive

Search, read, and upload files instantly

By Google

Add Google Drive in Claude (opens in new tab)

Gmail

Draft replies, summarize threads, & search your inbox

By Google

Add Gmail in Claude (opens in new tab)

Google Calendar

Manage your schedule and coordinate meetings effortlessly

By Google

Add Google Calendar in Claude (opens in new tab)

Microsoft 365

Access SharePoint, OneDrive, Outlook, and Teams directly in Claude

By Anthropic

Add Microsoft 365 in Claude (opens in new tab)

Canva

Auto-connect

Search, create, autofill, and export Canva designs

By Canva

Add Canva in Claude (opens in new tab)