Verity by Codacy

A pair programmer for coding agents. Verity works alongside the agent, catches logic errors, intent gaps and security flaws before the code reaches Git, and hands the fix back. On logic where the order of events matters, such as payments and authentication, formal verification searches for the sequence that breaks your rule, and only a bug it reproduces on the real code blocks. What it catches feeds a knowledge base the next session builds on.

Add to Claude
(opens in new tab)

What’s included

  • analyzeRun an independent AI review of the current change on demand — a second opinion on quality, security, and whether the code matches its stated intent. Use when the user asks to review, check, or analyz…
  • feedbackSend the user's feedback about Verity to the Verity team, verbatim. Use only when the user explicitly asks to send feedback.
  • initSet Verity up in this project: ask the setup questions in the session (sign in, and the Standard: use the team's, or write project rules from a repo profile), sign in, and run the install with those a…
  • insightsReport project quality metrics from accumulated run data, and manage the Standard's evolution suggestions. Use when the user asks for quality trends or metrics, or whether the Standard should change.
  • learnView and manage the durable project knowledge Verity has accumulated — decisions, patterns, gotchas, and conventions extracted from past analysis runs. Use when the user asks what Verity has learned,…
  • memoryBrowse, query, and extend the project knowledge graph at .verity/memory/ — typed nodes and edges covering decisions, patterns, security constraints, and gotchas. Use to pull prior context on files you…

  • PostCompactRuns after a conversation is compacted
  • PreToolUseRuns before a tool call
  • SessionEndRuns when a session ends
  • SessionStartRuns when a session starts
  • StopRuns when Claude finishes responding
  • UserPromptSubmitRuns when a prompt is submitted
View all plugins

Superpowers

Core skills library for Claude Code: TDD, debugging, collaboration patterns, and proven techniques

Add Superpowers in Claude (opens in new tab)

Supabase

Auto-connect

Manage databases, authentication, and storage

Add Supabase in Claude (opens in new tab)

Cloudflare

Build websites and applications, and manage your Cloudflare account

Add Cloudflare in Claude (opens in new tab)

Playwright

Browser automation and end-to-end testing MCP server by Microsoft. Enables Claude to interact with web pages, take screenshots, fill forms, click elements, and perform automated browser testing workflows.

Add Playwright in Claude (opens in new tab)

Atlassian

Auto-connect

Search, read and update Jira, Confluence, Bitbucket, Loom and other Atlassian apps with your existing Atlassian permissions.

Add Atlassian in Claude (opens in new tab)

Figma

Auto-connect

Generate diagrams and better code from Figma context

Add Figma in Claude (opens in new tab)