Versine

Send, request and split money with friends from within Claude - every payment is approved by you in the Versine app.

Add to Claude
(opens in new tab)

Versine lets Claude handle everyday money with the people you know: settle up after dinner,, ask a friend to pay you back, or set up a payment that repeats every month.

Claude can check your balance and recent activity, find a contact, and draft a payment or a request. Nothing leaves your account until you review it and approve it with your passkey in the Versine app. You choose what Claude may do with fine-grained permission set from the app settings.

Tools

  • add_contact
  • ask_to_settle
  • ask_to_settle_group
  • cancel_request
  • find_contact
  • get_balance
  • get_gifts
  • get_permissions
  • get_request_approval
  • get_status
  • list_activity
  • list_contacts
  • list_my_actions
  • list_request_schedules
  • list_scheduled_settle_ups
  • pause_scheduled_settle_up
  • schedule_request
  • schedule_settle_up
  • settle_up
  • settle_up_group
  • stop_request_schedule
  • submit_feedback
  • update_contact

Only use plugins from developers you trust. Anthropic does not control which tools developers make available and cannot verify that they will work as intended or that they won’t change.

View all plugins

Wispr Flow

Auto-connect

Your meetings, notes, and tasks from Wispr Flow — now native context for Claude.

Add Wispr Flow in Claude (opens in new tab)

Notion

Auto-connect

Connect your Notion workspace to search, update, and power workflows across tools

Add Notion in Claude (opens in new tab)

Atlassian

Auto-connect

Search, read and update Jira, Confluence, Bitbucket, Loom and other Atlassian apps with your existing Atlassian permissions.

Add Atlassian in Claude (opens in new tab)

HubSpot

Auto-connect

CRM context for every answer, insight, and action

Add HubSpot in Claude (opens in new tab)

Linear

Auto-connect

Manage issues, projects & team workflows in Linear

Add Linear in Claude (opens in new tab)

Granola

Auto-connect

The AI notepad for meetings, now in Claude. Ask about your notes, transcripts and meeting context.

Add Granola in Claude (opens in new tab)