Versori Skills

Skills for building data integrations using the Versori platform and versori-run SDK. Claude can bootstrap projects, ...

  • Install in
  • Made by Versori
  • Installs 240

Skills for building data integrations using the Versori platform and versori-run SDK. Claude can bootstrap projects, configure systems and connections, generate type-safe TypeScript workflows, run local validation via Deno, and deploy to production — with a research-first approach that grounds code generation in gathered API documentation.

View all plugins

Google Drive

Search, read, and upload files instantly

Add Google Drive in Claude (opens in new tab)

Gmail

Draft replies, summarize threads, & search your inbox

Add Gmail in Claude (opens in new tab)

Google Calendar

Manage your schedule and coordinate meetings effortlessly

Add Google Calendar in Claude (opens in new tab)

Microsoft 365

Access SharePoint, OneDrive, Outlook, and Teams directly in Claude

Add Microsoft 365 in Claude (opens in new tab)

Canva

Auto-connect

Search, create, autofill, and export Canva designs

Add Canva in Claude (opens in new tab)

Slack

Auto-connect

Send messages, create canvases, and fetch Slack data

Add Slack in Claude (opens in new tab)