Vertiso Memory

Portable, durable memory for every AI agent you use

Add to Claude
(opens in new tab)

Vertiso Memory is a portable, user-owned memory layer for AI agents. Connect it once, and your assistant can capture and recall durable facts, decisions, preferences, and project context across every tool you use, rather than starting from scratch in each new conversation.

It exposes a small, composable toolset over MCP: remember to capture a durable fact, recall for hybrid search with synthesized answers, search for a ranked hybrid record lookup, and get_memory to inspect specific memories. Session tools like hello, handoff, and wrap-up let work continue cleanly across sessions and devices.

Your data is yours. We do not train AI models on your content. Memories are sent to third-party LLM providers solely for retrieval and synthesis, under those providers' standard no-training API terms, and are deletable upon request.

Works with any OAuth-capable MCP client. Connect by adding the server URL; client registration and sign-in happen in the browser, with no API key to paste.

Available worldwide except where prohibited by applicable law or unsupported by our service providers.

Tools

  • archive_memory
  • forget
  • get_memory
  • goodbye
  • handoff
  • handoff_resume
  • hello
  • list_recent
  • recall
  • remember
  • search
  • unarchive_memory
  • update_memory
  • whoami

Only use plugins from developers you trust. Anthropic does not control which tools developers make available and cannot verify that they will work as intended or that they won’t change.

View all plugins

Notion

Auto-connect

Connect your Notion workspace to search, update, and power workflows across tools

By Notion

Add Notion in Claude (opens in new tab)

Granola

Auto-connect

The AI notepad for meetings, now in Claude. Ask about your notes, transcripts and meeting context.

By Granola

Add Granola in Claude (opens in new tab)

Zoom for Claude

Auto-connect

Search, recap, and act on your Zoom meetings

By Zoom

Add Zoom for Claude in Claude (opens in new tab)

Wispr Flow

Auto-connect

Your meetings, notes, and tasks from Wispr Flow — now native context for Claude.

By Wispr Flow

Add Wispr Flow in Claude (opens in new tab)

Your meeting notes, transcripts, and context – now part of every Claude conversation

By Fathom

Add Fathom – Your Meeting Intelligence Layer in Claude (opens in new tab)

Plaud

Search and extract insights from your Plaud recordings.

By Plaud

Add Plaud in Claude (opens in new tab)