viaNexus vAST

Power AI workflows with viaNexus: a financial data marketplace delivering prices, news, fundamentals, and global macro economic data directly from trusted provider partners.

Add to Claude
(opens in new tab)

viaNexus is the leading financial data marketplace and fintech infrastructure for AI workflows, offering a unified integration for agentic finance, global macro, corporate actions, and equity research. Access real-time and historical stock prices, dividends, stock splits, IPOs, corporate actions, fundamentals, news, earnings transcripts, index data, estimates, and global macro data—sourced directly from over 30 premier institutional data partners (including EIU, MT Newswires, Aiera, BMLL, ExtractAlpha, and IndexOne).

Powered by vAST (viaNexus Agentic Service Technology), our MCP server delivers an agent-ready financial data layer built for LLMs and autonomous AI agents in Claude, Cursor, ChatGPT, and custom Python/TypeScript environments.

Key Features & Capabilities:

Equities, Corporate Actions, Macro & Financial Data: Search and fetch bundled NexusCore reference data alongside premium NexusEdge partner datasets. Query real-time quotes, historical stock prices, corporate events (dividends, splits, spinoffs, IPOs), financial statements, analyst forecasts, news, and EIU global macroeconomic indicators.

Granular Entitlements & Compliance: vAST enforces row-level permissions server-side. Agents automatically discover and query only the datasets authorized by your subscription, guaranteeing institutional-grade license compliance.

Fintech-Grade Machine Auth: Built on OAuth 2.0 (PKCE) with signed software statements, replacing static API keys with short-lived, scoped tokens to eliminate credential leaks in production AI workflows.

Zero-Redeploy Dataset Upgrades: Connect once via standard MCP protocols. Expand your stock market, corporate event, and macro data subscriptions via the viaNexus console with zero client code changes.

Deliver compliant, normalized stock, corporate action, and financial market data directly to your AI workflows.

Tools

  • current_date
  • get_rule
  • create_rule
  • delete_rule
  • search
  • fetch

Only use plugins from developers you trust. Anthropic does not control which tools developers make available and cannot verify that they will work as intended or that they won’t change.

View all plugins

Stripe

Payment processing and financial infrastructure tools

By Stripe

Add Stripe in Claude (opens in new tab)

Retiring January 2027. Send QuickBooks invoices, estimates, payment links; get reports, bills, customers, leads, payroll, benchmarks and loans. Move to Intuit QuickBooks to keep working in Claude.

By Intuit QuickBooks

Add [Retiring] Intuit QuickBooks in Claude (opens in new tab)

Bigdata.com

Financial news, SEC filings, earnings call transcripts, fundamentals, sentiment, market data and stock research for AI, with every answer cited. The sources that move markets.

By RavenPack

Add Bigdata.com in Claude (opens in new tab)

PitchBook Premium

PitchBook data, embedded in the way you work.

By PitchBook

Add PitchBook Premium in Claude (opens in new tab)

Financial Datasets

Access stock market data

By Financial Datasets, Inc.

Add Financial Datasets in Claude (opens in new tab)

Quartr

Financial data and AI infrastructure for company research.

By Quartr

Add Quartr in Claude (opens in new tab)