Viator

Book travel experiences around the world

Add to Claude
(opens in new tab)

Discover and book unforgettable things to do with the Viator app. Search Viator's catalog of tours, attractions, and experiences using natural language. Just tell us where you're going and what you're interested in, and we will help you explore relevant options quickly and clearly. You can narrow results by destination, dates, price range, and categories, making it easy to move from a broad idea ("things to do in Paris") to options that fit your plans and budget. Each result focuses on practical details, so you can compare experiences without jumping between pages or tabs.

Tools

  • get_experience_details
  • search_experiences

Only use plugins from developers you trust. Anthropic does not control which tools developers make available and cannot verify that they will work as intended or that they won’t change.

View all plugins

Booking.com

Find hotels, homes and more

By Booking BV

Add Booking.com in Claude (opens in new tab)

Expedia

Plan travel: search flights and hotels with real-time prices and maps

By Expedia Group

Add Expedia in Claude (opens in new tab)

Kiwi.com

Search flights in Claude

By Kiwi.com

Add Kiwi.com in Claude (opens in new tab)

AccuWeather®

Hyper-local forecasts & alerts

By AccuWeather Inc.

Add AccuWeather® in Claude (opens in new tab)

lastminute.com

Search, compare and book flights, dynamic packages (flight + hotel) and hotels across global airlines and hotel suppliers.

By lastminute.com

Add lastminute.com in Claude (opens in new tab)

SlickTrip

Search flights, hotels and seats, then get alerted the moment a price drops.

By SlickTrip

Add SlickTrip in Claude (opens in new tab)