Vibe AI

Transcripts, summaries, action items, and memos from your Vibe Bot and Vibe Dot meetings

Add to Claude
(opens in new tab)

Pull what was said, decided, and assigned from meetings and calls captured with Vibe Bot, Vibe Dot, or the Vibe AI app. Search transcripts across meetings, get the summary and outline for any meeting, find action items and who owns them, and look up memos you captured on the go. Ask Claude "what did we decide in Thursday's client call" and the answer comes from your Vibe AI record.

Tools

  • get_meeting
  • get_meeting_outline
  • get_memo
  • get_summary
  • list_meetings
  • list_memos
  • list_summaries
  • search_meeting_transcript
  • search_meetings
  • search_memos

Only use plugins from developers you trust. Anthropic does not control which tools developers make available and cannot verify that they will work as intended or that they won’t change.

View all plugins

Wispr Flow

Auto-connect

Your meetings, notes, and tasks from Wispr Flow — now native context for Claude.

By Wispr Flow

Add Wispr Flow in Claude (opens in new tab)

Notion

Auto-connect

Connect your Notion workspace to search, update, and power workflows across tools

By Notion

Add Notion in Claude (opens in new tab)

Atlassian

Auto-connect

Search, read and update Jira, Confluence, Bitbucket, Loom and other Atlassian apps with your existing Atlassian permissions.

By Atlassian

Add Atlassian in Claude (opens in new tab)

HubSpot

Auto-connect

CRM context for every answer, insight, and action

By HubSpot

Add HubSpot in Claude (opens in new tab)

Linear

Auto-connect

Manage issues, projects & team workflows in Linear

By Linear (Linear Orbit, Inc.)

Add Linear in Claude (opens in new tab)

Granola

Auto-connect

The AI notepad for meetings, now in Claude. Ask about your notes, transcripts and meeting context.

By Granola

Add Granola in Claude (opens in new tab)