Vibe.co

Plan, launch and measure TV ads wherever you use Claude

Add to Claude
(opens in new tab)

TV advertising used to take a big budget and weeks of back-and-forth. With Vibe.co and Claude, it takes a conversation.

Vibe.co is a self-serve streaming TV platform with 500+ premium channels. Connect it to Claude and you can plan, launch, and optimize TV campaigns the same way you'd ask a colleague for help.

Ask a question, get an answer:

"How did my campaigns do last week, and what's driving my CPA?"

"Which channels and creatives are bringing in the most purchases?"

"Which campaigns haven't spent in the last 7 days?"

Go from idea to campaign:

"Create a retargeting campaign for my California site visitors at $200/day, optimized for purchases."

Claude drafts the budget, schedule, audiences, and channels, and attaches your creatives. You review it and publish when you're ready.

What you can do:

• See spend, reach, completion rate, conversions, and ROAS, broken down by campaign, channel, creative, geography, or device

• Spot what changed, so you can act quickly

• Build and edit campaigns and strategies

• Upload video creatives

• Target your own CRM lists, website visitors, lookalikes, B2B company lists, or Walmart Audiences

• Browse TV inventory and search locations

• Get answers from the Vibe help center

You stay in control. Claude only sees the advertisers your Vibe login can access, and new campaigns are saved as drafts. Publishing, resuming a campaign, or changing its budget always asks you to approve before anything goes live or spends money.

New to Vibe? Create a free account at vibe.co, then connect it here.

Tools

  • create_or_update_campaign
  • get_activity_log
  • get_advertiser_details
  • get_business_rules
  • get_campaign_details
  • get_creative_details
  • get_strategy_details
  • list_advertisers
  • list_campaigns
  • list_company_list_audiences
  • list_creatives
  • list_crm_audiences
  • list_firmographic_audiences
  • list_lookalike_audiences
  • list_strategies
  • list_tv_inventory
  • list_url_matching_audiences
  • prepare_creative_upload
  • query_metrics
  • search_help_center
  • search_locations
  • upload_creative
  • list_public_audiences
  • publish_campaign

Only use plugins from developers you trust. Anthropic does not control which tools developers make available and cannot verify that they will work as intended or that they won’t change.

View all plugins

HubSpot

Auto-connect

CRM context for every answer, insight, and action

Add HubSpot in Claude (opens in new tab)

Wispr Flow

Auto-connect

Your meetings, notes, and tasks from Wispr Flow — now native context for Claude.

Add Wispr Flow in Claude (opens in new tab)

Notion

Auto-connect

Connect your Notion workspace to search, update, and power workflows across tools

Add Notion in Claude (opens in new tab)

Atlassian

Auto-connect

Search, read and update Jira, Confluence, Bitbucket, Loom and other Atlassian apps with your existing Atlassian permissions.

Add Atlassian in Claude (opens in new tab)

vidIQ

Research and create for YouTube, Instagram & TikTok

Add vidIQ in Claude (opens in new tab)

Linear

Auto-connect

Manage issues, projects & team workflows in Linear

Add Linear in Claude (opens in new tab)