Vibe Prospecting

Power your chat with B2B data to create lead lists, research companies, personalize your outreach, and more.

Add to Claude
(opens in new tab)

Search any company or professional to access emails, phone numbers, roles, growth signals, tech stack details, business events, website changes, and more. Use it to **find qualified leads**, **research prospects**, **create personalized outreach**, or **identify talent**, all directly within your chat. Vibe Prospecting provides fresh and compliant B2B data through a complete enrichment hub.

View all plugins

Google Drive

Search, read, and upload files instantly

Add Google Drive in Claude (opens in new tab)

Gmail

Draft replies, summarize threads, & search your inbox

Add Gmail in Claude (opens in new tab)

Google Calendar

Manage your schedule and coordinate meetings effortlessly

Add Google Calendar in Claude (opens in new tab)

Microsoft 365

Access SharePoint, OneDrive, Outlook, and Teams directly in Claude

Add Microsoft 365 in Claude (opens in new tab)

Canva

Auto-connect

Search, create, autofill, and export Canva designs

Add Canva in Claude (opens in new tab)

Slack

Auto-connect

Send messages, create canvases, and fetch Slack data

Add Slack in Claude (opens in new tab)