Viberate music data

Music industry data inside Claude — artists, tracks, festivals, charts.

Add to Claude
(opens in new tab)

Real streaming numbers, social metrics, playlist placements, audience geography, and chart rankings for millions of artists and tracks across Spotify, YouTube, TikTok, Instagram, Deezer, Shazam, and radio.

Tools

  • buy_subscription
  • cancel_subscription
  • get_artist_audience
  • get_artist_chart
  • get_artist_details
  • get_artist_events
  • get_artist_metrics
  • get_artist_spotify_playlists
  • get_artist_top_tracks_by_channel
  • get_artist_tracks
  • get_festival_chart
  • get_festival_details
  • get_festival_lineup
  • get_reference_data
  • get_subscription_status
  • get_track_chart
  • get_track_details
  • get_track_metrics
  • get_track_spotify_playlists
  • manage_subscription
  • search_artists
  • search_festivals
  • search_tracks

Only use plugins from developers you trust. Anthropic does not control which tools developers make available and cannot verify that they will work as intended or that they won’t change.

View all plugins

Google Calendar

Manage your schedule and coordinate meetings effortlessly

By Google

Add Google Calendar in Claude (opens in new tab)

Microsoft 365

Access SharePoint, OneDrive, Outlook, and Teams directly in Claude

By Anthropic

Add Microsoft 365 in Claude (opens in new tab)

vidIQ

Research and create for YouTube, Instagram & TikTok

By vidIQ

Add vidIQ in Claude (opens in new tab)

Spotify

Music and podcast recommendations, just for you.

By Spotify

Add Spotify in Claude (opens in new tab)

Wispr Flow

Auto-connect

Your meetings, notes, and tasks from Wispr Flow — now native context for Claude.

By Wispr Flow

Add Wispr Flow in Claude (opens in new tab)

Calendly

Manage scheduling and access meeting recaps

By Calendly

Add Calendly in Claude (opens in new tab)