Video Creation Skills

Branded, narrated videos made by Claude: concept explainers, product demos recorded from your web app, macOS app or terminal, tutorials, launch clips and 9:16 reels, with word-synced captions. Builds your brand kit first, voices with a free local voice by default (paid voices only after you approve the cost), reviews every video against automated quality gates and exports MP4s.

Other plugins

Frontend Design

Frontend design skill for UI/UX implementation

Superpowers

Core skills library for Claude Code: TDD, debugging, collaboration patterns, and proven techniques

Code Review

Automated code review for pull requests using multiple specialized agents with confidence-based scoring

Context7

Upstash Context7 MCP server for up-to-date documentation lookup. Connects to Context7's hosted remote MCP server (https://mcp.context7.com/mcp) — no local Node.js or npx required — to pull version-specific documentation and code examples directly from source repositories into your LLM context. Authenticate with Context7 when prompted.

Code Simplifier

Agent that simplifies and refines code for clarity, consistency, and maintainability while preserving functionality

Playwright

Browser automation and end-to-end testing MCP server by Microsoft. Enables Claude to interact with web pages, take screenshots, fill forms, click elements, and perform automated browser testing workflows.