Video Editor AI

Clip editing studio: trim and edit a video from your MegaScenes library with cuts, transitions and effects, saved as a finished MP4. No generative media model in the initial renderer.

Add to Claude
(opens in new tab)

What’s included

  • Video Editor AI MegascenesConnects to megascenes.com

  • library-video-editUse when the person wants an edited MP4 from your own video: create the finished file with MegaScenes and give them its file link.
  • library-video-edit-megascenesUse when the person wants an edited MP4 from your own video: create the finished file with MegaScenes and give them its file link.
View all plugins

Adobe

Design, combine, and edit with Adobe pro tools

Add Adobe in Claude (opens in new tab)

Small Business

Pre-built small business workflows to help you run and grow your business. Supports a majority of the tools you already use. You approve every step that touches money or customers. Install and then ask Claude to help you get onboarded.

Add Small Business in Claude (opens in new tab)

Miro

Access and create new content on Miro boards

Add Miro in Claude (opens in new tab)

Google Drive

Search, read, and upload files instantly

Add Google Drive in Claude (opens in new tab)

Microsoft 365

Access SharePoint, OneDrive, Outlook, and Teams directly in Claude

Add Microsoft 365 in Claude (opens in new tab)

Canva

Auto-connect

Search, create, autofill, and export Canva designs

Add Canva in Claude (opens in new tab)