Video Game Studio

Tell Claude your game idea and play it minutes later: a finished browser game with levels, sound and a real ending.

Add to Claude
(opens in new tab)

What’s included

video-game-studioUse when someone wants a game made or improved, 2D or 3D: a platformer, racing, shooting, puzzle, quiz, card or arcade game, also as a present or for a website. Makes it look finished.Skill
View all plugins

Figma

Auto-connect

Generate diagrams and better code from Figma context

Add Figma in Claude (opens in new tab)

Adobe

Design, combine, and edit with Adobe pro tools

Add Adobe in Claude (opens in new tab)

Design

Accelerate design workflows — critique, design system management, UX writing, accessibility audits, research synthesis, and dev handoff. From exploration to pixel-perfect specs.

Add Design in Claude (opens in new tab)

Small Business

Pre-built small business workflows to help you run and grow your business. Supports a majority of the tools you already use. You approve every step that touches money or customers. Install and then ask Claude to help you get onboarded.

Add Small Business in Claude (opens in new tab)

Miro

Access and create new content on Miro boards

Add Miro in Claude (opens in new tab)

Google Drive

Search, read, and upload files instantly

Add Google Drive in Claude (opens in new tab)