Video Generator

Motion card studio: turn ordered text cards into a finished MP4 with animated titles, accent shapes and transitions, saved in your MegaScenes library. Cards rendered locally without a generative media model.

Add to Claude
(opens in new tab)
  • Developer tierVerified plugins come from developers whose identity Anthropic has verified. Learn more. Verified
  • Made by MegaScenes

What’s included

  • Video Generator MegascenesappConnects to megascenes.com

  • motion-title-cardsUse when the person wants animated text cards as a finished MP4: render their supplied titles and supporting sentences with MegaScenes and give them the file link.
View all plugins

Canva

Auto-connect

Search, create, autofill, and export Canva designs

Add Canva in Claude (opens in new tab)

Figma

Auto-connect

Generate diagrams and better code from Figma context

Add Figma in Claude (opens in new tab)

Frontend Design

Frontend design skill for UI/UX implementation

Add Frontend Design in Claude (opens in new tab)

vidIQ

Research and create for YouTube, Instagram & TikTok

Add vidIQ in Claude (opens in new tab)

Adobe

Design, combine, and edit with Adobe pro tools

Add Adobe in Claude (opens in new tab)

Design

Accelerate design workflows — critique, design system management, UX writing, accessibility audits, research synthesis, and dev handoff. From exploration to pixel-perfect specs.

Add Design in Claude (opens in new tab)