Video Merger

Video Merger: joins 2 to 10 videos already in your MegaScenes library into one MP4, in the order you choose, each optionally trimmed, and saves the result back to your library with a download link. It can also list your library videos and show your account and credit balance.

Other plugins

Frontend Design

Frontend design skill for UI/UX implementation

Superpowers

Core skills library for Claude Code: TDD, debugging, collaboration patterns, and proven techniques

Code Review

Automated code review for pull requests using multiple specialized agents with confidence-based scoring

Context7

Upstash Context7 MCP server for up-to-date documentation lookup. Connects to Context7's hosted remote MCP server (https://mcp.context7.com/mcp) — no local Node.js or npx required — to pull version-specific documentation and code examples directly from source repositories into your LLM context. Authenticate with Context7 when prompted.

Code Simplifier

Agent that simplifies and refines code for clarity, consistency, and maintainability while preserving functionality

Playwright

Browser automation and end-to-end testing MCP server by Microsoft. Enables Claude to interact with web pages, take screenshots, fill forms, click elements, and perform automated browser testing workflows.