Video to Text

Transcribe a video to text and get a clean, readable transcript with times and speakers, in the chat or as a file. Subtitles too, if you ask for them. Attach the video or link to the file.

Add to Claude
(opens in new tab)
  • Developer tierVerified plugins come from developers whose identity Anthropic has verified. Learn more. Verified
  • Made by Pagespool

What’s included

  • Pagespool for Video TranscriptionConnects to api.pagespool.com

  • video-to-textTranscribe a video to text, a clean transcript with times and speakers, or subtitles (SRT). Use when somebody wants the words of a recording as text, from an attached or linked video or audio file, in…
View all plugins

Canva

Auto-connect

Search, create, autofill, and export Canva designs

Add Canva in Claude (opens in new tab)

Figma

Auto-connect

Generate diagrams and better code from Figma context

Add Figma in Claude (opens in new tab)

Frontend Design

Frontend design skill for UI/UX implementation

Add Frontend Design in Claude (opens in new tab)

vidIQ

Research and create for YouTube, Instagram & TikTok

Add vidIQ in Claude (opens in new tab)

Adobe

Design, combine, and edit with Adobe pro tools

Add Adobe in Claude (opens in new tab)

Design

Accelerate design workflows — critique, design system management, UX writing, accessibility audits, research synthesis, and dev handoff. From exploration to pixel-perfect specs.

Add Design in Claude (opens in new tab)