VideoDB

Video editing, transcripts, summaries, clips, highlights, Shorts and Reels, subtitles and video search. Answers, summaries and translations come from VideoDB's hosted AI models. The VideoDB server uploads media, creates shareable playback/download links, switches collections between public and private, sends webhook alerts and feedback, and can permanently delete media, collections and analysis data. Processing and GPU sandbox compute use account credits. Desktop screen/audio capture requires a

Add to Claude
(opens in new tab)

What’s included

  • screen-recorderScreen recording and live video with prior notice and consent from affected people. Connect cameras or live streams (RTSP, RTMP, HLS), monitor events and send webhook alerts, search or play back strea…
  • transcribe-videoTranscribe a video or audio file to text. Use when the user wants the transcript of a YouTube video, podcast, interview, lecture, meeting or call recording, voice note or their own file ("transcribe t…
  • vertical-shorts-and-reelsTurn a long video into vertical Shorts, Reels or TikToks, with the moments picked for the user. Use when the user wants the best parts, highlights, funniest moments or strongest hooks found in a podca…
  • video-clipsCut clips from a video. Use when the user wants a clip of a time range ("cut 1:10 to 1:40", "trim the first 30 seconds"), a highlight reel or supercut of the moments that match what they name ("every…
  • video-editorVideo editing on a timeline. Use when the user wants to edit a video or put one together from their clips, photos and audio ("edit this into a Reel", "merge these clips", "add music and a title", "mak…
  • video-searchFind a moment in a video or ask a question about it. Use when the user wants to search inside a video, a library, or a meeting recording ("find where they talk about pricing", "which scenes show a pho…

  • /clipCut a clip or highlight reel from a video. Usage - /videodb:clip <YouTube link, URL or m- id> <mm:ss-mm:ss | "highlights of ...">
  • /findFind a moment in a video or ask it a question. Usage - /videodb:find <YouTube link, URL or m- id> <what to look for, or a question>
  • /setupSet up VideoDB in this project: SDK, API key and the hosted MCP server, then verify the connection
  • /shortsPick the best moments of a long video for vertical Shorts, Reels or TikToks. Usage - /videodb:shorts <YouTube link, URL or m- id> [how many, how long, what kind of moments]
  • /subtitlesBurn subtitles into a video. Usage - /videodb:subtitles <YouTube link, URL or m- id> [style, e.g. "white on black box" or "translate to Spanish"]. For the transcript as text use /videodb:transcript…
  • /summarizeSummarize or analyze a video. Usage - /videodb:summarize <YouTube link, URL or m- id> [key points | chapters | action items | "scene by scene" | "editing breakdown"]
  • /transcriptGet the transcript of a video or audio file. Usage - /videodb:transcript <YouTube link, URL or m- id> [timestamps | speakers | srt | vtt | "translate to Spanish"]
View all plugins

Adobe

Design, combine, and edit with Adobe pro tools

Add Adobe in Claude (opens in new tab)

Small Business

Pre-built small business workflows to help you run and grow your business. Supports a majority of the tools you already use. You approve every step that touches money or customers. Install and then ask Claude to help you get onboarded.

Add Small Business in Claude (opens in new tab)

Miro

Access and create new content on Miro boards

Add Miro in Claude (opens in new tab)

Google Drive

Search, read, and upload files instantly

Add Google Drive in Claude (opens in new tab)

Microsoft 365

Access SharePoint, OneDrive, Outlook, and Teams directly in Claude

Add Microsoft 365 in Claude (opens in new tab)

Canva

Auto-connect

Search, create, autofill, and export Canva designs

Add Canva in Claude (opens in new tab)