VideoDB

Watch, search and edit videos with Claude. Find moments by what’s said or shown, then turn them into shareable clips.

Add to Claude
(opens in new tab)

VideoDB lets Claude understand what’s said and shown in videos, find matching moments, and turn them into playable clips. Start with a public video link or a video in your VideoDB library. Get answers and summaries backed by playable clips of the relevant moments, ready to watch and share.

Key capabilities:

• **Watch and understand videos:** Get answers and summaries backed by playable clips showing the relevant moments. Analyze scenes, actions, and on-screen text shot by shot, including videos without speech.

• **Find moments and make clips:** Search videos and searchable libraries by what’s said or shown, cut matching segments, and combine them into highlight reels, montages, or compilations.

• **Organize footage:** Create shot lists with fields such as location, shot size, subjects, and activities, and find relevant footage across your library.

• **Transcribe and add captions:** Transcribe speech into timestamped text, retrieve transcripts, and add burned-in subtitles.

• **Edit and reframe videos:** Trim footage, add text, images, or existing audio tracks, and reframe for Shorts and Reels. Stream the results or request an MP4 export.

• **Monitor and search live video:** Connect RTSP feeds for continuous analysis and indexing, search recorded moments, and send event alerts to a webhook you configure.

Try asking:

• "Break down this video shot by shot: framing, on-screen text, and pacing."

• "Find where they discuss pricing in this video and combine those moments into one clip."

• "Transcribe this video and add in captions."

Getting started

Connect your VideoDB account, then share a public video link or ask, "What’s in my VideoDB library?" For files on your computer, upload them at console.videodb.io first. The connector uses browser sign-in; no API key is needed in chat. Processing uses your VideoDB credits.

Tools

  • add_subtitles
  • aggregate_index
  • ask_collection
  • ask_video
  • compile_clips
  • connect_rtstream
  • create_collection
  • create_event
  • create_highlight_clip
  • create_index
  • create_rtstream_alert
  • create_rtstream_index
  • delete_audio
  • delete_collection
  • delete_image
  • delete_index
  • delete_scene_index
  • delete_understanding
  • delete_video
  • download_stream
  • download_timeline_render
  • export_rtstream_recording
  • generate_clip
  • generate_thumbnail

Only use plugins from developers you trust. Anthropic does not control which tools developers make available and cannot verify that they will work as intended or that they won’t change.

View all plugins

Canva

Auto-connect

Search, create, autofill, and export Canva designs

Add Canva in Claude (opens in new tab)

Figma

Auto-connect

Generate diagrams and better code from Figma context

Add Figma in Claude (opens in new tab)

Frontend Design

Frontend design skill for UI/UX implementation

Add Frontend Design in Claude (opens in new tab)

vidIQ

Research and create for YouTube, Instagram & TikTok

Add vidIQ in Claude (opens in new tab)

Adobe

Design, combine, and edit with Adobe pro tools

Add Adobe in Claude (opens in new tab)

Design

Accelerate design workflows — critique, design system management, UX writing, accessibility audits, research synthesis, and dev handoff. From exploration to pixel-perfect specs.

Add Design in Claude (opens in new tab)