VideoRecompress Studio

VideoRecompress Studio on your Windows PC from your AI agent: shrinking video files with H.265/AV1 and GPU encoding, one file or a whole folder. Runs locally on your files.

Add to Claude
(opens in new tab)

What’s included

  • Videorecompress StudioRuns on your computer

  • contenta-videoCompress and re-encode video files with the VideoRecompress Studio CLI (videorecompress). Use when the user asks to shrink videos, convert to H.265/HEVC, AV1 or VP9, prepare videos for WhatsApp, Disco…
View all plugins

Adobe

Design, combine, and edit with Adobe pro tools

Add Adobe in Claude (opens in new tab)

Small Business

Pre-built small business workflows to help you run and grow your business. Supports a majority of the tools you already use. You approve every step that touches money or customers. Install and then ask Claude to help you get onboarded.

Add Small Business in Claude (opens in new tab)

Miro

Access and create new content on Miro boards

Add Miro in Claude (opens in new tab)

Google Drive

Search, read, and upload files instantly

Add Google Drive in Claude (opens in new tab)

Microsoft 365

Access SharePoint, OneDrive, Outlook, and Teams directly in Claude

Add Microsoft 365 in Claude (opens in new tab)

Canva

Auto-connect

Search, create, autofill, and export Canva designs

Add Canva in Claude (opens in new tab)