vidIQ

Use live vidIQ creator intelligence to research YouTube and short-form video, analyze performance, and make stronger content decisions.

Add to Claude
(opens in new tab)

What’s included

  • vidiq-channel-auditAudit an authorized YouTube channel over 30, 60, or 90 days. Compare performance, formats, and portfolio patterns; recommend evidence-led actions without generating content or changing state.
  • vidiq-comment-insightsFind deidentified viewer phrases, questions, objections, and desired outcomes in YouTube comments, with transcripts as creator context. Use for audience research, hooks, titles, scripts, or offers.
  • vidiq-competitor-watchlistAudit an authorized YouTube channel's competitor watchlist, identify direct competitors and format references, discover emerging channels, and propose or execute explicitly approved follow/unfollow ch…
  • vidiq-get-startedConnect vidIQ MCP, check channels and credits, troubleshoot errors, recover jobs, and choose a workflow. Use for setup, connection or capability checks, and account or job problems.
  • vidiq-new-upload-reviewAssess a new YouTube upload against its channel's performance at the same publication age. Recommend whether to wait, inspect packaging, or reassess during its first hours or days.
  • vidiq-next-video-plannerRank original next-video opportunities for an authorized YouTube channel using channel fit, competitors, outliers, search demand, and trend timing. Use for topic selection and evidence-based briefs, w…

  • vidiq-mcp-specialistResearches creator opportunities and channel performance with vidIQ MCP, routes requests to the right workflow, and handles media jobs and authorized account changes.
View all plugins

Canva

Auto-connect

Search, create, autofill, and export Canva designs

Add Canva in Claude (opens in new tab)

Figma

Auto-connect

Generate diagrams and better code from Figma context

Add Figma in Claude (opens in new tab)

Shopify

Build, manage, and analyze your Shopify store

Add Shopify in Claude (opens in new tab)

Frontend Design

Frontend design skill for UI/UX implementation

Add Frontend Design in Claude (opens in new tab)

vidIQ

Research and create for YouTube, Instagram & TikTok

Add vidIQ in Claude (opens in new tab)

HubSpot

Auto-connect

CRM context for every answer, insight, and action

Add HubSpot in Claude (opens in new tab)