vidIQ

Research and create for YouTube, Instagram & TikTok

Add to Claude
(opens in new tab)

vidIQ gives Claude access to creator intelligence and content workflows across YouTube, Instagram, and TikTok. Research YouTube keywords, trends, outlier videos, channels, competitors, transcripts, comments, and performance data. Analyze connected channels with YouTube Analytics, generate titles, scripts, clips, and comment-reply drafts, find stock B-roll, compose and edit media, render motion graphics, and manage competitor watchlists. Discover public Instagram profiles and reels, and search Instagram and TikTok outlier content and creators.

Data for Instagram and TikTok comes from a mix of third-party sources and vidIQ’s own first-party collection. Instagram data is not sourced through Meta’s official API.

Tools

  • vidiq_keyword_research
  • vidiq_outliers
  • vidiq_similar_thumbnails
  • vidiq_channel_stats
  • vidiq_trending_videos
  • vidiq_channel_search
  • vidiq_video_earnings_estimate
  • vidiq_earnings_calculate
  • vidiq_video_stats
  • vidiq_get_videos_by_ids
  • vidiq_youtube_search
  • vidiq_get_channels_by_ids
  • vidiq_balance
  • vidiq_user_channels
  • vidiq_channel_videos
  • vidiq_video_transcript
  • vidiq_video_comments
  • vidiq_channel_performance_trends
  • vidiq_channel_analytics
  • vidiq_subscriber_insights
  • vidiq_trend_categories
  • vidiq_similar_channels
  • vidiq_similar_videos
  • vidiq_submit_feedback

Only use plugins from developers you trust. Anthropic does not control which tools developers make available and cannot verify that they will work as intended or that they won’t change.

View all plugins

Canva

Auto-connect

Search, create, autofill, and export Canva designs

By Canva

Add Canva in Claude (opens in new tab)

Figma

Auto-connect

Generate diagrams and better code from Figma context

By Figma

Add Figma in Claude (opens in new tab)

Adobe

Design, combine, and edit with Adobe pro tools

By Adobe Inc.

Add Adobe in Claude (opens in new tab)

Miro

Access and create new content on Miro boards

By Miro

Add Miro in Claude (opens in new tab)

HyperFrames by HeyGen

Edit videos, build motion effects, hooks and captions with Claude.

By HeyGen Technologies

Add HyperFrames by HeyGen in Claude (opens in new tab)

Picsart Media Studio

Turn your clips and photos into finished videos

By PicsArt, Inc.

Add Picsart Media Studio in Claude (opens in new tab)