Visier

Find people, productivity and business impact insights

Add to Claude
(opens in new tab)

Ask Vee questions about your people and work data in Visier. Get insights on work performance, employee satisfaction, attrition predictions, and retention of key team members. Requires a Vee subscription.

Tools

  • search_metrics
  • search_analytic_objects
  • search_dimensions_for_metric
  • search_dimensions_for_analytic_object
  • search_filter_dimension_members
  • search_analytic_object_properties
  • aggregate_metric_values
  • list_analytic_object_property_values

Only use plugins from developers you trust. Anthropic does not control which tools developers make available and cannot verify that they will work as intended or that they won’t change.

View all plugins

Gusto

Query and analyze your Gusto data

By Gusto

Add Gusto in Claude (opens in new tab)

Ashby

Search, analyze, and act on your recruiting data

By Ashby

Add Ashby in Claude (opens in new tab)

Lattice

Lattice, wherever you work.

By Lattice

Add Lattice in Claude (opens in new tab)

BambooHR

Look up employees, check time off, run reports, and manage goals and hiring

By BambooHR LLC

Add BambooHR in Claude (opens in new tab)

Deel

Manage your global workforce, right in Claude.

By Deel

Add Deel in Claude (opens in new tab)

Metaview

The AI platform for recruiting.

By Metaview

Add Metaview in Claude (opens in new tab)