VistaPrint

Create custom printed products

Add to Claude
(opens in new tab)

VistaPrint helps small businesses transform their ideas into custom printed products. Through easy-to-use digital tools and expert design support, we make it simple to create everything your business needs—from custom t-shirts and storefront signs to premium packaging and marketing materials. Whether your business is Food & Beverage, Health, Wellness and Beauty, Retail, or something else, VistaPrint can help you prepare for an event with eye-catching signage and displays, create gifts & giveaways for your employees and customers, and outfit your team with custom apparel like branded t-shirts, polos, sweatshirts and jackets.

Tools

  • add_to_cart
  • configure_product
  • create_document
  • edit_document
  • get_document
  • get_price
  • list_projects
  • product_details
  • refine_product_selections
  • remove_asset_background
  • render_preview
  • request_product_selection
  • search_assets
  • search_products
  • search_templates
  • upload_asset

Only use plugins from developers you trust. Anthropic does not control which tools developers make available and cannot verify that they will work as intended or that they won’t change.

View all plugins

Wispr Flow

Auto-connect

Your meetings, notes, and tasks from Wispr Flow — now native context for Claude.

By Wispr Flow

Add Wispr Flow in Claude (opens in new tab)

Notion

Auto-connect

Connect your Notion workspace to search, update, and power workflows across tools

By Notion

Add Notion in Claude (opens in new tab)

Atlassian

Auto-connect

Search, read and update Jira, Confluence, Bitbucket, Loom and other Atlassian apps with your existing Atlassian permissions.

By Atlassian

Add Atlassian in Claude (opens in new tab)

Shopify

Build, manage, and analyze your Shopify store

By Shopify

Add Shopify in Claude (opens in new tab)

HubSpot

Auto-connect

CRM context for every answer, insight, and action

By HubSpot

Add HubSpot in Claude (opens in new tab)

Linear

Auto-connect

Manage issues, projects & team workflows in Linear

By Linear (Linear Orbit, Inc.)

Add Linear in Claude (opens in new tab)