Vital Care Finder

Find and compare US doctors by specialty, medical need, location, and insurance plan.

Add to Claude
(opens in new tab)

Vital Care Finder helps people find primary and specialist care across the United States. Describe the type of doctor or medical issue, provide a ZIP code or city and state, and optionally add an insurance carrier or plan to filter results.

Compare nearby providers using distance, ratings, areas of clinical focus, insurance match, relative cost indicators, experience, and location details. Open a provider’s profile, view locations on a map, and call the practice directly.

Vital Care Finder does not book appointments or guarantee insurance coverage. Confirm availability, network status, and benefits with the provider and insurer.

Tools

  • find_doctor
  • find_insurance_plan

Only use plugins from developers you trust. Anthropic does not control which tools developers make available and cannot verify that they will work as intended or that they won’t change.

View all plugins

PubMed

Search biomedical literature from PubMed

Add PubMed in Claude (opens in new tab)

Strava

Analyze, summarize, and explore your Strava data

Add Strava in Claude (opens in new tab)

athletedata

Connect Garmin, WHOOP, Oura, Apple Health and 40+ apps so Claude can analyse your training, sleep and HRV and send workouts straight to your watch.

Add athletedata in Claude (opens in new tab)

Hevy

Hevy is a mobile app for tracking gym workouts. Analyse your workouts, build programs and save them to Hevy.

Add Hevy in Claude (opens in new tab)

Flexpa

All your health records, from your doctor's office to your health insurance, in one place

Add Flexpa in Claude (opens in new tab)

Levels

Use your Levels glucose, meals and lab data in Claude, and log from the chat.

Add Levels in Claude (opens in new tab)