Vm Disk Cleanup

Prevent and recover from disk-full errors in Cowork session VMs and Claude Code environments. Clears caches, temp files, build artifacts, and node_modules in phased cleanup.

Add to Claude
(opens in new tab)

What’s included

vm-cleanupSkill
View all plugins

Supabase

Auto-connect

Manage databases, authentication, and storage

Add Supabase in Claude (opens in new tab)

Vercel

Auto-connect

Analyze, debug, and manage projects and deployments

Add Vercel in Claude (opens in new tab)

Datadog

Auto-connect

Debug and resolve issues using Datadog telemetry

Add Datadog in Claude (opens in new tab)

Cloudflare

Build websites and applications, and manage your Cloudflare account

Add Cloudflare in Claude (opens in new tab)

Netlify

Create, deploy, manage, and secure websites on Netlify.

Add Netlify in Claude (opens in new tab)

Sentry

Search, query, and debug errors intelligently

Add Sentry in Claude (opens in new tab)