Vocal Remover

Vocal remover: split a song from your MegaScenes library into the instrumental and the vocals, two files for karaoke, covers, practice and remixes, or into six stems.

Add to Claude
(opens in new tab)
  • Developer tierVerified plugins come from developers whose identity Anthropic has verified. Learn more. Verified
  • Made by MegaScenes

What’s included

  • Megascenes Vocal RemoverConnects to megascenes.com

  • vocal-removerUse whenever the person asks for the vocals to be removed from a song, a karaoke or instrumental version, an a cappella, or a song split into stems. Delivers it as a finished file with Vocal Remover b…
View all plugins

Canva

Auto-connect

Search, create, autofill, and export Canva designs

Add Canva in Claude (opens in new tab)

Figma

Auto-connect

Generate diagrams and better code from Figma context

Add Figma in Claude (opens in new tab)

Frontend Design

Frontend design skill for UI/UX implementation

Add Frontend Design in Claude (opens in new tab)

vidIQ

Research and create for YouTube, Instagram & TikTok

Add vidIQ in Claude (opens in new tab)

Adobe

Design, combine, and edit with Adobe pro tools

Add Adobe in Claude (opens in new tab)

Spotify

Music and podcast recommendations, just for you.

Add Spotify in Claude (opens in new tab)