Voice Cleaner

Voice Cleaner: removes background noise from the speech in an audio or video file from your MegaScenes library and saves the cleaned copy back to your library. In a video the picture stays exactly the same and only the sound track is replaced.

Other plugins

Frontend Design

Frontend design skill for UI/UX implementation

Superpowers

Core skills library for Claude Code: TDD, debugging, collaboration patterns, and proven techniques

Code Review

Automated code review for pull requests using multiple specialized agents with confidence-based scoring

Context7

Upstash Context7 MCP server for up-to-date documentation lookup. Connects to Context7's hosted remote MCP server (https://mcp.context7.com/mcp) — no local Node.js or npx required — to pull version-specific documentation and code examples directly from source repositories into your LLM context. Authenticate with Context7 when prompted.

Code Simplifier

Agent that simplifies and refines code for clarity, consistency, and maintainability while preserving functionality

Playwright

Browser automation and end-to-end testing MCP server by Microsoft. Enables Claude to interact with web pages, take screenshots, fill forms, click elements, and perform automated browser testing workflows.