Voiceflow

Connect to Voiceflow, then build and improve agents with shared product guidance.

Add to Claude
(opens in new tab)

What’s included

  • VoiceflowConnects to mcp.voiceflow.com
  • Voiceflow KnowledgeConnects to www.voiceflow.com

  • voiceflowAnswer Voiceflow product and how-to questions, or build, customize, deploy, inspect, and debug agents and website widgets. Routes tasks to focused skills and cites current documentation for facts.
  • voiceflow-buildBuild or extend Voiceflow agents and playbooks, choose the right architecture, and connect routing and tools. Use after the user describes what they want to build.
  • voiceflow-debugDiagnose broken Voiceflow behavior from configuration, traces, and transcripts. Use for wrong routing, failed tools, empty values, or unexpected answers.
  • voiceflow-environmentsResolve Voiceflow environment aliases and drafts, clone environments, compare changes, and merge or publish only after the user confirms each action.
  • voiceflow-evaluationsCreate or run Voiceflow saved tests and evaluations, define quality criteria, and interpret test results without overstating coverage.
  • voiceflow-functionsCreate or debug Voiceflow function code, sandbox behavior, fetch parsing, outputs, and exit paths. Use when logic cannot be handled by an existing integration or one API request.
View all plugins

Superpowers

Core skills library for Claude Code: TDD, debugging, collaboration patterns, and proven techniques

Add Superpowers in Claude (opens in new tab)

Notion

Auto-connect

Connect your Notion workspace to search, update, and power workflows across tools

Add Notion in Claude (opens in new tab)

Atlassian

Auto-connect

Search, read and update Jira, Confluence, Bitbucket, Loom and other Atlassian apps with your existing Atlassian permissions.

Add Atlassian in Claude (opens in new tab)

Supabase

Auto-connect

Manage databases, authentication, and storage

Add Supabase in Claude (opens in new tab)

Linear

Auto-connect

Manage issues, projects & team workflows in Linear

Add Linear in Claude (opens in new tab)

Zoom for Claude

Auto-connect

Search, recap, and act on your Zoom meetings

Add Zoom for Claude in Claude (opens in new tab)