Voila API

Voila API: shipment creation, tracking, history, manifesting, webhooks, Sorted/Peoplevox/Mintsoft/Veeqo/JD integration

A definitive integration guide for the Voila API by The Despatch Company. This plugin equips Claude with comprehensive knowledge of Voila's REST API schemas, shipment workflows, and courier management capabilities — covering shipment creation, real-time tracking, manifesting, collections, webhooks, and pricing. It supports three shipping workflows: Smart Shipping (automatic courier selection), Manual Selection, and Bulk Asynchronous processing.

Includes detailed endpoint documentation across nine categories: authentication, couriers, labeling, tracking, smart shipping, pricing and services, webhooks, utilities, and third-party integrations with platforms like Sorted, Peoplevox, Mintsoft, Veeqo, and JD. Bundled Node.js and Python scripts let you query live courier data and field requirements directly.

How to use: Once installed, ask Claude about any Voila API operation. Try prompts like: "Create a shipment using Smart Shipping to a UK address", "How do I set up webhooks for tracking updates?", "Show me how to authenticate with the Voila API", "List available courier services and pricing for my parcel", or "Help me integrate Voila with Mintsoft". You can also use /voila-api to invoke the skill directly.

Other plugins

Frontend Design

Frontend design skill for UI/UX implementation

Superpowers

Core skills library for Claude Code: TDD, debugging, collaboration patterns, and proven techniques

Code Review

Automated code review for pull requests using multiple specialized agents with confidence-based scoring

Context7

Upstash Context7 MCP server for up-to-date documentation lookup. Connects to Context7's hosted remote MCP server (https://mcp.context7.com/mcp) — no local Node.js or npx required — to pull version-specific documentation and code examples directly from source repositories into your LLM context. Authenticate with Context7 when prompted.

Code Simplifier

Agent that simplifies and refines code for clarity, consistency, and maintainability while preserving functionality

Playwright

Browser automation and end-to-end testing MCP server by Microsoft. Enables Claude to interact with web pages, take screenshots, fill forms, click elements, and perform automated browser testing workflows.