Voltn

Search, read, organize and share your Voltn files from Claude, with each user's own permissions and a full audit trail.

Add to Claude
(opens in new tab)

Voltn is a European file sharing and collaboration platform. This connector gives Claude secure access to your Voltn space, so you can work with your documents in natural language.

What you can do:

- Find documents by name, full text or meaning, with date filters ("the contracts updated last month").

- Read and summarize files: Word, PDF and text documents, including earlier versions.

- Organize content: create folders, upload notes written by Claude, rename, move and copy files.

- Share securely: create share links with precise permissions (preview only, download, password, expiration), send files by email, or request files from third parties through deposit links.

- Stay in control: see who viewed or downloaded a share, the full activity of a file or folder, and its version history; extend or revoke links at any time.

Security by design:

- Each user signs in with their own Voltn account through OAuth, and every action runs with their existing permissions.

- The Voltn access token stays on the server and is never exposed to the AI.

- Every action is recorded in Voltn's audit trail, including the connector's identity and the originating IP address.

- The connector never deletes files or folders.

Tools

  • browse_folder
  • copy
  • create_deposit_link
  • create_folder
  • create_upload_link
  • download_file
  • file_activity
  • file_info
  • folder_activity
  • get_download_url
  • get_path
  • list_deposit_links
  • list_roots
  • list_shares
  • list_versions
  • move
  • read_file
  • recent_files
  • rename
  • request_files_by_email
  • resolve_path
  • revoke_deposit_link
  • revoke_share
  • search

Only use plugins from developers you trust. Anthropic does not control which tools developers make available and cannot verify that they will work as intended or that they won’t change.

View all plugins

Wispr Flow

Auto-connect

Your meetings, notes, and tasks from Wispr Flow — now native context for Claude.

By Wispr Flow

Add Wispr Flow in Claude (opens in new tab)

Notion

Auto-connect

Connect your Notion workspace to search, update, and power workflows across tools

By Notion

Add Notion in Claude (opens in new tab)

Atlassian

Auto-connect

Search, read and update Jira, Confluence, Bitbucket, Loom and other Atlassian apps with your existing Atlassian permissions.

By Atlassian

Add Atlassian in Claude (opens in new tab)

HubSpot

Auto-connect

CRM context for every answer, insight, and action

By HubSpot

Add HubSpot in Claude (opens in new tab)

Linear

Auto-connect

Manage issues, projects & team workflows in Linear

By Linear (Linear Orbit, Inc.)

Add Linear in Claude (opens in new tab)

Granola

Auto-connect

The AI notepad for meetings, now in Claude. Ask about your notes, transcripts and meeting context.

By Granola

Add Granola in Claude (opens in new tab)