Voluum

Manage and analyze your Voluum ad-tracking campaigns directly from Claude.

Add to Claude
(opens in new tab)

Connect Claude to Voluum, the performance-marketing tracking and analytics platform. Query campaigns, offers, landers, and traffic sources; run and break down reports; manage automation rules; and optimize paid-traffic campaigns — all in natural language. Uses your own Voluum OAuth login and acts on your behalf against the live Voluum API.

Tools

  • any_affiliate_network_created
  • any_campaign_created
  • any_flow_created
  • any_lander_created
  • any_offer_created
  • any_traffic_source_created
  • archive_affiliate_networks
  • archive_campaigns
  • archive_flows
  • archive_landers
  • archive_offers
  • archive_traffic_sources
  • bulk_create_landers_csv
  • bulk_create_offers_csv
  • bulk_update_campaigns_csv
  • bulk_update_landers_csv
  • bulk_update_offers_csv
  • clear_integration_mappings
  • create_affiliate_network
  • create_campaign
  • create_custom_column
  • create_flow
  • create_integration
  • create_lander

Only use plugins from developers you trust. Anthropic does not control which tools developers make available and cannot verify that they will work as intended or that they won’t change.

View all plugins

Schedule posts, analyze, and manage social media with AI

By Metricool

Add Metricool Social Media Management in Claude (opens in new tab)

Windsor.ai

Instagram, Meta Ads, Google Ads, Google Analytics, Google Search Console, Google Business Profile, YouTube, TikTok, LinkedIn & 350+ sources. Report on them and manage ads and posts.

By Windsor.ai

Add Windsor.ai in Claude (opens in new tab)

Windsor.ai for Social Media

Analyze and post organic social content across Instagram, Facebook, TikTok, YouTube, LinkedIn, Threads and Google Business Profile. Reply to comments and reviews, update videos and listings.

By Windsor.ai

Add Windsor.ai for Social Media in Claude (opens in new tab)

Analyze & manage ad campaigns & social. PPC, SEO, ecommerce & social media analytics. Google Ads, Meta Ads, Facebook Ads, TikTok Ads, LinkedIn Ads, Instagram, Google Analytics, Search Console & more

By Supermetrics

Add Supermetrics Marketing Analytics in Claude (opens in new tab)

Buffer

Plan, schedule and analyze your social media posts

By Buffer

Add Buffer in Claude (opens in new tab)

Klaviyo

Report, strategize & create with real-time Klaviyo data

By Klaviyo

Add Klaviyo in Claude (opens in new tab)