Vouch

**Stage. Verify. Promote.**

  • Developer tierVerified plugins come from developers whose identity Anthropic has verified. Learn more. Verified

What’s included

  • vouch-initScaffold a new vouch pipeline project — interview-style. Produces pipeline.md describing stages, optional budget.json wallet, optional checklist.md witness template, and an initial state file. Use thi…
  • vouch-promoteTournament-gate ANY change to a Claude Code artifact. Candidates can be prompts, SKILL.md files, subagent definitions, MCP/settings configs, hooks, agent flows, full pipeline.md files — anything you'd…
  • vouch-resumeResume a failed or interrupted vouch run. Re-runs phases that are in failed/skipped state without disturbing completed phases. Useful after a crash, after topping up the budget, or after fixing whatev…
  • vouch-runExecute a vouch pipeline by running stages sequentially, debiting the budget per stage, spawning the vouch-stage subagent for the work, and optionally calling vouch-adversary on any Claim objects in t…
  • vouch-statusPrint a compact status dashboard for a vouch project — current run progress, phase breakdown, last-N runs, budget balance, latest adversary survival rate. Useful at any point during or after a run.
  • vouch-verifyRun the vouch adversary against a list of Claims and write verified verdicts. Use this standalone (without /vouch-run) when you already have a JSON file of claims and want survival scores attached. In…
  • vouch-witnessEvaluate a target document against a markdown checklist. Produces a witness report with per-section pass/fail, severity-weighted score, and follow-up questions sourced from the markdown — not from cod…

  • vouch-adversaryVerify a list of claim objects against one or more verification modes (source / contradiction / cross_reference / temporal). Returns the same claim list with verdicts, confidence_delta, and quotes att…
  • vouch-judgeCompare two candidates under a named judging criterion and return a winner verdict. Candidates can be prompts, SKILL.md files, subagent definitions, settings/MCP configs, hooks, pipeline.md files, or…
  • vouch-stageExecute one stage of a vouch pipeline. Reads the stage description from pipeline.md, runs whatever the stage requires (LLM call, tool invocation, computation), and writes the result as JSON to the pat…
View all plugins

Google Drive

Search, read, and upload files instantly

Add Google Drive in Claude (opens in new tab)

Gmail

Draft replies, summarize threads, & search your inbox

Add Gmail in Claude (opens in new tab)

Google Calendar

Manage your schedule and coordinate meetings effortlessly

Add Google Calendar in Claude (opens in new tab)

Microsoft 365

Access SharePoint, OneDrive, Outlook, and Teams directly in Claude

Add Microsoft 365 in Claude (opens in new tab)

Canva

Auto-connect

Search, create, autofill, and export Canva designs

Add Canva in Claude (opens in new tab)

Slack

Auto-connect

Send messages, create canvases, and fetch Slack data

Add Slack in Claude (opens in new tab)