VillageSQL Skills

Skills for VillageSQL (MySQL with extensions): build extensions end-to-end (including porting PostgreSQL extensions to MySQL) and install VillageSQL Server.

Add to Claude
(opens in new tab)

Builds production-quality VillageSQL (MySQL) extensions end-to-end through a structured 7-phase, persona-driven workflow. Five specialized personas — Product Strategist, Architect, Team Lead, CTO, and End-User — each own distinct phases with strict quality gates, ensuring every extension passes feasibility analysis, incremental implementation with parallel code review, CTO quality audit, and live user acceptance testing before delivery.

The skill dynamically discovers the current VillageSQL Extension Framework (VEF) API from live SDK headers rather than hardcoded references, ensuring compatibility across SDK updates. It supports both C++ (default) and Rust extensions, and is commonly used to port PostgreSQL extensions to MySQL using a dedicated porting guide. Each phase produces tracked artifacts — architecture docs, limitation logs, acceptance criteria, and test output — so nothing is lost between steps.

How to use: Install the plugin and invoke the skill to start building an extension. The workflow begins automatically at Phase 0, where you describe your extension and confirm your environment. Example prompts:

/vsql-extension-builder Build a JSON path query extension for MySQL — starts the full 7-phase workflow from scratch.
/vsql-extension-builder Port the pg_trgm trigram extension from PostgreSQL to MySQL — activates the PostgreSQL porting guide and walks through adaptation.
Say resume at any point to pick up from the last completed gate after a session interruption.

The workflow handles scaffold generation from GitHub templates, CMake build configuration, automated test execution, three parallel code-review agents (Reuse, Quality, Efficiency), a CTO critic checklist audit, and final documentation generation including README, TESTING guide, known limitations with upstream issue drafts, and a structured closing summary.

What’s included

  • Villagesql DocsConnects to villagesql.com

  • vsql-docsAnswer a VillageSQL question from the published documentation at villagesql.com/docs. Use when the user asks how a VillageSQL feature, extension, SQL statement, system variable, or error message works…
  • vsql-extension-builderBuild a VillageSQL extension — custom SQL functions or custom types — in C++ or Rust, including a port of an existing PostgreSQL extension. Use when the user wants to create, scaffold, test, or port a…
  • vsql-install-serverGet a working VillageSQL server on this machine and prove it works — choose an install path (installer, Docker, or source), start the server, connect, load a bundled extension, and call one of its fun…
View all plugins

Supabase

Auto-connect

Manage databases, authentication, and storage

Add Supabase in Claude (opens in new tab)

Cloudflare

Build websites and applications, and manage your Cloudflare account

Add Cloudflare in Claude (opens in new tab)

Superpowers

Core skills library for Claude Code: TDD, debugging, collaboration patterns, and proven techniques

Add Superpowers in Claude (opens in new tab)

Vercel

Auto-connect

Analyze, debug, and manage projects and deployments

Add Vercel in Claude (opens in new tab)

Playwright

Browser automation and end-to-end testing MCP server by Microsoft. Enables Claude to interact with web pages, take screenshots, fill forms, click elements, and perform automated browser testing workflows.

Add Playwright in Claude (opens in new tab)

Datadog

Auto-connect

Debug and resolve issues using Datadog telemetry

Add Datadog in Claude (opens in new tab)