Vuetify MCP

Official Vuetify docs, APIs, and bins for AI agents

Add to Claude
(opens in new tab)

Vuetify MCP is the official hosted Model Context Protocol server for the Vuetify ecosystem. It gives Claude, Cursor, Grok, and other MCP clients live, queryable access to Vuetify 3/4 component and directive APIs, installation and feature guides, FAQs, release notes, v3→v4 upgrade guidance, and the Vuetify0 (headless) composable/component surface.

Public documentation tools work with no account. Creating or updating Vuetify Bins, Playground demos, and vtfy.link short URLs uses Vuetify One OAuth (not a pasted API key).

Use it when an agent needs current Vuetify APIs instead of training-cutoff guesses: install a Vite/Nuxt app the documented way, look up VBtn props, migrate a v3 project, or pull a v0 selection/form primitive before inventing one.

Hosted endpoint: https://mcp.vuetifyjs.com/mcp (streamable HTTP).

Tools

  • create_bug_report
  • create_vuetify_bin
  • create_vuetify_link
  • create_vuetify_playground
  • get_all_bins
  • get_all_links
  • get_all_playgrounds
  • get_bin
  • get_component_api_by_version
  • get_directive_api_by_version
  • get_exposed_exports
  • get_feature_guide
  • get_feature_guides
  • get_frequently_asked_questions
  • get_installation_guide
  • get_playground
  • get_release_notes_by_version
  • get_upgrade_guide
  • get_v4_breaking_changes
  • get_vuetify0_component_guide
  • get_vuetify0_component_list
  • get_vuetify0_composable_guide
  • get_vuetify0_composable_list
  • get_vuetify0_exports_list

Only use plugins from developers you trust. Anthropic does not control which tools developers make available and cannot verify that they will work as intended or that they won’t change.

View all plugins

Vercel

Auto-connect

Analyze, debug, and manage projects and deployments

By Vercel

Add Vercel in Claude (opens in new tab)

Context7

Up-to-date docs for LLMs and AI code editors

By Context7

Add Context7 in Claude (opens in new tab)

Microsoft Learn

Search trusted Microsoft docs to power your development

By Microsoft

Add Microsoft Learn in Claude (opens in new tab)

Atlassian

Auto-connect

Search, read and update Jira, Confluence, Bitbucket, Loom and other Atlassian apps with your existing Atlassian permissions.

By Atlassian

Add Atlassian in Claude (opens in new tab)

Supabase

Auto-connect

Manage databases, authentication, and storage

By Supabase

Add Supabase in Claude (opens in new tab)

Linear

Auto-connect

Manage issues, projects & team workflows in Linear

By Linear (Linear Orbit, Inc.)

Add Linear in Claude (opens in new tab)