Vybit Notifications

Send push notifications with personalized sounds via the Vybit platform

Add to Claude
(opens in new tab)

Integrates Claude with the Vybit notification platform. Create and manage notification endpoints (vybits), trigger push notifications with custom sounds, browse and subscribe to public vybits, manage access permissions, view notification logs, and monitor API usage.

Tools

  • vybit_list
  • vybit_get
  • vybit_create
  • vybit_update
  • vybit_delete
  • vybit_trigger
  • sounds_list
  • sound_get
  • meter_get
  • get_current_time
  • vybits_browse_public
  • vybit_get_public
  • subscription_create
  • subscriptions_list
  • subscription_get
  • subscription_update
  • subscription_delete
  • logs_list
  • log_get
  • vybit_logs
  • subscription_logs
  • peeps_list
  • peep_get
  • peep_create

Only use plugins from developers you trust. Anthropic does not control which tools developers make available and cannot verify that they will work as intended or that they won’t change.

View all plugins

Google Drive

Search, read, and upload files instantly

By Google

Add Google Drive in Claude (opens in new tab)

Gmail

Draft replies, summarize threads, & search your inbox

By Google

Add Gmail in Claude (opens in new tab)

Google Calendar

Manage your schedule and coordinate meetings effortlessly

By Google

Add Google Calendar in Claude (opens in new tab)

Microsoft 365

Access SharePoint, OneDrive, Outlook, and Teams directly in Claude

By Anthropic

Add Microsoft 365 in Claude (opens in new tab)

Canva

Auto-connect

Search, create, autofill, and export Canva designs

By Canva

Add Canva in Claude (opens in new tab)

Slack

Auto-connect

Send messages, create canvases, and fetch Slack data

By Slack

Add Slack in Claude (opens in new tab)