Vylo

Your meeting memory

Add to Claude
(opens in new tab)

Vylo records your meetings and writes clean English notes, across 18+ Indian languages. Connect it to Claude to ask about your own conversations — what was said, what you agreed to, and what you still owe someone. Read-only: Claude can see your meetings, summaries and transcripts, and can change nothing.

Tools

  • get_call_summaries
  • get_capabilities
  • get_transcript
  • list_calls
  • list_commitments
  • list_folders
  • list_team
  • list_people

Only use plugins from developers you trust. Anthropic does not control which tools developers make available and cannot verify that they will work as intended or that they won’t change.

View all plugins

Notion

Auto-connect

Connect your Notion workspace to search, update, and power workflows across tools

By Notion

Add Notion in Claude (opens in new tab)

Granola

Auto-connect

The AI notepad for meetings, now in Claude. Ask about your notes, transcripts and meeting context.

By Granola

Add Granola in Claude (opens in new tab)

Zoom for Claude

Auto-connect

Search, recap, and act on your Zoom meetings

By Zoom

Add Zoom for Claude in Claude (opens in new tab)

Wispr Flow

Auto-connect

Your meetings, notes, and tasks from Wispr Flow — now native context for Claude.

By Wispr Flow

Add Wispr Flow in Claude (opens in new tab)

Your meeting notes, transcripts, and context – now part of every Claude conversation

By Fathom

Add Fathom – Your Meeting Intelligence Layer in Claude (opens in new tab)

Plaud

Search and extract insights from your Plaud recordings.

By Plaud

Add Plaud in Claude (opens in new tab)