Wander.md

Search, read, create and edit notes in Wander.

Add to Claude
(opens in new tab)

What’s included

  • WanderConnects to mcp.wander.md

  • wander-notesSearches, reads, creates, edits and organizes Wander notes, keeps images and files in a vault, shows history, undoes changes, and publishes or deletes a note when asked. Use when the person asks what…
  • wander-onboardingStarts a person on Wander: lists the vaults this connection can see, offers a new vault when there is none, and says how writes and undo work. Use when the person first asks about Wander or their note…
View all plugins

Notion

Auto-connect

Connect your Notion workspace to search, update, and power workflows across tools

Add Notion in Claude (opens in new tab)

Zoom for Claude

Auto-connect

Search, recap, and act on your Zoom meetings

Add Zoom for Claude in Claude (opens in new tab)

Google Drive

Search, read, and upload files instantly

Add Google Drive in Claude (opens in new tab)

Microsoft 365

Access SharePoint, OneDrive, Outlook, and Teams directly in Claude

Add Microsoft 365 in Claude (opens in new tab)

Slack

Auto-connect

Send messages, create canvases, and fetch Slack data

Add Slack in Claude (opens in new tab)

Atlassian

Auto-connect

Search, read and update Jira, Confluence, Bitbucket, Loom and other Atlassian apps with your existing Atlassian permissions.

Add Atlassian in Claude (opens in new tab)