Waybill.ge

Connect Claude to your company's financial systems in Georgia: issue and track RS.GE e-waybills and e-invoices, view petroleum special invoices and confirm or reject the ones you receive, ask read-only questions about your Balance.ge or 1C (OneSoft) accounting, QuickShipper deliveries, GeoNav vehicles and Bank of Georgia, TBC Bank and ProCredit Bank accounts, and check companies in the public registry (NAPR) and official NBG exchange rates, in plain language.

Other plugins

Frontend Design

Frontend design skill for UI/UX implementation

Superpowers

Core skills library for Claude Code: TDD, debugging, collaboration patterns, and proven techniques

Code Review

Automated code review for pull requests using multiple specialized agents with confidence-based scoring

Context7

Upstash Context7 MCP server for up-to-date documentation lookup. Connects to Context7's hosted remote MCP server (https://mcp.context7.com/mcp) — no local Node.js or npx required — to pull version-specific documentation and code examples directly from source repositories into your LLM context. Authenticate with Context7 when prompted.

Code Simplifier

Agent that simplifies and refines code for clarity, consistency, and maintainability while preserving functionality

Playwright

Browser automation and end-to-end testing MCP server by Microsoft. Enables Claude to interact with web pages, take screenshots, fill forms, click elements, and perform automated browser testing workflows.