Wealthbox

Advisor workflows for Wealthbox CRM: onboarding data orchestration, client service request tracking, recommendation and suitability records, client meeting preparation, and identifying clients affected by external changes.

Add to Claude
(opens in new tab)

What’s included

  • document-recommendation-suitabilityCombine interaction evidence and current financial data into a complete record of the client context, recommendation, targeted risk, supporting rationale, and resulting work.
  • identify-clients-affected-by-changeRead an external change and determine which Wealthbox clients or prospects are likely to be affected and what follow-up should occur.
  • manage-client-service-requestConvert a client request into a tracked, multi-step Wealthbox service process informed by the complete client relationship.
  • orchestrate-onboarding-dataBuild a verified onboarding data set from uploaded materials and connected systems, reconcile conflicting sources, and route the resulting information and work to Wealthbox and the appropriate special…
  • prepare-client-meetingCreate a concise, decision-ready briefing for an upcoming client or prospect meeting by synthesizing the complete client relationship across connected systems.
View all plugins

Small Business

Pre-built small business workflows to help you run and grow your business. Supports a majority of the tools you already use. You approve every step that touches money or customers. Install and then ask Claude to help you get onboarded.

Add Small Business in Claude (opens in new tab)

HubSpot

Auto-connect

CRM context for every answer, insight, and action

Add HubSpot in Claude (opens in new tab)

monday.com

Auto-connect

monday.com project management & CRM for projects, tasks, portfolios, boards, workflows, milestones, dependencies, forms, dashboards, cross-project portfolio status, and critical paths.

Add monday.com in Claude (opens in new tab)

Atlassian

Auto-connect

Search, read and update Jira, Confluence, Bitbucket, Loom and other Atlassian apps with your existing Atlassian permissions.

Add Atlassian in Claude (opens in new tab)

Linear

Auto-connect

Manage issues, projects & team workflows in Linear

Add Linear in Claude (opens in new tab)

ClickUp

Auto-connect

Project management & collaboration for teams & agents

Add ClickUp in Claude (opens in new tab)