Wealthbox

Search, update, and manage Wealthbox data from inside Claude

Add to Claude
(opens in new tab)

Wealthbox is a CRM built for financial advisors and wealth management firms. This connector brings your Wealthbox data directly into Claude.

Search and update contacts, review and add notes, and track opportunities across your pipeline. Manage projects and workflow templates, and look up or create tasks. Check calendar events and meetings tied to any client. Work with the custom objects and custom fields specific to your firm, add comments and tags to keep records organized, link related contacts together, and look up users, teams, and workspaces across your organization.

Built for financial advisors, enterprise RIA firms, and broker-dealers already running client relationships in Wealthbox. Ask Claude to prep for a client meeting, follow up on a deal, or update a record, and it works directly against your live CRM data.

Tools

  • AddRelatedContact
  • AddTag
  • CreateComment
  • CreateContact
  • CreateCustomObject
  • CreateEvent
  • CreateNote
  • CreateOpportunity
  • CreateProject
  • CreateTag
  • CreateTask
  • CreateWorkflow
  • GetContact
  • GetCustomFieldValue
  • GetCustomObject
  • GetCustomObjectType
  • GetEvent
  • GetMeeting
  • GetNote
  • GetOpportunity
  • GetOpportunityPipeline
  • GetOpportunityStage
  • GetProject
  • GetRepeatingTask

Only use plugins from developers you trust. Anthropic does not control which tools developers make available and cannot verify that they will work as intended or that they won’t change.

View all plugins

Wispr Flow

Auto-connect

Your meetings, notes, and tasks from Wispr Flow — now native context for Claude.

Add Wispr Flow in Claude (opens in new tab)

HubSpot

Auto-connect

CRM context for every answer, insight, and action

Add HubSpot in Claude (opens in new tab)

monday.com

Auto-connect

monday.com project management & CRM for projects, tasks, portfolios, boards, workflows, milestones, dependencies, forms, dashboards, cross-project portfolio status, and critical paths.

Add monday.com in Claude (opens in new tab)

Small Business

Pre-built small business workflows to help you run and grow your business. Supports a majority of the tools you already use. You approve every step that touches money or customers. Install and then ask Claude to help you get onboarded.

Add Small Business in Claude (opens in new tab)

Google Calendar

Manage your schedule and coordinate meetings effortlessly

Add Google Calendar in Claude (opens in new tab)

Microsoft 365

Access SharePoint, OneDrive, Outlook, and Teams directly in Claude

Add Microsoft 365 in Claude (opens in new tab)