Webex Meetings

AI-powered workflows for Webex meetings

Add to Claude
(opens in new tab)

Streamline meeting management with automated scheduling, transcript access, and recaps.

Tools

  • webex-list-meetings
  • webex-create-meeting
  • webex-update-meeting
  • webex-delete-meeting
  • webex-get-meeting-status
  • webex-get-meeting-summary
  • webex-list-recordings
  • webex-list-transcripts

Only use plugins from developers you trust. Anthropic does not control which tools developers make available and cannot verify that they will work as intended or that they won’t change.

View all plugins

ClickUp

Auto-connect

Project management & collaboration for teams & agents

By ClickUp

Add ClickUp in Claude (opens in new tab)

Wispr Flow

Auto-connect

Your meetings, notes, and tasks from Wispr Flow — now native context for Claude.

By Wispr Flow

Add Wispr Flow in Claude (opens in new tab)

Gmail

Draft replies, summarize threads, & search your inbox

By Google

Add Gmail in Claude (opens in new tab)

Microsoft 365

Access SharePoint, OneDrive, Outlook, and Teams directly in Claude

By Anthropic

Add Microsoft 365 in Claude (opens in new tab)

Slack

Auto-connect

Send messages, create canvases, and fetch Slack data

By Slack

Add Slack in Claude (opens in new tab)

Notion

Auto-connect

Connect your Notion workspace to search, update, and power workflows across tools

By Notion

Add Notion in Claude (opens in new tab)