Webex for Claude

Access your Webex meetings, messaging, and Vidcast content securely in Claude.

Add to Claude
(opens in new tab)

Webex Suite MCP gives you secure access to your Webex meetings, messages, and Vidcast content right inside Claude, everything you need is available where you work.

Meetings - View your upcoming and past meetings, check who attended and their status, create or update a meeting, get meeting summaries, and access recordings and transcripts all through a simple ask.

"What meetings do I have this week?"

"Summarise my last team meeting."

"Schedule a 30-min call with my team on Friday at 2pm."

"Show me the transcripts from yesterday's product review."

Messaging - Search across all your Webex spaces and messages, read or send messages, create and manage spaces, and share or download files without opening Webex.

"Find all my unread messages for today”

"Create a new space called 'FY27 Planning’”

"What's the latest update in the launch-readiness space?"

Vidcast - Browse your own videos, find content shared with you, search across org-wide Vidcasts, and get transcripts or highlights from any video so you can get the key moments from any video.

"Show me videos that were shared with me in this week.”

"Get the highlights from the yesterday’s all-hands video."

"Find Vidcast videos about the new product onboarding."

All of this works securely through your existing Webex account, no new logins, no extra setup required.

Tools

  • vidcast-get-video-highlights
  • vidcast-get-video-transcript
  • vidcast-list-my-videos
  • vidcast-list-shared-with-me
  • vidcast-search-videos
  • webex-download-file
  • webex-get-meeting-status
  • webex-get-meeting-summary
  • webex-get-message
  • webex-get-space
  • webex-list-meetings
  • webex-list-recordings
  • webex-list-transcripts
  • webex-manage-meeting
  • webex-manage-membership
  • webex-manage-space
  • webex-manage-webhook
  • webex-search-messages
  • webex-search-spaces
  • webex-share-file
  • webex-upload-file

Only use plugins from developers you trust. Anthropic does not control which tools developers make available and cannot verify that they will work as intended or that they won’t change.

View all plugins

HubSpot

Auto-connect

CRM context for every answer, insight, and action

By HubSpot

Add HubSpot in Claude (opens in new tab)

ClickUp

Auto-connect

Project management & collaboration for teams & agents

By ClickUp

Add ClickUp in Claude (opens in new tab)

Wispr Flow

Auto-connect

Your meetings, notes, and tasks from Wispr Flow — now native context for Claude.

By Wispr Flow

Add Wispr Flow in Claude (opens in new tab)

Gmail

Draft replies, summarize threads, & search your inbox

By Google

Add Gmail in Claude (opens in new tab)

Microsoft 365

Access SharePoint, OneDrive, Outlook, and Teams directly in Claude

By Anthropic

Add Microsoft 365 in Claude (opens in new tab)

Slack

Auto-connect

Send messages, create canvases, and fetch Slack data

By Slack

Add Slack in Claude (opens in new tab)