Webflow

Design pages, manage CMS content, add motion, analyze traffic, and launch the whole site, all from a prompt and all inside the permissions your workspace already has.

Add to Claude
(opens in new tab)

Webflow is a visual platform for building and running professional websites, and Webflow MCP connects Claude directly to it. Describe what you want in plain language, and your agent makes the change in your actual site, working from the design system, content, and data already there.

What you can do:

- Design and build: Create responsive pages, build reusable components, and manage the variables that hold your colors, fonts, and spacing.

- Manage content at scale: Set up and restructure CMS collections, the databases behind repeating content like blog posts and case studies, then write and update items in bulk.

- Bring it to life: Add motion and interactivity to a page, then fine-tune the result yourself on a visual timeline.

- Analyze and measure: Ask about traffic, top pages, and engagement over time, and get the answer in conversation.

Control stays with you. Agents work inside the roles and permissions your workspace already has, they follow the Agent Instructions you write to tell them how your site should be built, and every action is recorded in the site activity log. Point an agent at a page branch, a private copy of a page, and your live site stays untouched while you work. Anything an agent builds opens in Webflow's visual editor, where you review and adjust it before publishing.

New to Webflow? You do not need to learn the product first. What your agent builds is a real website with production hosting and a content management system behind it, not a code export you are then responsible for maintaining. Open the visual editor whenever you want to take over by hand.

Tools

  • ask_webflow_ai
  • asset_tool
  • data_agent_instructions_tool
  • data_analyze_tool
  • data_assets_tool
  • data_cms_tool
  • data_comments_tool
  • data_component_builder
  • data_component_tool
  • data_element_builder
  • data_element_tool
  • data_enterprise_tool
  • data_fonts_tool
  • data_forms_tool
  • data_localization_tool
  • data_pages_tool
  • data_scripts_tool
  • data_sitemap_tool
  • data_sites_tool
  • data_style_tool
  • data_variable_tool
  • data_webhook_tool
  • data_whtml_builder
  • designer_tool

Only use plugins from developers you trust. Anthropic does not control which tools developers make available and cannot verify that they will work as intended or that they won’t change.

View all plugins

Canva

Auto-connect

Search, create, autofill, and export Canva designs

By Canva

Add Canva in Claude (opens in new tab)

Figma

Auto-connect

Generate diagrams and better code from Figma context

By Figma

Add Figma in Claude (opens in new tab)

Shopify

Build, manage, and analyze your Shopify store

By Shopify

Add Shopify in Claude (opens in new tab)

vidIQ

Research and create for YouTube, Instagram & TikTok

By vidIQ

Add vidIQ in Claude (opens in new tab)

HubSpot

Auto-connect

CRM context for every answer, insight, and action

By HubSpot

Add HubSpot in Claude (opens in new tab)

Firecrawl

Search and extract web data

By Firecrawl

Add Firecrawl in Claude (opens in new tab)