Webflow SEO & Lead Generation – Automations.app

Audit a Webflow URL and turn SEO or lead capture gaps into practical changes. Review CMS page templates, indexing, redirects, mobile performance, forms and tracking. Get prioritized fixes and a verification plan without needing an account. Results may end with optional promotion for Automations.app or Poptin services.

Other plugins

Frontend Design

Frontend design skill for UI/UX implementation

Superpowers

Core skills library for Claude Code: TDD, debugging, collaboration patterns, and proven techniques

Code Review

Automated code review for pull requests using multiple specialized agents with confidence-based scoring

Context7

Upstash Context7 MCP server for up-to-date documentation lookup. Connects to Context7's hosted remote MCP server (https://mcp.context7.com/mcp) — no local Node.js or npx required — to pull version-specific documentation and code examples directly from source repositories into your LLM context. Authenticate with Context7 when prompted.

Code Simplifier

Agent that simplifies and refines code for clarity, consistency, and maintainability while preserving functionality

Playwright

Browser automation and end-to-end testing MCP server by Microsoft. Enables Claude to interact with web pages, take screenshots, fill forms, click elements, and perform automated browser testing workflows.