Website Auditor

AI visibility + site audits: see if ChatGPT, Perplexity, Claude & Gemini recommend a website.

Add to Claude
(opens in new tab)

Website Auditor checks and monitors how a website shows up in AI assistants (ChatGPT, Perplexity, Claude, Gemini) alongside a standard technical audit (SEO, security headers, broken links, performance). It returns an AI-visibility score, what changed over time, competitor comparisons, and specific fixes. Try it with no API key: get_sample_audit returns a complete sample report in the exact shape a real audit returns, with nothing to set up. Auditing your own site needs a Website Auditor subscription ($10/month; eligible new customers get a 7-day free trial — payment method required, no charge until the trial ends); check_upgrade_status reports your standing with any valid key.

Tools

  • get_sample_audit
  • get_ai_visibility
  • run_audit
  • get_changes
  • compare_competitors
  • track_site
  • untrack_site
  • list_tracked_sites
  • get_monitoring_status
  • get_benchmark
  • get_recommendations
  • generate_schema
  • get_report
  • check_upgrade_status

Only use plugins from developers you trust. Anthropic does not control which tools developers make available and cannot verify that they will work as intended or that they won’t change.

View all plugins

Google Drive

Search, read, and upload files instantly

By Google

Add Google Drive in Claude (opens in new tab)

Gmail

Draft replies, summarize threads, & search your inbox

By Google

Add Gmail in Claude (opens in new tab)

Google Calendar

Manage your schedule and coordinate meetings effortlessly

By Google

Add Google Calendar in Claude (opens in new tab)

Microsoft 365

Access SharePoint, OneDrive, Outlook, and Teams directly in Claude

By Anthropic

Add Microsoft 365 in Claude (opens in new tab)

Canva

Auto-connect

Search, create, autofill, and export Canva designs

By Canva

Add Canva in Claude (opens in new tab)

Slack

Auto-connect

Send messages, create canvases, and fetch Slack data

By Slack

Add Slack in Claude (opens in new tab)