Website Generator by B12

Build a website or web app in minutes! Generate, design, write code, and create copy for your website. Powered by B12. Contact: hello@b12.io

Add to Claude
(opens in new tab)

The Website Generator MCP allows you to create a professional, engaging, and user-friendly website or web app in seconds using AI. To start, provide a name for your project/business, along with a description of what to build (goals, structure, etc.).

Tools

  • generate_website

Only use plugins from developers you trust. Anthropic does not control which tools developers make available and cannot verify that they will work as intended or that they won’t change.

View all plugins

Shopify

Build, manage, and analyze your Shopify store

By Shopify

Add Shopify in Claude (opens in new tab)

HubSpot

Auto-connect

CRM context for every answer, insight, and action

By HubSpot

Add HubSpot in Claude (opens in new tab)

Firecrawl

Search and extract web data

By Firecrawl

Add Firecrawl in Claude (opens in new tab)

Netlify

Create, deploy, manage, and secure websites on Netlify.

By Netlify

Add Netlify in Claude (opens in new tab)

Lovable

Auto-connect

Build, iterate, inspect, and deploy Lovable apps

By Lovable

Add Lovable in Claude (opens in new tab)

Gamma

Create presentations, docs, socials, and sites with AI

By Gamma

Add Gamma in Claude (opens in new tab)