Website Redesign & Landing Page Design

Website redesign and landing page design from a link. Claude looks at your page in a real browser and builds a new version with your own photos, prices and colors, as a finished HTML page. For a Shopify shop, you also get a section file. No site yet? Link a page you like.

Add to Claude
(opens in new tab)

What’s included

  • Pagespool for Website ScreenshotsConnects to api.pagespool.com

  • website-redesignWebsite redesign and landing page design. A new version of someone's homepage or online shop, a landing page for a business, or a website like one they link. Use for every request to make, redo or imp…
View all plugins

Adobe

Design, combine, and edit with Adobe pro tools

Add Adobe in Claude (opens in new tab)

Small Business

Pre-built small business workflows to help you run and grow your business. Supports a majority of the tools you already use. You approve every step that touches money or customers. Install and then ask Claude to help you get onboarded.

Add Small Business in Claude (opens in new tab)

Miro

Access and create new content on Miro boards

Add Miro in Claude (opens in new tab)

Google Drive

Search, read, and upload files instantly

Add Google Drive in Claude (opens in new tab)

Microsoft 365

Access SharePoint, OneDrive, Outlook, and Teams directly in Claude

Add Microsoft 365 in Claude (opens in new tab)

Canva

Auto-connect

Search, create, autofill, and export Canva designs

Add Canva in Claude (opens in new tab)