Website SEO Audit

Find out what keeps your website from showing up well on Google. Claude checks your site page by page, tells you the one thing to fix first, and writes new titles and descriptions that you can paste in.

Add to Claude
(opens in new tab)
  • Developer tierVerified plugins come from developers whose identity Anthropic has verified. Learn more. Verified
  • Made by Pagespool
  • Categories Marketing, Websites

What’s included

  • Pagespool for SiteOne CrawlerConnects to api.pagespool.com

  • website-seo-auditSEO audit of a website, with new titles and meta descriptions to paste in. Use when somebody asks what is wrong with their site's SEO, why it doesn't show up or rank on Google, how to improve it, and…
View all plugins

Shopify

Build, manage, and analyze your Shopify store

Add Shopify in Claude (opens in new tab)

HubSpot

Auto-connect

CRM context for every answer, insight, and action

Add HubSpot in Claude (opens in new tab)

Schedule posts, analyze, and manage social media with AI

Add Metricool Social Media Management in Claude (opens in new tab)

Firecrawl

Search and extract web data

Add Firecrawl in Claude (opens in new tab)

Playwright

Browser automation and end-to-end testing MCP server by Microsoft. Enables Claude to interact with web pages, take screenshots, fill forms, click elements, and perform automated browser testing workflows.

Add Playwright in Claude (opens in new tab)

Windsor.ai

Instagram, Meta Ads, Google Ads, Google Analytics, Google Search Console, Google Business Profile, YouTube, TikTok, LinkedIn & 350+ sources. Report on them and manage ads and posts.

Add Windsor.ai in Claude (opens in new tab)