Webull

Your Global Multi-Asset Trading & Analysis Powerhouse

Add to Claude
(opens in new tab)

Connect your Webull account to Claude and explore global financial markets through natural conversation. Ask about account balances, positions, real-time quotes, historical price bars, K-line charts, futures and options data, analyst ratings and price targets, or manage your watchlists — all without leaving the chat.

Webull MCP brings institutional-grade market intelligence to your fingertips, combining real-time data, deep analytics, and portfolio visibility with bank-level account security, so you can research, monitor, and act with confidence.

Tools

  • add_watchlist_instruments
  • create_watchlist
  • delete_watchlist
  • get_account_balance
  • get_account_list
  • get_account_positions
  • get_analyst_rating
  • get_analyst_target_price
  • get_company_profile
  • get_crypto_bars
  • get_crypto_instruments
  • get_crypto_snapshot
  • get_event_bars
  • get_event_categories
  • get_event_depth
  • get_event_events
  • get_event_instruments
  • get_event_series
  • get_event_snapshot
  • get_event_tick
  • get_futures_bars
  • get_futures_depth
  • get_futures_footprint
  • get_futures_instruments

Only use plugins from developers you trust. Anthropic does not control which tools developers make available and cannot verify that they will work as intended or that they won’t change.

View all plugins

Stripe

Payment processing and financial infrastructure tools

By Stripe

Add Stripe in Claude (opens in new tab)

Retiring January 2027. Send QuickBooks invoices, estimates, payment links; get reports, bills, customers, leads, payroll, benchmarks and loans. Move to Intuit QuickBooks to keep working in Claude.

By Intuit QuickBooks

Add [Retiring] Intuit QuickBooks in Claude (opens in new tab)

Interactive Brokers (IBKR)

Trade, invest, analyze, and manage global markets

By Interactive Brokers

Add Interactive Brokers (IBKR) in Claude (opens in new tab)

Era Context

Manage your personal finances using Claude

By Tinwell Labs Inc, DBA Era

Add Era Context in Claude (opens in new tab)

PocketSmith Complete Access

Search and categorise transactions, track your budgets and analyse spending trends, forecast your net worth and monitor your cashflow! Work with your live PocketSmith data in plain language.

By PocketSmith Ltd

Add PocketSmith Complete Access in Claude (opens in new tab)

Intuit Credit Karma

Credit score factors & insights

By Intuit Credit Karma

Add Intuit Credit Karma in Claude (opens in new tab)