WeInc

Make and publish a real website from your Claude chat, with your own domain, a contact form, online booking and changes by chat.

Add to Claude
(opens in new tab)

WeInc puts real websites on the internet from your Claude chat, for any kind of business or project. Your sites show right in the chat as picture cards.

Put the page Claude made online. Say "put this page online" and WeInc hosts that exact page as a real website: its own web address and a contact form whose messages reach you. No files to download and no hosting to set up.

Or make a site from a description. A restaurant, salon, plumber, law firm, clinic, gym, church, school, charity, consultant or shop; an online store; a blog; a portfolio; a landing page; a wedding or event page with RSVPs. For example "Make a website for Rivera Plumbing in Austin, we do drain cleaning from $120, open Mon-Sat 7am-6pm": a finished draft is in your WeInc account in seconds, with your services, prices and hours on it.

Use your own domain. Ask whether a name is free and what it costs a year, or connect a domain you already own: Claude gives you the one setting to change where you bought it, and checks when your site is live there. Nothing is bought in the chat.

Let customers book online. Add a booking section with your services and opening hours; you are emailed about each booking and visitors get a confirmation and a reminder. No payment is taken.

Change it by chat: reword a headline, update your hours, rename a service or translate the site; add a service, product or question; add a WhatsApp or Call button. Every change stores an undo point. Bigger design changes open in the WeInc editor with your request ready to confirm.

Afterwards, ask "any new enquiries?" to read what visitors sent through your contact form, "is my site on Google?" to see whether search engines can read it, or get a printable QR code that opens your site.

You need a WeInc account, free to create at my.we.inc; you sign in once. Making and changing sites is free, and Claude asks before anything goes live.

Tools

  • add_item
  • browse_styles
  • check_domain
  • contact_button
  • create_website
  • edit_website
  • import_page
  • add_booking
  • connect_domain
  • my_websites
  • publish_website
  • read_website
  • request_change
  • search_check
  • site_qr
  • start_website
  • website_details
  • website_enquiries

Only use plugins from developers you trust. Anthropic does not control which tools developers make available and cannot verify that they will work as intended or that they won’t change.

View all plugins

Shopify

Build, manage, and analyze your Shopify store

By Shopify

Add Shopify in Claude (opens in new tab)

HubSpot

Auto-connect

CRM context for every answer, insight, and action

By HubSpot

Add HubSpot in Claude (opens in new tab)

Firecrawl

Search and extract web data

By Firecrawl

Add Firecrawl in Claude (opens in new tab)

Playwright

Browser automation and end-to-end testing MCP server by Microsoft. Enables Claude to interact with web pages, take screenshots, fill forms, click elements, and perform automated browser testing workflows.

anthropics/claude-plugins-official

Add Playwright in Claude (opens in new tab)

Netlify

Create, deploy, manage, and secure websites on Netlify.

By Netlify

Add Netlify in Claude (opens in new tab)

Lovable

Auto-connect

Build, iterate, inspect, and deploy Lovable apps

By Lovable

Add Lovable in Claude (opens in new tab)