Copy Any Design by WeInc

Share a link or a screenshot of a site you like and get your own live website in that design, with your name and words. A preview link in under a minute; going live is free.

Add to Claude
(opens in new tab)

Copy Any Design turns a website you like into your own. Share a link to any public page, or a screenshot or mock-up, and WeInc rebuilds that design for your business: same sections, grid, spacing, type, colours, corners, shadows and phone layout, with your name and words. A preview link comes back in the chat, usually within half a minute.

Ask Claude: "Copy this website's design for my bakery", "Screenshot to website", "Make it closer to the original", "Use my own photos", or "Rebuild my website on WeInc" (your own words and pictures are kept once WeInc confirms the site is yours).

Only the design is copied. The other site's words, photos, logos, names, sign-in or payment forms and tracking code are never taken; every page is checked before it is saved.

Nothing goes public without your yes. Claude can publish it to a free weinc.app address and connect your own domain. Designs made in Claude Design can be brought in from their shared link too.

Needs a WeInc account; you can create one free when Claude asks you to sign in. Making and publishing the copy on its weinc.app address is free. Your own domain and removing the WeInc badge are part of a paid WeInc plan.

Tools

  • check_domain
  • connect_domain
  • copy_design
  • design_from_screenshot
  • import_design
  • my_websites
  • publish_website
  • read_design
  • refine_design
  • website_details

Only use plugins from developers you trust. Anthropic does not control which tools developers make available and cannot verify that they will work as intended or that they won’t change.

View all plugins

Canva

Auto-connect

Search, create, autofill, and export Canva designs

By Canva

Add Canva in Claude (opens in new tab)

Atlassian

Auto-connect

Search, read and update Jira, Confluence, Bitbucket, Loom and other Atlassian apps with your existing Atlassian permissions.

By Atlassian

Add Atlassian in Claude (opens in new tab)

Figma

Auto-connect

Generate diagrams and better code from Figma context

By Figma

Add Figma in Claude (opens in new tab)

HubSpot

Auto-connect

CRM context for every answer, insight, and action

By HubSpot

Add HubSpot in Claude (opens in new tab)

Linear

Auto-connect

Manage issues, projects & team workflows in Linear

By Linear (Linear Orbit, Inc.)

Add Linear in Claude (opens in new tab)

Adobe

Design, combine, and edit with Adobe pro tools

By Adobe Inc.

Add Adobe in Claude (opens in new tab)