Domain for Anything by WeInc

Point a domain you own at anything: your Notion page, Linktree, Shopify store, booking page, Google Doc or a page made in Claude. Secure https, one DNS change, right from chat.

Add to Claude
(opens in new tab)

Domain for Anything by WeInc puts your own domain on whatever you already use. Say "point acme.com to my Linktree" and Claude sets it up in seconds: WeInc issues the secure https certificate and gives you the one DNS record to add where you bought the domain. Email on the domain keeps working.

What you can do:

- Point a domain at any https page: a Notion page, Linktree, Shopify store, booking page, Google Doc or anything else.

- Put a page made in Claude, or a WeInc website, on your own domain.

- Move an old domain to a new site, keeping every path.

- Ask "is this domain free?" or "is my domain working?".

- Change where a domain points, or disconnect it, any time.

Safe by design: shortened links, downloads, non-https addresses and fake sign-in pages are refused, and nothing is bought in the chat.

Starters: "Connect my domain", "Point my domain to my Notion page", "Use my own domain", "Is this domain free?", "Is my domain working?".

Needs a WeInc account; you can create one free when Claude asks you to sign in. Forwarding your domain to any link is free. Putting your WeInc website on your own domain is part of Starter.

Tools

  • connect_my_domain
  • disconnect_my_domain
  • import_page
  • is_my_domain_working
  • is_this_domain_free
  • my_domains
  • my_websites
  • point_my_domain
  • publish_website

Only use plugins from developers you trust. Anthropic does not control which tools developers make available and cannot verify that they will work as intended or that they won’t change.

View all plugins

Atlassian

Auto-connect

Search, read and update Jira, Confluence, Bitbucket, Loom and other Atlassian apps with your existing Atlassian permissions.

Add Atlassian in Claude (opens in new tab)

HubSpot

Auto-connect

CRM context for every answer, insight, and action

Add HubSpot in Claude (opens in new tab)

Linear

Auto-connect

Manage issues, projects & team workflows in Linear

Add Linear in Claude (opens in new tab)

Wispr Flow

Auto-connect

Your meetings, notes, and tasks from Wispr Flow — now native context for Claude.

Add Wispr Flow in Claude (opens in new tab)

Notion

Auto-connect

Connect your Notion workspace to search, update, and power workflows across tools

Add Notion in Claude (opens in new tab)

Superpowers

Core skills library for Claude Code: TDD, debugging, collaboration patterns, and proven techniques

Add Superpowers in Claude (opens in new tab)