Instant Website by WeInc

Say "make me a website" and see a real one in about a second. Say yes and it is live on its own link within seconds, with a contact form that reaches you.

Add to Claude
(opens in new tab)

Instant Website turns a sentence about your business into a real website on the internet: a live link anyone can visit, not a mock-up or a code file.

Tell Claude what you do. Claude writes the words from what you said and the site is made in about a second: colours and fonts suited to your kind of business (or the colour you ask for), photos of businesses like yours, your services, prices and opening hours in their own sections, your name and town in the heading and the page title. You see a private preview straight away in the chat. Nothing goes public until you say yes; then it is live on its own weinc.app address in seconds (under 9), and Claude tells you how long it took.

Every site has a contact form, plus Call and WhatsApp buttons when you give your numbers. Messages visitors send are emailed to you and kept in your WeInc account.

The page shows only what you told Claude. Nothing is made up to fill gaps: no invented reviews, prices, phone numbers or opening hours.

Change it by asking: new hours, a new service, a different headline. Claude edits the words in the chat and publishes the change when you say so. When you want your own web address, Claude checks whether a name is free or connects a domain you already own.

Tools: instant_website (make the site), publish_website (put it live), read_website and edit_website (change the words), check_domain (is a name free), connect_domain (use a domain you own), my_websites and website_details.

Starters: "Make me a website", "Website in seconds", "Put my business online", "Change my website".

Needs a WeInc account; you can create one free when Claude asks you to sign in. Making a site and putting it live on its weinc.app address is free. Your own domain is part of a paid WeInc plan.

Tools

  • check_domain
  • connect_domain
  • edit_website
  • instant_website
  • my_websites
  • publish_website
  • read_website
  • website_details

Only use plugins from developers you trust. Anthropic does not control which tools developers make available and cannot verify that they will work as intended or that they won’t change.

View all plugins

Canva

Auto-connect

Search, create, autofill, and export Canva designs

By Canva

Add Canva in Claude (opens in new tab)

Figma

Auto-connect

Generate diagrams and better code from Figma context

By Figma

Add Figma in Claude (opens in new tab)

HubSpot

Auto-connect

CRM context for every answer, insight, and action

By HubSpot

Add HubSpot in Claude (opens in new tab)

Adobe

Design, combine, and edit with Adobe pro tools

By Adobe Inc.

Add Adobe in Claude (opens in new tab)

Wispr Flow

Auto-connect

Your meetings, notes, and tasks from Wispr Flow — now native context for Claude.

By Wispr Flow

Add Wispr Flow in Claude (opens in new tab)

Notion

Auto-connect

Connect your Notion workspace to search, update, and power workflows across tools

By Notion

Add Notion in Claude (opens in new tab)