WeTransfer

Send files from your chat via WeTransfer — get a shareable link or email them to recipients, using your own WeTransfer account.

Add to Claude
(opens in new tab)

Send files straight from your conversation with WeTransfer.

Connect your WeTransfer account and share any file from your chat — documents, images, exports, generated assets — without leaving the conversation. Just ask, and the connector uploads the files to WeTransfer and returns a clean, shareable download link. Prefer to send it directly? Add recipients and WeTransfer will email the transfer for you, sent from your own account.

What you can do

- Share one or many files at once and get a ready-to-share download link

- Email a transfer to one or more recipients, with an optional title and message

- Send large files without bloating the conversation

How it works

Every transfer is created in your own WeTransfer account, so it appears in your transfer history and follows your plan's limits and expiry. You sign in securely with your WeTransfer account — the assistant only ever gets permission to send files on your behalf, and never sees your WeTransfer password. You can disconnect at any time to revoke access.

Tools

  • send_files

Only use plugins from developers you trust. Anthropic does not control which tools developers make available and cannot verify that they will work as intended or that they won’t change.

View all plugins

Google Drive

Search, read, and upload files instantly

Add Google Drive in Claude (opens in new tab)

Microsoft 365

Access SharePoint, OneDrive, Outlook, and Teams directly in Claude

Add Microsoft 365 in Claude (opens in new tab)

Slack

Auto-connect

Send messages, create canvases, and fetch Slack data

Add Slack in Claude (opens in new tab)

Notion

Auto-connect

Connect your Notion workspace to search, update, and power workflows across tools

Add Notion in Claude (opens in new tab)

Atlassian

Auto-connect

Search, read and update Jira, Confluence, Bitbucket, Loom and other Atlassian apps with your existing Atlassian permissions.

Add Atlassian in Claude (opens in new tab)

Linear

Auto-connect

Manage issues, projects & team workflows in Linear

Add Linear in Claude (opens in new tab)