WeWeb

Build your WeWeb projects using Claude

Add to Claude
(opens in new tab)

WeWeb MCP let's you use all the features of WeWeb's nocode editor through Claude.

Tools

  • activateIconSet
  • addElements
  • addRowToWeWebTable
  • addSection
  • addWeWebTableColumn
  • addWeWebTableConstraint
  • changeDefaultTheme
  • checkIconNames
  • createApiBackendWorkflow
  • createAppWorkflow
  • createClass
  • createDesignSystemClass
  • createDesignSystemTokens
  • createElementWorkflow
  • createEnvVariable
  • createEventTriggerBackendWorkflow
  • createFunctionWorkflow
  • createInternalBackendWorkflow
  • createMiddlewareBackendWorkflow
  • createPage
  • createPageWorkflow
  • createTableIntegration
  • createTableView
  • createTableViewIntegration

Only use plugins from developers you trust. Anthropic does not control which tools developers make available and cannot verify that they will work as intended or that they won’t change.

View all plugins

Lovable

Auto-connect

Build, iterate, inspect, and deploy Lovable apps

By Lovable

Add Lovable in Claude (opens in new tab)

Notion

Auto-connect

Connect your Notion workspace to search, update, and power workflows across tools

By Notion

Add Notion in Claude (opens in new tab)

Supabase

Auto-connect

Manage databases, authentication, and storage

By Supabase

Add Supabase in Claude (opens in new tab)

Shopify

Build, manage, and analyze your Shopify store

By Shopify

Add Shopify in Claude (opens in new tab)

HubSpot

Auto-connect

CRM context for every answer, insight, and action

By HubSpot

Add HubSpot in Claude (opens in new tab)

Firecrawl

Search and extract web data

By Firecrawl

Add Firecrawl in Claude (opens in new tab)