Wflow

Agent skills for wflow.com document approval workflows; requires the wflow MCP server.

Add to Claude
(opens in new tab)

What’s included

  • WflowConnects to mcp.wflow.com

  • approval-pathsDesign, review, export, bulk-edit, create and copy approval paths (approval templates) in wflow.com through the wflow MCP. Four branches: (A) guided design from scratch ending in an Excel of paths and…
  • audit-trailGenerate an audit-trail PDF (event history) for wflow.com documents in the "Sent to ERP" (SentToERP) state through the wflow MCP and attach it to each document as a regular attachment. Use for: "gener…
  • issued-invoices-importImport issued (outgoing) invoices that were created in another system – invoicing tool, e-shop, ERP, a hand-kept Excel – from any xls / xlsx / csv into wflow.com through the wflow MCP, optionally with…
  • missing-recurring-invoicesFor accountants: find regular received invoices (rent, energy, licences, services) missing in wflow.com for a month and prepare an Excel basis for accruals with amount, cost centre, contract, activity…
  • user-managementManage users and roles in wflow.com via the wflow MCP: user onboarding (manually or by a template user, also across multiple organizations), creating / editing / auditing a role, delegation (starting…
View all plugins

Small Business

Pre-built small business workflows to help you run and grow your business. Supports a majority of the tools you already use. You approve every step that touches money or customers. Install and then ask Claude to help you get onboarded.

Add Small Business in Claude (opens in new tab)

Atlassian

Auto-connect

Search, read and update Jira, Confluence, Bitbucket, Loom and other Atlassian apps with your existing Atlassian permissions.

Add Atlassian in Claude (opens in new tab)

Linear

Auto-connect

Manage issues, projects & team workflows in Linear

Add Linear in Claude (opens in new tab)

ClickUp

Auto-connect

Project management & collaboration for teams & agents

Add ClickUp in Claude (opens in new tab)

monday.com

Auto-connect

monday.com project management & CRM for projects, tasks, portfolios, boards, workflows, milestones, dependencies, forms, dashboards, cross-project portfolio status, and critical paths.

Add monday.com in Claude (opens in new tab)

Stripe

Payment processing and financial infrastructure tools

Add Stripe in Claude (opens in new tab)