What If Explorer
Anthropic verifiedDiscover possibilities you haven't considered: what-if questions and niche assumptions grounded in real-world events.
- Made by Lumin
Other plugins
Frontend Design
Anthropic verifiedFrontend design skill for UI/UX implementation
Superpowers
Anthropic verifiedCore skills library for Claude Code: TDD, debugging, collaboration patterns, and proven techniques
Code Review
Anthropic verifiedAutomated code review for pull requests using multiple specialized agents with confidence-based scoring
Context7
Anthropic verifiedUpstash Context7 MCP server for up-to-date documentation lookup. Connects to Context7's hosted remote MCP server (https://mcp.context7.com/mcp) — no local Node.js or npx required — to pull version-specific documentation and code examples directly from source repositories into your LLM context. Authenticate with Context7 when prompted.
Code Simplifier
Anthropic verifiedAgent that simplifies and refines code for clarity, consistency, and maintainability while preserving functionality
Playwright
Anthropic verifiedBrowser automation and end-to-end testing MCP server by Microsoft. Enables Claude to interact with web pages, take screenshots, fill forms, click elements, and perform automated browser testing workflows.