What If the Detective Built This

Find out what actually happened before anyone acts, and give a plain-verdict review when asked to have the Detective take a look: the evidence chain rebuilt from your own records, every party that could cause or hide the problem checked against a record it does not control (your own monitors, dashboards and vendors included), plain means you can inspect and undo instead of a black box, one small prepared check per known threat, and the standing rules held under the deadline. By Lex from

Add to Claude
(opens in new tab)

What’s included

what-if-the-detective-built-thisUse to investigate suspicious results before approving a payment or acting on a claim. Load this skill when a partner reports a jump in signups, sales or traffic but your own activity records disagree…Skill
View all plugins

Supabase

Auto-connect

Manage databases, authentication, and storage

Add Supabase in Claude (opens in new tab)

Small Business

Pre-built small business workflows to help you run and grow your business. Supports a majority of the tools you already use. You approve every step that touches money or customers. Install and then ask Claude to help you get onboarded.

Add Small Business in Claude (opens in new tab)

Notion

Auto-connect

Connect your Notion workspace to search, update, and power workflows across tools

Add Notion in Claude (opens in new tab)

Atlassian

Auto-connect

Search, read and update Jira, Confluence, Bitbucket, Loom and other Atlassian apps with your existing Atlassian permissions.

Add Atlassian in Claude (opens in new tab)

Vercel

Auto-connect

Analyze, debug, and manage projects and deployments

Add Vercel in Claude (opens in new tab)

HubSpot

Auto-connect

CRM context for every answer, insight, and action

Add HubSpot in Claude (opens in new tab)