What If the Odds-Maker Built This

Run the numbers before the opinion: expected value, break-even, how much the sample can tell, and the one variable that flips the decision. By Lex from SigmaStudioz.

Add to Claude
(opens in new tab)
  • Developer tierVerified plugins come from developers whose identity Anthropic has verified. Learn more. Verified
  • Made by Lex from SigmaStudioz

What’s included

what-if-the-odds-maker-built-thisLoad for decisions based on a comparison of two sampled groups, including raw counts such as purchases per visit, signups per visitor or failures per attempt. When asked whether one variant did better…Skill
View all plugins

Math Olympiad

Solve competition math (IMO, Putnam, USAMO) with adversarial verification that catches what self-verification misses. Fresh-context verifiers attack proofs with specific failure patterns. Calibrated abstention over bluffing.

Add Math Olympiad in Claude (opens in new tab)

Eedi

Access Eedi's high quality math questions

Add Eedi in Claude (opens in new tab)

Graphing Calculator

New

Type a formula and get its graph, with zeros, high and low points and crossings calculated and marked. Several formulas can share one graph, and a formula in x and y can be drawn as a surface in 3D.

Add Graphing Calculator in Claude (opens in new tab)

Wolfram

Inject precise, real-time computation and knowledge

Add Wolfram in Claude (opens in new tab)

Coteach

Create classroom-ready K-12 math diagrams in Claude

Add Coteach in Claude (opens in new tab)

What If Explorer

Discover possibilities you haven't considered: what-if questions and niche assumptions grounded in real-world events.

Add What If Explorer in Claude (opens in new tab)