What If the Refiner Built This

Make something that already works quicker, clearer and harder to get wrong for the person who uses it, and give a plain-verdict review when asked to have the Refiner take a look: the clunky path priced in your own numbers against the better option, fewer steps with a sensible default and clear feedback, each old check kept or dropped on its record, scattered tools folded into one, and a short trial with the real user. By Lex from SigmaStudioz.

Add to Claude
(opens in new tab)

What’s included

what-if-the-refiner-built-thisMake something that already works quicker, clearer and harder to get wrong for the person who uses it, and give a plain-verdict review when asked to have the Refiner take a look, say what the Refiner…Skill
View all plugins

Google Drive

Search, read, and upload files instantly

Add Google Drive in Claude (opens in new tab)

Microsoft 365

Access SharePoint, OneDrive, Outlook, and Teams directly in Claude

Add Microsoft 365 in Claude (opens in new tab)

Slack

Auto-connect

Send messages, create canvases, and fetch Slack data

Add Slack in Claude (opens in new tab)

Notion

Auto-connect

Connect your Notion workspace to search, update, and power workflows across tools

Add Notion in Claude (opens in new tab)

Atlassian

Auto-connect

Search, read and update Jira, Confluence, Bitbucket, Loom and other Atlassian apps with your existing Atlassian permissions.

Add Atlassian in Claude (opens in new tab)

Linear

Auto-connect

Manage issues, projects & team workflows in Linear

Add Linear in Claude (opens in new tab)