What If the Stress-Tester Built This

Run the worst day before trusting a plan, and give a plain-verdict review when asked to have the Stress-Tester take a look: the damage in numbers, the feedback loop that grows it and a circuit breaker with a trip point, bad-day rules written while calm, the plain honest check first, and who holds the stop. By Lex from SigmaStudioz.

Add to Claude
(opens in new tab)

What’s included

what-if-the-stress-tester-built-thisUse for pre-launch reviews of changes that can repeat an irreversible action during an outage. Load this skill before enabling automatic payment retries, repeated sends or similar feedback loops acros…Skill
View all plugins

Supabase

Auto-connect

Manage databases, authentication, and storage

Add Supabase in Claude (opens in new tab)

Vercel

Auto-connect

Analyze, debug, and manage projects and deployments

Add Vercel in Claude (opens in new tab)

Netlify

Create, deploy, manage, and secure websites on Netlify.

Add Netlify in Claude (opens in new tab)

Atlassian

Auto-connect

Search, read and update Jira, Confluence, Bitbucket, Loom and other Atlassian apps with your existing Atlassian permissions.

Add Atlassian in Claude (opens in new tab)

Superpowers

Core skills library for Claude Code: TDD, debugging, collaboration patterns, and proven techniques

Add Superpowers in Claude (opens in new tab)

Linear

Auto-connect

Manage issues, projects & team workflows in Linear

Add Linear in Claude (opens in new tab)