What If the Tactician Built This

Play each real option forward to its end state, including how the other side will answer, and give a plain-verdict review when asked to have the Tactician take a look: the one narrow path that still wins with its deliberate sacrifice named, reversible steps first with the risky one rehearsed, the loop changed when a party will not move, and the exact execution with the point where a specialist takes over. By Lex from SigmaStudioz.

Add to Claude
(opens in new tab)
  • Developer tierVerified plugins come from developers whose identity Anthropic has verified. Learn more. Verified
  • Made by Lex from SigmaStudioz

What’s included

what-if-the-tactician-built-thisUse for negotiation strategy when a counterparty can respond and a deadline constrains the next move. Load this skill for a renewal ultimatum, a major customer threatening to leave unless the price ch…Skill
View all plugins

HubSpot

Auto-connect

CRM context for every answer, insight, and action

Add HubSpot in Claude (opens in new tab)

Atlassian

Auto-connect

Search, read and update Jira, Confluence, Bitbucket, Loom and other Atlassian apps with your existing Atlassian permissions.

Add Atlassian in Claude (opens in new tab)

Linear

Auto-connect

Manage issues, projects & team workflows in Linear

Add Linear in Claude (opens in new tab)

Asana

Auto-connect

Connect to Asana to coordinate tasks, projects, and goals

Add Asana in Claude (opens in new tab)

ClickUp

Auto-connect

Project management & collaboration for teams & agents

Add ClickUp in Claude (opens in new tab)

monday.com

Auto-connect

monday.com project management & CRM for projects, tasks, portfolios, boards, workflows, milestones, dependencies, forms, dashboards, cross-project portfolio status, and critical paths.

Add monday.com in Claude (opens in new tab)