Whatagraph Marketing

Marketing playbooks on your Whatagraph data: daily checks, pacing, weekly reports, tracking checks, a sweep across every client, live shareable reports, scheduled checks and approved campaign edits for Google Ads, Meta, GA4, LinkedIn, TikTok and more.

Add to Claude
(opens in new tab)

What’s included

  • WhatagraphConnects to mcp.whatagraph.com

  • account-changesWhat changed in the ad accounts: campaigns, ad sets, ad groups and ads that started, stopped or moved spend sharply, by client, ranked by how much spend is at stake. Use for "what changed in our campa…
  • add-missing-dataBring spend, revenue, leads or plans that live outside the connected ad platforms into Whatagraph so totals cover the whole budget: TV, radio, print, influencer, affiliate and retail media spend, reve…
  • budget-pacingBudget pacing across clients, channels and campaigns: spend to date against plan, projected month-end or flight-end spend, and the daily spend needed to land on budget. Works with monthly budgets and…
  • client-setupSet up one view of a client's marketing in Whatagraph so every answer uses the same numbers: roll many ad accounts into one source, put spend next to revenue or leads, define ROAS, CPA or CPL once, gi…
  • creative-reviewReview ad creatives on Meta, Google, TikTok, LinkedIn and other channels by looking at the actual images next to their results: winners, losers, what the best ones share, fatigue, and ads that take mo…
  • daily-checkMorning check of every client's ad accounts: yesterday against the recent average, spend moving without results, campaigns that stopped delivering, cost per result outside range, and possible tracking…

  • portfolio-checkRead-only health sweep across every client and ad account in Whatagraph in one pass, returning one table with the accounts that need attention first. Use when the user manages several clients or many…
View all plugins

Small Business

Pre-built small business workflows to help you run and grow your business. Supports a majority of the tools you already use. You approve every step that touches money or customers. Install and then ask Claude to help you get onboarded.

Add Small Business in Claude (opens in new tab)

Notion

Auto-connect

Connect your Notion workspace to search, update, and power workflows across tools

Add Notion in Claude (opens in new tab)

Google Drive

Search, read, and upload files instantly

Add Google Drive in Claude (opens in new tab)

Microsoft 365

Access SharePoint, OneDrive, Outlook, and Teams directly in Claude

Add Microsoft 365 in Claude (opens in new tab)

Slack

Auto-connect

Send messages, create canvases, and fetch Slack data

Add Slack in Claude (opens in new tab)

Atlassian

Auto-connect

Search, read and update Jira, Confluence, Bitbucket, Loom and other Atlassian apps with your existing Atlassian permissions.

Add Atlassian in Claude (opens in new tab)