WhatsApp Business Skills - Automations.app

Plan and optimize WhatsApp Business messaging with skills for Cloud API readiness, templates, opt-in, customer support, WhatsApp Flows, click-to-WhatsApp ads, ecommerce, reporting, and deliverability.

Add to Claude
(opens in new tab)

What’s included

  • whatsapp-campaign-reportingAnalyze WhatsApp Business messaging campaigns using exports, dashboard metrics, conversions and cost data.
  • whatsapp-click-to-whatsapp-adsPlan and audit Click-to-WhatsApp ads, ad copy, conversation starters, and attribution from spend to qualified chats.
  • whatsapp-cloud-api-readinessReview WhatsApp Cloud API setup, permissions, webhook design, status handling, and staging readiness.
  • whatsapp-commerce-journeysDraft consent-aware WhatsApp Business ecommerce workflows for order updates, support, and post-purchase follow-up.
  • whatsapp-deliverability-and-qualityDiagnose WhatsApp message failures, quality issues, status gaps, templates, and sender-health changes.
  • whatsapp-flows-designDesign WhatsApp Flows for appointments, lead qualification, and structured customer intake.
View all plugins

Small Business

Pre-built small business workflows to help you run and grow your business. Supports a majority of the tools you already use. You approve every step that touches money or customers. Install and then ask Claude to help you get onboarded.

Add Small Business in Claude (opens in new tab)

HubSpot

Auto-connect

CRM context for every answer, insight, and action

Add HubSpot in Claude (opens in new tab)

ClickUp

Auto-connect

Project management & collaboration for teams & agents

Add ClickUp in Claude (opens in new tab)

monday.com

Auto-connect

monday.com project management & CRM for projects, tasks, portfolios, boards, workflows, milestones, dependencies, forms, dashboards, cross-project portfolio status, and critical paths.

Add monday.com in Claude (opens in new tab)

Gmail

Draft replies, summarize threads, & search your inbox

Add Gmail in Claude (opens in new tab)

Microsoft 365

Access SharePoint, OneDrive, Outlook, and Teams directly in Claude

Add Microsoft 365 in Claude (opens in new tab)