Whenever

Build and manage Whenever workflow automations from Claude.

Add to Claude
(opens in new tab)

What’s included

WheneverConnects to mcp.whenever.devConnector
View all plugins

Supabase

Auto-connect

Manage databases, authentication, and storage

Add Supabase in Claude (opens in new tab)

Vercel

Auto-connect

Analyze, debug, and manage projects and deployments

Add Vercel in Claude (opens in new tab)

Zapier

Automate workflows across 10k+ apps. Run one-off actions or build automations with triggers and actions for Facebook Lead Ads, Typeform, LinkedIn, Instagram, YouTube, Google Ads, Telegram, webhooks.

Add Zapier in Claude (opens in new tab)

Netlify

Create, deploy, manage, and secure websites on Netlify.

Add Netlify in Claude (opens in new tab)

Lovable

Auto-connect

Build, iterate, inspect, and deploy Lovable apps

Add Lovable in Claude (opens in new tab)

Hostinger Connector

Manage your Hostinger services via Claude — deploy websites, launch eCommerce stores, configure domains and DNS, control VPS servers, run email marketing campaigns, and manage your subscriptions.

Add Hostinger Connector in Claude (opens in new tab)