Whimsical

Create and edit flowcharts, mind maps, wireframes, and other diagrams and docs

Add to Claude
(opens in new tab)

Turn ideas, conversations and code into visual explanations, editable diagrams and shared documents in Whimsical.

Create flowcharts, sequence diagrams, architecture diagrams, mind maps, wireframes and interactive UI designs. Brainstorm with sticky notes, map team processes, or turn a technical discussion into an implementation plan with diagrams embedded directly in the document.

Search your workspace, read existing boards and docs, make changes, and respond to comments without leaving your conversation with Claude.

Everything you create is saved in your Whimsical workspace, where you and your team can continue editing and collaborating.

Connect with your Whimsical account. A free account is supported.

Tools

  • search
  • fetch
  • get_resources
  • how_to
  • create_resource
  • add_board_content
  • edit_board
  • edit_doc
  • edit_mindmap
  • edit_sequence_diagram
  • edit_flowchart
  • edit_wireframe
  • layout_flowchart
  • arrange_objects
  • copy_resource
  • move_resource
  • update_resource
  • delete_resource
  • get_comments
  • edit_comment
  • get_history
  • get_user_view
  • send_feedback
  • upload_attachments

Only use plugins from developers you trust. Anthropic does not control which tools developers make available and cannot verify that they will work as intended or that they won’t change.

View all plugins

Canva

Auto-connect

Search, create, autofill, and export Canva designs

Add Canva in Claude (opens in new tab)

Figma

Auto-connect

Generate diagrams and better code from Figma context

Add Figma in Claude (opens in new tab)

Frontend Design

Frontend design skill for UI/UX implementation

Add Frontend Design in Claude (opens in new tab)

vidIQ

Research and create for YouTube, Instagram & TikTok

Add vidIQ in Claude (opens in new tab)

Adobe

Design, combine, and edit with Adobe pro tools

Add Adobe in Claude (opens in new tab)

Design

Accelerate design workflows — critique, design system management, UX writing, accessibility audits, research synthesis, and dev handoff. From exploration to pixel-perfect specs.

Add Design in Claude (opens in new tab)