Wiley Scholar Gateway

Scholar Gateway MCP server by Wiley for accessing academic research and publications

Add to Claude
(opens in new tab)

What’s included

View all plugins

Consensus

Explore scientific research

Add Consensus in Claude (opens in new tab)

Vercel

Auto-connect

Analyze, debug, and manage projects and deployments

Add Vercel in Claude (opens in new tab)

PubMed

Search biomedical literature from PubMed

Add PubMed in Claude (opens in new tab)

Firecrawl

Search and extract web data

Add Firecrawl in Claude (opens in new tab)

Context7

Up-to-date docs for LLMs and AI code editors

Add Context7 in Claude (opens in new tab)

Stripe

Payment processing and financial infrastructure tools

Add Stripe in Claude (opens in new tab)