Windmill HR

Draft performance reviews, manage 1:1s, send pulses, and collect feedback in Windmill, without ever leaving Claude.

Add to Claude
(opens in new tab)

Windmill is the AI-powered performance review platform for People Ops teams, and this connector brings your whole review workflow into Claude. Instead of clicking through dashboards, just ask.

Key features:

• Performance reviews: Track review cycles, see who's done and who still needs a nudge, and pull full context (feedback, AI recaps, 1:1 notes) when drafting a review.

• Feedback: Give feedback and shoutouts, request feedback about anyone on your team, and query everything that's been shared.

• 1:1s: Create recurring 1:1s, prep and update shared agendas, and check upcoming meetings.

• Pulse surveys: Create and schedule pulses, send them instantly, nudge non-responders, and analyze results.

• People data: Query and update employees, manage groups, and invite workspace members.

• AI recaps: Pull weekly AI-generated summaries of each employee's work, surfaced automatically from connected work tools.

• Private notes: Keep running notes about colleagues that only you can see —

ready when review season arrives.

• Workforce insights: Query aggregated stats and surface each person's top collaborators through organizational network analysis.

All access respects your Windmill role and permissions.

Try asking: "Who hasn't finished their reviews in the Q3 cycle?" — "Send the engagement pulse to the engineering team now" — "What did Marcus ship last week?" — "Summarize the feedback Sarah received this quarter."

Tools

  • employees_count
  • employees_groups_load
  • employees_query
  • employees_update
  • feedback_create
  • feedback_delete
  • feedback_edit
  • feedback_load_visibility_setting
  • feedback_query
  • feedback_requests_cancel
  • feedback_requests_create
  • feedback_requests_query
  • feedback_shoutouts_load_config
  • help_center_page_load
  • help_center_search
  • load_resources
  • members_count
  • members_invite
  • members_query
  • ona_collaborators_top_query
  • one-on-one-events_next
  • one-on-one-events_query
  • one-on-ones_calendar_query
  • one-on-ones_create

Only use plugins from developers you trust. Anthropic does not control which tools developers make available and cannot verify that they will work as intended or that they won’t change.

View all plugins

Wispr Flow

Auto-connect

Your meetings, notes, and tasks from Wispr Flow — now native context for Claude.

By Wispr Flow

Add Wispr Flow in Claude (opens in new tab)

Google Calendar

Manage your schedule and coordinate meetings effortlessly

By Google

Add Google Calendar in Claude (opens in new tab)

Microsoft 365

Access SharePoint, OneDrive, Outlook, and Teams directly in Claude

By Anthropic

Add Microsoft 365 in Claude (opens in new tab)

Notion

Auto-connect

Connect your Notion workspace to search, update, and power workflows across tools

By Notion

Add Notion in Claude (opens in new tab)

Granola

Auto-connect

The AI notepad for meetings, now in Claude. Ask about your notes, transcripts and meeting context.

By Granola

Add Granola in Claude (opens in new tab)

Zoom for Claude

Auto-connect

Search, recap, and act on your Zoom meetings

By Zoom

Add Zoom for Claude in Claude (opens in new tab)