Windows-MCP

MCP Server that enables Claude to interact with Windows OS

Add to Claude
(opens in new tab)

Windows-MCP is an open-source project that enables seamless integration between AI agents and the Windows operating system. Acting as an MCP server, it bridges the gap between large language models (LLMs) and the Windows OS, allowing agents to perform tasks such as **file navigation, application control, UI interaction, QA testing, and more**.

**KEY FEATURES**

- **Seamless Windows Integration**: Interacts natively with Windows UI elements, opens applications, controls windows, simulates user input, and more.

- **Use Any LLM (Vision Optional)**: Does not rely on traditional computer vision techniques or fine-tuned models. Works with any LLM, reducing complexity and setup time.

- **Rich Toolset for UI Automation**: Includes tools for keyboard and mouse control, window management, and capturing window or UI state.

- **Lightweight & Open-Source**: Minimal dependencies with full source code available under the MIT license.

- **Customizable & Extendable**: Easily adapt or extend tools to suit custom automation workflows or AI integrations.

- **Real-Time Interaction**: Typical latency between actions ranges from `0.2` to `0.9` seconds, depending on system load, active applications, and LLM inference speed.

**MINIMUM REQUIREMENTS**

- **Python 3.13+**

- **UV Package Manager** — `curl -LsSf https://astral.sh/uv/install.sh | sh`

Tools

  • App
  • PowerShell
  • FileSystem
  • Screenshot
  • Snapshot
  • Click
  • Type
  • Scroll
  • Move
  • Shortcut
  • Wait
  • Scrape
  • MultiSelect
  • MultiEdit
  • Clipboard
  • Process
  • Notification
  • Registry

Only use plugins from developers you trust. Anthropic does not control which tools developers make available and cannot verify that they will work as intended or that they won’t change.

View all plugins

Google Drive

Search, read, and upload files instantly

By Google

Add Google Drive in Claude (opens in new tab)

Gmail

Draft replies, summarize threads, & search your inbox

By Google

Add Gmail in Claude (opens in new tab)

Google Calendar

Manage your schedule and coordinate meetings effortlessly

By Google

Add Google Calendar in Claude (opens in new tab)

Microsoft 365

Access SharePoint, OneDrive, Outlook, and Teams directly in Claude

By Anthropic

Add Microsoft 365 in Claude (opens in new tab)

Canva

Auto-connect

Search, create, autofill, and export Canva designs

By Canva

Add Canva in Claude (opens in new tab)

Slack

Auto-connect

Send messages, create canvases, and fetch Slack data

By Slack

Add Slack in Claude (opens in new tab)