Windsor.ai Ads and Marketing Data

Analyze Instagram, Meta Ads (Facebook Ads), Google Ads, Google Analytics 4, YouTube, Search Console, TikTok, Google Business Profile and Facebook Pages in Claude, Cowork and Claude Code through Windsor.ai, along with LinkedIn, Shopify, Google Merchant Center, Amazon, Threads, Microsoft Ads, GoHighLevel, HubSpot, Salesforce, Stripe and the rest of Windsor.ai's 350+ sources, and make changes on many of them. Report on campaigns, keywords, search terms, quality score, impression share, ROAS and

  • Install in
  • Plugin source View source
  • Installs 1,773

Connect Claude Code to 325+ business data sources via Windsor.ai. Query marketing, sales, CRM, ecommerce, finance, and analytics data from Google Ads, Meta, HubSpot, Salesforce, Shopify, Stripe, and hundreds more — directly from your terminal.

Other plugins

Frontend Design

Frontend design skill for UI/UX implementation

Superpowers

Core skills library for Claude Code: TDD, debugging, collaboration patterns, and proven techniques

Code Review

Automated code review for pull requests using multiple specialized agents with confidence-based scoring

Context7

Upstash Context7 MCP server for up-to-date documentation lookup. Connects to Context7's hosted remote MCP server (https://mcp.context7.com/mcp) — no local Node.js or npx required — to pull version-specific documentation and code examples directly from source repositories into your LLM context. Authenticate with Context7 when prompted.

Code Simplifier

Agent that simplifies and refines code for clarity, consistency, and maintainability while preserving functionality

Playwright

Browser automation and end-to-end testing MCP server by Microsoft. Enables Claude to interact with web pages, take screenshots, fill forms, click elements, and perform automated browser testing workflows.