Windsor.ai

Instagram, Meta Ads, Google Ads, Google Analytics, Google Search Console, Google Business Profile, YouTube, TikTok, LinkedIn & 350+ sources. Report on them and manage ads and posts.

Add to Claude
(opens in new tab)

Ask Claude about your data from 350+ sources in one chat, then make changes to campaigns, posts and listings. One question can compare Meta Ads and Google Ads spend with GA4 sessions and Shopify or HubSpot revenue. Use it for cross-channel reports, SEO, social media, PPC, CRM and ecommerce, across one ad account or several.

Data you can query: Instagram, Meta Ads (Facebook Ads), Google Ads, Google Analytics 4, Google Search Console, Google Business Profile, Facebook Pages, YouTube, TikTok, TikTok Ads, LinkedIn Ads, LinkedIn Pages, Google Merchant Center, Microsoft Ads (Bing), Amazon Ads, Pinterest, Snapchat, Shopify, Amazon Seller Central, Klaviyo, HubSpot, Salesforce, GoHighLevel, Stripe, QuickBooks, BigQuery and more.

Claude asks you to confirm each change before it runs, and new campaigns, ad sets and ads are created paused. You can make these changes:

- Google Ads: create Search and Display campaigns, ad groups and responsive search ads, pause or enable, set budgets, bidding strategies, target CPA or ROAS, geo and language targeting, ad schedules, keywords, negative keywords and Customer Match lists

- Meta Ads: create campaigns, ad sets and image or video ads, duplicate ad sets, edit targeting, bids and creative, set budgets, pause or enable, boost posts

- LinkedIn Ads, TikTok Ads, Microsoft Ads, Amazon Ads and ChatGPT Ads: pause or enable and set budgets. LinkedIn Ads also covers targeting, schedules and ads built from existing posts

- Instagram: publish image, carousel, video and story posts, and reply to, hide or delete comments

- Facebook Pages, LinkedIn Pages and Threads: publish posts

- Google Business Profile: publish posts, reply to reviews, update hours and listing details

- Klaviyo flows, Salesforce records, GoHighLevel contacts and invoices, Amazon Seller Central listings

To add a source, ask Claude for the sign-in link. Free forever plan for 1 data source, no credit card. More sources need a paid plan, from $19/month (billed annually) for 3.

Tools

  • get_current_user
  • get_connectors
  • get_options
  • get_fields
  • get_data
  • get_custom_fields
  • create_custom_field
  • list_actions
  • execute_action
  • upload_files
  • get_connector_authorization_url
  • get_connector_connect_info
  • get_destinations
  • get_destination_setup_info
  • get_destination_tasks
  • create_destination_task
  • get_windsor_login_url
  • get_subscription_url
  • contact_windsor

Only use plugins from developers you trust. Anthropic does not control which tools developers make available and cannot verify that they will work as intended or that they won’t change.

View all plugins

Schedule posts, analyze, and manage social media with AI

By Metricool

Add Metricool Social Media Management in Claude (opens in new tab)

Windsor.ai for Social Media

Analyze and post organic social content across Instagram, Facebook, TikTok, YouTube, LinkedIn, Threads and Google Business Profile. Reply to comments and reviews, update videos and listings.

By Windsor.ai

Add Windsor.ai for Social Media in Claude (opens in new tab)

Analyze & manage ad campaigns & social. PPC, SEO, ecommerce & social media analytics. Google Ads, Meta Ads, Facebook Ads, TikTok Ads, LinkedIn Ads, Instagram, Google Analytics, Search Console & more

By Supermetrics

Add Supermetrics Marketing Analytics in Claude (opens in new tab)

Buffer

Plan, schedule and analyze your social media posts

By Buffer

Add Buffer in Claude (opens in new tab)

Klaviyo

Report, strategize & create with real-time Klaviyo data

By Klaviyo

Add Klaviyo in Claude (opens in new tab)

Semrush

Auto-connect

SEO, keyword research, competitor analysis, traffic and market analytics, backlink analysis, domain analysis, and PPC

By Semrush Holdings, Inc.

Add Semrush in Claude (opens in new tab)