Windsor.ai for CRM

Report on and update your CRM from Claude through Windsor.ai: HubSpot, Salesforce, Pipedrive, GoHighLevel, Zoho CRM and ActiveCampaign. Ask about new leads, leads by source, pipeline by stage, won and lost deals, leads without follow-up, recent appointments and duplicate contacts. Create, update and upsert HubSpot contacts, create companies, tasks and notes, and create and update deals; create, update and delete Salesforce records, update or upsert them in bulk and convert leads; create

Add to Claude
(opens in new tab)

What’s included

  • Windsor CrmConnects to mcp.windsor.ai

  • crm-get-startedSet up Windsor.ai for CRM and get to a first answer: sign in to the Windsor.ai CRM MCP server, connect or reconnect HubSpot, Salesforce, Pipedrive, GoHighLevel, Zoho CRM or ActiveCampaign, resolve whi…
  • crm-insightsReport, rank, compare, and trend CRM performance across HubSpot, Salesforce, Pipedrive, GoHighLevel, Zoho CRM, and ActiveCampaign through Windsor.ai. Use when the user asks about contacts, companies,…
  • crm-manageMake confirmed changes in HubSpot, Salesforce, Pipedrive and GoHighLevel through Windsor.ai - create and update HubSpot contacts, companies, deals, tasks and notes, associate records and manage list m…
  • gohighlevelAnalyze GoHighLevel CRM data through Windsor.ai. Use when the user asks about their GoHighLevel account — contacts, opportunities and pipeline stages, deal value, appointments, campaigns, lead sources…
  • hubspotAnalyze HubSpot CRM and marketing data through Windsor.ai. Use when the user asks about their HubSpot contacts, companies, deals, pipeline stages, deal value, owners, lead sources, or marketing email…
  • pipedriveAnalyze and update Pipedrive through Windsor.ai. Use when the user asks about Pipedrive deals, pipelines, stages, deal value, won and lost deals, people, organizations, activities or owners, or wants…
  • salesforceAnalyze and update Salesforce through Windsor.ai. Use when the user asks about Salesforce leads, contacts, accounts, opportunities, stages, amounts, owners, campaigns, tasks or custom objects, or want…

  • /duplicate-contactsContacts that share an email or a phone number, and contacts with no email, for CRM cleanup
  • /new-leadsNew leads and contacts of the last 7 days with source, owner and stage, and the leads with no follow-up yet
  • /pipeline-reportCRM pipeline report by stage, value and owner from HubSpot, Salesforce, Pipedrive, GoHighLevel, Zoho or ActiveCampaign
  • /weekly-crm-summaryThe last 7 days in the CRM against the 7 days before - new contacts, new deals, won deals, won revenue and open pipeline

  • crm-analystCRM analyst for Windsor.ai. Use for multi-step work across HubSpot, Salesforce, Pipedrive, GoHighLevel, Zoho CRM and ActiveCampaign, such as diagnosing why the pipeline shrank, finding which lead sour…
View all plugins

HubSpot

Auto-connect

CRM context for every answer, insight, and action

Add HubSpot in Claude (opens in new tab)

monday.com

Auto-connect

monday.com project management & CRM for projects, tasks, portfolios, boards, workflows, milestones, dependencies, forms, dashboards, cross-project portfolio status, and critical paths.

Add monday.com in Claude (opens in new tab)

Small Business

Pre-built small business workflows to help you run and grow your business. Supports a majority of the tools you already use. You approve every step that touches money or customers. Install and then ask Claude to help you get onboarded.

Add Small Business in Claude (opens in new tab)

Atlassian

Auto-connect

Search, read and update Jira, Confluence, Bitbucket, Loom and other Atlassian apps with your existing Atlassian permissions.

Add Atlassian in Claude (opens in new tab)

Shopify

Build, manage, and analyze your Shopify store

Add Shopify in Claude (opens in new tab)

Linear

Auto-connect

Manage issues, projects & team workflows in Linear

Add Linear in Claude (opens in new tab)