Windsor.ai for CRM & Pipeline

Connect your CRM, your ad accounts and Google Analytics 4 from Claude through Windsor.ai, and see which campaigns your deals came from. Report cost per lead, cost per opportunity and cost per won deal by campaign, closed-won revenue against ad spend per channel, the funnel from impressions to won deals, pipeline by stage and win rate by source. Works with Meta Ads, GA4, Google Ads, TikTok Ads, LinkedIn Ads, Microsoft Ads, GoHighLevel, HubSpot, Salesforce, Pipedrive, Zoho CRM and ActiveCampaign.

Add to Claude
(opens in new tab)

What’s included

  • Windsor PipelineConnects to mcp.windsor.ai

  • crm-insightsReport, rank, compare, and trend crm performance across HubSpot, Salesforce, Pipedrive, GoHighLevel, Zoho CRM, and ActiveCampaign through Windsor.ai. Use when the user asks about contacts, companies,…
  • crm-manageMake confirmed changes in HubSpot, Salesforce, Pipedrive and GoHighLevel through Windsor.ai - create and update HubSpot contacts and deals, create companies, tasks and notes, upsert contacts, associat…
  • facebook-adsAnalyze and manage Meta Ads (Facebook & Instagram ad placements) through Windsor.ai. Use when the user asks about their Facebook Ads / Meta Ads performance (campaign, ad set, or ad metrics such as spe…
  • gohighlevelAnalyze GoHighLevel CRM data through Windsor.ai. Use when the user asks about their GoHighLevel account, such as contacts, opportunities and pipeline stages, deal value, appointments, campaigns, lead…
  • google-adsAnalyze and manage Google Ads through Windsor.ai. Use when the user asks about their Google Ads performance, such as pulling campaign, ad group, or keyword metrics (cost, impressions, clicks, conversi…
  • google-analytics-4Analyze Google Analytics 4 (GA4) data through Windsor.ai. Use when the user asks about their GA4 website or app analytics — sessions, users, new users, engagement, conversions/key events, bounce/engag…

  • /ad-spend-to-revenueAd spend per platform next to the leads, deals and won revenue the CRM attributes to it, with cost per lead and return on ad spend
  • /cost-per-leadCost per lead, per opportunity and per won deal for each ad campaign, matched to CRM contacts by UTM campaign
  • /full-funnelThe funnel from ad impressions to won deals - impressions, clicks, GA4 sessions, leads, deals and won deals with the rate between each step
  • /new-leadsNew leads and contacts of the last 7 days with source, owner and stage, and the leads with no follow-up yet
  • /pipeline-reportCRM pipeline report by stage, value and owner from HubSpot, Salesforce, Pipedrive, GoHighLevel, Zoho or ActiveCampaign
  • /weekly-marketing-sales-summaryThe last 7 days against the 7 days before - ad spend, leads, new deals, won deals and won revenue

  • blended-revenue-analystJoins ad spend with GA4 and CRM data through Windsor.ai to show which channels and campaigns produce leads, deals and won revenue - cost per lead, cost per opportunity, cost per won deal, return on ad…
View all plugins

Small Business

Pre-built small business workflows to help you run and grow your business. Supports a majority of the tools you already use. You approve every step that touches money or customers. Install and then ask Claude to help you get onboarded.

Add Small Business in Claude (opens in new tab)

HubSpot

Auto-connect

CRM context for every answer, insight, and action

Add HubSpot in Claude (opens in new tab)

Notion

Auto-connect

Connect your Notion workspace to search, update, and power workflows across tools

Add Notion in Claude (opens in new tab)

Atlassian

Auto-connect

Search, read and update Jira, Confluence, Bitbucket, Loom and other Atlassian apps with your existing Atlassian permissions.

Add Atlassian in Claude (opens in new tab)

Supabase

Auto-connect

Manage databases, authentication, and storage

Add Supabase in Claude (opens in new tab)

Linear

Auto-connect

Manage issues, projects & team workflows in Linear

Add Linear in Claude (opens in new tab)