Windsor.ai for E-commerce

Report on and update your stores, marketplaces and shopping feeds from Claude through Windsor.ai: Shopify, Amazon Seller Central, WooCommerce, BigCommerce, Klaviyo and Google Merchant Center. Ask about sales, orders, average order value, top products, stock, Amazon sales by ASIN, Merchant Center product issues and Klaviyo revenue. Update Shopify products and inventory, fulfill orders, create and end discounts, manage collections and tags, update Amazon listings and prices, update WooCommerce

Add to Claude
(opens in new tab)

What’s included

  • Windsor EcommerceConnects to mcp.windsor.ai

  • amazon-seller-centralAnalyze Amazon Seller Central sales and update listings through Windsor.ai. Use when the user asks about Amazon sales, orders, units, revenue, sessions or conversion by ASIN or SKU, inventory, or list…
  • ecommerce-get-startedSet up Windsor.ai for E-commerce and get to a first answer: sign in to the Windsor.ai e-commerce MCP server, connect or reconnect Shopify, Amazon Seller Central, WooCommerce, BigCommerce, Klaviyo or G…
  • ecommerce-insightsReport, rank, compare, and trend e-commerce performance across Shopify, Amazon Seller Central, WooCommerce, BigCommerce, Klaviyo, and Google Merchant Center through Windsor.ai. Use when the user asks…
  • ecommerce-manageMake confirmed changes on Shopify, Amazon Seller Central, WooCommerce, Klaviyo and Google Merchant Center through Windsor.ai - update Shopify products and inventory, fulfill orders, create, end and de…
  • google-merchant-centerAnalyze and update Google Merchant Center products through Windsor.ai. Use when the user asks about their Merchant Center product feed or Shopping results (clicks, impressions and CTR by product, cate…
  • klaviyoAnalyze Klaviyo email and SMS performance and manage flows through Windsor.ai. Use when the user asks about their Klaviyo campaigns, flows, lists, or metrics: opens, clicks, conversions, revenue, unsu…
  • shopifyAnalyze and update a Shopify store through Windsor.ai. Use when the user asks about Shopify orders, sales, revenue, average order value, refunds, products, variants, inventory, customers or discounts,…
  • woocommerceAnalyze and update a WooCommerce store through Windsor.ai. Use when the user asks about WooCommerce orders, revenue, products, stock or coupons, or wants to update a product, change an order status, a…

  • /compare-store-periodsThis period against the previous one for every connected store - orders, revenue, average order value and units, with what moved most
  • /low-stockProducts running low on stock, with days of stock left at the current sales rate
  • /merchant-center-issuesGoogle Merchant Center products with errors or disapprovals, grouped by issue, with the fix for each
  • /store-salesOrders, revenue and average order value over time across connected stores, with the best-selling products

  • ecommerce-analystE-commerce analyst for Windsor.ai. Use for multi-step work across Shopify, Amazon Seller Central, WooCommerce, BigCommerce, Klaviyo and Google Merchant Center, such as diagnosing a drop in sales, find…
View all plugins

Small Business

Pre-built small business workflows to help you run and grow your business. Supports a majority of the tools you already use. You approve every step that touches money or customers. Install and then ask Claude to help you get onboarded.

Add Small Business in Claude (opens in new tab)

ClickUp

Auto-connect

Project management & collaboration for teams & agents

Add ClickUp in Claude (opens in new tab)

Microsoft 365

Access SharePoint, OneDrive, Outlook, and Teams directly in Claude

Add Microsoft 365 in Claude (opens in new tab)

Slack

Auto-connect

Send messages, create canvases, and fetch Slack data

Add Slack in Claude (opens in new tab)

Atlassian

Auto-connect

Search, read and update Jira, Confluence, Bitbucket, Loom and other Atlassian apps with your existing Atlassian permissions.

Add Atlassian in Claude (opens in new tab)

HubSpot

Auto-connect

CRM context for every answer, insight, and action

Add HubSpot in Claude (opens in new tab)