Windsor.ai for Finance

Report on payments, subscriptions and accounting from Claude through Windsor.ai: Stripe, QuickBooks, PayPal, Xero, Chargebee and Braintree. Ask about revenue, refunds, fees, payouts, MRR and churn, unpaid and overdue invoices, and expenses by category. Create Stripe customers and subscriptions, and create, import, update, recategorize, void and delete QuickBooks transactions.

Add to Claude
(opens in new tab)
  • Developer tierVerified plugins come from developers whose identity Anthropic has verified. Learn more. Verified
  • Made by Windsor.ai
  • Categories Finance, APIs, Finances

What’s included

  • Windsor FinanceConnects to mcp.windsor.ai

  • finance-get-startedSet up Windsor.ai for Finance and get to a first answer: sign in to the Windsor.ai finance MCP server, connect or reconnect Stripe, QuickBooks, PayPal, Xero, Chargebee or Braintree, resolve which acco…
  • finance-insightsReport, rank, compare, and trend finance performance across Stripe, QuickBooks, PayPal, Xero, Chargebee, and Braintree through Windsor.ai. Use when the user asks about revenue, charges, refunds, payou…
  • finance-manageMake confirmed changes in Stripe and QuickBooks Online through Windsor.ai - create Stripe customers and subscriptions; create, import, update, recategorize, void and delete QuickBooks transactions, an…
  • quickbooksAnalyze and update QuickBooks Online through Windsor.ai. Use when the user asks about QuickBooks income, expenses, profit and loss, invoices, bills, payments, accounts or vendors, or wants to create a…
  • stripeAnalyze Stripe payments and subscriptions through Windsor.ai, and create customers and subscriptions. Use when the user asks about Stripe charges, revenue, refunds, fees, payouts, balance, invoices, p…

  • /mrr-reportMonthly recurring revenue, new, expansion, contraction and churned MRR, and active subscriptions from Stripe or Chargebee
  • /overdue-invoicesUnpaid and overdue invoices from QuickBooks or Xero, by customer and age
  • /revenue-reportWeekly gross revenue, refunds and net revenue from Stripe, PayPal, Braintree, Chargebee, QuickBooks or Xero, against the previous period

  • finance-analystFinance analyst for Windsor.ai. Use for multi-step work across Stripe, QuickBooks, PayPal, Xero, Chargebee and Braintree, such as reconciling payouts with accounting, explaining a change in revenue or…
View all plugins

Small Business

Pre-built small business workflows to help you run and grow your business. Supports a majority of the tools you already use. You approve every step that touches money or customers. Install and then ask Claude to help you get onboarded.

Add Small Business in Claude (opens in new tab)

Stripe

Payment processing and financial infrastructure tools

Add Stripe in Claude (opens in new tab)

Retiring January 2027. Send QuickBooks invoices, estimates, payment links; get reports, bills, customers, leads, payroll, benchmarks and loans. Move to Intuit QuickBooks to keep working in Claude.

Add [Retiring] Intuit QuickBooks in Claude (opens in new tab)

LSEG

Price bonds, analyze yield curves, evaluate FX carry trades, value options, and build macro dashboards using LSEG financial data and analytics.

Add LSEG in Claude (opens in new tab)

Xero

Access your Xero financials from any conversation

Add Xero in Claude (opens in new tab)

NetSuite

Connect Claude to NetSuite data for analysis & insights

Add NetSuite in Claude (opens in new tab)