Windsor.ai for Local Business

Run the online presence of a local business, or of every location an agency manages, from Claude through Windsor.ai. Report on Google Business Profile views on Search and Maps, calls, direction requests, website clicks, bookings and the search keywords that find each location, with reviews, ratings and reply rates. Answer Google reviews, publish local posts and keep hours, holiday hours, services and photos current after you approve. Add Instagram, TikTok, Facebook Pages, YouTube, LinkedIn Pages

Add to Claude
(opens in new tab)

What’s included

  • Windsor Local BusinessConnects to mcp.windsor.ai

  • facebook-organicFacebook Pages (organic) through Windsor.ai: Page and post insights (views, reach, engagement, reactions, follows, video and Reels plays), post comments, replying to, hiding or unhiding comments, publ…
  • google-business-profileGoogle Business Profile through Windsor.ai: location views, clicks, calls, direction requests and search keywords, reviews and ratings, local posts and photos, and confirmed changes; publish, update o…
  • instagramInstagram (organic) through Windsor.ai: account and post insights (reach, views, likes, comments, saves, shares, follower growth), comments, and publishing image, carousel, Reel and story posts, plus…
  • linkedin-pagesLinkedIn company pages (organic) through Windsor.ai: follower growth, page views, post impressions, clicks, reactions, comments, shares and engagement rate, follower and visitor breakdowns by industry…
  • local-business-get-startedSet up Windsor.ai for Local Business and get to a first answer: sign in to the Windsor.ai MCP server, connect Google Business Profile locations and the business's Instagram, TikTok, Facebook Page and…
  • local-business-insightsReport on local businesses and multi-location brands through Windsor.ai: Google Business Profile views on Search and Maps, calls, direction requests, website clicks, bookings and food orders per locat…

  • /comment-inboxInstagram, TikTok, YouTube, Facebook Page and LinkedIn Page comments and Threads replies that have no answer from the account, with drafted replies, posted or hidden after you approve
  • /local-reportLocation report for the last 30 days: Google Business Profile views on Search and Maps, calls, direction requests, website clicks, top search keywords, new reviews and unanswered reviews per location,…
  • /publish-postDraft one post and publish it to Instagram, Facebook Pages, LinkedIn Pages, Threads, TikTok, YouTube or Google Business Profile, or cross-post it to several, after you approve every version
  • /review-repliesFind Google Business Profile reviews without an owner reply, draft replies, and publish them after you approve
  • /social-reportOrganic social report across Instagram, Facebook Pages, LinkedIn Pages, Threads, TikTok and YouTube for the last 30 days, with the best posts per platform

  • local-business-analystLocal business analyst for Windsor.ai. Use for multi-step work on one local business or every location of a brand or agency client: diagnosing a drop in calls, direction requests or views on Google Ma…
View all plugins

Shopify

Build, manage, and analyze your Shopify store

Add Shopify in Claude (opens in new tab)

HubSpot

Auto-connect

CRM context for every answer, insight, and action

Add HubSpot in Claude (opens in new tab)

Small Business

Pre-built small business workflows to help you run and grow your business. Supports a majority of the tools you already use. You approve every step that touches money or customers. Install and then ask Claude to help you get onboarded.

Add Small Business in Claude (opens in new tab)

Canva

Auto-connect

Search, create, autofill, and export Canva designs

Add Canva in Claude (opens in new tab)

Notion

Auto-connect

Connect your Notion workspace to search, update, and power workflows across tools

Add Notion in Claude (opens in new tab)

Figma

Auto-connect

Generate diagrams and better code from Figma context

Add Figma in Claude (opens in new tab)