Windsor.ai for Organic Traffic

Report on organic search and website traffic from Claude through Windsor.ai. See Google Search Console clicks, impressions, CTR and position by query and page, branded and non-branded queries, and clicks from Google's generative AI features (AI Overviews, AI Mode and Discover); GA4 sessions, engagement and key events from organic search and AI assistants by landing page; Bing search performance from Bing Webmaster Tools; keyword rankings and backlinks from Semrush, Ahrefs, SE Ranking and

Add to Claude
(opens in new tab)

What’s included

  • Windsor Organic TrafficConnects to mcp.windsor.ai

  • google-analytics-4Analyze Google Analytics 4 (GA4) data through Windsor.ai. Use when the user asks about their GA4 website or app analytics — sessions, users, new users, engagement, conversions/key events, bounce/engag…
  • google-business-profileGoogle Business Profile through Windsor.ai: location views, clicks, calls, direction requests and search keywords, reviews and ratings, local posts and photos, and confirmed changes; publish, update o…
  • google-search-consoleAnalyze Google Search Console (organic search) data through Windsor.ai. Use when the user asks about their site's organic Google Search performance — clicks, impressions, CTR, or average position, bro…
  • organic-traffic-get-startedSet up Windsor.ai for Organic Traffic and get to a first answer: sign in to the Windsor.ai organic traffic MCP server, connect or reconnect Google Search Console, GA4, Google Business Profile, Bing We…
  • organic-traffic-insightsReport, rank, compare, and trend organic search and website traffic through Windsor.ai across Google Search Console, GA4, Google Business Profile, Bing Webmaster Tools, PageSpeed Insights, Semrush, Ah…
  • seo-toolsRead SEO tool and webmaster data through Windsor.ai - Semrush, Ahrefs, SE Ranking and Serpstat rankings, keywords, backlinks and competitors, Bing Webmaster Tools search performance, and PageSpeed Ins…

  • /find-traffic-dropFind the pages, queries or channel behind a drop in organic clicks or sessions
  • /index-checkCheck how Google indexes a list of URLs, and the state of the property's sitemaps, with Search Console URL inspection
  • /page-speed-checkCore Web Vitals and performance score for the site's top organic landing pages from PageSpeed Insights
  • /review-repliesFind Google Business Profile reviews without an owner reply, draft replies, and publish them after you approve
  • /seo-reportOrganic search report from Google Search Console - top queries and pages, movers, branded share, and pages with high impressions and low CTR

  • organic-traffic-analystOrganic search and SEO analyst for Windsor.ai. Use for multi-step work across Google Search Console, GA4, Google Business Profile, Bing Webmaster Tools, PageSpeed Insights and the SEO tools, such as d…
View all plugins

Supabase

Auto-connect

Manage databases, authentication, and storage

Add Supabase in Claude (opens in new tab)

Shopify

Build, manage, and analyze your Shopify store

Add Shopify in Claude (opens in new tab)

Vercel

Auto-connect

Analyze, debug, and manage projects and deployments

Add Vercel in Claude (opens in new tab)

HubSpot

Auto-connect

CRM context for every answer, insight, and action

Add HubSpot in Claude (opens in new tab)

Firecrawl

Search and extract web data

Add Firecrawl in Claude (opens in new tab)

Schedule posts, analyze, and manage social media with AI

Add Metricool Social Media Management in Claude (opens in new tab)