Windsor.ai for Paid Media

Create and manage Google Ads and Meta Ads (Facebook) campaigns, find wasted spend, manage TikTok, LinkedIn, Microsoft (Bing) and Amazon Ads, and report on all your PPC and paid social advertising.

Add to Claude
(opens in new tab)

Create, manage and report on ad campaigns in Google Ads, Meta Ads (Facebook, Instagram), TikTok Ads, LinkedIn Ads, Microsoft Ads (Bing) and Amazon Ads from one chat.

What people use it for:

- Build Google Ads Search campaigns, from keywords to ads and sitelinks

- Launch Meta Ads campaigns for sales, leads, traffic or messages

- Find search terms that waste spend and add them as negative keywords

- See why a campaign is limited by budget or an ad is not running

- Spot tired creatives from frequency

Changes (Claude asks you to confirm each one; new campaigns, ad sets and ads start paused or as drafts):

- Google Ads: create Search campaigns, ad groups, responsive search ads, sitelinks and callouts. Pause or enable campaigns, ad groups, ads. Add, pause or remove keywords. Add or remove negative keywords. Set budgets, bidding strategies, target CPA and ROAS, max CPC, locations, languages and ad schedules. Build Customer Match lists

- Meta Ads: create campaigns, ad sets and image, video and click-to-message ads. Duplicate ad sets. Edit targeting, bids, schedules, ad copy, images and buttons. Set budgets and spend caps. Pause or enable. Boost posts

- LinkedIn Ads: pause or enable campaigns and ads, set budgets, schedules and targeting, create ads from existing posts

- TikTok Ads and Microsoft Ads: pause or enable campaigns and ad groups (and ads on TikTok Ads), set budgets

- Amazon Ads: pause or enable Sponsored Products campaigns, set daily budgets

Reports:

- Spend, clicks and conversions by platform, campaign, ad set and ad, plus CPA and ROAS where reported

- Google Ads and Microsoft Ads: search terms, keywords, impression share and Quality Score

- Meta Ads: results by age, gender, country and placement, with creative and lead metrics

- LinkedIn Ads: leads by company, job title, seniority and industry

- Amazon Ads: ACoS, ROAS, search terms and products

Tools

  • contact_windsor
  • create_custom_field
  • create_destination_task
  • execute_action
  • get_connector_authorization_url
  • get_connector_connect_info
  • get_connectors
  • get_current_user
  • get_custom_fields
  • get_data
  • get_destination_setup_info
  • get_destination_tasks
  • get_destinations
  • get_fields
  • get_options
  • get_subscription_url
  • get_windsor_login_url
  • list_actions
  • upload_files

Only use plugins from developers you trust. Anthropic does not control which tools developers make available and cannot verify that they will work as intended or that they won’t change.

View all plugins

Schedule posts, analyze, and manage social media with AI

Add Metricool Social Media Management in Claude (opens in new tab)

Windsor.ai

Instagram, Meta Ads, Google Ads, Google Analytics, Google Search Console, Google Business Profile, YouTube, TikTok, LinkedIn & 350+ sources. Report on them and manage ads and posts.

Add Windsor.ai in Claude (opens in new tab)

Windsor.ai for Social Media

Analyze and post organic social content across Instagram, Facebook, TikTok, YouTube, LinkedIn, Threads and Google Business Profile. Reply to comments and reviews, update videos and listings.

Add Windsor.ai for Social Media in Claude (opens in new tab)

Marketing

Create content, plan campaigns, and analyze performance across marketing channels. Maintain brand voice consistency, track competitors, and report on what's working.

Add Marketing in Claude (opens in new tab)

Analyze & manage ad campaigns & social. PPC, SEO, ecommerce & social media analytics. Google Ads, Meta Ads, Facebook Ads, TikTok Ads, LinkedIn Ads, Instagram, Google Analytics, Search Console & more

Add Supermetrics Marketing Analytics in Claude (opens in new tab)

Buffer

Plan, schedule and analyze your social media posts

Add Buffer in Claude (opens in new tab)