Windsor.ai for Paid Media

Create, change and report on ad campaigns in Google Ads, Meta Ads (Facebook and Instagram), TikTok Ads, LinkedIn Ads, Microsoft Ads (Bing), Amazon Ads and ChatGPT Ads from Claude through Windsor.ai. Create Google Ads Search, Display and Performance Max campaigns, Meta Ads campaigns, ad sets, ads and lead forms, TikTok Ads and ChatGPT Ads campaigns, ad groups and ads, and Microsoft Ads ad groups, keywords and responsive search ads. Set budgets and bids, add negative keywords on Google Ads

Add to Claude
(opens in new tab)
  • Developer tierVerified plugins come from developers whose identity Anthropic has verified. Learn more. Verified
  • Made by Windsor.ai
  • Categories Marketing, APIs

What’s included

  • Windsor Paid MediaConnects to mcp.windsor.ai

  • amazon-adsAnalyze and manage Amazon Ads (Sponsored Products, Sponsored Brands, Sponsored Display) through Windsor.ai. Use when the user asks about their Amazon Ads performance (spend, clicks, impressions, sales…
  • chatgpt-adsAnalyze and manage ChatGPT Ads (OpenAI Ads) through Windsor.ai. Use when the user asks about their ads in ChatGPT, such as spend, impressions, clicks, CTR, CPC, CPM, conversions, CPA, attributed sales…
  • facebook-adsAnalyze and manage Meta Ads (Facebook & Instagram ad placements) through Windsor.ai. Use when the user asks about their Facebook Ads / Meta Ads performance (campaign, ad set, or ad metrics such as spe…
  • google-adsAnalyze and manage Google Ads through Windsor.ai. Use when the user asks about their Google Ads performance, such as pulling campaign, ad group, or keyword metrics (cost, impressions, clicks, conversi…
  • linkedin-adsAnalyze and manage LinkedIn Ads through Windsor.ai. Use when the user asks about their LinkedIn Ads performance — spend, impressions, clicks, CTR, CPC, conversions, or leads at campaign, campaign-grou…
  • microsoft-adsAnalyze and manage Microsoft Advertising (Bing Ads) through Windsor.ai. Use when the user asks about their Microsoft Ads performance — pulling live campaign, ad group, keyword, or ad metrics (spend, i…

  • /campaign-reportCampaign performance report across every connected ad account: Google Ads, Meta Ads, TikTok Ads, LinkedIn Ads, Microsoft Ads, Amazon Ads and ChatGPT Ads
  • /compare-channelsCompare spend, conversions, cost per conversion and ROAS by ad platform for this period against the previous one
  • /optimization-reviewRead-only review of every connected ad account that ends in a numbered list of proposed changes; safe to run as a scheduled task because it never applies anything
  • /pacingMonth-to-date ad spend against budget for every connected account, client or brand, with the ones projected to over- or under-spend
  • /search-termsFind Google Ads search terms that spend without converting and push them as negative keywords after you confirm
  • /wasted-spendFind ad spend that is not converting across all connected ad platforms and fix it after you approve

  • paid-media-analystPaid media analyst for one business or one client in Windsor.ai. Use for multi-step performance work across that business's Google Ads, Meta Ads, TikTok Ads, LinkedIn Ads, Microsoft Ads, Amazon Ads an…
  • portfolio-analystRuns the same Windsor.ai review across many accounts at once - every client of an agency, or every brand, site, location or market of one business - and returns one row per client or brand with flags…
View all plugins

Schedule posts, analyze, and manage social media with AI

Add Metricool Social Media Management in Claude (opens in new tab)

Windsor.ai

Instagram, Meta Ads, Google Ads, Google Analytics, Google Search Console, Google Business Profile, YouTube, TikTok, LinkedIn & 350+ sources. Report on them and manage ads and posts.

Add Windsor.ai in Claude (opens in new tab)

Small Business

Pre-built small business workflows to help you run and grow your business. Supports a majority of the tools you already use. You approve every step that touches money or customers. Install and then ask Claude to help you get onboarded.

Add Small Business in Claude (opens in new tab)

Windsor.ai for Social Media

Analyze and post organic social content across Instagram, Facebook, TikTok, YouTube, LinkedIn, Threads and Google Business Profile. Reply to comments and reviews, update videos and listings.

Add Windsor.ai for Social Media in Claude (opens in new tab)

Analyze Instagram, Meta Ads (Facebook Ads), Google Ads, Google Analytics 4, YouTube, Search Console, TikTok, Google Business Profile and Facebook Pages in Claude, Cowork and Claude Code through Windsor.ai, along with LinkedIn, Shopify, Google Merchant Center, Amazon, Threads, Microsoft Ads, GoHighLevel, HubSpot, Salesforce, Stripe and the rest of Windsor.ai's 350+ sources, and make changes on many of them. Report on campaigns, keywords, search terms, quality score, impression share, ROAS and

Add Windsor.ai Ads and Marketing Data in Claude (opens in new tab)

Adspirer

Cross-platform ad management for Google Ads, Meta Ads, TikTok Ads, and LinkedIn Ads. 91 tools for keyword research, campaign creation, performance analysis, and budget optimization.

Add Adspirer in Claude (opens in new tab)