Windsor.ai for Search Ads

Report on and manage search ads in Google Ads, Microsoft Ads (Bing Ads) and Yahoo! JAPAN Ads from Claude through Windsor.ai, with tools built for search ads: per-platform reports, a search terms report and a wasted spend report. Find search terms and ad groups that spend without converting, check Quality Score, impression share and budget pacing, and compare campaigns. In Google Ads and Microsoft Ads, add and remove keywords and negative keywords, set budgets, bids and bidding strategies, pause

Add to Claude
(opens in new tab)
  • Developer tierVerified plugins come from developers whose identity Anthropic has verified. Learn more. Verified
  • Made by Windsor.ai
  • Categories Marketing, APIs

What’s included

  • Windsor Search AdsConnects to mcp.windsor.ai

  • google-adsAnalyze and manage Google Ads through Windsor.ai. Use when the user asks about their Google Ads performance, such as pulling campaign, ad group, or keyword metrics (cost, impressions, clicks, conversi…
  • microsoft-adsAnalyze and manage Microsoft Advertising (Bing Ads) through Windsor.ai. Use when the user asks about their Microsoft Ads performance — pulling live campaign, ad group, keyword, or ad metrics (spend, i…
  • search-ads-get-startedSet up Windsor.ai for Search Ads and get to a first answer - sign in to the Windsor.ai search ads MCP server, connect or reconnect Google Ads, Microsoft Ads (Bing Ads) or Yahoo! JAPAN Ads accounts, re…
  • search-ads-insightsReport, rank, compare and trend search ads performance in Google Ads, Microsoft Ads (Bing Ads) and Yahoo! JAPAN Ads through Windsor.ai - spend, clicks, impressions, CTR, CPC, conversions, CPA, ROAS, Q…
  • search-ads-manageMake confirmed changes on Google Ads and Microsoft Ads (Bing Ads) through Windsor.ai: pause or enable campaigns, ad groups, ads and assets; set budgets, bids, max CPC, target CPA and ROAS and bidding…

  • /campaign-reportCampaign performance report across every connected Google Ads, Microsoft Ads (Bing Ads) and Yahoo! JAPAN Ads account
  • /pacingMonth-to-date ad spend against budget for every connected account, client or brand, with the ones projected to over- or under-spend
  • /search-termsSearch terms that spend without converting on Google Ads or Microsoft Ads (Bing Ads), added as negative keywords after you approve
  • /wasted-spendAd groups on Google Ads, Microsoft Ads and Yahoo! JAPAN Ads that spend without converting, or at more than twice the account's cost per conversion, fixed after you approve

  • search-ads-analystSearch ads analyst for Windsor.ai. Use for multi-step work across Google Ads, Microsoft Ads (Bing Ads) and Yahoo! JAPAN Ads, such as diagnosing a drop in conversions or a rise in CPA, finding search t…
View all plugins

Schedule posts, analyze, and manage social media with AI

Add Metricool Social Media Management in Claude (opens in new tab)

Windsor.ai

Instagram, Meta Ads, Google Ads, Google Analytics, Google Search Console, Google Business Profile, YouTube, TikTok, LinkedIn & 350+ sources. Report on them and manage ads and posts.

Add Windsor.ai in Claude (opens in new tab)

Small Business

Pre-built small business workflows to help you run and grow your business. Supports a majority of the tools you already use. You approve every step that touches money or customers. Install and then ask Claude to help you get onboarded.

Add Small Business in Claude (opens in new tab)

Windsor.ai for Social Media

Analyze and post organic social content across Instagram, Facebook, TikTok, YouTube, LinkedIn, Threads and Google Business Profile. Reply to comments and reviews, update videos and listings.

Add Windsor.ai for Social Media in Claude (opens in new tab)

Analyze Instagram, Meta Ads (Facebook Ads), Google Ads, Google Analytics 4, YouTube, Search Console, TikTok, Google Business Profile and Facebook Pages in Claude, Cowork and Claude Code through Windsor.ai, along with LinkedIn, Shopify, Google Merchant Center, Amazon, Threads, Microsoft Ads, GoHighLevel, HubSpot, Salesforce, Stripe and the rest of Windsor.ai's 350+ sources, and make changes on many of them. Report on campaigns, keywords, search terms, quality score, impression share, ROAS and

Add Windsor.ai Ads and Marketing Data in Claude (opens in new tab)

Adspirer

Cross-platform ad management for Google Ads, Meta Ads, TikTok Ads, and LinkedIn Ads. 91 tools for keyword research, campaign creation, performance analysis, and budget optimization.

Add Adspirer in Claude (opens in new tab)