Windsor.ai for Shopping Feeds

Find and fix product feed and Shopping ads problems from Claude through Windsor.ai, with Meta Ads, Google Ads, Google Analytics 4, Google Search Console, Google Merchant Center, Shopify, Microsoft Ads (Bing Ads) and WooCommerce on one server. See which products are disapproved or demoted and why, product status by country and destination, and spend, revenue and ROAS per product in Google Shopping and Performance Max, Microsoft Shopping and Meta catalog ads, next to free listing clicks and

Add to Claude
(opens in new tab)

What’s included

  • Windsor ShoppingConnects to mcp.windsor.ai

  • facebook-adsAnalyze and manage Meta Ads (Facebook & Instagram ad placements) through Windsor.ai. Use when the user asks about their Facebook Ads / Meta Ads performance (campaign, ad set, or ad metrics such as spe…
  • google-adsAnalyze and manage Google Ads through Windsor.ai. Use when the user asks about their Google Ads performance, such as pulling campaign, ad group, or keyword metrics (cost, impressions, clicks, conversi…
  • google-analytics-4Analyze Google Analytics 4 (GA4) data through Windsor.ai. Use when the user asks about their GA4 website or app analytics — sessions, users, new users, engagement, conversions/key events, bounce/engag…
  • google-merchant-centerAnalyze and update Google Merchant Center products through Windsor.ai. Use when the user asks about their Merchant Center product feed or Shopping results (clicks, impressions and CTR by product, cate…
  • google-search-consoleAnalyze Google Search Console (organic search) data through Windsor.ai. Use when the user asks about their site's organic Google Search performance — clicks, impressions, CTR, or average position, bro…
  • microsoft-adsAnalyze and manage Microsoft Advertising (Bing Ads) through Windsor.ai. Use when the user asks about their Microsoft Ads performance, such as pulling campaign, ad group, keyword, or ad metrics (spend,…

  • /feed-issuesGoogle Merchant Center products that are disapproved, demoted or pending, grouped by issue with the number of products affected and the fix for each
  • /product-performanceSpend, clicks, conversion value and ROAS per product for the last 30 days across Google Ads Shopping and Performance Max, Microsoft Ads Shopping and Meta Ads catalog ads, with free listing clicks from…
  • /wasted-product-spendProducts in Google Ads, Microsoft Ads and Meta Ads catalog ads that spend without converting, with fixes that run after you approve them

  • shopping-analystShopping feeds analyst for Windsor.ai. Use for multi-step work across Google Merchant Center, Google Ads, Meta Ads, Microsoft Ads (Bing Ads), Google Analytics 4, Google Search Console, Shopify and Woo…
View all plugins

Small Business

Pre-built small business workflows to help you run and grow your business. Supports a majority of the tools you already use. You approve every step that touches money or customers. Install and then ask Claude to help you get onboarded.

Add Small Business in Claude (opens in new tab)

Shopify

Build, manage, and analyze your Shopify store

Add Shopify in Claude (opens in new tab)

Google Drive

Search, read, and upload files instantly

Add Google Drive in Claude (opens in new tab)

Microsoft 365

Access SharePoint, OneDrive, Outlook, and Teams directly in Claude

Add Microsoft 365 in Claude (opens in new tab)

Slack

Auto-connect

Send messages, create canvases, and fetch Slack data

Add Slack in Claude (opens in new tab)

Notion

Auto-connect

Connect your Notion workspace to search, update, and power workflows across tools

Add Notion in Claude (opens in new tab)