Windsor.ai for Social Ads

Create, change and report on paid social campaigns in Meta Ads (Facebook and Instagram), TikTok Ads, LinkedIn Ads, Pinterest Ads and Snapchat Ads from Claude through Windsor.ai. Create Meta Ads campaigns, ad sets, ads, lead forms and website, lookalike and customer list audiences, TikTok Ads campaigns, ad groups and ads, and LinkedIn Ads company list audiences and ads from existing posts. Set budgets, bids and targeting, and pause or enable campaigns, ad sets and ads. Report on spend, reach

Add to Claude
(opens in new tab)
  • Developer tierVerified plugins come from developers whose identity Anthropic has verified. Learn more. Verified
  • Made by Windsor.ai
  • Categories Marketing, APIs

What’s included

  • Windsor Social AdsConnects to mcp.windsor.ai

  • facebook-adsAnalyze and manage Meta Ads (Facebook & Instagram ad placements) through Windsor.ai. Use when the user asks about their Facebook Ads / Meta Ads performance (campaign, ad set, or ad metrics such as spe…
  • linkedin-adsAnalyze and manage LinkedIn Ads through Windsor.ai. Use when the user asks about their LinkedIn Ads performance — spend, impressions, clicks, CTR, CPC, conversions, or leads at campaign, campaign-grou…
  • pinterest-adsAnalyze and manage Pinterest Ads through Windsor.ai. Use when the user asks about their Pinterest Ads performance - spend, impressions, clicks, CTR, CPC, CPM, reach, frequency, conversions, checkouts,…
  • snapchat-adsAnalyze and manage Snapchat Ads through Windsor.ai. Use when the user asks about their Snapchat Ads performance - spend, impressions, swipes, swipe-up rate, CPC, CPM, frequency, video views, purchases…
  • social-ads-get-startedSet up Windsor.ai for Social Ads and get to a first answer - sign in to the Windsor.ai social ads MCP server, connect or reconnect Meta Ads, TikTok Ads, LinkedIn Ads, Pinterest Ads or Snapchat Ads acc…
  • social-ads-insightsReport, rank, compare, and trend paid social performance across Meta Ads, TikTok Ads, LinkedIn Ads, Pinterest Ads and Snapchat Ads through Windsor.ai: spend, impressions, reach, frequency, clicks, CTR…

  • /campaign-reportCampaign performance report across every connected paid social account: Meta Ads, TikTok Ads, LinkedIn Ads, Pinterest Ads and Snapchat Ads
  • /compare-channelsCompare spend, conversions, cost per conversion and ROAS by social ad platform for this period against the previous one
  • /optimization-reviewRead-only review of every connected ad account that ends in a numbered list of proposed changes; safe to run as a scheduled task because it never applies anything
  • /pacingMonth-to-date ad spend against budget for every connected account, client or brand, with the ones projected to over- or under-spend
  • /wasted-spendFind ad spend that is not converting across all connected ad platforms and fix it after you approve

  • portfolio-analystRuns the same Windsor.ai review across many accounts at once - every client of an agency, or every brand, site, location or market of one business - and returns one row per client or brand with flags…
  • social-ads-analystPaid social analyst for one business or one client in Windsor.ai. Use for multi-step performance work across that business's Meta Ads, TikTok Ads, LinkedIn Ads, Pinterest Ads and Snapchat Ads accounts…
View all plugins

Schedule posts, analyze, and manage social media with AI

Add Metricool Social Media Management in Claude (opens in new tab)

Windsor.ai

Instagram, Meta Ads, Google Ads, Google Analytics, Google Search Console, Google Business Profile, YouTube, TikTok, LinkedIn & 350+ sources. Report on them and manage ads and posts.

Add Windsor.ai in Claude (opens in new tab)

Small Business

Pre-built small business workflows to help you run and grow your business. Supports a majority of the tools you already use. You approve every step that touches money or customers. Install and then ask Claude to help you get onboarded.

Add Small Business in Claude (opens in new tab)

Windsor.ai for Social Media

Analyze and post organic social content across Instagram, Facebook, TikTok, YouTube, LinkedIn, Threads and Google Business Profile. Reply to comments and reviews, update videos and listings.

Add Windsor.ai for Social Media in Claude (opens in new tab)

Analyze Instagram, Meta Ads (Facebook Ads), Google Ads, Google Analytics 4, YouTube, Search Console, TikTok, Google Business Profile and Facebook Pages in Claude, Cowork and Claude Code through Windsor.ai, along with LinkedIn, Shopify, Google Merchant Center, Amazon, Threads, Microsoft Ads, GoHighLevel, HubSpot, Salesforce, Stripe and the rest of Windsor.ai's 350+ sources, and make changes on many of them. Report on campaigns, keywords, search terms, quality score, impression share, ROAS and

Add Windsor.ai Ads and Marketing Data in Claude (opens in new tab)

Adspirer

Cross-platform ad management for Google Ads, Meta Ads, TikTok Ads, and LinkedIn Ads. 91 tools for keyword research, campaign creation, performance analysis, and budget optimization.

Add Adspirer in Claude (opens in new tab)