Windsor.ai for Social Media

Publish and manage organic social from Claude through Windsor.ai. Publish Reels, image, carousel and story posts to Instagram, text and photo posts to Facebook Pages and LinkedIn company pages, text and image posts to Threads, and local posts to Google Business Profile. Reply to, hide or delete Instagram comments, answer Threads replies, reply to Google reviews, and update Google Business Profile hours and listing details. Report on reach, views, engagement, follower growth, Reels watch time and

Other plugins

Frontend Design

Frontend design skill for UI/UX implementation

Superpowers

Core skills library for Claude Code: TDD, debugging, collaboration patterns, and proven techniques

Code Review

Automated code review for pull requests using multiple specialized agents with confidence-based scoring

Context7

Upstash Context7 MCP server for up-to-date documentation lookup. Connects to Context7's hosted remote MCP server (https://mcp.context7.com/mcp) — no local Node.js or npx required — to pull version-specific documentation and code examples directly from source repositories into your LLM context. Authenticate with Context7 when prompted.

Code Simplifier

Agent that simplifies and refines code for clarity, consistency, and maintainability while preserving functionality

Playwright

Browser automation and end-to-end testing MCP server by Microsoft. Enables Claude to interact with web pages, take screenshots, fill forms, click elements, and perform automated browser testing workflows.