Windsor.ai for Social Media

Analyze and post organic social content across Instagram, Facebook, TikTok, YouTube, LinkedIn, Threads and Google Business Profile. Reply to comments and reviews, update videos and listings.

Add to Claude
(opens in new tab)

Windsor.ai for Social Media is a focused workspace for organic social. It connects your Instagram, Facebook, TikTok, YouTube, LinkedIn, Threads and Google Business Profile accounts, so you can compare reach, engagement and follower growth across channels.

Reports you can ask for:

- Instagram: followers, reach, views, interactions, Reels average watch time and skip rate

- YouTube: views, watch time, subscribers, traffic sources, search terms, retention and comments

- TikTok: views, likes, comments, shares and follower changes

- Facebook Pages and LinkedIn Pages: impressions, reactions or likes, comments, shares and follower growth

- Threads: post views, likes, replies, reposts and quotes

- Google Business Profile: Search and Maps views, search keywords, calls, website clicks, direction requests and reviews

Claude asks you to confirm each change before it runs. Changes you can make:

- Instagram: publish image, Reel, carousel and story posts; reply to, hide, unhide or delete comments; delete published media

- Facebook Pages: publish text, link, photo, video and Reel posts; upload images; schedule posts up to 29 days ahead; list or cancel scheduled posts; edit or delete posts; reply to Messenger messages

- TikTok: reply to, hide or unhide comments; delete the account's own comments and replies

- YouTube: upload videos; reply to and moderate comments; edit titles, descriptions, tags and privacy; add or remove playlist videos

- LinkedIn Pages: publish text, link and image posts; upload images

- Threads: publish text and image posts and replies

- Google Business Profile: publish, edit or delete posts; reply to reviews; add or remove photos; update details, categories, services, service areas, attributes, address, hours and open status

It connects only your social sources, so tools stay on task. For paid ads, add Windsor.ai for Paid Media or the main Windsor.ai connector. Windsor.ai is independent and not affiliated with or endorsed by connected platforms.

Tools

  • contact_windsor
  • create_custom_field
  • create_destination_task
  • execute_action
  • get_connector_authorization_url
  • get_connector_connect_info
  • get_connectors
  • get_current_user
  • get_custom_fields
  • get_data
  • get_destination_setup_info
  • get_destination_tasks
  • get_destinations
  • get_fields
  • get_options
  • get_subscription_url
  • get_windsor_login_url
  • list_actions

Only use plugins from developers you trust. Anthropic does not control which tools developers make available and cannot verify that they will work as intended or that they won’t change.

View all plugins

Schedule posts, analyze, and manage social media with AI

Add Metricool Social Media Management in Claude (opens in new tab)

Windsor.ai

Instagram, Meta Ads, Google Ads, Google Analytics, Google Search Console, Google Business Profile, YouTube, TikTok, LinkedIn & 350+ sources. Report on them and manage ads and posts.

Add Windsor.ai in Claude (opens in new tab)

Marketing

Create content, plan campaigns, and analyze performance across marketing channels. Maintain brand voice consistency, track competitors, and report on what's working.

Add Marketing in Claude (opens in new tab)

Analyze & manage ad campaigns & social. PPC, SEO, ecommerce & social media analytics. Google Ads, Meta Ads, Facebook Ads, TikTok Ads, LinkedIn Ads, Instagram, Google Analytics, Search Console & more

Add Supermetrics Marketing Analytics in Claude (opens in new tab)

Buffer

Plan, schedule and analyze your social media posts

Add Buffer in Claude (opens in new tab)

Klaviyo

Report, strategize & create with real-time Klaviyo data

Add Klaviyo in Claude (opens in new tab)