Windsor.ai for Web Analytics

Ask about your website and organic search traffic from Claude through Windsor.ai. Report on Google Analytics 4 sessions, users, engagement, key events and revenue by channel and landing page, Google Search Console clicks, impressions, CTR and position by query and page, AI assistant referral traffic, traffic drops, Core Web Vitals, and keyword rankings and backlinks. Works with GA4, Search Console, Google Business Profile, Microsoft Clarity, Bing Webmaster Tools, Yandex Metrica, PageSpeed

Add to Claude
(opens in new tab)

What’s included

  • Windsor Web AnalyticsConnects to mcp.windsor.ai

  • google-analytics-4Analyze Google Analytics 4 (GA4) data through Windsor.ai. Use when the user asks about their GA4 website or app analytics — sessions, users, new users, engagement, conversions/key events, bounce/engag…
  • google-business-profileGoogle Business Profile through Windsor.ai: location views, clicks, calls, direction requests and search keywords, reviews and ratings, local posts and photos, and confirmed changes; publish, update o…
  • google-search-consoleAnalyze Google Search Console (organic search) data through Windsor.ai. Use when the user asks about their site's organic Google Search performance — clicks, impressions, CTR, or average position, bro…
  • product-analyticsRead web and product analytics data through Windsor.ai from Microsoft Clarity, Matomo, Plausible, Piwik PRO, Yandex Metrica, Adobe Analytics, Amplitude and Mixpanel - visits, pageviews, sources, event…
  • seo-toolsRead SEO tool and webmaster data through Windsor.ai - Semrush, Ahrefs, SE Ranking and Serpstat rankings, keywords, backlinks and competitors, Bing Webmaster Tools search performance, and PageSpeed Ins…
  • web-analytics-get-startedSet up Windsor.ai for Web Analytics and get to a first answer: sign in to the Windsor.ai web analytics MCP server, connect or reconnect Google Analytics 4, Google Search Console, Google Business Profi…
  • web-analytics-insightsReport, rank, compare, and trend website and search performance through Windsor.ai across Google Analytics 4, Google Search Console, Google Business Profile, Bing Webmaster Tools, PageSpeed Insights,…

  • /find-traffic-dropFind the channel, source or landing page behind a drop in sessions or organic clicks
  • /page-speed-checkCore Web Vitals and performance score for the site's top landing pages from PageSpeed Insights
  • /seo-reportOrganic search report from Google Search Console - top queries and pages, movers, and pages with high impressions and low CTR
  • /traffic-reportWebsite traffic by channel for the last 30 days against the 30 days before - sessions, users, engaged sessions and key events

  • web-analytics-analystWeb analytics and SEO analyst for Windsor.ai. Use for multi-step work across GA4, Search Console, Google Business Profile, Bing Webmaster Tools, PageSpeed Insights and the SEO and product analytics to…
View all plugins

Supabase

Auto-connect

Manage databases, authentication, and storage

Add Supabase in Claude (opens in new tab)

Shopify

Build, manage, and analyze your Shopify store

Add Shopify in Claude (opens in new tab)

Vercel

Auto-connect

Analyze, debug, and manage projects and deployments

Add Vercel in Claude (opens in new tab)

HubSpot

Auto-connect

CRM context for every answer, insight, and action

Add HubSpot in Claude (opens in new tab)

Firecrawl

Search and extract web data

Add Firecrawl in Claude (opens in new tab)

Schedule posts, analyze, and manage social media with AI

Add Metricool Social Media Management in Claude (opens in new tab)