Windsor.ai for YouTube & Video

YouTube channel analytics in Claude through Windsor.ai, with tools built for video: daily views, watch time, average view duration, likes, comments, shares and subscribers gained and lost; top videos by views, watch time or engagement; audience by age, gender, country, device and subscribed status; traffic sources and the YouTube search terms behind them; the retention curve of a video; and a comparison of public competitor channels you follow. Read-only.

Add to Claude
(opens in new tab)
  • Developer tierVerified plugins come from developers whose identity Anthropic has verified. Learn more. Verified
  • Made by Windsor.ai

What’s included

  • Windsor VideoConnects to mcp.windsor.ai

  • video-get-startedSet up Windsor.ai for YouTube & Video and get to a first answer - sign in to the Windsor.ai video MCP server, connect a YouTube channel or follow public YouTube channels, resolve which channel a reque…
  • video-insightsReport on YouTube channels through Windsor.ai - daily views, watch time, average view duration, likes, comments, shares and subscribers gained and lost; top videos by views, watch time or engagement;…

  • /channel-reportYouTube channel report: views, watch time, subscribers gained and lost, and the top videos of the last 30 days
  • /competitor-channelsCompare public YouTube channels you follow in Windsor.ai, such as competitors: subscribers, total views and the videos they published recently

  • video-analystYouTube analyst for Windsor.ai. Use for multi-step work on the user's YouTube channels, such as diagnosing a drop in views or watch time, finding which topics, formats and traffic sources drive growth…
View all plugins

Canva

Auto-connect

Search, create, autofill, and export Canva designs

Add Canva in Claude (opens in new tab)

Figma

Auto-connect

Generate diagrams and better code from Figma context

Add Figma in Claude (opens in new tab)

Frontend Design

Frontend design skill for UI/UX implementation

Add Frontend Design in Claude (opens in new tab)

vidIQ

Research and create for YouTube, Instagram & TikTok

Add vidIQ in Claude (opens in new tab)

Adobe

Design, combine, and edit with Adobe pro tools

Add Adobe in Claude (opens in new tab)

Design

Accelerate design workflows — critique, design system management, UX writing, accessibility audits, research synthesis, and dev handoff. From exploration to pixel-perfect specs.

Add Design in Claude (opens in new tab)