Wingify

Optimize digital experiences directly from Claude and supercharge your CRO workflow.

Add to Claude
(opens in new tab)

Wingify helps teams analyze experimentation performance, review behavior insights, and manage testing campaigns directly from Claude.

Tools

  • calculate_sample_size_tool
  • clone_wingify_campaign_tool
  • create_ab_campaign
  • create_split_url_campaign
  • fe_create_feature_flag_rules_tool
  • fe_create_feature_flag_tool
  • fe_create_feature_flag_with_defaults_tool
  • fe_delete_feature_flag_rule_tool
  • fe_delete_feature_flag_tool
  • fe_get_feature_flag_rule_tool
  • fe_get_feature_flag_tool
  • fe_get_fme_metrics_tool
  • fe_list_feature_flag_rules_tool
  • fe_list_feature_flags_tool
  • fe_list_projects_and_environments_tool
  • fe_toggle_feature_flag_rules_tool
  • fe_toggle_feature_flag_tool
  • fe_update_feature_flag_rule_tool
  • fe_update_feature_flag_tool
  • fetch_campaign_daywise_data_report_tool
  • fetch_campaign_report_tool
  • get_account_details_tool
  • get_campaign_variation_code_tool
  • get_campaigns_overview_tool

Only use plugins from developers you trust. Anthropic does not control which tools developers make available and cannot verify that they will work as intended or that they won’t change.

View all plugins

Shopify

Build, manage, and analyze your Shopify store

By Shopify

Add Shopify in Claude (opens in new tab)

HubSpot

Auto-connect

CRM context for every answer, insight, and action

By HubSpot

Add HubSpot in Claude (opens in new tab)

Firecrawl

Search and extract web data

By Firecrawl

Add Firecrawl in Claude (opens in new tab)

Netlify

Create, deploy, manage, and secure websites on Netlify.

By Netlify

Add Netlify in Claude (opens in new tab)

Lovable

Auto-connect

Build, iterate, inspect, and deploy Lovable apps

By Lovable

Add Lovable in Claude (opens in new tab)

Gamma

Create presentations, docs, socials, and sites with AI

By Gamma

Add Gamma in Claude (opens in new tab)