Wingspan

Ask Claude about the contractors you pay through Wingspan, what you owe them, and what is holding up a payment — then onboard contractors and log payments as drafts, with a preview before anything is written.

Add to Claude
(opens in new tab)

What’s included

  • WingspanConnects to api.wingspan.app

  • checking-paymentsLook up what a company owes its contractors through Wingspan and what has happened to a particular payment. Use for "what do we owe", "what did we pay last month", "how much is outstanding", "what is…
  • connectCheck the Wingspan connection and report who it is signed in as. Run this after installing the plugin or after re-authorizing, or whenever you want to confirm Claude is reading the right Wingspan acco…
  • creating-draft-payablesCreate draft payables — new payment obligations to contractors — in Wingspan. Nothing is paid. Use for "log a payment", "pay [name] $500 for [work]", "record these payments", "add these payments to th…
  • finding-contractorsFind, filter and inspect the contractors a company pays through Wingspan, including who still has onboarding paperwork outstanding and which licenses they share. Use for "who do we pay", "list our con…
  • onboarding-contractorsAdd contractors to Wingspan, assign them to an existing engagement and send their invites. Use for "add these contractors", "onboard these people", "invite [name] to Wingspan", "create contractor reco…
  • outstandingList the contractors who have one named onboarding requirement outstanding, such as a W-9, a certificate of insurance or a background check. Run it with the requirement's name. It reports who has not…
  • troubleshooting-connectionDiagnose Wingspan connection and permission problems. Use when a Wingspan tool returns an authentication or permission error, when the tools report nothing at all, when an answer looks like it came fr…
  • using-wingspan-toolsThe shared rules every Wingspan tool call follows: ids, paging, previewing a write, and what the tools cannot do. Load this before any Wingspan tool call, and whenever someone asks about the people th…
View all plugins

Small Business

Pre-built small business workflows to help you run and grow your business. Supports a majority of the tools you already use. You approve every step that touches money or customers. Install and then ask Claude to help you get onboarded.

Add Small Business in Claude (opens in new tab)

Stripe

Payment processing and financial infrastructure tools

Add Stripe in Claude (opens in new tab)

Shopify

Build, manage, and analyze your Shopify store

Add Shopify in Claude (opens in new tab)

HubSpot

Auto-connect

CRM context for every answer, insight, and action

Add HubSpot in Claude (opens in new tab)

monday.com

Auto-connect

monday.com project management & CRM for projects, tasks, portfolios, boards, workflows, milestones, dependencies, forms, dashboards, cross-project portfolio status, and critical paths.

Add monday.com in Claude (opens in new tab)

Retiring January 2027. Send QuickBooks invoices, estimates, payment links; get reports, bills, customers, leads, payroll, benchmarks and loans. Move to Intuit QuickBooks to keep working in Claude.

Add [Retiring] Intuit QuickBooks in Claude (opens in new tab)