WisdomAI

Trustworthy answers from your governed enterprise data

Add to Claude
(opens in new tab)

WisdomAI is the enterprise data harness inside Claude, for the complex analytical questions where the answer has to be deterministic, traceable, and consistent.

Connectors provide access. Catalogs and semantic layers provide definitions. The WisdomAI harness applies both at runtime by selecting the right context for each question, enforcing row- and column-level security for the person asking, optimizing execution for the underlying platform, verifying results, and repairing failed queries.

Business context strengthens continuously as WisdomAI learns from documents, query logs, catalogs, semantic layers, dbt, and BI metadata, proactively identifies where it lacked sufficient context, and routes proposed changes through expert review and versioning. Corrections become governed organizational knowledge rather than one-time fixes buried in individual conversations.

WisdomAI works across data platforms, sources, and deployment environments, including fully on-premises for regulated data that cannot leave your environment. The harness, the context, and query execution stay behind your firewall; only the answer crosses.

Every answer is grounded in governed definitions, enterprise data, and visible sources making it trustworthy enough to run your business on.

Use WisdomAI in Claude to:

- Ask questions of governed business data: "How did Q3 net revenue track against plan in EMEA?"

- Follow up in the same line of analysis: "Break that down by segment and show the last 4 quarters"

- Investigate an open-ended question end to end: "We missed plan in EMEA last quarter. What drove it, which segments and accounts moved most, and what should we watch going into Q4?"

- Trace an answer to its definitions and sources: "Which definition of net revenue was used, and what data did it come from?"

- See what's available to you: "What data do I have access to, and which metrics are defined for finance?"

Tools

  • cancel_chat
  • create_domain_draft
  • delete_domain_knowledge
  • delete_domain_metric
  • delete_domain_relationship
  • delete_domain_synonym_set
  • delete_reviewed_query
  • get_chat_result
  • get_domain_draft
  • get_domain_entity
  • get_domain_knowledge
  • get_domain_metric
  • get_domain_synonym_set
  • get_domain_table_descriptions
  • get_reviewed_query
  • list_domain_entities
  • list_domain_knowledge
  • list_domain_metrics
  • list_domain_relationships
  • list_domain_synonym_sets
  • list_domain_tables
  • list_domains_v2
  • list_reviewed_queries
  • new_chat

Only use plugins from developers you trust. Anthropic does not control which tools developers make available and cannot verify that they will work as intended or that they won’t change.

View all plugins

Notion

Auto-connect

Connect your Notion workspace to search, update, and power workflows across tools

By Notion

Add Notion in Claude (opens in new tab)

Wispr Flow

Auto-connect

Your meetings, notes, and tasks from Wispr Flow — now native context for Claude.

By Wispr Flow

Add Wispr Flow in Claude (opens in new tab)

Google Cloud BigQuery

BigQuery: Advanced analytical insights for agents

By Google

Add Google Cloud BigQuery in Claude (opens in new tab)

Atlassian

Auto-connect

Search, read and update Jira, Confluence, Bitbucket, Loom and other Atlassian apps with your existing Atlassian permissions.

By Atlassian

Add Atlassian in Claude (opens in new tab)

Supabase

Auto-connect

Manage databases, authentication, and storage

By Supabase

Add Supabase in Claude (opens in new tab)

HubSpot

Auto-connect

CRM context for every answer, insight, and action

By HubSpot

Add HubSpot in Claude (opens in new tab)