Wispr Flow

Your meetings, notes, and tasks from Wispr Flow — now native context for Claude.

Add to Claude
(opens in new tab)

Wispr Flow brings your meetings into Claude.

Connect Wispr Flow to let Claude work directly with everything you capture — recorded meetings, transcripts, scratchpad notes, calendar events, and action items. No copy-pasting, no switching tabs. Just ask.

What you can do:

- Search and recall meetings — "What did we decide about pricing last week?" Claude finds the meeting, reads the transcript, and answers.

- Summarize and extract — Pull action items, decisions, and open questions from any recording or series of meetings.

- Stay on top of your calendar — Look up upcoming meetings, resolve calendar invites, and prep before you walk in.

- Capture and track tasks — Create, update, and search action items so follow-ups never slip.

- Work across your notes — Search and reference scratchpad notes alongside your meeting history.

How it works:

Once connected, Claude can query your Wispr Flow account in natural language — surfacing the right meeting, transcript, or note exactly when you need it. Everything stays tied to your account, accessed only when you ask.

Whether you're recapping a standup, prepping for a 1:1, or chasing down a decision from three weeks ago, Wispr Flow gives Claude the context to actually help.

Get started with Wispr Flow at wisprflow.ai.

Tools

  • add_task
  • get_account_info
  • get_calendar_event
  • get_meeting
  • get_meeting_by_calendar_id
  • get_scratchpad_note
  • get_task
  • get_upcoming_meeting
  • list_meeting_series
  • list_upcoming_meetings
  • resolve_calendar_link
  • search_calendar_events
  • search_meetings
  • search_scratchpad_notes
  • search_tasks
  • update_task

Only use plugins from developers you trust. Anthropic does not control which tools developers make available and cannot verify that they will work as intended or that they won’t change.

View all plugins

Google Calendar

Manage your schedule and coordinate meetings effortlessly

By Google

Add Google Calendar in Claude (opens in new tab)

Microsoft 365

Access SharePoint, OneDrive, Outlook, and Teams directly in Claude

By Anthropic

Add Microsoft 365 in Claude (opens in new tab)

Notion

Auto-connect

Connect your Notion workspace to search, update, and power workflows across tools

By Notion

Add Notion in Claude (opens in new tab)

Atlassian

Auto-connect

Search, read and update Jira, Confluence, Bitbucket, Loom and other Atlassian apps with your existing Atlassian permissions.

By Atlassian

Add Atlassian in Claude (opens in new tab)

HubSpot

Auto-connect

CRM context for every answer, insight, and action

By HubSpot

Add HubSpot in Claude (opens in new tab)

Linear

Auto-connect

Manage issues, projects & team workflows in Linear

By Linear (Linear Orbit, Inc.)

Add Linear in Claude (opens in new tab)