Within

Explore your org's processes

Add to Claude
(opens in new tab)

Bring your organization's processes and operational knowledge into your AI assistant. The Within MCP connects to your Within workspace so you can query your organization's processes, explore the process index knowledge graph linking processes to systems and teams, and ground answers in how your business actually runs — not generic guesses.

Tools

  • fetch
  • get_agent_builder_instructions
  • get_agent_builder_resource
  • get_artifact_content
  • get_artifact_details
  • get_capture_stats
  • get_hierarchy_node_details
  • get_observation_citation
  • get_process_details
  • get_process_hierarchy
  • get_process_observations
  • get_recent_process_changes
  • list_accessible_workspaces
  • list_sessions
  • list_users
  • search
  • search_artifact_text
  • search_artifacts
  • search_processes
  • query_process_hierarchy
  • query_process_details

Only use plugins from developers you trust. Anthropic does not control which tools developers make available and cannot verify that they will work as intended or that they won’t change.

View all plugins

Wispr Flow

Auto-connect

Your meetings, notes, and tasks from Wispr Flow — now native context for Claude.

By Wispr Flow

Add Wispr Flow in Claude (opens in new tab)

Notion

Auto-connect

Connect your Notion workspace to search, update, and power workflows across tools

By Notion

Add Notion in Claude (opens in new tab)

Atlassian

Auto-connect

Search, read and update Jira, Confluence, Bitbucket, Loom and other Atlassian apps with your existing Atlassian permissions.

By Atlassian

Add Atlassian in Claude (opens in new tab)

HubSpot

Auto-connect

CRM context for every answer, insight, and action

By HubSpot

Add HubSpot in Claude (opens in new tab)

Linear

Auto-connect

Manage issues, projects & team workflows in Linear

By Linear (Linear Orbit, Inc.)

Add Linear in Claude (opens in new tab)

Granola

Auto-connect

The AI notepad for meetings, now in Claude. Ask about your notes, transcripts and meeting context.

By Granola

Add Granola in Claude (opens in new tab)