Wix: AI website builder & custom domains

Build your entire site and buy a domain right from the chat. Just ask Wix for the website you want, including all the functionality you need, and get a complete, business-ready site generated for you in minutes. You can also connect the perfect custom domain to your site and manage everything seamlessly in one place. If you like, you can edit your site with your AI agent or inside the Wix Harmony editor using tons more AI tools and smooth drag and drop. For developers: build and deploy Wix apps

  • Install in
  • Plugin source View source
  • Installs 3,442

Build, manage, and deploy Wix sites and apps with AI-assisted development. This plugin provides 16 specialized skills covering the full Wix CLI development workflow — from dashboard extensions and backend APIs to site widgets, service plugins, and CMS data collections. An intelligent orchestrator skill automatically determines the right extension type for your use case, spawns implementation sub-agents, and validates the result.

The plugin includes deep knowledge of the Wix Design System (WDS) component library for building polished admin interfaces, reference-driven API discovery for Wix SDKs, and a built-in MCP server that connects to Wix's platform for direct site management, eCommerce, and CMS operations.

How to use: Ask Claude to build features for your Wix CLI app and the orchestrator skill automatically activates. Try prompts like:

"Create a dashboard page for managing customer orders" · "Add a backend API endpoint for handling form submissions" · "Build a site widget that displays a product carousel" · "Add a service plugin for custom shipping rate calculations" · "Set up a data collection for storing user reviews" · "Create a dashboard modal for editing product details"

The plugin handles extension registration, TypeScript validation, and build checks automatically, and surfaces any manual steps (like enabling capabilities in the Wix dashboard) at the end of each task.

Other plugins

Frontend Design

Frontend design skill for UI/UX implementation

Superpowers

Core skills library for Claude Code: TDD, debugging, collaboration patterns, and proven techniques

Code Review

Automated code review for pull requests using multiple specialized agents with confidence-based scoring

Context7

Upstash Context7 MCP server for up-to-date documentation lookup. Connects to Context7's hosted remote MCP server (https://mcp.context7.com/mcp) — no local Node.js or npx required — to pull version-specific documentation and code examples directly from source repositories into your LLM context. Authenticate with Context7 when prompted.

Code Simplifier

Agent that simplifies and refines code for clarity, consistency, and maintainability while preserving functionality

Playwright

Browser automation and end-to-end testing MCP server by Microsoft. Enables Claude to interact with web pages, take screenshots, fill forms, click elements, and perform automated browser testing workflows.