Wix

Create a website or online store, get a domain, and manage it all on Wix

Add to Claude
(opens in new tab)

Create a professional website from a prompt, or bring a site you built with code or another AI tool and publish it with reliable hosting and your own domain. Then run your business from the same place: sell products and take payments, schedule appointments, manage events, keep track of your customers, and update your content and forms, all just by asking the chat. From a landing page to a full online business, Wix gets you online in minutes and helps you grow.

Tools

  • WixREADME
  • SearchWixWDSDocumentation
  • SearchWixRESTDocumentation
  • SearchWixSDKDocumentation
  • SearchBuildAppsDocumentation
  • SearchWixHeadlessDocumentation
  • ReadFullDocsArticle
  • ReadFullDocsMethodSchema
  • CallWixSiteAPI
  • ListWixSites
  • ManageWixSite
  • SupportAndFeedback

Only use plugins from developers you trust. Anthropic does not control which tools developers make available and cannot verify that they will work as intended or that they won’t change.

View all plugins

Shopify

Build, manage, and analyze your Shopify store

Add Shopify in Claude (opens in new tab)

HubSpot

Auto-connect

CRM context for every answer, insight, and action

Add HubSpot in Claude (opens in new tab)

Firecrawl

Search and extract web data

Add Firecrawl in Claude (opens in new tab)

Playwright

Browser automation and end-to-end testing MCP server by Microsoft. Enables Claude to interact with web pages, take screenshots, fill forms, click elements, and perform automated browser testing workflows.

Add Playwright in Claude (opens in new tab)

Netlify

Create, deploy, manage, and secure websites on Netlify.

Add Netlify in Claude (opens in new tab)

Lovable

Auto-connect

Build, iterate, inspect, and deploy Lovable apps

Add Lovable in Claude (opens in new tab)