Wonder

Create and edit designs with Claude on a canvas where every design is real code.

Add to Claude
(opens in new tab)

Design on a canvas that Claude can read and write to. Generate UI from your code, sync designs and components, and ship faster.

Wonder MCP connects Claude directly to your canvas, where it can inspect existing designs, components, variables, and documentation, create new screens and flows, and edit designs in place. Because Wonder is built on real HTML and CSS, Claude works with the actual design structure and styling instead of screenshots.

Bring your product context onto the canvas, explore and refine UI, and move approved designs back into production without rebuilding them.

Tools

  • close_file
  • create_artboard
  • delete_elements
  • duplicate_elements
  • execute_action
  • fetch_image_content
  • fetch_image_description
  • find_elements
  • finish_artboard
  • finish_session
  • get_additional_context
  • get_artboards
  • get_basic_info
  • get_design_context
  • get_design_guidelines
  • get_element_code
  • get_element_tree
  • get_skills
  • get_wonder_info
  • list_actions
  • list_files
  • open_file
  • prepare_image_upload
  • rename_elements

Only use plugins from developers you trust. Anthropic does not control which tools developers make available and cannot verify that they will work as intended or that they won’t change.

View all plugins

Canva

Auto-connect

Search, create, autofill, and export Canva designs

By Canva

Add Canva in Claude (opens in new tab)

Atlassian

Auto-connect

Search, read and update Jira, Confluence, Bitbucket, Loom and other Atlassian apps with your existing Atlassian permissions.

By Atlassian

Add Atlassian in Claude (opens in new tab)

Figma

Auto-connect

Generate diagrams and better code from Figma context

By Figma

Add Figma in Claude (opens in new tab)

Linear

Auto-connect

Manage issues, projects & team workflows in Linear

By Linear (Linear Orbit, Inc.)

Add Linear in Claude (opens in new tab)

Adobe

Design, combine, and edit with Adobe pro tools

By Adobe Inc.

Add Adobe in Claude (opens in new tab)

Wispr Flow

Auto-connect

Your meetings, notes, and tasks from Wispr Flow — now native context for Claude.

By Wispr Flow

Add Wispr Flow in Claude (opens in new tab)