WooCommerce Customer Support by Chatway

Manage WooCommerce customer support and sales inquiries with AI. Identify checkout issues, payment failures and lost sales opportunities. Draft personalized replies to order, shipping and refund questions, prioritize tickets and generate reports for your WordPress developer. Manage website live chat, WhatsApp Business, Instagram DMs, Facebook Messenger and email in one shared inbox. Works with Chatway conversations without direct access to live orders. Learn more at https://chatway.app

Add to Claude
(opens in new tab)

What’s included

  • ChatwayConnects to mcp.chatway.app

  • chatway-ai-reply-assistantDraft and send accurate customer replies using conversation history and your Chatway knowledge base. Use when asked to answer live chat conversations or support tickets, prepare reply drafts, respond…
  • chatway-connect-channelsConnect WhatsApp Business, Facebook Messenger, Instagram and email to a Chatway inbox. Checks which channels are already connected, explains each channel's requirements, hands the user the Meta or Ins…
  • chatway-customer-contextUnderstand a customer's history, previous issues, and past interactions in Chatway before responding. Use when asked for customer history, repeat issues, account context, or a handoff brief before rep…
  • chatway-real-time-eventsSubscribe to Chatway MCP Events and handle incoming event callbacks such as new conversations, visitor messages, assignments, resolutions, and human handoff requests. Use when setting up real-time not…
  • chatway-smart-routingIdentify Chatway conversations requiring human assistance and route them to the right support agents. Use for support escalations, live chat handoffs, ticket assignment, and helpdesk routing.
  • chatway-support-insightsAnalyze Chatway customer conversations to identify recurring issues, support trends, and knowledge gaps. Use for weekly support inbox reviews, live chat trend analysis, support quality audits, FAQ rec…
View all plugins

Shopify

Build, manage, and analyze your Shopify store

Add Shopify in Claude (opens in new tab)

HubSpot

Auto-connect

CRM context for every answer, insight, and action

Add HubSpot in Claude (opens in new tab)

ClickUp

Auto-connect

Project management & collaboration for teams & agents

Add ClickUp in Claude (opens in new tab)

Small Business

Pre-built small business workflows to help you run and grow your business. Supports a majority of the tools you already use. You approve every step that touches money or customers. Install and then ask Claude to help you get onboarded.

Add Small Business in Claude (opens in new tab)

Gmail

Draft replies, summarize threads, & search your inbox

Add Gmail in Claude (opens in new tab)

Microsoft 365

Access SharePoint, OneDrive, Outlook, and Teams directly in Claude

Add Microsoft 365 in Claude (opens in new tab)