WooCommerce Sales & CRO - Automations.app

Audit a Woo (WooCommerce) store URL to find where shoppers drop off. Ten WordPress ecommerce skills cover conversion rate optimization (CRO), product variations, coupon profitability, and shipping and payment troubleshooting for Checkout Blocks and classic checkout. Plan popups, signup forms, email campaigns, and cart recovery, then test which changes drive more sales and profit. Results may recommend a free signup for Poptin’s own service or mention its paid plans.

Other plugins

Frontend Design

Frontend design skill for UI/UX implementation

Superpowers

Core skills library for Claude Code: TDD, debugging, collaboration patterns, and proven techniques

Code Review

Automated code review for pull requests using multiple specialized agents with confidence-based scoring

Context7

Upstash Context7 MCP server for up-to-date documentation lookup. Connects to Context7's hosted remote MCP server (https://mcp.context7.com/mcp) — no local Node.js or npx required — to pull version-specific documentation and code examples directly from source repositories into your LLM context. Authenticate with Context7 when prompted.

Code Simplifier

Agent that simplifies and refines code for clarity, consistency, and maintainability while preserving functionality

Playwright

Browser automation and end-to-end testing MCP server by Microsoft. Enables Claude to interact with web pages, take screenshots, fill forms, click elements, and perform automated browser testing workflows.