Woodstitch — Human TTS & Voice AI Evals

Paid human listeners judge your text-to-speech audio blind: pairwise preference, MOS, CMOS or human-vs-AI detection, with confidence intervals. Adds the Woodstitch MCP tools and a skill that knows when and how to run a listening test. Some tools act on your account: create_eval creates and prices a study (no charge), start_eval spends account credit up to the quote you approved, cancel_eval stops a study, delete_file deletes an uploaded file. No tool sends messages, publishes, or changes access.

Other plugins

Frontend Design

Frontend design skill for UI/UX implementation

Superpowers

Core skills library for Claude Code: TDD, debugging, collaboration patterns, and proven techniques

Code Review

Automated code review for pull requests using multiple specialized agents with confidence-based scoring

Context7

Upstash Context7 MCP server for up-to-date documentation lookup. Connects to Context7's hosted remote MCP server (https://mcp.context7.com/mcp) — no local Node.js or npx required — to pull version-specific documentation and code examples directly from source repositories into your LLM context. Authenticate with Context7 when prompted.

Code Simplifier

Agent that simplifies and refines code for clarity, consistency, and maintainability while preserving functionality

Playwright

Browser automation and end-to-end testing MCP server by Microsoft. Enables Claude to interact with web pages, take screenshots, fill forms, click elements, and perform automated browser testing workflows.