Word (By Anthropic)

Control Microsoft Word with AppleScript automation

Add to Claude
(opens in new tab)

This extension allows Claude to interact with Microsoft Word on macOS, enabling document creation, editing, formatting, and management.

It uses macOS AppleScript automation to control Word and requires your explicit permission through macOS security prompts before accessing Microsoft Word. It is not affiliated with or endorsed by Microsoft Corporation.

Tools

  • create_document
  • open_document
  • get_document_text
  • insert_text
  • replace_text
  • format_text
  • save_document
  • close_document
  • export_pdf

Only use plugins from developers you trust. Anthropic does not control which tools developers make available and cannot verify that they will work as intended or that they won’t change.

View all plugins

Google Drive

Search, read, and upload files instantly

Add Google Drive in Claude (opens in new tab)

Gmail

Draft replies, summarize threads, & search your inbox

Add Gmail in Claude (opens in new tab)

Google Calendar

Manage your schedule and coordinate meetings effortlessly

Add Google Calendar in Claude (opens in new tab)

Microsoft 365

Access SharePoint, OneDrive, Outlook, and Teams directly in Claude

Add Microsoft 365 in Claude (opens in new tab)

Canva

Auto-connect

Search, create, autofill, and export Canva designs

Add Canva in Claude (opens in new tab)

Slack

Auto-connect

Send messages, create canvases, and fetch Slack data

Add Slack in Claude (opens in new tab)