WordPress

Build & publish with WordPress

Add to Claude
(opens in new tab)

Build and manage WordPress sites through a conversation. Describe your business, portfolio, or store, and get a complete site tailored to your needs. You can also work on a site you already have to refine pages, update menus, connect a domain, check your traffic, and update your design.

Here are some ways to start:

- “Help me create a website for my business.”,

- “Turn my idea into a blog or portfolio website.”,

- “Help me improve my existing WordPress site.”

You stay in control. Choose what your agent can do on each site and whether it asks before every change or goes ahead on its own.

Works with any site built on WordPress.com or through the Jetpack plugin. Authenticate through WordPress.com to set up the connection and start chatting.

Tools

  • docs
  • wpcom-attach-domain-to-site
  • wpcom-blocks-allowed
  • wpcom-change-account-currency
  • wpcom-checkout-url
  • wpcom-content-items-create
  • wpcom-content-items-delete
  • wpcom-content-items-get
  • wpcom-content-items-list
  • wpcom-content-items-update
  • wpcom-content-terms-create
  • wpcom-content-terms-delete
  • wpcom-content-terms-get
  • wpcom-content-terms-list
  • wpcom-content-terms-update
  • wpcom-content-types-get
  • wpcom-content-types-list
  • wpcom-detach-domain-from-site
  • wpcom-domain-details
  • wpcom-domain-dns-public-check
  • wpcom-domain-dns-records
  • wpcom-domain-forwarding-delete
  • wpcom-domain-forwarding-list
  • wpcom-domain-forwarding-save

Only use plugins from developers you trust. Anthropic does not control which tools developers make available and cannot verify that they will work as intended or that they won’t change.

View all plugins

monday.com

monday.com project management & CRM for projects, tasks, portfolios, boards, workflows, milestones, dependencies, forms, dashboards, cross-project portfolio status, and critical paths.

By monday.com

Add monday.com in Claude (opens in new tab)

ElevenLabs

Manage your ElevenAgents voice agents in your chat

By ElevenLabs

Add ElevenLabs in Claude (opens in new tab)

Shopify

Build, manage, and analyze your Shopify store

By Shopify

Add Shopify in Claude (opens in new tab)

Schedule posts, analyze, and manage social media with AI

By Metricool

Add Metricool Social Media Management in Claude (opens in new tab)

Granola

The AI notepad for meetings, now in Claude. Ask about your notes, transcripts and meeting context.

By Granola

Add Granola in Claude (opens in new tab)

Adobe

Design, combine, and edit with Adobe pro tools

By Adobe Inc.

Add Adobe in Claude (opens in new tab)