Wordpress MCP

Manage WordPress sites through the WordPress MCP Adapter — content, admin, WooCommerce, and more

Add to Claude
(opens in new tab)

What’s included

  • wp-adminWordPress site administration through the MCP Adapter. Use when the user asks to "check site status", "manage users", "update settings", "check plugins", "review site health", "manage comments", "chec…
  • wp-contentManage WordPress content through the MCP Adapter. Use when the user asks to "create a post", "edit a page", "publish content", "update my WordPress site", "draft a blog post", "manage media", "list my…
  • wp-woocommerceWooCommerce store management through the WordPress MCP Adapter. Use when the user asks about "orders", "products", "customers", "sales", "inventory", "coupons", "WooCommerce", "store", "ecommerce", "s…
View all plugins

Atlassian

Auto-connect

Search, read and update Jira, Confluence, Bitbucket, Loom and other Atlassian apps with your existing Atlassian permissions.

Add Atlassian in Claude (opens in new tab)

HubSpot

Auto-connect

CRM context for every answer, insight, and action

Add HubSpot in Claude (opens in new tab)

Linear

Auto-connect

Manage issues, projects & team workflows in Linear

Add Linear in Claude (opens in new tab)

ClickUp

Auto-connect

Project management & collaboration for teams & agents

Add ClickUp in Claude (opens in new tab)

monday.com

Auto-connect

monday.com project management & CRM for projects, tasks, portfolios, boards, workflows, milestones, dependencies, forms, dashboards, cross-project portfolio status, and critical paths.

Add monday.com in Claude (opens in new tab)

Small Business

Pre-built small business workflows to help you run and grow your business. Supports a majority of the tools you already use. You approve every step that touches money or customers. Install and then ask Claude to help you get onboarded.

Add Small Business in Claude (opens in new tab)