Workable

Your AI assistant for Hiring and HR — inside Workable

Add to Claude
(opens in new tab)

Connect your AI assistant directly to Workable. With 40+ tools spanning the full hiring lifecycle, you can manage jobs, move candidates through pipeline stages, add reviews and comments, handle requisitions and offers, and access employee and HR data all without leaving your AI interface. Whether you're sourcing talent, tracking approvals, or pulling workforce insights, the Workable MCP server turns natural language into real actions across your recruiting and HR operations.

Tools

  • get_candidates
  • get_candidate
  • disqualify_candidate
  • move_candidate
  • get_candidate_activities
  • get_candidate_activity
  • get_disqualification_reasons
  • add_comment
  • create_candidate
  • create_talent_pool_candidate
  • add_review
  • get_candidate_offer
  • get_account_custom_attributes
  • get_departments
  • create_department
  • update_department
  • delete_department
  • merge_department
  • get_employees
  • get_employee
  • get_events
  • get_event
  • get_jobs
  • get_job

Only use plugins from developers you trust. Anthropic does not control which tools developers make available and cannot verify that they will work as intended or that they won’t change.

View all plugins

Gusto

Query and analyze your Gusto data

Add Gusto in Claude (opens in new tab)

Ashby

Search, analyze, and act on your recruiting data

Add Ashby in Claude (opens in new tab)

Human Resources

Streamline people operations — recruiting, onboarding, performance reviews, compensation analysis, and policy guidance. Maintain compliance and keep your team running smoothly.

Add Human Resources in Claude (opens in new tab)

Lattice

Lattice, wherever you work.

Add Lattice in Claude (opens in new tab)

BambooHR

Look up employees, check time off, run reports, and manage goals and hiring

Add BambooHR in Claude (opens in new tab)

Deel

Manage your global workforce, right in Claude.

Add Deel in Claude (opens in new tab)