Workato

Automate workflows and connect your business apps

Add to Claude
(opens in new tab)

Execute enterprise automation recipes, manage integrations between business applications, monitor workflow performance, and create complex data transformations through Workato’s enterprise automation platform. Build and deploy sophisticated business process automations using natural language commands for streamlined operations.

View all plugins

Supabase

Auto-connect

Manage databases, authentication, and storage

By Supabase

Add Supabase in Claude (opens in new tab)

Vercel

Auto-connect

Analyze, debug, and manage projects and deployments

By Vercel

Add Vercel in Claude (opens in new tab)

Zapier

Automate workflows across 10k+ apps. Run one-off actions or build automations with triggers and actions for Facebook Lead Ads, Typeform, LinkedIn, Instagram, YouTube, Google Ads, Telegram, webhooks.

By Zapier

Add Zapier in Claude (opens in new tab)

Netlify

Create, deploy, manage, and secure websites on Netlify.

By Netlify

Add Netlify in Claude (opens in new tab)

Lovable

Auto-connect

Build, iterate, inspect, and deploy Lovable apps

By Lovable

Add Lovable in Claude (opens in new tab)

Hostinger Connector

Manage your Hostinger services via Claude — deploy websites, launch eCommerce stores, configure domains and DNS, control VPS servers, run email marketing campaigns, and manage your subscriptions.

By Hostinger

Add Hostinger Connector in Claude (opens in new tab)