Sana from Workday

Bring Workday agents, data, and actions into Claude

Add to Claude
(opens in new tab)

Connect Claude to Sana. The connector lets Sana and other enabled agents use the worker and organization information each person is allowed to see, then complete supported actions in Workday.

Employees can check pay or time off, find policy answers, submit expenses, and manage supported approvals without leaving Claude. HR and finance self-service are available today, and the connector is built to support broader agent capabilities over time, including more specialized and multi-step work.

As Workday adds agents, admins can make them available in Claude through the connector already in place. Each request follows the roles, permissions, approval chains, and audit controls already configured in Workday.

The use of this connector is subject to your Universal Main Subscription Agreement (UMSA) and the End-User License Agreement (https://www.workday.com/en-us/legal/end-user-agreement.html).

Available capabilities depend on your organization’s entitlements and configuration.

Tools

  • get_workday_plugin_run_status
  • send_a2ui_action_to_workday_plugin
  • send_action_to_workday_plugin
  • send_query_to_workday_plugin

Only use plugins from developers you trust. Anthropic does not control which tools developers make available and cannot verify that they will work as intended or that they won’t change.

View all plugins

Wispr Flow

Auto-connect

Your meetings, notes, and tasks from Wispr Flow — now native context for Claude.

By Wispr Flow

Add Wispr Flow in Claude (opens in new tab)

Notion

Auto-connect

Connect your Notion workspace to search, update, and power workflows across tools

By Notion

Add Notion in Claude (opens in new tab)

Atlassian

Auto-connect

Search, read and update Jira, Confluence, Bitbucket, Loom and other Atlassian apps with your existing Atlassian permissions.

By Atlassian

Add Atlassian in Claude (opens in new tab)

HubSpot

Auto-connect

CRM context for every answer, insight, and action

By HubSpot

Add HubSpot in Claude (opens in new tab)

Linear

Auto-connect

Manage issues, projects & team workflows in Linear

By Linear (Linear Orbit, Inc.)

Add Linear in Claude (opens in new tab)

Granola

Auto-connect

The AI notepad for meetings, now in Claude. Ask about your notes, transcripts and meeting context.

By Granola

Add Granola in Claude (opens in new tab)