Workday Developer Agent for Claude

Use Workday Developer Agent to build Workday Extend apps from the Claude Code CLI.

The Workday Developer Agent plugin lets developers use Workday Developer Agent from Claude Code. Workday Developer Agent is Workday’s purpose-built agent for developing Workday Extend apps. When you ask Claude to create, scaffold, edit or fix an Extend app in a project you have open in VS Code or Cursor, Claude hands the task to the Developer Agent, which does the file work.

The agent runs in the Developer Agent panel in your IDE, where you see the live session and approve or reject every gated edit. Claude then summarizes what changed. The plugin includes a skill that tells Claude when to delegate, a local MCP server started through the Workday CLI (wdcli), a session start hook that checks whether you opened Claude Code in an Extend project, and a /dev-agent-doctor command that checks your wdcli install, sign-in and IDE extension.

How to use:
You need a Workday Developer Platform account. Download and install the Workday Developer CLI (wdcli) from the Workday Developer Portal and sign in, install the Workday Developer Agent extension in VS Code or Cursor and sign in, then install this plugin in Claude Code. Open an Extend project in your IDE and ask Claude for the change you want. Try “Scaffold a new page in my Extend app”, “Add a business object”, or “Fix this WQL query”. If the agent isn’t reachable, run /dev-agent-doctor.

Other plugins

Frontend Design

Frontend design skill for UI/UX implementation

Superpowers

Core skills library for Claude Code: TDD, debugging, collaboration patterns, and proven techniques

Code Review

Automated code review for pull requests using multiple specialized agents with confidence-based scoring

Context7

Upstash Context7 MCP server for up-to-date documentation lookup. Connects to Context7's hosted remote MCP server (https://mcp.context7.com/mcp) — no local Node.js or npx required — to pull version-specific documentation and code examples directly from source repositories into your LLM context. Authenticate with Context7 when prompted.

Code Simplifier

Agent that simplifies and refines code for clarity, consistency, and maintainability while preserving functionality

Playwright

Browser automation and end-to-end testing MCP server by Microsoft. Enables Claude to interact with web pages, take screenshots, fill forms, click elements, and perform automated browser testing workflows.