Workflow Builder for GoHighLevel

See what your GoHighLevel automations do in plain words, find mistakes before customers do, and turn a simple description into a ready workflow. New workflows are saved as drafts and go live only after your separate yes. You get all MakeBox tools for GoHighLevel, not only workflows: more than 700 actions for contacts, conversations, calendars, deals, invoices, emails, social posts, AI agents and more. One MakeBox plan covers all the tools and all MakeBox plugins for GoHighLevel.

Add to Claude
(opens in new tab)

What’s included

  • Makebox GhlConnects to mcp.makebox.ai

  • audit-automationCheck a GoHighLevel workflow for mistakes, such as no stop after a reply, double messages, texts at night, missing consent, gaps and dead ends, and give the fix for each. Use when someone asks to chec…
  • change-automationChange an existing GoHighLevel workflow, such as a message text, a wait, a condition, sending hours or a step to add or remove, with the old and new version shown before it is saved. Use when someone…
  • check-automation-resultsShow how a GoHighLevel workflow performs, with how many people entered, finished, replied or left, which steps fail and why. Use when someone asks how many people a workflow reached, whether it brings…
  • design-automationTurn a plain description into a complete GoHighLevel workflow with trigger, waits, conditions and ready message texts, check it and save it as a draft after approval. Use when someone wants to create,…
  • explain-automationsList the workflows and automations in a GoHighLevel location and explain in plain words what one of them does, step by step. Use when someone asks what automations or workflows they have, which are li…
  • more-gohighlevel-toolsRead or change any other part of GoHighLevel than workflows, and show everything MakeBox can do there. Use when no other installed skill fits, always before the first tool call, also for a short compl…
  • publish-automationPut a GoHighLevel workflow live or take it off, after a last check and a separate yes. Use when someone says publish, activate, turn on, launch or go live with an automation or workflow, or to pause,…
  • trace-contactFind out why one person did not get a message from a GoHighLevel workflow, did not enter it, got stuck in it or left it. Use when someone asks why a contact or customer did not receive the text or ema…
View all plugins

HubSpot

Auto-connect

CRM context for every answer, insight, and action

Add HubSpot in Claude (opens in new tab)

Small Business

Pre-built small business workflows to help you run and grow your business. Supports a majority of the tools you already use. You approve every step that touches money or customers. Install and then ask Claude to help you get onboarded.

Add Small Business in Claude (opens in new tab)

ClickUp

Auto-connect

Project management & collaboration for teams & agents

Add ClickUp in Claude (opens in new tab)

monday.com

Auto-connect

monday.com project management & CRM for projects, tasks, portfolios, boards, workflows, milestones, dependencies, forms, dashboards, cross-project portfolio status, and critical paths.

Add monday.com in Claude (opens in new tab)

Gmail

Draft replies, summarize threads, & search your inbox

Add Gmail in Claude (opens in new tab)

Microsoft 365

Access SharePoint, OneDrive, Outlook, and Teams directly in Claude

Add Microsoft 365 in Claude (opens in new tab)