Workiom

Build and publish Workiom vibe apps — self-contained pages that run inside a Workiom workspace and read and write its lists using the viewer's own session.

Add to Claude
(opens in new tab)

What’s included

  • WorkiomConnects to mcp.workiom.com

  • workiom-vibe-appsGenerate Workiom "vibe apps" — self-contained static web apps, one page or several plus any assets they need, that run inside a Workiom tenant at {tenant}.workiom.com/vibe/{appId}/ and interact with W…
View all plugins

Small Business

Pre-built small business workflows to help you run and grow your business. Supports a majority of the tools you already use. You approve every step that touches money or customers. Install and then ask Claude to help you get onboarded.

Add Small Business in Claude (opens in new tab)

Notion

Auto-connect

Connect your Notion workspace to search, update, and power workflows across tools

Add Notion in Claude (opens in new tab)

Supabase

Auto-connect

Manage databases, authentication, and storage

Add Supabase in Claude (opens in new tab)

Cloudflare

Build websites and applications, and manage your Cloudflare account

Add Cloudflare in Claude (opens in new tab)

Airtable

Bring your structured data to Claude

Add Airtable in Claude (opens in new tab)

Lovable

Auto-connect

Build, iterate, inspect, and deploy Lovable apps

Add Lovable in Claude (opens in new tab)