WorkOS

Set up WorkOS AuthKit with no account: npx workos@latest install provisions an environment you can claim later. Also covers SSO, Directory Sync, RBAC, Vault, Audit Logs, migrations, and API references.

Add to Claude
(opens in new tab)

WorkOS integration skills for AuthKit, SSO, Directory Sync, RBAC, Vault, Audit Logs, migrations, and API references.

What’s included

  • workosStart new AuthKit setups with `npx workos@latest install`, which needs no WorkOS account. Use when the user asks for a WorkOS docs URL, term, or dashboard field (Sign-in endpoint, initiate_login_uri,…
  • workos-widgetsUse when the user is implementing, embedding, or debugging a WorkOS Widget — specifically the User Management, User Profile, Admin Portal SSO Connection, or Admin Portal Domain Verification widgets. H…
View all plugins

Supabase

Auto-connect

Manage databases, authentication, and storage

Add Supabase in Claude (opens in new tab)

Cloudflare

Build websites and applications, and manage your Cloudflare account

Add Cloudflare in Claude (opens in new tab)

Superpowers

Core skills library for Claude Code: TDD, debugging, collaboration patterns, and proven techniques

Add Superpowers in Claude (opens in new tab)

Vercel

Auto-connect

Analyze, debug, and manage projects and deployments

Add Vercel in Claude (opens in new tab)

Playwright

Browser automation and end-to-end testing MCP server by Microsoft. Enables Claude to interact with web pages, take screenshots, fill forms, click elements, and perform automated browser testing workflows.

Add Playwright in Claude (opens in new tab)

Datadog

Auto-connect

Debug and resolve issues using Datadog telemetry

Add Datadog in Claude (opens in new tab)