WorkOS

Manage your WorkOS workspace from Claude

Add to Claude
(opens in new tab)

The official WorkOS connector lets you manage your WorkOS workspace from Claude in plain language, backed by the same API that powers the WorkOS Dashboard .

Ask Claude to look up an organization, audit a user's memberships, check an SSO connection, inspect a Directory Sync (SCIM) setup, review roles and permissions, or make changes across 300+ operations spanning the WorkOS platform.

**What you can do**

- Query your data: organizations, users and memberships, SSO connections, Directory Sync directories and users, roles/permissions/groups (RBAC), audit logs and events, AuthKit applications, domains, webhooks, and more.

- Take action: create and update organizations, manage users and memberships, configure connections, and run other administrative operations.

- Discover what's available: Claude can list the supported operations and their inputs, then pick the right one for your request.

**Built for enterprise trust**

- Secure OAuth 2.0 authentication — Claude acts with your own WorkOS identity and permissions, never a shared API key, and only within a single environment.

- Destructive and billing-sensitive actions require explicit confirmation before they run.

- Admins can disable the connector or restrict it to read-only, and access is always scoped to what your role is allowed to do.

WorkOS is the enterprise-identity platform trusted by leading AI and SaaS companies for SSO, Directory Sync, AuthKit user management, RBAC, FGA, Vault, and audit logging. This connector brings that control surface into Claude.

Tools

  • list_operations
  • mutate
  • query
  • whoami

Only use plugins from developers you trust. Anthropic does not control which tools developers make available and cannot verify that they will work as intended or that they won’t change.

View all plugins

Atlassian

Auto-connect

Search, read and update Jira, Confluence, Bitbucket, Loom and other Atlassian apps with your existing Atlassian permissions.

By Atlassian

Add Atlassian in Claude (opens in new tab)

Superpowers

Core skills library for Claude Code: TDD, debugging, collaboration patterns, and proven techniques

Skills and hooks · obra/superpowers

Add Superpowers in Claude (opens in new tab)

Supabase

Auto-connect

Manage databases, authentication, and storage

By Supabase

Add Supabase in Claude (opens in new tab)

Vercel

Auto-connect

Analyze, debug, and manage projects and deployments

By Vercel

Add Vercel in Claude (opens in new tab)

Linear

Auto-connect

Manage issues, projects & team workflows in Linear

By Linear (Linear Orbit, Inc.)

Add Linear in Claude (opens in new tab)

Context7

Up-to-date docs for LLMs and AI code editors

By Context7

Add Context7 in Claude (opens in new tab)