World Monitor

Source-backed global intelligence in Claude: world news briefs, country risk, armed conflict, maritime chokepoints, natural hazards and market snapshots from the World Monitor MCP server, with skills that keep sources, observation times and data gaps in every answer.

Other plugins

Frontend Design

Frontend design skill for UI/UX implementation

Superpowers

Core skills library for Claude Code: TDD, debugging, collaboration patterns, and proven techniques

Code Review

Automated code review for pull requests using multiple specialized agents with confidence-based scoring

Context7

Upstash Context7 MCP server for up-to-date documentation lookup. Connects to Context7's hosted remote MCP server (https://mcp.context7.com/mcp) — no local Node.js or npx required — to pull version-specific documentation and code examples directly from source repositories into your LLM context. Authenticate with Context7 when prompted.

Code Simplifier

Agent that simplifies and refines code for clarity, consistency, and maintainability while preserving functionality

Playwright

Browser automation and end-to-end testing MCP server by Microsoft. Enables Claude to interact with web pages, take screenshots, fill forms, click elements, and perform automated browser testing workflows.