WP Repo Standard

Start a WordPress plugin from wordpress-plugin-boilerplate (/wp-repo-standard:new), bring an existing WordPress plugin or theme repo up to its standard (/wp-repo-standard:adopt), or get a plugin through WordPress.org review (/wp-repo-standard:submit): automatic versioned releases, a deploy switch, linked issues, a protected main and WordPress skills for Claude.

Add to Claude
(opens in new tab)

What’s included

  • adoptBring an existing WordPress plugin or theme repo up to the wordpress-plugin-boilerplate standard. It adds ignore files, automatic versioned releases, a deploy workflow with an on/off switch, a linked-…
  • assetsMake or refresh a WordPress plugin's directory images in .wordpress-org/ - the icon, the banner and the screenshots that match readme.txt's captions - from a local site and headless Chrome, then ship…
  • newStart a new WordPress plugin from wordpress-plugin-boilerplate. Renames everything, resets the version to 1.0.0, creates the GitHub repo, applies the protected-main settings, and pushes so the first r…
  • submitPrepare a WordPress plugin or theme for the WordPress.org plugin or theme directory and see it through review. It audits the code, readme and package against what reviewers flag, runs the repo's pre-s…
View all plugins

Superpowers

Core skills library for Claude Code: TDD, debugging, collaboration patterns, and proven techniques

Add Superpowers in Claude (opens in new tab)

Supabase

Auto-connect

Manage databases, authentication, and storage

Add Supabase in Claude (opens in new tab)

Cloudflare

Build websites and applications, and manage your Cloudflare account

Add Cloudflare in Claude (opens in new tab)

Playwright

Browser automation and end-to-end testing MCP server by Microsoft. Enables Claude to interact with web pages, take screenshots, fill forms, click elements, and perform automated browser testing workflows.

Add Playwright in Claude (opens in new tab)

Atlassian

Auto-connect

Search, read and update Jira, Confluence, Bitbucket, Loom and other Atlassian apps with your existing Atlassian permissions.

Add Atlassian in Claude (opens in new tab)

Figma

Auto-connect

Generate diagrams and better code from Figma context

Add Figma in Claude (opens in new tab)