Wrike

Manage, update and move work forward from Claude

Add to Claude
(opens in new tab)

Access your Wrike workspace directly from Claude to plan, prioritise, update and track work. Turn chats into projects, tasks, and timelines your team can see and execute. Pull in meeting notes, assign owners, set due dates — all without switching tools. Keep your team moving forward, right from Claude.

Tools

  • create_item_comment
  • get_item_comments
  • get_item_details
  • get_my_inbox
  • get_users
  • search_customitemtypes
  • search_item_customfields
  • search_items
  • search_users
  • search_workflows
  • get_approvals
  • search_approvals
  • create_project_folder_item
  • create_task_item
  • get_items_children
  • update_items
  • search_spaces
  • add_attachments_to_item
  • search_blueprints
  • create_item_from_blueprint
  • search_requestforms
  • get_requestform
  • prefill_requestform
  • submit_requestform

Only use plugins from developers you trust. Anthropic does not control which tools developers make available and cannot verify that they will work as intended or that they won’t change.

View all plugins

Atlassian

Auto-connect

Search, read and update Jira, Confluence, Bitbucket, Loom and other Atlassian apps with your existing Atlassian permissions.

By Atlassian

Add Atlassian in Claude (opens in new tab)

HubSpot

Auto-connect

CRM context for every answer, insight, and action

By HubSpot

Add HubSpot in Claude (opens in new tab)

Linear

Auto-connect

Manage issues, projects & team workflows in Linear

By Linear (Linear Orbit, Inc.)

Add Linear in Claude (opens in new tab)

Asana

Auto-connect

Connect to Asana to coordinate tasks, projects, and goals

By Asana

Add Asana in Claude (opens in new tab)

ClickUp

Auto-connect

Project management & collaboration for teams & agents

By ClickUp

Add ClickUp in Claude (opens in new tab)

monday.com

Auto-connect

monday.com project management & CRM for projects, tasks, portfolios, boards, workflows, milestones, dependencies, forms, dashboards, cross-project portfolio status, and critical paths.

By monday.com

Add monday.com in Claude (opens in new tab)