Writesonic
Anthropic verifiedOther plugins
Frontend Design
Anthropic verifiedFrontend design skill for UI/UX implementation
Superpowers
Anthropic verifiedCore skills library for Claude Code: TDD, debugging, collaboration patterns, and proven techniques
Code Review
Anthropic verifiedAutomated code review for pull requests using multiple specialized agents with confidence-based scoring
Context7
Anthropic verifiedUpstash Context7 MCP server for up-to-date documentation lookup. Connects to Context7's hosted remote MCP server (https://mcp.context7.com/mcp) — no local Node.js or npx required — to pull version-specific documentation and code examples directly from source repositories into your LLM context. Authenticate with Context7 when prompted.
Code Simplifier
Anthropic verifiedAgent that simplifies and refines code for clarity, consistency, and maintainability while preserving functionality
Playwright
Anthropic verifiedBrowser automation and end-to-end testing MCP server by Microsoft. Enables Claude to interact with web pages, take screenshots, fill forms, click elements, and perform automated browser testing workflows.