Writing Skills

16 production writing-style skills for AI agents: 9 measurable frameworks (plain language, ASD-STE100, AP journalism, GOV.UK, Orwell's rules) and 7 character voices, as portable SKILL.md files.

Other plugins

Frontend Design

Frontend design skill for UI/UX implementation

Superpowers

Core skills library for Claude Code: TDD, debugging, collaboration patterns, and proven techniques

Code Review

Automated code review for pull requests using multiple specialized agents with confidence-based scoring

Context7

Upstash Context7 MCP server for up-to-date documentation lookup. Connects to Context7's hosted remote MCP server (https://mcp.context7.com/mcp) — no local Node.js or npx required — to pull version-specific documentation and code examples directly from source repositories into your LLM context. Authenticate with Context7 when prompted.

Code Simplifier

Agent that simplifies and refines code for clarity, consistency, and maintainability while preserving functionality

Playwright

Browser automation and end-to-end testing MCP server by Microsoft. Enables Claude to interact with web pages, take screenshots, fill forms, click elements, and perform automated browser testing workflows.