Wyatt
Anthropic verifiedConnect Claude to your Wyatt workspace to work with documents, tasks, context, and background agents.
Other plugins
Frontend Design
Anthropic verifiedFrontend design skill for UI/UX implementation
Superpowers
Anthropic verifiedCore skills library for Claude Code: TDD, debugging, collaboration patterns, and proven techniques
Code Review
Anthropic verifiedAutomated code review for pull requests using multiple specialized agents with confidence-based scoring
Context7
Anthropic verifiedUpstash Context7 MCP server for up-to-date documentation lookup. Connects to Context7's hosted remote MCP server (https://mcp.context7.com/mcp) — no local Node.js or npx required — to pull version-specific documentation and code examples directly from source repositories into your LLM context. Authenticate with Context7 when prompted.
Code Simplifier
Anthropic verifiedAgent that simplifies and refines code for clarity, consistency, and maintainability while preserving functionality
Playwright
Anthropic verifiedBrowser automation and end-to-end testing MCP server by Microsoft. Enables Claude to interact with web pages, take screenshots, fill forms, click elements, and perform automated browser testing workflows.