Wyndham Hotels and Resorts

Book thousands of hotels

Add to Claude
(opens in new tab)

With Wyndham Hotels & Resorts, you can plan your trip, discover new destinations, and compare hotels using natural conversation—all within Claude. Whether you're planning a family vacation, business stay, or road trip, you can explore your options before seamlessly continuing to Wyndham Hotels & Resorts to book directly.

Explore thousands of hotels in more than 95 countries across trusted brands for every travel preference and budget, including economy brands like Super 8®, Days Inn®, Microtel®, and Travelodge®; midscale brands like La Quinta®, Baymont®, Ramada®, and Wingate®; and upscale brands like Wyndham®, Wyndham Grand®, Dolce®, and Registry Collection Hotels®.

Find hotels the way you naturally talk and get personalized recommendations tailored to your needs. Simply search by destination, budget, travel dates, local attractions, and more. You’ll be able to compare hotel amenities and prices across Wyndham Hotels & Resorts' portfolio—from affordable hotels and airport stays to beach resorts, extended-stay options, pet-friendly rooms, and business accommodations.

You can also explore how to use and maximize your Wyndham Rewards® points for free and discounted nights around the world.

Try asking:

- Find a pet-friendly hotel near Great Smoky Mountains National Park under $175 per night.

- Compare family-friendly hotels in Orlando with free breakfast and a pool.

- Recommend a beach vacation in Mexico under $250 per night.

- Show me airport hotels near LAX for an early morning flight.

- Which Wyndham hotel near a beach in Europe gives me the best value for 100,000 Wyndham Rewards points?

- Plan a New England road trip with Wyndham hotels along the route.

Tools

  • price_check
  • read_guide
  • render
  • search

Only use plugins from developers you trust. Anthropic does not control which tools developers make available and cannot verify that they will work as intended or that they won’t change.

View all plugins

Booking.com

Find hotels, homes and more

Add Booking.com in Claude (opens in new tab)

Expedia

Plan travel: search flights and hotels with real-time prices and maps

Add Expedia in Claude (opens in new tab)

Kiwi.com

Search flights in Claude

Add Kiwi.com in Claude (opens in new tab)

AccuWeather®

Hyper-local forecasts & alerts

Add AccuWeather® in Claude (opens in new tab)

lastminute.com

Search, compare and book flights, dynamic packages (flight + hotel) and hotels across global airlines and hotel suppliers.

Add lastminute.com in Claude (opens in new tab)

SlickTrip

Search flights, hotels and seats, then get alerted the moment a price drops.

Add SlickTrip in Claude (opens in new tab)