X Ads - Automations.app

12 read-only X Ads (Twitter Ads) skills for campaign planning, delivery, creative, audiences, conversion tracking, attribution, and optimization.

Add to Claude
(opens in new tab)

What’s included

  • x-ads-attributionCreate a side-by-side ledger: dates, currency, event, date basis, click/view windows, models, coverage, deduplication, revenue and maturity. Show X attributed conversions and observed site/CRM results…
  • x-ads-audience-reviewDefine a baseline and test one targeting lever at a time. Use X keywords as signals, not Google Search query match types. Treat follower look-alikes as similar audiences, not guaranteed followers. Rec…
  • x-ads-budget-pacingUse actual spend and elapsed eligible days; project base-case end spend as average daily spend × remaining eligible days + to-date spend. Compare required daily spend with recent delivery and scenario…
  • x-ads-campaign-planMap the business outcome to a measurable result. For awareness use CPM with reach/frequency where available; for traffic use link clicks and downstream sessions; for sales name the validated conversio…
  • x-ads-conversion-qaConfirm the event name, account, intended trigger and first/last observed occurrence from sanitized summaries. Compare confirmed business events with platform events over matched dates; check browser/…
  • x-ads-creative-briefExtract a supported benefit, proof point, action and offer terms from provided sources. Draft three distinct hooks with one CTA each; include sound-off captions for video and ensure the opening frames…
View all plugins

Schedule posts, analyze, and manage social media with AI

Add Metricool Social Media Management in Claude (opens in new tab)

Windsor.ai

Instagram, Meta Ads, Google Ads, Google Analytics, Google Search Console, Google Business Profile, YouTube, TikTok, LinkedIn & 350+ sources. Report on them and manage ads and posts.

Add Windsor.ai in Claude (opens in new tab)

Small Business

Pre-built small business workflows to help you run and grow your business. Supports a majority of the tools you already use. You approve every step that touches money or customers. Install and then ask Claude to help you get onboarded.

Add Small Business in Claude (opens in new tab)

Windsor.ai for Social Media

Analyze and post organic social content across Instagram, Facebook, TikTok, YouTube, LinkedIn, Threads and Google Business Profile. Reply to comments and reviews, update videos and listings.

Add Windsor.ai for Social Media in Claude (opens in new tab)
New

Ask about your Facebook and Instagram ads in plain words and get answers from your live Meta ad account through the bundled PaidSync connector: audit my Meta ads, are my ads tired, are my ad sets competing, is my Meta pixel and Conversions API working, where should my Facebook budget go, why are my Facebook leads bad, build a Meta campaign. Every change is shown first and made only after you approve it. No access to connect? Paste an export, a screenshot or a short brief and every skill still

Add Meta Ads Skills by PaidSync.ai in Claude (opens in new tab)

Audit Reddit Ads, review community and keyword targeting, draft transparent Reddit ad creative, and diagnose Reddit Pixel, Conversions API, attribution, CPA, and budget pacing with nine read-only skills.

Add Reddit Ads Optimizer – Automations.app in Claude (opens in new tab)