X Ads by Markifact

Create, manage and report on X Ads in Claude. Markifact's X Ads (Twitter Ads) MCP builds campaigns, ad groups and text, image, video and carousel ads, manages budgets, targeting and audiences, and pulls reports. Every change waits for your approval.

Other plugins

Frontend Design

Frontend design skill for UI/UX implementation

Superpowers

Core skills library for Claude Code: TDD, debugging, collaboration patterns, and proven techniques

Code Review

Automated code review for pull requests using multiple specialized agents with confidence-based scoring

Context7

Upstash Context7 MCP server for up-to-date documentation lookup. Connects to Context7's hosted remote MCP server (https://mcp.context7.com/mcp) — no local Node.js or npx required — to pull version-specific documentation and code examples directly from source repositories into your LLM context. Authenticate with Context7 when prompted.

Code Simplifier

Agent that simplifies and refines code for clarity, consistency, and maintainability while preserving functionality

Playwright

Browser automation and end-to-end testing MCP server by Microsoft. Enables Claude to interact with web pages, take screenshots, fill forms, click elements, and perform automated browser testing workflows.