X Content Intelligence

Scrape X (Twitter) for insights, analyze community trends and tone, and generate matching content — posts, replies, and content calendars. Powered by Apify.

Add to Claude
(opens in new tab)

What’s included

  • x-content-generatorGenerate X (Twitter) content based on community insights and trends. Use this skill when the user asks to "write a tweet", "create X content", "generate posts for X", "draft a thread", "write somethin…
  • x-insightsScrape and analyze X (Twitter) content for insights. Use this skill when the user asks to "scrape X", "analyze tweets", "scan my X feed", "get X insights", "what's trending on X", "analyze this X comm…
View all plugins

Canva

Auto-connect

Search, create, autofill, and export Canva designs

Add Canva in Claude (opens in new tab)

Figma

Auto-connect

Generate diagrams and better code from Figma context

Add Figma in Claude (opens in new tab)

Shopify

Build, manage, and analyze your Shopify store

Add Shopify in Claude (opens in new tab)

Frontend Design

Frontend design skill for UI/UX implementation

Add Frontend Design in Claude (opens in new tab)

vidIQ

Research and create for YouTube, Instagram & TikTok

Add vidIQ in Claude (opens in new tab)

HubSpot

Auto-connect

CRM context for every answer, insight, and action

Add HubSpot in Claude (opens in new tab)