Xata

Manage Xata projects, Postgres branches, schemas, data, and platform resources through the Xata MCP server.

Add to Claude
(opens in new tab)

What’s included

XataConnects to api.xata.techConnector
View all plugins

Supabase

Auto-connect

Manage databases, authentication, and storage

Add Supabase in Claude (opens in new tab)

Cloudflare

Build websites and applications, and manage your Cloudflare account

Add Cloudflare in Claude (opens in new tab)

Vercel

Auto-connect

Analyze, debug, and manage projects and deployments

Add Vercel in Claude (opens in new tab)

Netlify

Create, deploy, manage, and secure websites on Netlify.

Add Netlify in Claude (opens in new tab)

Datadog

Auto-connect

Debug and resolve issues using Datadog telemetry

Add Datadog in Claude (opens in new tab)

Notion

Auto-connect

Connect your Notion workspace to search, update, and power workflows across tools

Add Notion in Claude (opens in new tab)