Xero

Access your Xero financials from any conversation

Add to Claude
(opens in new tab)

Check your P&L, cash position, outstanding invoices, top customers and more — directly from Claude. Xero surfaces real-time financial summaries with flexible date ranges, year-over-year comparisons, and links back to Xero for deeper analysis. Claude connects with read-only access. Any data retrieved is used only to respond to your questions and is never stored between sessions.

Tools

  • get_financial_position
  • get_cash_position
  • get_profit_and_loss
  • get_top_customers_by_revenue
  • get_organisation_financial_year
  • get_organisation_info
  • get_aged_receivables
  • get_aged_payables
  • get_invoices
  • show_invoices_summary
  • get_contacts
  • get_bills
  • get_repeating_invoices
  • get_repeating_bills
  • get_tracking_categories
  • get_purchase_orders
  • get_chart_of_accounts
  • get_bank_account_transactions
  • get_1099_report_summary
  • get_connected_organisations

Only use plugins from developers you trust. Anthropic does not control which tools developers make available and cannot verify that they will work as intended or that they won’t change.

View all plugins

Stripe

Payment processing and financial infrastructure tools

By Stripe

Add Stripe in Claude (opens in new tab)

Retiring January 2027. Send QuickBooks invoices, estimates, payment links; get reports, bills, customers, leads, payroll, benchmarks and loans. Move to Intuit QuickBooks to keep working in Claude.

By Intuit QuickBooks

Add [Retiring] Intuit QuickBooks in Claude (opens in new tab)

NetSuite

Connect Claude to NetSuite data for analysis & insights

By Oracle NetSuite

Add NetSuite in Claude (opens in new tab)

freee

freeeの各種プロダクトへのデータ下書作成、自動登録、登録済みデータの分析 / Draft, register, and analyze data across freee products

By freee K.K.

Add freee in Claude (opens in new tab)

Ramp

Auto-connect

Analyze spend and handle expenses, bills and approvals in Ramp

By Ramp

Add Ramp in Claude (opens in new tab)

Zoho Books

Zoho Books MCP for Smart Finance Ops

By Zoho

Add Zoho Books in Claude (opens in new tab)