XMemo

XMemo is the Memory OS for AI agents. Give Claude a user-owned memory it shares with your other AI tools, so you can switch AIs and keep everything: projects, decisions, preferences, and progress.

Add to Claude
(opens in new tab)

What’s included

  • XmemoConnects to xmemo.dev

  • audit-progressAudit implementation or project progress against the approved XMemo plan, checkpoint, decisions, and current evidence. Use when Claude must verify another agent's completion report, reconcile multi-ag…
  • brainstormRun a structured XMemo-grounded brainstorm that recalls prior goals, constraints, decisions, and failed approaches; generates distinct options; tests them; and converges on a user-approved direction.
  • checkpointSave one verified XMemo working checkpoint for the current project now, replacing the previous one, so the next session or agent can continue from an exact next action. Use when the user asks to check…
  • distill-sessionTurn an important Claude conversation or work session into concise, retrieval-ready XMemo outcomes. Use when summarizing key points, preserving decisions and rationale, extracting TODOs and unresolved…
  • get-startedGet a new XMemo user from install to a useful first result in under a minute. Use when the user has just installed or connected XMemo, is new to it, asks what XMemo can do or how to start, or when an…
  • handoff-workPrepare or receive a professional XMemo handoff between Claude sessions or compatible AI agents such as Claude, Codex, GitHub Copilot, or Kiro. Use when switching agents, transferring unfinished work,…

  • PostToolBatch
  • PreCompactRuns before a conversation is compacted
  • SessionEndRuns when a session ends
  • SessionStartRuns when a session starts
  • StopRuns when Claude finishes responding
  • StopFailure
  • TaskCompleted
View all plugins

Notion

Auto-connect

Connect your Notion workspace to search, update, and power workflows across tools

Add Notion in Claude (opens in new tab)

Superpowers

Core skills library for Claude Code: TDD, debugging, collaboration patterns, and proven techniques

Add Superpowers in Claude (opens in new tab)

ElevenLabs

Manage your ElevenAgents voice agents in your chat

Add ElevenLabs in Claude (opens in new tab)

Granola

Auto-connect

The AI notepad for meetings, now in Claude. Ask about your notes, transcripts and meeting context.

Add Granola in Claude (opens in new tab)

Zoom for Claude

Auto-connect

Search, recap, and act on your Zoom meetings

Add Zoom for Claude in Claude (opens in new tab)

monday.com

Auto-connect

monday.com project management & CRM for projects, tasks, portfolios, boards, workflows, milestones, dependencies, forms, dashboards, cross-project portfolio status, and critical paths.

Add monday.com in Claude (opens in new tab)