XO Medtech

Work your XO Medtech campaigns from your AI assistant: plan outreach, draft in your voice, run the daily to-do list, send approved contacts to your CRM, and check campaign health.

Add to Claude
(opens in new tab)

What’s included

  • XoConnects to mcp.xomedtech.com

  • campaign-health-checkSummarize how one XO Medtech campaign, or all of them, is doing — outreach progress, what is overdue, who replied and what to do next. Use when the user asks for a campaign status, pipeline or outreac…
  • daily-outreach-todoWork through today's outreach to-do list for an XO Medtech campaign, one contact at a time. Use when the user asks what outreach is due, wants to work their sequence or follow-ups, or says they sent a…
  • draft-in-my-voiceDraft or redraft an outreach email or LinkedIn message for an XO Medtech contact using one of the user's saved voice prompts, or save a new voice prompt. Use when the user asks to write to a contact "…
  • plan-outreach-sequencePick a segment of companies and contacts in an XO Medtech campaign and draft their first outreach emails for review. Use when the user wants to start outreach on a campaign, plan who to contact next,…
  • push-approved-to-crmApprove a contact's outreach email in XO Medtech and send the contact, their company and the email to the organization's connected CRM, with the user's confirmation at each step. Use when the user ask…
View all plugins

HubSpot

Auto-connect

CRM context for every answer, insight, and action

Add HubSpot in Claude (opens in new tab)

Small Business

Pre-built small business workflows to help you run and grow your business. Supports a majority of the tools you already use. You approve every step that touches money or customers. Install and then ask Claude to help you get onboarded.

Add Small Business in Claude (opens in new tab)

monday.com

Auto-connect

monday.com project management & CRM for projects, tasks, portfolios, boards, workflows, milestones, dependencies, forms, dashboards, cross-project portfolio status, and critical paths.

Add monday.com in Claude (opens in new tab)

Atlassian

Auto-connect

Search, read and update Jira, Confluence, Bitbucket, Loom and other Atlassian apps with your existing Atlassian permissions.

Add Atlassian in Claude (opens in new tab)

Shopify

Build, manage, and analyze your Shopify store

Add Shopify in Claude (opens in new tab)

Linear

Auto-connect

Manage issues, projects & team workflows in Linear

Add Linear in Claude (opens in new tab)