Xsolla AI Toolkit

Xsolla agent skills toolkit — guided, end-to-end workflows for merchant setup, catalog design, Login/NewID, Pay Station, webhooks, storefront build, and shop branding, calling Xsolla REST APIs directly.

Add to Claude
(opens in new tab)

What’s included

  • Xsolla DocsConnects to xsolla.mcp.kapa.ai

  • catalog-designConfigures the Xsolla catalog for a game and wires the full sell-side flow: virtual items, virtual currency and its packages, bundles, game key packages, item groups, regional pricing and regional sal…
  • headless-checkout-integrationIntegrates Xsolla Headless Checkout — a fully customizable, client-controlled payment UI built on the @xsolla/pay-station-sdk JavaScript SDK, where card data stays isolated in secure iframes and payme…
  • login-setupIntegrates Xsolla Login (a.k.a. NewID) — the player identity layer that issues JWTs for the Store, Pay Station, webhooks, and the partner's own backend. Covers Publisher Account configuration (OAuth 2…
  • login-stylingApplies a custom visual style / theme / brand to the Xsolla Login widget (Login Widget 2.0, `@xsolla/login-sdk`) — the sign-in, sign-up, and password-reset screens. Primary path is API-based: upload a…
  • merchant-setupGuide for setting up a new Xsolla merchant account and obtaining API credentials. Use this skill whenever a user needs to create an Xsolla Publisher Account, get API keys, understand the difference be…
  • productionTakes an Xsolla headless shop from sandbox to live production payments — licensing agreement, tax interview, flipping sandbox flags / token mode, deploying a public HTTPS storefront + webhooks, and a…
  • shop-setupOrchestrator and entry point for building a complete Xsolla Headless Shop — an AI-assembled storefront from Login + Store API + Headless Checkout SDK. START HERE for any request to build a shop end-to…
  • webhooks-implImplements and validates the backend that receives Xsolla webhooks for a headless web shop — server-to-server notifications for user_validation, payment / order_paid, refund / order_canceled, and subs…
View all plugins

Atlassian

Auto-connect

Search, read and update Jira, Confluence, Bitbucket, Loom and other Atlassian apps with your existing Atlassian permissions.

Add Atlassian in Claude (opens in new tab)

Superpowers

Core skills library for Claude Code: TDD, debugging, collaboration patterns, and proven techniques

Add Superpowers in Claude (opens in new tab)

Supabase

Auto-connect

Manage databases, authentication, and storage

Add Supabase in Claude (opens in new tab)

Linear

Auto-connect

Manage issues, projects & team workflows in Linear

Add Linear in Claude (opens in new tab)

Cloudflare

Build websites and applications, and manage your Cloudflare account

Add Cloudflare in Claude (opens in new tab)

Playwright

Browser automation and end-to-end testing MCP server by Microsoft. Enables Claude to interact with web pages, take screenshots, fill forms, click elements, and perform automated browser testing workflows.

Add Playwright in Claude (opens in new tab)