xTiles

Projects that keep Claude in context

Add to Claude
(opens in new tab)

Turn any conversation into a living xTiles project: next move, decisions, risks, and open questions, always up to date. Pull any project back into the chat with its current state — so the next conversation starts where the work left off.

Tools

  • xtiles_create_project_from_markdown
  • xtiles_create_tasks
  • xtiles_create_tiles_from_markdown_by_view
  • xtiles_create_tiles_from_markdown_in_my_planner
  • xtiles_create_tiles_from_markdown_in_project_planner
  • xtiles_create_tiles_from_markdown_in_view
  • xtiles_create_view_from_markdown
  • xtiles_delete_tasks
  • xtiles_get_collection_content
  • xtiles_get_current_user
  • xtiles_get_page_layout
  • xtiles_get_planner_content
  • xtiles_get_project_content
  • xtiles_get_task
  • xtiles_get_user_timezone
  • xtiles_get_view_content
  • xtiles_get_view_content_with_project
  • xtiles_get_workflow
  • xtiles_list_projects
  • xtiles_list_tasks
  • xtiles_list_workflows
  • xtiles_search_projects
  • xtiles_search_users
  • xtiles_update_task

Only use plugins from developers you trust. Anthropic does not control which tools developers make available and cannot verify that they will work as intended or that they won’t change.

View all plugins

Wispr Flow

Auto-connect

Your meetings, notes, and tasks from Wispr Flow — now native context for Claude.

By Wispr Flow

Add Wispr Flow in Claude (opens in new tab)

Notion

Auto-connect

Connect your Notion workspace to search, update, and power workflows across tools

By Notion

Add Notion in Claude (opens in new tab)

Atlassian

Auto-connect

Search, read and update Jira, Confluence, Bitbucket, Loom and other Atlassian apps with your existing Atlassian permissions.

By Atlassian

Add Atlassian in Claude (opens in new tab)

HubSpot

Auto-connect

CRM context for every answer, insight, and action

By HubSpot

Add HubSpot in Claude (opens in new tab)

Linear

Auto-connect

Manage issues, projects & team workflows in Linear

By Linear (Linear Orbit, Inc.)

Add Linear in Claude (opens in new tab)

Granola

Auto-connect

The AI notepad for meetings, now in Claude. Ask about your notes, transcripts and meeting context.

By Granola

Add Granola in Claude (opens in new tab)