Xweather API & Maps

Xweather Weather API, Raster Maps, MapsGL, and Webhooks — build and run Weather API request URLs, generate static map images and tile URLs, work with the MapsGL JavaScript, Apple-platform, and Android SDKs, and set up push data delivery.

Other plugins

Frontend Design

Frontend design skill for UI/UX implementation

Superpowers

Core skills library for Claude Code: TDD, debugging, collaboration patterns, and proven techniques

Code Review

Automated code review for pull requests using multiple specialized agents with confidence-based scoring

Context7

Upstash Context7 MCP server for up-to-date documentation lookup. Connects to Context7's hosted remote MCP server (https://mcp.context7.com/mcp) — no local Node.js or npx required — to pull version-specific documentation and code examples directly from source repositories into your LLM context. Authenticate with Context7 when prompted.

Code Simplifier

Agent that simplifies and refines code for clarity, consistency, and maintainability while preserving functionality

Playwright

Browser automation and end-to-end testing MCP server by Microsoft. Enables Claude to interact with web pages, take screenshots, fill forms, click elements, and perform automated browser testing workflows.