Yardi Deal Manager

Surface commercial leasing pipeline insights from Yardi Deal Manager

Add to Claude
(opens in new tab)

Connect your Yardi Deal Manager data to Claude and interact with it conversationally. Ask questions about deals, tenants, properties, vacancies and CRM records and get clear answers instantly. Built for leasing teams, brokers, asset managers and property owners who need timely, reliable insights to make confident decisions. All interactions operate within the security and governance controls of your existing Yardi configuration.

Tools

  • dm_deals_get_active_deals
  • dm_deals_get_deal_activities
  • dm_deals_get_deal_economics
  • dm_deals_get_deal_id
  • dm_deals_get_deal_information
  • dm_deals_get_deal_stage_history
  • dm_object_get_object_detail
  • dm_pendingtask_get_pending_tasks
  • dm_proposals_get_proposal_comparison
  • dm_proposals_get_proposals
  • dm_reports_get_activity_report
  • dm_reports_get_leasing_activity_report
  • dm_reports_get_leasing_expiry_report
  • dm_tenant_get_tenants

Only use plugins from developers you trust. Anthropic does not control which tools developers make available and cannot verify that they will work as intended or that they won’t change.

View all plugins

Shopify

Build, manage, and analyze your Shopify store

By Shopify

Add Shopify in Claude (opens in new tab)

HubSpot

Auto-connect

CRM context for every answer, insight, and action

By HubSpot

Add HubSpot in Claude (opens in new tab)

monday.com

Auto-connect

monday.com project management & CRM for projects, tasks, portfolios, boards, workflows, milestones, dependencies, forms, dashboards, cross-project portfolio status, and critical paths.

By monday.com

Add monday.com in Claude (opens in new tab)

Retiring January 2027. Send QuickBooks invoices, estimates, payment links; get reports, bills, customers, leads, payroll, benchmarks and loans. Move to Intuit QuickBooks to keep working in Claude.

By Intuit QuickBooks

Add [Retiring] Intuit QuickBooks in Claude (opens in new tab)

Apollo.io

Auto-connect

Find leads by hiring and funding signals, enrich contacts, and manage outreach sequences

By Apollo.io

Add Apollo.io in Claude (opens in new tab)

Hostinger Connector

Manage your Hostinger services via Claude — deploy websites, launch eCommerce stores, configure domains and DNS, control VPS servers, run email marketing campaigns, and manage your subscriptions.

By Hostinger

Add Hostinger Connector in Claude (opens in new tab)