Yardi Matrix

Real estate market intelligence from Yardi Matrix

Add to Claude
(opens in new tab)

Ask straightforward questions about properties, markets and portfolios to get the answers you need from Yardi Matrix. Search properties by location, owner or risk profile; pull rent trends and occupancy metrics; benchmark portfolios against their markets; surface distressed assets and acquisition opportunities; and generate data-rich market intelligence reports. Yardi Matrix is designed for analysts, investors and asset managers who need reliable real estate data quickly to make informed decisions.

Tools

  • get_dataset_summary
  • validate_data_quality
  • get_schema_info
  • get_query_guidance
  • search_data_types
  • get_property_ids
  • search_properties
  • search_by_owner
  • fetch_property_unit_mix
  • fetch_property_demographics
  • fetch_financial_forecast
  • find_distressed_assets
  • calculate_risk_scores
  • loan_maturity_analysis
  • market_analysis
  • portfolio_market_comparison
  • best_demonstrated_practice
  • Portfolio_Performance_Benchmark_Comparison
  • Rent_Growth_Submarket_Comparison
  • Role_1_Distressed_Asset
  • Role_1_GSE_Loan_Watch
  • Role_1_Late_Cycle_Construction
  • Role_1_Low_DSCR_Identifier
  • Role_1_Maturing_Loans_Next_2yr

Only use plugins from developers you trust. Anthropic does not control which tools developers make available and cannot verify that they will work as intended or that they won’t change.

View all plugins

AppFolio Realm-X

Operate your portfolio directly from Claude

By AppFolio, Inc.

Add AppFolio Realm-X in Claude (opens in new tab)

Yardi Virtuoso

Real-time Yardi data & insights

By Yardi

Add Yardi Virtuoso in Claude (opens in new tab)

Cotality

Access Cotality’s property and location intelligence

By Cotality

Add Cotality in Claude (opens in new tab)

Yardi Deal Manager

Surface commercial leasing pipeline insights from Yardi Deal Manager

By Yardi

Add Yardi Deal Manager in Claude (opens in new tab)

Google Drive

Search, read, and upload files instantly

By Google

Add Google Drive in Claude (opens in new tab)

Gmail

Draft replies, summarize threads, & search your inbox

By Google

Add Gmail in Claude (opens in new tab)