Yardi Virtuoso

Real-time Yardi data & insights

Add to Claude
(opens in new tab)

Yardi Virtuoso provides secure, real-time access to Yardi data and tools through Claude. It enables investment, property and asset management professionals to query financial models, predictive maintenance insights, market analysis, and portfolio data using natural language. Users can ask complex operational questions, explore strategic scenarios, and perform analysis without manual data extraction, all grounded in accurate, enterprise-grade Yardi data.

Tools

  • rfm_connectai_create_work_order
  • rfm_connectai_search_work_orders
  • rfm_workorder_mark_work_order_as_complete
  • vn_mcpframework_get_autocomplete
  • vn_mcpframework_list_autocomplete_types

Only use plugins from developers you trust. Anthropic does not control which tools developers make available and cannot verify that they will work as intended or that they won’t change.

View all plugins

Atlassian

Auto-connect

Search, read and update Jira, Confluence, Bitbucket, Loom and other Atlassian apps with your existing Atlassian permissions.

By Atlassian

Add Atlassian in Claude (opens in new tab)

HubSpot

Auto-connect

CRM context for every answer, insight, and action

By HubSpot

Add HubSpot in Claude (opens in new tab)

Linear

Auto-connect

Manage issues, projects & team workflows in Linear

By Linear (Linear Orbit, Inc.)

Add Linear in Claude (opens in new tab)

Asana

Auto-connect

Connect to Asana to coordinate tasks, projects, and goals

By Asana

Add Asana in Claude (opens in new tab)

ClickUp

Auto-connect

Project management & collaboration for teams & agents

By ClickUp

Add ClickUp in Claude (opens in new tab)

monday.com

Auto-connect

monday.com project management & CRM for projects, tasks, portfolios, boards, workflows, milestones, dependencies, forms, dashboards, cross-project portfolio status, and critical paths.

By monday.com

Add monday.com in Claude (opens in new tab)