Yelp

Discover and connect with local services, restaurants, and nearby businesses

Add to Claude
(opens in new tab)

Discover and connect with local service professionals, restaurants, and other nearby businesses.

Search for any local business need and view results powered by Yelp, with business results featuring Yelp photos, ratings, reviews, business information, service professional response times, and more, and then connect with the local businesses that meet your needs. For service pros, you can request a quote by choosing a service and answering project questions. For supported restaurants, you can check reservation availability and book a table on Yelp. You can also open business pages on Yelp for more detailed business information, reviews, hours, menus, and photos.

Use it for everyday local needs, from finding a contractor or auto repair shop to discovering a restaurant and making plans.

Tools

  • yelp_search_local_businesses

Only use plugins from developers you trust. Anthropic does not control which tools developers make available and cannot verify that they will work as intended or that they won’t change.

View all plugins

Wispr Flow

Auto-connect

Your meetings, notes, and tasks from Wispr Flow — now native context for Claude.

By Wispr Flow

Add Wispr Flow in Claude (opens in new tab)

Notion

Auto-connect

Connect your Notion workspace to search, update, and power workflows across tools

By Notion

Add Notion in Claude (opens in new tab)

Atlassian

Auto-connect

Search, read and update Jira, Confluence, Bitbucket, Loom and other Atlassian apps with your existing Atlassian permissions.

By Atlassian

Add Atlassian in Claude (opens in new tab)

Shopify

Build, manage, and analyze your Shopify store

By Shopify

Add Shopify in Claude (opens in new tab)

HubSpot

Auto-connect

CRM context for every answer, insight, and action

By HubSpot

Add HubSpot in Claude (opens in new tab)

Linear

Auto-connect

Manage issues, projects & team workflows in Linear

By Linear (Linear Orbit, Inc.)

Add Linear in Claude (opens in new tab)