You.com Agent Skills

You.com skills for search, contents, research, finance, and integration discovery with MCP, ARD, API-key, OAuth, and MPP/x402 payment guidance.

  • Install in
  • Plugin source View source
  • Installs 1,593

You.com agent skills for web search, research with citations, and content extraction. Guided integrations for Vercel AI SDK, Claude Agent SDK, OpenAI Agents SDK, crewAI, LangChain, Microsoft Teams.ai, direct REST API, and bash CLI.

Other plugins

Frontend Design

Frontend design skill for UI/UX implementation

Superpowers

Core skills library for Claude Code: TDD, debugging, collaboration patterns, and proven techniques

Code Review

Automated code review for pull requests using multiple specialized agents with confidence-based scoring

Context7

Upstash Context7 MCP server for up-to-date documentation lookup. Connects to Context7's hosted remote MCP server (https://mcp.context7.com/mcp) — no local Node.js or npx required — to pull version-specific documentation and code examples directly from source repositories into your LLM context. Authenticate with Context7 when prompted.

Code Simplifier

Agent that simplifies and refines code for clarity, consistency, and maintainability while preserving functionality

Playwright

Browser automation and end-to-end testing MCP server by Microsoft. Enables Claude to interact with web pages, take screenshots, fill forms, click elements, and perform automated browser testing workflows.