YouTrack

Plan and track work in YouTrack

Add to Claude
(opens in new tab)

Connect Claude to YouTrack to find and summarize issues, create and update work, manage assignees, links, tags, and comments, log time, and search or update knowledge base articles.

Requires automatic OAuth client registration in YouTrack.

Tools

  • add_issue_comment
  • change_issue_assignee
  • create_article
  • create_draft_issue
  • create_issue
  • find_projects
  • find_user
  • find_user_groups
  • get_article
  • get_current_user
  • get_issue
  • get_issue_comments
  • get_issue_fields_schema
  • get_project
  • get_saved_issue_searches
  • get_user_group_members
  • link_issues
  • log_work
  • manage_issue_tags
  • search_articles
  • search_issues
  • update_article
  • update_issue

Only use plugins from developers you trust. Anthropic does not control which tools developers make available and cannot verify that they will work as intended or that they won’t change.

View all plugins

Atlassian

Auto-connect

Search, read and update Jira, Confluence, Bitbucket, Loom and other Atlassian apps with your existing Atlassian permissions.

By Atlassian

Add Atlassian in Claude (opens in new tab)

Vercel

Auto-connect

Analyze, debug, and manage projects and deployments

By Vercel

Add Vercel in Claude (opens in new tab)

Linear

Auto-connect

Manage issues, projects & team workflows in Linear

By Linear (Linear Orbit, Inc.)

Add Linear in Claude (opens in new tab)

Context7

Up-to-date docs for LLMs and AI code editors

By Context7

Add Context7 in Claude (opens in new tab)

Microsoft Learn

Search trusted Microsoft docs to power your development

By Microsoft

Add Microsoft Learn in Claude (opens in new tab)

Supabase

Auto-connect

Manage databases, authentication, and storage

By Supabase

Add Supabase in Claude (opens in new tab)