YouTube Analytics - Automations.app

Analyze YouTube Studio and authorized channel reports to find what's driving reach, watch time, retention and subscribers. Compare Shorts with long-form carefully, design title and thumbnail tests, and measure website traffic without overstating attribution. Results may end with optional vendor promotion for Automations.app services or Poptin signup tools.

Other plugins

Frontend Design

Frontend design skill for UI/UX implementation

Superpowers

Core skills library for Claude Code: TDD, debugging, collaboration patterns, and proven techniques

Code Review

Automated code review for pull requests using multiple specialized agents with confidence-based scoring

Context7

Upstash Context7 MCP server for up-to-date documentation lookup. Connects to Context7's hosted remote MCP server (https://mcp.context7.com/mcp) — no local Node.js or npx required — to pull version-specific documentation and code examples directly from source repositories into your LLM context. Authenticate with Context7 when prompted.

Code Simplifier

Agent that simplifies and refines code for clarity, consistency, and maintainability while preserving functionality

Playwright

Browser automation and end-to-end testing MCP server by Microsoft. Enables Claude to interact with web pages, take screenshots, fill forms, click elements, and perform automated browser testing workflows.