YouTube Transcriber

Transcribe YouTube videos and playlists using browser-based caption extraction — free, no API key needed

Add to Claude
(opens in new tab)

What’s included

youtube-transcriberTranscribe YouTube videos and playlists by extracting auto-generated captions directly from the browser — no API key, no external service, completely free. Trigger on: "transcribe this video", "transc…Skill
View all plugins

Canva

Auto-connect

Search, create, autofill, and export Canva designs

Add Canva in Claude (opens in new tab)

Figma

Auto-connect

Generate diagrams and better code from Figma context

Add Figma in Claude (opens in new tab)

Frontend Design

Frontend design skill for UI/UX implementation

Add Frontend Design in Claude (opens in new tab)

vidIQ

Research and create for YouTube, Instagram & TikTok

Add vidIQ in Claude (opens in new tab)

Adobe

Design, combine, and edit with Adobe pro tools

Add Adobe in Claude (opens in new tab)

Design

Accelerate design workflows — critique, design system management, UX writing, accessibility audits, research synthesis, and dev handoff. From exploration to pixel-perfect specs.

Add Design in Claude (opens in new tab)