Zacks Data

Trusted Financial Data from Zacks Investment Research

Add to Claude
(opens in new tab)

Use Zacks Investment Research’s trusted data right in your AI chat — and give your AI assistant an edge. Zacks Connect AI is a Model Context Protocol (MCP) server that plugs the Zacks Rank, estimates, fundamentals, and market news straight into Claude, ChatGPT, Cursor, and other MCP-compatible agents.

Tools

  • get_balance_sheet
  • get_cash_flow
  • get_company_snapshot
  • get_income_statement

Only use plugins from developers you trust. Anthropic does not control which tools developers make available and cannot verify that they will work as intended or that they won’t change.

View all plugins

Stripe

Payment processing and financial infrastructure tools

By Stripe

Add Stripe in Claude (opens in new tab)

Retiring January 2027. Send QuickBooks invoices, estimates, payment links; get reports, bills, customers, leads, payroll, benchmarks and loans. Move to Intuit QuickBooks to keep working in Claude.

By Intuit QuickBooks

Add [Retiring] Intuit QuickBooks in Claude (opens in new tab)

Bigdata.com

Financial news, SEC filings, earnings call transcripts, fundamentals, sentiment, market data and stock research for AI, with every answer cited. The sources that move markets.

By RavenPack

Add Bigdata.com in Claude (opens in new tab)

PitchBook Premium

PitchBook data, embedded in the way you work.

By PitchBook

Add PitchBook Premium in Claude (opens in new tab)

Financial Datasets

Access stock market data

By Financial Datasets, Inc.

Add Financial Datasets in Claude (opens in new tab)

Quartr

Financial data and AI infrastructure for company research.

By Quartr

Add Quartr in Claude (opens in new tab)