Zapier

Automate workflows across 10,000+ apps. Run one-off actions or build automations with triggers and actions for Facebook Lead Ads, Typeform, LinkedIn, Instagram, YouTube, Google Ads, Telegram, webhooks.

  • Install in
  • Plugin source View source
  • Installs 3,302

Connect 8,000+ apps to your AI workflow. Discover, enable, and execute Zapier actions directly from your client.

Other plugins

Frontend Design

Frontend design skill for UI/UX implementation

Superpowers

Core skills library for Claude Code: TDD, debugging, collaboration patterns, and proven techniques

Code Review

Automated code review for pull requests using multiple specialized agents with confidence-based scoring

Context7

Upstash Context7 MCP server for up-to-date documentation lookup. Connects to Context7's hosted remote MCP server (https://mcp.context7.com/mcp) — no local Node.js or npx required — to pull version-specific documentation and code examples directly from source repositories into your LLM context. Authenticate with Context7 when prompted.

Code Simplifier

Agent that simplifies and refines code for clarity, consistency, and maintainability while preserving functionality

Playwright

Browser automation and end-to-end testing MCP server by Microsoft. Enables Claude to interact with web pages, take screenshots, fill forms, click elements, and perform automated browser testing workflows.