Zapier

Automate workflows across 10k+ apps. Run one-off actions or build automations with triggers and actions for Facebook Lead Ads, Typeform, LinkedIn, Instagram, YouTube, Google Ads, Telegram, webhooks.

Add to Claude
(opens in new tab)

Zapier connects Claude to 10k+ apps. Take one-off actions from chat, build automations that run on their own, and manage your app connections in one place.

Automate it: Zaps use an event trigger, a schedule, or a webhook and keep running after the chat ends. Describe one in plain words; Claude builds, tests, and turns it on when you approve. Triggers include Facebook Lead Ads, Typeform, Jotform, Google Forms, Shopify orders, Stripe payments, Calendly bookings, new Google Sheets rows, Gmail or Outlook email, and webhooks.

- Example: "When a new lead comes in, add it to my CRM and text me."

- Example: form submission adds a Google Sheets row and emails your team.

- List, check, pause, edit, or delete automations from chat.

Do it now, by job:

- Leads and CRM: add or update contacts and deals in HubSpot, Salesforce, Pipedrive, Follow Up Boss, HighLevel, or Zoho CRM.

- Social and ads: publish to Facebook Pages, Instagram, LinkedIn, Pinterest, Google Business Profile; YouTube; Google Ads and Analytics.

- Messages: Gmail, Outlook, Mailchimp; Slack, Teams, Telegram, Discord; Twilio, SMS, WhatsApp.

- Finance and ops: QuickBooks Online, Xero, Stripe, Shopify, Square, Jobber.

- Files and tasks: Google Sheets, Airtable, Notion, Google Drive, OneDrive, Dropbox, Asana, Trello, ClickUp, monday.com.

- Webhooks: GET or POST with Webhooks by Zapier.

Also: Tally, Squarespace Forms, Wix, Gravity Forms, Webflow, Calendly, Buffer, RingCentral, Google Calendar, Google Docs.

Try asking:

- When a new lead comes in, add it to my CRM and text me.

- Sync two apps so new Shopify orders land in Google Sheets.

- Which QuickBooks invoices are unpaid?

- Post this update to our LinkedIn company page.

See connected apps, sign in to new ones, and choose enabled actions. Use for connect-apps jobs, integrations, workflow automation, capture leads, post to social media, and send a text message when something happens. Save repeats as a Zapier skill.

Tools

  • create_workflow
  • search_triggers
  • execute_zapier_write_action
  • execute_zapier_read_action
  • discover_zapier_actions
  • inspect_zapier_actions
  • enable_zapier_action
  • run_workflow
  • enable_workflow
  • publish_workflow_draft
  • create_workflow_draft
  • update_workflow_draft
  • run_workflow_draft
  • import_zap_to_workflow
  • list_workflows
  • get_workflow
  • list_workflow_runs
  • check_workflow_run
  • get_run_output
  • get_trigger_fields
  • get_trigger_field_choices
  • get_trigger_run
  • update_workflow
  • disable_workflow

Only use plugins from developers you trust. Anthropic does not control which tools developers make available and cannot verify that they will work as intended or that they won’t change.

View all plugins

Supabase

Auto-connect

Manage databases, authentication, and storage

By Supabase

Add Supabase in Claude (opens in new tab)

Vercel

Auto-connect

Analyze, debug, and manage projects and deployments

By Vercel

Add Vercel in Claude (opens in new tab)

Netlify

Create, deploy, manage, and secure websites on Netlify.

By Netlify

Add Netlify in Claude (opens in new tab)

Lovable

Auto-connect

Build, iterate, inspect, and deploy Lovable apps

By Lovable

Add Lovable in Claude (opens in new tab)

Hostinger Connector

Manage your Hostinger services via Claude — deploy websites, launch eCommerce stores, configure domains and DNS, control VPS servers, run email marketing campaigns, and manage your subscriptions.

By Hostinger

Add Hostinger Connector in Claude (opens in new tab)

Make

Build Make automations and AI Agents from Claude

By Make

Add Make in Claude (opens in new tab)