Zapier for Customer Support

Work the support queue in Zendesk, Freshdesk, Help Scout, Intercom and Front: find tickets and read their history, draft replies for agent approval, look up the customer's Recharge subscription, ShipStation shipment or Vitally account, escalate bugs to GitHub, GitLab or Shortcut, flag urgent tickets and send a daily ticket digest. Works through Zapier, once from a chat or as an automation for every new ticket.

Other plugins

Frontend Design

Frontend design skill for UI/UX implementation

Superpowers

Core skills library for Claude Code: TDD, debugging, collaboration patterns, and proven techniques

Code Review

Automated code review for pull requests using multiple specialized agents with confidence-based scoring

Context7

Upstash Context7 MCP server for up-to-date documentation lookup. Connects to Context7's hosted remote MCP server (https://mcp.context7.com/mcp) — no local Node.js or npx required — to pull version-specific documentation and code examples directly from source repositories into your LLM context. Authenticate with Context7 when prompted.

Code Simplifier

Agent that simplifies and refines code for clarity, consistency, and maintainability while preserving functionality

Playwright

Browser automation and end-to-end testing MCP server by Microsoft. Enables Claude to interact with web pages, take screenshots, fill forms, click elements, and perform automated browser testing workflows.