Zapier for Home Services

Run the office side of a home service business with Jobber, Housecall Pro and ServiceTitan: answer new leads, chase open estimates, text appointment reminders and get more Google reviews. Works through Zapier with JobNimbus, ServiceM8, Workiz, CompanyCam and QuickBooks Online, plus leads from Yelp, Angi, Thumbtack, CallRail and Facebook Lead Ads. Built for plumbing, HVAC, roofing, electrical, cleaning and landscaping companies. Do it once from a chat or keep it running as an automation.

Add to Claude
(opens in new tab)

What’s included

  • appointment-remindersTexts customers a reminder before their visit, with the arrival window and technician, from the Jobber, Housecall Pro, ServiceTitan, ServiceM8 or Workiz schedule through Zapier, once or every evening…
  • estimate-follow-upChases quotes and estimates that customers haven't approved in Jobber, Housecall Pro, ServiceTitan, JobNimbus, DripJobs or Roofr through Zapier, drafting follow-up texts or emails once or a few days a…
  • google-reviewsGets more Google reviews through Zapier by sending customers a review link when a job is marked complete in Jobber, Housecall Pro or ServiceTitan, and reads and replies to new Google Business Profile…
  • home-services-setupSets up Zapier for a plumbing, HVAC, roofing, electrical, cleaning or landscaping business by connecting Jobber, Housecall Pro, ServiceTitan or JobNimbus plus one lead source, then showing one useful…
  • job-lookupFinds customers, jobs, quotes, estimates and invoices in Jobber, Housecall Pro, ServiceTitan or JobNimbus through Zapier, and adds notes or updates status. Also covers ServiceM8, Workiz, AccuLynx, Qui…
  • new-lead-intakeCaptures new home service leads from Yelp, Angi, Thumbtack, CallRail and Facebook Lead Ads through Zapier, adds them to Jobber, Housecall Pro or ServiceTitan, and texts them back fast, once or every t…

  • SessionStartRuns when a session starts
View all plugins

Small Business

Pre-built small business workflows to help you run and grow your business. Supports a majority of the tools you already use. You approve every step that touches money or customers. Install and then ask Claude to help you get onboarded.

Add Small Business in Claude (opens in new tab)

HubSpot

Auto-connect

CRM context for every answer, insight, and action

Add HubSpot in Claude (opens in new tab)

ClickUp

Auto-connect

Project management & collaboration for teams & agents

Add ClickUp in Claude (opens in new tab)

monday.com

Auto-connect

monday.com project management & CRM for projects, tasks, portfolios, boards, workflows, milestones, dependencies, forms, dashboards, cross-project portfolio status, and critical paths.

Add monday.com in Claude (opens in new tab)

Gmail

Draft replies, summarize threads, & search your inbox

Add Gmail in Claude (opens in new tab)

Microsoft 365

Access SharePoint, OneDrive, Outlook, and Teams directly in Claude

Add Microsoft 365 in Claude (opens in new tab)