Zapier for Real Estate

Work real estate leads and deals in Follow Up Boss, kvCORE and Lofty: find and update contacts, add notes and tasks, text new leads within minutes, rank who to call first, post new listings and open a Dotloop loop when a deal goes under contract. Works through Zapier with Brivity, Sierra Interactive, Wise Agent, BoomTown, Real Geeks, Homebot and Fello. For agents, teams and brokerages, once from a chat or as an automation.

Other plugins

Frontend Design

Frontend design skill for UI/UX implementation

Superpowers

Core skills library for Claude Code: TDD, debugging, collaboration patterns, and proven techniques

Code Review

Automated code review for pull requests using multiple specialized agents with confidence-based scoring

Context7

Upstash Context7 MCP server for up-to-date documentation lookup. Connects to Context7's hosted remote MCP server (https://mcp.context7.com/mcp) — no local Node.js or npx required — to pull version-specific documentation and code examples directly from source repositories into your LLM context. Authenticate with Context7 when prompted.

Code Simplifier

Agent that simplifies and refines code for clarity, consistency, and maintainability while preserving functionality

Playwright

Browser automation and end-to-end testing MCP server by Microsoft. Enables Claude to interact with web pages, take screenshots, fill forms, click elements, and perform automated browser testing workflows.