Zapier for Sales

Work leads and deals in Follow Up Boss, Pipedrive, Salesforce, HubSpot, Close, Zoho CRM and LeadConnector: text new leads within minutes, log Plaud, Fathom and Fireflies call notes to the CRM, create deals when a Calendly meeting is booked, and track PandaDoc and Docusign proposals. Works through Zapier with Quo, Twilio, RingCentral and Aircall for calls and texts. Do it once from a chat or as an automation for every new lead or booked meeting.

Add to Claude
(opens in new tab)

What’s included

  • call-loggingPulls call notes and transcripts from Plaud, Fathom, Fireflies.ai, Aircall and Dialpad through Zapier and logs summaries as CRM notes or tasks. Use when the user says "log my calls to Salesforce", "Fa…
  • lead-lookupFinds contacts, leads and deals in Follow Up Boss, Salesforce, HubSpot, Pipedrive, Close or LeadConnector through Zapier, adds notes and tasks, and answers pipeline questions. Use when the user names…
  • meeting-bookedActs on new Calendly, Chili Piper or SavvyCal bookings through Zapier by creating or updating the CRM deal, assigning an owner, alerting Slack and prepping the rep with account context. Use when the u…
  • new-lead-follow-upTexts or emails new leads within minutes through Quo, Twilio, RingCentral or the CRM, and creates follow-up tasks in Follow Up Boss, HubSpot or Pipedrive through Zapier, once or for every new lead. Us…
  • proposal-trackingSends and tracks PandaDoc and Docusign proposals through Zapier, creates Stripe invoices once they're signed, and alerts the rep in Slack. Use when the user says "send the proposal", "contract status"…
  • sales-setupSets up Zapier for a sales rep or team on Follow Up Boss, Salesforce, HubSpot, Pipedrive or Close by connecting the CRM, phone and calendar, then showing today's leads or bookings. Use when the user s…

  • SessionStartRuns when a session starts
View all plugins

Small Business

Pre-built small business workflows to help you run and grow your business. Supports a majority of the tools you already use. You approve every step that touches money or customers. Install and then ask Claude to help you get onboarded.

Add Small Business in Claude (opens in new tab)

HubSpot

Auto-connect

CRM context for every answer, insight, and action

Add HubSpot in Claude (opens in new tab)

ClickUp

Auto-connect

Project management & collaboration for teams & agents

Add ClickUp in Claude (opens in new tab)

monday.com

Auto-connect

monday.com project management & CRM for projects, tasks, portfolios, boards, workflows, milestones, dependencies, forms, dashboards, cross-project portfolio status, and critical paths.

Add monday.com in Claude (opens in new tab)

Microsoft 365

Access SharePoint, OneDrive, Outlook, and Teams directly in Claude

Add Microsoft 365 in Claude (opens in new tab)

Slack

Auto-connect

Send messages, create canvases, and fetch Slack data

Add Slack in Claude (opens in new tab)