Zebra BI

The Zebra BI MCP connector bundled with the skills that put it to work: interactive IBCS-style charts and tables of your business data, variance explanations, and data stories you can export as a PDF, a shareable artifact page, or PowerPoint and Excel files with live Zebra BI visuals.

Add to Claude
(opens in new tab)

What’s included

  • Zebra BiConnects to mcp.zebrabi.com

  • chart-from-dataShow business figures as an interactive IBCS-style Zebra BI chart or table with the render_visual tool. Use when presenting findings from business data such as sales, costs, budgets or KPIs, even if t…
  • data-sourceResolve a dataset once and remember it: a local CSV or Excel file, an Excel file in SharePoint/OneDrive, or a Power BI semantic model through a Power BI/Fabric MCP. Profiles it (encoding, date order,…
  • data-storyTurn a dataset into an IBCS data story told in the conversation: one key message, supporting messages, and one Zebra BI dashboard with a chart for each. Takes a CSV or Excel file (local or SharePoint/…
  • excel-visualTurn the data selected in Excel into a Zebra BI chart or table in IBCS notation: actuals against previous year, plan or forecast, with the variances marked in green and red. A time category (months, q…
  • story-artifactTurn a data story into one shareable Claude artifact page with its Zebra BI charts: the key message, the KPIs, one section per supporting message with its chart, and where to look next. A plain artifa…
  • story-brandSet the brand data stories are dressed in, the PDF, the PowerPoint deck and the Excel workbook around the Zebra BI charts, and the voice the narrative is written in. Without one, stories use the edito…
View all plugins

Small Business

Pre-built small business workflows to help you run and grow your business. Supports a majority of the tools you already use. You approve every step that touches money or customers. Install and then ask Claude to help you get onboarded.

Add Small Business in Claude (opens in new tab)

Notion

Auto-connect

Connect your Notion workspace to search, update, and power workflows across tools

Add Notion in Claude (opens in new tab)

Adobe

Design, combine, and edit with Adobe pro tools

Add Adobe in Claude (opens in new tab)

Miro

Access and create new content on Miro boards

Add Miro in Claude (opens in new tab)

Google Drive

Search, read, and upload files instantly

Add Google Drive in Claude (opens in new tab)

Microsoft 365

Access SharePoint, OneDrive, Outlook, and Teams directly in Claude

Add Microsoft 365 in Claude (opens in new tab)