Zeeg

Work with your Zeeg scheduling, CRM and AI phone agents from Claude: book and move meetings, keep CRM records clean, and review and tune voice agents. Every voice agent call opens by telling the person that an AI is calling and that the call is recorded and transcribed. Connects to the Zeeg MCP server, hosted in Germany.

Add to Claude
(opens in new tab)

What’s included

  • ZeegConnects to api.zeeg.me

  • agent-tuningReview a Zeeg AI phone agent's calls through the Zeeg MCP tools, suggest concrete improvements to its prompt, greetings and routing, and apply the ones the user approves. Use when the user asks how th…
  • booking-operationsBook, reschedule, cancel or hand over Zeeg meetings, mark no-shows, and find open times, through the Zeeg MCP tools. Use when the user asks to schedule someone, find a slot, move or cancel a booking,…
  • crm-hygieneKeep the Zeeg CRM clean through the Zeeg MCP tools - find duplicate or incomplete people and companies, fill missing fields from booking and form context, and link people to their companies. Use when…
View all plugins

HubSpot

Auto-connect

CRM context for every answer, insight, and action

Add HubSpot in Claude (opens in new tab)

monday.com

Auto-connect

monday.com project management & CRM for projects, tasks, portfolios, boards, workflows, milestones, dependencies, forms, dashboards, cross-project portfolio status, and critical paths.

Add monday.com in Claude (opens in new tab)

Small Business

Pre-built small business workflows to help you run and grow your business. Supports a majority of the tools you already use. You approve every step that touches money or customers. Install and then ask Claude to help you get onboarded.

Add Small Business in Claude (opens in new tab)

Atlassian

Auto-connect

Search, read and update Jira, Confluence, Bitbucket, Loom and other Atlassian apps with your existing Atlassian permissions.

Add Atlassian in Claude (opens in new tab)

Superpowers

Core skills library for Claude Code: TDD, debugging, collaboration patterns, and proven techniques

Add Superpowers in Claude (opens in new tab)

Shopify

Build, manage, and analyze your Shopify store

Add Shopify in Claude (opens in new tab)