Zendesk MCP Bridge

Triage, investigate, update and report on Zendesk tickets.

Add to Claude
(opens in new tab)

Zendesk MCP Bridge brings live Zendesk Support workflows into Claude. Using their existing Zendesk account and permissions, users can prioritize assigned tickets, investigate ticket conversations and history, draft replies and internal notes for approval, make controlled ticket updates, preview bulk maintenance before applying it, and create support summaries from live ticket data.

Zendesk Bridge Open EAP: To use this plugin, please enroll in the Zendesk Bridge Open EAP from Zendesk Admin Center > AI > External AI.

Read the announcement https://support.zendesk.com/hc/en-us/articles/11485591370650.

Tools

  • C_helpcenter_createArticle
  • C_helpcenter_listArticles
  • C_helpcenter_listCategories
  • C_helpcenter_listSections
  • C_helpcenter_showArticle
  • C_helpcenter_updateArticle
  • C_helpcenter_updateTranslation
  • C_incidents_list_active_incidents
  • C_tickets_createTicket
  • C_tickets_getTicketById
  • C_tickets_updateTicket
  • C_users_getUserById
  • C_zendesk-public-api_get_chat
  • C_zendesk-public-api_get_talk_account_overview
  • C_zendesk-public-api_get_talk_current_queue_activity
  • C_zendesk-public-api_list_chats
  • C_zendesk-public-api_list_groups
  • C_zendesk-public-api_list_macros
  • C_zendesk-public-api_list_organizations
  • C_zendesk-public-api_list_queues
  • C_zendesk-public-api_list_requests
  • C_zendesk-public-api_list_satisfaction_ratings
  • C_zendesk-public-api_list_search_results
  • C_zendesk-public-api_list_slapolicies

Only use plugins from developers you trust. Anthropic does not control which tools developers make available and cannot verify that they will work as intended or that they won’t change.

View all plugins

Notion

Auto-connect

Connect your Notion workspace to search, update, and power workflows across tools

By Notion

Add Notion in Claude (opens in new tab)

Small Business

Pre-built small business workflows to help you run and grow your business. Supports a majority of the tools you already use. You approve every step that touches money or customers. Install and then ask Claude to help you get onboarded.

Skills · anthropics/knowledge-work-plugins

Add Small Business in Claude (opens in new tab)

Wispr Flow

Auto-connect

Your meetings, notes, and tasks from Wispr Flow — now native context for Claude.

By Wispr Flow

Add Wispr Flow in Claude (opens in new tab)

Atlassian

Auto-connect

Search, read and update Jira, Confluence, Bitbucket, Loom and other Atlassian apps with your existing Atlassian permissions.

By Atlassian

Add Atlassian in Claude (opens in new tab)

Supabase

Auto-connect

Manage databases, authentication, and storage

By Supabase

Add Supabase in Claude (opens in new tab)

Shopify

Build, manage, and analyze your Shopify store

By Shopify

Add Shopify in Claude (opens in new tab)