Zilliz

Zilliz Cloud management plugin with 14 skills covering cluster lifecycle, collection schema, vector search, index tun...

  • Install in
  • Made by Zilliz
  • Plugin source View source
  • Installs 774

Zilliz Cloud management plugin with 14 skills covering cluster lifecycle, collection schema, vector search, index tuning, bulk import, RBAC, backups, and monitoring.

Other plugins

Frontend Design

Frontend design skill for UI/UX implementation

Superpowers

Core skills library for Claude Code: TDD, debugging, collaboration patterns, and proven techniques

Code Review

Automated code review for pull requests using multiple specialized agents with confidence-based scoring

Context7

Upstash Context7 MCP server for up-to-date documentation lookup. Connects to Context7's hosted remote MCP server (https://mcp.context7.com/mcp) — no local Node.js or npx required — to pull version-specific documentation and code examples directly from source repositories into your LLM context. Authenticate with Context7 when prompted.

Code Simplifier

Agent that simplifies and refines code for clarity, consistency, and maintainability while preserving functionality

Playwright

Browser automation and end-to-end testing MCP server by Microsoft. Enables Claude to interact with web pages, take screenshots, fill forms, click elements, and perform automated browser testing workflows.