Zillow

Search homes, rentals, neighborhoods, and affordability

Add to Claude
(opens in new tab)

Search millions of U.S. homes and rentals with rich filters for price, home type, commute time, schools, pets, and amenities. Get detailed property information by address, explore city and neighborhood real estate insights, access Zestimate home value estimates, and understand local market trends. You can also calculate home affordability and monthly mortgage payments using live rates from Zillow Home Loans. No Zillow account required.

Tools

  • calculateHomeAffordability
  • get_rent_zestimate
  • get_zestimate
  • get_zestimate_history
  • get_zestimate_info
  • interestRateMortgagePaymentSimulator
  • zillow_city_neighborhood_real_estate_information
  • zillow_property_details_by_address_or_name
  • zillow_property_search

Only use plugins from developers you trust. Anthropic does not control which tools developers make available and cannot verify that they will work as intended or that they won’t change.

View all plugins

Shopify

Build, manage, and analyze your Shopify store

By Shopify

Add Shopify in Claude (opens in new tab)

vidIQ

Research and create for YouTube, Instagram & TikTok

By vidIQ

Add vidIQ in Claude (opens in new tab)

Fourthwall

Make custom merch & streetwear

By Fourthwall

Add Fourthwall in Claude (opens in new tab)

Flipsnack

Find, create, update, share, embed, and get analytics for the flipbooks in your Flipsnack account.

By Flipsnack

Add Flipsnack in Claude (opens in new tab)

Bling MCP

Access and manage your Bling directly in Claude.

By Bling

Add Bling MCP in Claude (opens in new tab)

Yelp

Discover and connect with local services, restaurants, and nearby businesses

By Yelp Inc.

Add Yelp in Claude (opens in new tab)