Zip

Look up purchase requests, approvals, vendors, purchase orders and invoices in Zip, the AI for Procurement platform, directly from Claude.

Add to Claude
(opens in new tab)

Connect Claude to your Zip account to answer procurement questions in plain language, using your own data and your own Zip permissions.

What you can do:

- Check the status of purchase requests, who has approved them, and what is still pending

- Look up vendors, agreements, purchase orders, invoices and credit memos

- Review your pending approvals

- Search the catalog and browse departments, locations, GL accounts, categories and other company settings

- Inspect workflow configurations and intake forms to see how requests are routed

Tools

  • get_agreement
  • get_attachment
  • get_attachment_download_url
  • get_cash_back
  • get_category
  • get_change_order
  • get_context_library
  • get_credit_memo
  • get_currency
  • get_department
  • get_expense_category
  • get_field
  • get_gl_account
  • get_invoice
  • get_item_account
  • get_item_receipt
  • get_location
  • get_lookup
  • get_lookup_option
  • get_options_for_field
  • get_payment_terms
  • get_payout
  • get_permission_group
  • get_product

Only use plugins from developers you trust. Anthropic does not control which tools developers make available and cannot verify that they will work as intended or that they won’t change.

View all plugins

ClickUp

Auto-connect

Project management & collaboration for teams & agents

By ClickUp

Add ClickUp in Claude (opens in new tab)

Wispr Flow

Auto-connect

Your meetings, notes, and tasks from Wispr Flow — now native context for Claude.

By Wispr Flow

Add Wispr Flow in Claude (opens in new tab)

Gmail

Draft replies, summarize threads, & search your inbox

By Google

Add Gmail in Claude (opens in new tab)

Microsoft 365

Access SharePoint, OneDrive, Outlook, and Teams directly in Claude

By Anthropic

Add Microsoft 365 in Claude (opens in new tab)

Slack

Auto-connect

Send messages, create canvases, and fetch Slack data

By Slack

Add Slack in Claude (opens in new tab)

Notion

Auto-connect

Connect your Notion workspace to search, update, and power workflows across tools

By Notion

Add Notion in Claude (opens in new tab)