ZipRecruiter

Search ZipRecruiter jobs and apply without leaving Claude. Find remote, part time and full time jobs near you.

Add to Claude
(opens in new tab)

Find jobs hiring now on ZipRecruiter and apply without leaving Claude. Search by job title or location, including jobs near you, then narrow results by salary, distance, remote or work from home, part time or full time, and date posted. When you find a job you like, sign in or create a ZipRecruiter account and apply right in the chat. Claude can use the resume and contact info already on your ZipRecruiter profile, or you can add them in the conversation, and it will walk you through any screening questions. For jobs hosted on a company's website, you'll finish applying on their site.

Examples:

"Find part time warehouse jobs near me"

"Find remote customer service jobs that pay at least $20 an hour"

"Apply to the second job"

Tools

  • search_jobs

Only use plugins from developers you trust. Anthropic does not control which tools developers make available and cannot verify that they will work as intended or that they won’t change.

View all plugins

Indeed

Search for jobs on Indeed

By Indeed

Add Indeed in Claude (opens in new tab)

Upwork

Post jobs, hire talent, or find work

By Upwork

Add Upwork in Claude (opens in new tab)

Dice

Find active tech jobs on Dice

By Dice.com

Add Dice in Claude (opens in new tab)

Snagajob

Find your next job.

By JobGet

Add Snagajob in Claude (opens in new tab)

BoardWise

Calm board-defense guidance for licensed pros.

By BoardWise

Add BoardWise in Claude (opens in new tab)

Google Drive

Search, read, and upload files instantly

By Google

Add Google Drive in Claude (opens in new tab)