Zite

Manage and query your Zite data

Add to Claude
(opens in new tab)

Zite helps users inspect, query, analyze, and update their private workspace data through Claude, including databases, tables, fields, records, and aggregations.

Tools

  • list_databases
  • get_database
  • get_table_schema
  • query_records
  • count_records
  • get_record
  • aggregate_records
  • create_database
  • create_table
  • update_table
  • delete_table
  • create_field
  • update_field
  • delete_field
  • create_record
  • update_record
  • delete_record
  • bulk_create_records
  • bulk_update_records

Only use plugins from developers you trust. Anthropic does not control which tools developers make available and cannot verify that they will work as intended or that they won’t change.

View all plugins

Notion

Auto-connect

Connect your Notion workspace to search, update, and power workflows across tools

By Notion

Add Notion in Claude (opens in new tab)

Supabase

Auto-connect

Manage databases, authentication, and storage

By Supabase

Add Supabase in Claude (opens in new tab)

Airtable

Bring your structured data to Claude

By Airtable

Add Airtable in Claude (opens in new tab)

Cloudflare

Build websites and applications, and manage your Cloudflare account

By Cloudflare

Add Cloudflare in Claude (opens in new tab)

Lovable

Auto-connect

Build, iterate, inspect, and deploy Lovable apps

By Lovable

Add Lovable in Claude (opens in new tab)

Google Cloud BigQuery

BigQuery: Advanced analytical insights for agents

By Google

Add Google Cloud BigQuery in Claude (opens in new tab)