Zocdoc

Find in-network doctors, see ratings from real patients, and book instantly

Add to Claude
(opens in new tab)

Find and book care with Zocdoc, right from Claude. Simply share what you’re looking for and explore in-network doctors who accept new patients. Compare ratings from real patients, see open appointments, and book instantly, all without leaving your chat. With 250,000+ doctors across 200+ specialties and 20,000 insurance plans, you can find the right care and get seen sooner. One in three appointments take place within 48 hours of booking. Join more than 20 million patients who trust Zocdoc to find and book care.

Tools

  • bookAppointment
  • findCare
  • searchProviderByName

Only use plugins from developers you trust. Anthropic does not control which tools developers make available and cannot verify that they will work as intended or that they won’t change.

View all plugins

Strava

Analyze, summarize, and explore your Strava data

By Strava, Inc.

Add Strava in Claude (opens in new tab)

athletedata

Connect Garmin, WHOOP, Oura, Apple Health and 40+ apps so Claude can analyse your training, sleep and HRV and send workouts straight to your watch.

By HealthspanOS AG

Add athletedata in Claude (opens in new tab)

Hevy

Hevy is a mobile app for tracking gym workouts. Analyse your workouts, build programs and save them to Hevy.

By Hevy Studios S.L.

Add Hevy in Claude (opens in new tab)

Flexpa

All your health records, from your doctor's office to your health insurance, in one place

By Flexpa

Add Flexpa in Claude (opens in new tab)

Data from The Demographic and Health Surveys Program

By ICF

Add Demographic and Health Surveys in Claude (opens in new tab)

athenahealth (beta)

Your athenahealth records, securely connected to Claude

By athenahealth

Add athenahealth (beta) in Claude (opens in new tab)