Zocks

Analyze client conversations, patterns, and insights.

Add to Claude
(opens in new tab)

Zocks connects Claude to the client data financial advisors rely on - including conversation intelligence, meeting insights, and the goals, concerns, and planning opportunities captured across every interaction. With access to this context through Zocks, Claude can analyze client history to surface tax considerations, estate planning signals, and other client-specific insights advisors may want to explore further.

Tools

  • contacts_search_contacts
  • contacts_get_contact_details
  • meetings_list_past_sessions
  • meetings_list_upcoming_sessions
  • meetings_get_transcript
  • ai_results_list_results
  • ai_results_get_ai_result
  • ai_results_get_agent_result

Only use plugins from developers you trust. Anthropic does not control which tools developers make available and cannot verify that they will work as intended or that they won’t change.

View all plugins

Shopify

Build, manage, and analyze your Shopify store

By Shopify

Add Shopify in Claude (opens in new tab)

HubSpot

Auto-connect

CRM context for every answer, insight, and action

By HubSpot

Add HubSpot in Claude (opens in new tab)

monday.com

Auto-connect

monday.com project management & CRM for projects, tasks, portfolios, boards, workflows, milestones, dependencies, forms, dashboards, cross-project portfolio status, and critical paths.

By monday.com

Add monday.com in Claude (opens in new tab)

Retiring January 2027. Send QuickBooks invoices, estimates, payment links; get reports, bills, customers, leads, payroll, benchmarks and loans. Move to Intuit QuickBooks to keep working in Claude.

By Intuit QuickBooks

Add [Retiring] Intuit QuickBooks in Claude (opens in new tab)

Apollo.io

Auto-connect

Find leads by hiring and funding signals, enrich contacts, and manage outreach sequences

By Apollo.io

Add Apollo.io in Claude (opens in new tab)

Affinity

Search, update, and prep deals without switching tabs.

By Affinity

Add Affinity in Claude (opens in new tab)