Zocks Advisor Intelligence

Seven skills for financial advisors, built exclusively on Zocks' structured meeting intelligence: behavioral profiles and relationship temperature, attrition-risk ranking, a held-away asset pipeline, client journey dossiers, annual review packs, next-best-action analysis, and a two-horizon tax opportunity scan. Every skill requires the Zocks MCP connection and refuses to run without it — no transcript uploads or other connectors can substitute.

Add to Claude
(opens in new tab)

What’s included

  • client-attrition-riskFinds the clients an advisor is quietly losing from their own book, ranking the households that have gone silent past their usual rhythm by how they felt last time, whether their sentiment was already…
  • client-behavioral-profileReads one advisory client or household two ways — a fast temperature check on whether they are cooling, steady or warming, and a full behavioral profile covering what motivates them, what they are afr…
  • client-journeyBuilds a client-ready Client Journey for one household — a five-stage lifecycle timeline marking where the family sits today, a relationship tree including beneficiaries never met, their outside profe…
  • held-away-radarRanked pipeline of held-away asset opportunities from the advisor's own recent meetings — old 401(k)s, outside brokerage accounts, inheritances, business sale proceeds, real estate, spouse assets — gr…
  • household-review-packPrepares an annual or semi-annual household review from the last 12 to 24 months — goals then versus now, what changed in their finances and their life, the decisions taken, the commitments made, and…
  • next-best-actionDeep single-household analysis naming the one highest-value next action and proving why — unused tax space, a closing Roth conversion window, RMD and IRMAA sequencing, Social Security and survivor mat…
  • tax-opportunity-scanBuilds a household's full tax opportunity picture from every analyzed meeting on record, across two horizons — current-year items with deadlines (deferral capacity, a second plan nobody checked, taxab…
View all plugins

HubSpot

Auto-connect

CRM context for every answer, insight, and action

Add HubSpot in Claude (opens in new tab)

Small Business

Pre-built small business workflows to help you run and grow your business. Supports a majority of the tools you already use. You approve every step that touches money or customers. Install and then ask Claude to help you get onboarded.

Add Small Business in Claude (opens in new tab)

Notion

Auto-connect

Connect your Notion workspace to search, update, and power workflows across tools

Add Notion in Claude (opens in new tab)

Shopify

Build, manage, and analyze your Shopify store

Add Shopify in Claude (opens in new tab)

Granola

Auto-connect

The AI notepad for meetings, now in Claude. Ask about your notes, transcripts and meeting context.

Add Granola in Claude (opens in new tab)

Zoom for Claude

Auto-connect

Search, recap, and act on your Zoom meetings

Add Zoom for Claude in Claude (opens in new tab)