Connect MCP to Zoho Books for automated billing and finance workflows.
Tools
- get_item
- list_contacts
- list_taxes
- delete_contact
- get_expense
- get_invoice
- get_user
- create_item
- delete_sales_order
- delete_item
- update_tax
- delete_estimate
- list_invoices
- update_estimate
- create_purchase_order
- update_purchase_order
- create_sales_order
- get_customer_payment
- get_contact
- list_purchase_orders
- list_users
- delete_customer_payment
- list_sales_orders
- get_purchase_order
Only use plugins from developers you trust. Anthropic does not control which tools developers make available and cannot verify that they will work as intended or that they won’t change.

