Zoho CRM

MCP Server for Zoho CRM Workflows

Add to Claude
(opens in new tab)

Enable MCP to automate Zoho CRM leads, deals, and contacts using actions.

Tools

  • Get_Organization
  • Get_Modules
  • Get_Module
  • Get_Fields
  • Get_Layouts
  • Get_Layout
  • Get_Users
  • Get_User
  • Search_Records
  • Get_Records
  • Get_Record
  • executeCOQLQuery
  • Create_Records
  • Update_Record
  • Update_Records
  • Upsert_Records
  • Delete_Record
  • Delete_Records
  • Create_Field
  • Create_Notes
  • Update_Notes
  • Delete_Notes
  • Update_Users
  • Update_User

Only use plugins from developers you trust. Anthropic does not control which tools developers make available and cannot verify that they will work as intended or that they won’t change.

View all plugins

HubSpot

Auto-connect

CRM context for every answer, insight, and action

Add HubSpot in Claude (opens in new tab)

Shopify

Build, manage, and analyze your Shopify store

Add Shopify in Claude (opens in new tab)

monday.com

Auto-connect

monday.com project management & CRM for projects, tasks, portfolios, boards, workflows, milestones, dependencies, forms, dashboards, cross-project portfolio status, and critical paths.

Add monday.com in Claude (opens in new tab)

Small Business

Pre-built small business workflows to help you run and grow your business. Supports a majority of the tools you already use. You approve every step that touches money or customers. Install and then ask Claude to help you get onboarded.

Add Small Business in Claude (opens in new tab)

Retiring January 2027. Send QuickBooks invoices, estimates, payment links; get reports, bills, customers, leads, payroll, benchmarks and loans. Move to Intuit QuickBooks to keep working in Claude.

Add [Retiring] Intuit QuickBooks in Claude (opens in new tab)

Apollo.io

Auto-connect

Find leads by hiring and funding signals, enrich contacts, and manage outreach sequences

Add Apollo.io in Claude (opens in new tab)