Zoho Desk

Zoho Desk MCP for Customer Support Automation

Add to Claude
(opens in new tab)

Automate Zoho Desk customer support workflows with MCP tools for managing tickets, contacts, and knowledge base articles.

Tools

  • getAccount
  • getContact
  • createTicket
  • updateTicket
  • getTickets
  • getTicket
  • deleteTicket
  • getTicketsByContact
  • getTicketsMetrics
  • markTicketAsRead
  • getTicketHistory
  • sendReply
  • getThreads
  • getThread
  • getTicketConversations
  • createTicketComment
  • updateTicketComment
  • getTicketComments
  • getTicketComment
  • deleteTicketComment
  • searchTickets
  • searchContacts
  • searchAccounts
  • createTask

Only use plugins from developers you trust. Anthropic does not control which tools developers make available and cannot verify that they will work as intended or that they won’t change.

View all plugins

HubSpot

Auto-connect

CRM context for every answer, insight, and action

By HubSpot

Add HubSpot in Claude (opens in new tab)

monday.com

Auto-connect

monday.com project management & CRM for projects, tasks, portfolios, boards, workflows, milestones, dependencies, forms, dashboards, cross-project portfolio status, and critical paths.

By monday.com

Add monday.com in Claude (opens in new tab)

Atlassian

Auto-connect

Search, read and update Jira, Confluence, Bitbucket, Loom and other Atlassian apps with your existing Atlassian permissions.

By Atlassian

Add Atlassian in Claude (opens in new tab)

Shopify

Build, manage, and analyze your Shopify store

By Shopify

Add Shopify in Claude (opens in new tab)

Linear

Auto-connect

Manage issues, projects & team workflows in Linear

By Linear (Linear Orbit, Inc.)

Add Linear in Claude (opens in new tab)

Asana

Auto-connect

Connect to Asana to coordinate tasks, projects, and goals

By Asana

Add Asana in Claude (opens in new tab)