Zoho Projects

Zoho Projects MCP for Task & Project Automation

Add to Claude
(opens in new tab)

Control Zoho Projects data and task operations through MCP tools.

Tools

  • getAllPortals
  • getPortalDetails
  • getAllProjects
  • getProjectDetails
  • createProject
  • updateProject
  • trashProject
  • restoreProject
  • getTaskListsByPortal
  • getAllProjectTaskLists
  • getTaskListDetails
  • createTaskList
  • createDefaultTasklist
  • updateTaskList
  • getTasksByPortal
  • getTasksByProject
  • getTaskDetails
  • createTask
  • updateTask
  • getPhases
  • getProjectPhases
  • getPhaseDetail
  • createPhase
  • updatePhase

Only use plugins from developers you trust. Anthropic does not control which tools developers make available and cannot verify that they will work as intended or that they won’t change.

View all plugins

Atlassian

Auto-connect

Search, read and update Jira, Confluence, Bitbucket, Loom and other Atlassian apps with your existing Atlassian permissions.

By Atlassian

Add Atlassian in Claude (opens in new tab)

HubSpot

Auto-connect

CRM context for every answer, insight, and action

By HubSpot

Add HubSpot in Claude (opens in new tab)

Linear

Auto-connect

Manage issues, projects & team workflows in Linear

By Linear (Linear Orbit, Inc.)

Add Linear in Claude (opens in new tab)

Asana

Auto-connect

Connect to Asana to coordinate tasks, projects, and goals

By Asana

Add Asana in Claude (opens in new tab)

ClickUp

Auto-connect

Project management & collaboration for teams & agents

By ClickUp

Add ClickUp in Claude (opens in new tab)

monday.com

Auto-connect

monday.com project management & CRM for projects, tasks, portfolios, boards, workflows, milestones, dependencies, forms, dashboards, cross-project portfolio status, and critical paths.

By monday.com

Add monday.com in Claude (opens in new tab)