Zoho Show

Create, edit and manage presentation decks

Add to Claude
(opens in new tab)

Connect to Zoho Show to build presentations just by describing what you need. Your deck comes together with slides, text, shapes, themes, and layouts - all without leaving the chat. Restructure existing decks, refine individual slides, and turn rough outlines into polished, shareable presentations.

Tools

  • createPresentation
  • createSdkPresentationAnchoringAlign
  • createSdkPresentationAnchoringDistribute
  • createSdkPresentationAnchoringFeasibility
  • createSdkPresentationAnchoringSnap
  • createSdkPresentationAnchoringStatus
  • createSdkPresentationDataBatchUpdate
  • createSdkPresentationDataUpdate
  • createSdkPresentationDataValidate
  • createSdkPresentationSlideAudio
  • createSdkPresentationSlidePicture
  • createSdkPresentationSlideStructuredChart
  • createSdkPresentationSlideStructuredFlowchart
  • createSdkPresentationSlideStructuredTable
  • createSdkPresentationSlideTableDeletecolumns
  • createSdkPresentationSlideTableDeleterows
  • createSdkPresentationSlideTableEditcelltext
  • createSdkPresentationSlideTableInsertcolumns
  • createSdkPresentationSlideTableInsertrows
  • createSdkPresentationSlideTableMergecells
  • createSdkPresentationSlideTableSetcelltext
  • createSdkPresentationSlideTableUnmergecells
  • createSdkPresentationSlideTextEdit
  • createSdkPresentationSlideTextStyle

Only use plugins from developers you trust. Anthropic does not control which tools developers make available and cannot verify that they will work as intended or that they won’t change.

View all plugins

Adobe

Design, combine, and edit with Adobe pro tools

Add Adobe in Claude (opens in new tab)

Small Business

Pre-built small business workflows to help you run and grow your business. Supports a majority of the tools you already use. You approve every step that touches money or customers. Install and then ask Claude to help you get onboarded.

Add Small Business in Claude (opens in new tab)

Miro

Access and create new content on Miro boards

Add Miro in Claude (opens in new tab)

Google Drive

Search, read, and upload files instantly

Add Google Drive in Claude (opens in new tab)

Microsoft 365

Access SharePoint, OneDrive, Outlook, and Teams directly in Claude

Add Microsoft 365 in Claude (opens in new tab)

Canva

Auto-connect

Search, create, autofill, and export Canva designs

Add Canva in Claude (opens in new tab)