Zoho Analytics Cloud

Zoho Analytics MCP Server lets AI assistants query and analyze business data using natural language.

Add to Claude
(opens in new tab)

The Zoho Analytics MCP connector enables AI assistants to interact with business data and analytics using natural language.

It can access reports, dashboards, tables, and data across connected data sources.

With the required permissions, it can query, analyze, and manage data and analytics resources.

Tools

  • ZohoMCP_executeTool
  • ZohoMCP_getFeatures
  • ZohoMCP_getSchema
  • ZohoMCP_listTools

Only use plugins from developers you trust. Anthropic does not control which tools developers make available and cannot verify that they will work as intended or that they won’t change.

View all plugins

Notion

Auto-connect

Connect your Notion workspace to search, update, and power workflows across tools

Add Notion in Claude (opens in new tab)

Small Business

Pre-built small business workflows to help you run and grow your business. Supports a majority of the tools you already use. You approve every step that touches money or customers. Install and then ask Claude to help you get onboarded.

Add Small Business in Claude (opens in new tab)

Wispr Flow

Auto-connect

Your meetings, notes, and tasks from Wispr Flow — now native context for Claude.

Add Wispr Flow in Claude (opens in new tab)

Atlassian

Auto-connect

Search, read and update Jira, Confluence, Bitbucket, Loom and other Atlassian apps with your existing Atlassian permissions.

Add Atlassian in Claude (opens in new tab)

Supabase

Auto-connect

Manage databases, authentication, and storage

Add Supabase in Claude (opens in new tab)

HubSpot

Auto-connect

CRM context for every answer, insight, and action

Add HubSpot in Claude (opens in new tab)