Zoho Billing

Zoho Billing MCP Server lets AI assistants access and manage billing and subscription data using natural language.

Add to Claude
(opens in new tab)

The Zoho Billing MCP connector enables AI assistants to interact with billing and subscription data using natural language.

It can manage customers, subscriptions, invoices, payments, plans, and related billing records.

With the required permissions, it can create, update, and manage billing operations and records.

Tools

  • ZohoMCP_executeTool
  • ZohoMCP_getFeatures
  • ZohoMCP_getSchema
  • ZohoMCP_listTools

Only use plugins from developers you trust. Anthropic does not control which tools developers make available and cannot verify that they will work as intended or that they won’t change.

View all plugins

Wispr Flow

Auto-connect

Your meetings, notes, and tasks from Wispr Flow — now native context for Claude.

Add Wispr Flow in Claude (opens in new tab)

Notion

Auto-connect

Connect your Notion workspace to search, update, and power workflows across tools

Add Notion in Claude (opens in new tab)

Atlassian

Auto-connect

Search, read and update Jira, Confluence, Bitbucket, Loom and other Atlassian apps with your existing Atlassian permissions.

Add Atlassian in Claude (opens in new tab)

Shopify

Build, manage, and analyze your Shopify store

Add Shopify in Claude (opens in new tab)

HubSpot

Auto-connect

CRM context for every answer, insight, and action

Add HubSpot in Claude (opens in new tab)

Linear

Auto-connect

Manage issues, projects & team workflows in Linear

Add Linear in Claude (opens in new tab)