Zoho CRM

Connect Claude to Zoho CRM, the cloud sales and customer platform. Query, create, update, and delete records, customize modules and fields, and manage workflow rules in plain language

Add to Claude
(opens in new tab)

Zoho CRM is a cloud-based platform that brings sales, marketing, and customer service together. Teams use it to manage leads, contacts, accounts, and deals, follow structured sales processes with Blueprint, automate follow-ups with workflows and Cadences, and get AI insights from Zia.

The Zoho CRM connector gives Claude secure access to your CRM, so you can read, update, and configure it through

conversation instead of navigating screens and menus.

Capabilities

Insights: Query standard and custom modules with COQL, with filtering, sorting, grouping, and pagination. Explore modules and field schemas.

Record management: Create, read, update, and delete records in any module. Run bulk operations and work with related records,

such as the contacts and deals under an account.

Customization: Create custom modules and fields, adjust field properties such as label and required status, and manage page

layouts, including activating or deactivating them.

Workflow automation: Create, update, and list workflow rules, reorder their sequence, manage task actions, and review workflow

configuration.

Ideal for

Sales teams who want faster lookups and cleaner data, sales operations teams running bulk updates, and CRM admins and

developers configuring modules, fields, layouts, and automation.

Benefits

Spend less time on manual searching, data entry, and repetitive edits. Keep data accurate and consistent at scale. Set up and administer your CRM faster, without switching between tools.

Security and access

Sign-in uses OAuth, and every action follows your Zoho CRM role and permissions, so Claude can only do what your account allows. Calls count toward your Zoho CRM API credits.

Tools

  • ZohoMCP_executeTool
  • ZohoMCP_getFeatures
  • ZohoMCP_getSchema
  • ZohoMCP_listTools

Only use plugins from developers you trust. Anthropic does not control which tools developers make available and cannot verify that they will work as intended or that they won’t change.

View all plugins

Notion

Auto-connect

Connect your Notion workspace to search, update, and power workflows across tools

By Notion

Add Notion in Claude (opens in new tab)

HubSpot

Auto-connect

CRM context for every answer, insight, and action

By HubSpot

Add HubSpot in Claude (opens in new tab)

Wispr Flow

Auto-connect

Your meetings, notes, and tasks from Wispr Flow — now native context for Claude.

By Wispr Flow

Add Wispr Flow in Claude (opens in new tab)

Google Cloud BigQuery

BigQuery: Advanced analytical insights for agents

By Google

Add Google Cloud BigQuery in Claude (opens in new tab)

Atlassian

Auto-connect

Search, read and update Jira, Confluence, Bitbucket, Loom and other Atlassian apps with your existing Atlassian permissions.

By Atlassian

Add Atlassian in Claude (opens in new tab)

Supabase

Auto-connect

Manage databases, authentication, and storage

By Supabase

Add Supabase in Claude (opens in new tab)