Zoho Desk

Zoho Desk MCP Server lets AI assistants access and manage customer support data using natural language.

Add to Claude
(opens in new tab)

The Zoho Desk MCP connector enables AI assistants to interact with customer support data using natural language.

It can retrieve and manage tickets, contacts, accounts, and support activities.

With the required permissions, it can create, update, assign, and manage support tickets and related records.

Tools

  • ZohoMCP_executeTool
  • ZohoMCP_getFeatures
  • ZohoMCP_getSchema
  • ZohoMCP_listTools

Only use plugins from developers you trust. Anthropic does not control which tools developers make available and cannot verify that they will work as intended or that they won’t change.

View all plugins

ClickUp

Auto-connect

Project management & collaboration for teams & agents

By ClickUp

Add ClickUp in Claude (opens in new tab)

Wispr Flow

Auto-connect

Your meetings, notes, and tasks from Wispr Flow — now native context for Claude.

By Wispr Flow

Add Wispr Flow in Claude (opens in new tab)

Gmail

Draft replies, summarize threads, & search your inbox

By Google

Add Gmail in Claude (opens in new tab)

Microsoft 365

Access SharePoint, OneDrive, Outlook, and Teams directly in Claude

By Anthropic

Add Microsoft 365 in Claude (opens in new tab)

Slack

Auto-connect

Send messages, create canvases, and fetch Slack data

By Slack

Add Slack in Claude (opens in new tab)

Notion

Auto-connect

Connect your Notion workspace to search, update, and power workflows across tools

By Notion

Add Notion in Claude (opens in new tab)