Zoho Invoice

Zoho Invoice MCP Server lets AI assistants manage invoices, payments, and billing data using natural language.

Add to Claude
(opens in new tab)

The Zoho Invoice MCP connector enables AI assistants to manage invoicing and payment data using natural language.

It can create, retrieve, update, and manage invoices, customers, estimates, expenses, and payments.

With the required permissions, it can automate invoicing and related financial operations.

Tools

  • ZohoMCP_executeTool
  • ZohoMCP_getFeatures
  • ZohoMCP_getSchema
  • ZohoMCP_listTools

Only use plugins from developers you trust. Anthropic does not control which tools developers make available and cannot verify that they will work as intended or that they won’t change.

View all plugins

Wispr Flow

Auto-connect

Your meetings, notes, and tasks from Wispr Flow — now native context for Claude.

Add Wispr Flow in Claude (opens in new tab)

Notion

Auto-connect

Connect your Notion workspace to search, update, and power workflows across tools

Add Notion in Claude (opens in new tab)

Atlassian

Auto-connect

Search, read and update Jira, Confluence, Bitbucket, Loom and other Atlassian apps with your existing Atlassian permissions.

Add Atlassian in Claude (opens in new tab)

HubSpot

Auto-connect

CRM context for every answer, insight, and action

Add HubSpot in Claude (opens in new tab)

Linear

Auto-connect

Manage issues, projects & team workflows in Linear

Add Linear in Claude (opens in new tab)

Granola

Auto-connect

The AI notepad for meetings, now in Claude. Ask about your notes, transcripts and meeting context.

Add Granola in Claude (opens in new tab)