Zoho Mail

Zoho Mail MCP Server lets AI assistants access and manage emails using natural language.

Add to Claude
(opens in new tab)

The Zoho Mail MCP connector enables AI assistants to interact with email and mailbox data using natural language.

It can search, read, organize, and manage emails, folders, contacts, and related mail activities.

With the required permissions, it can also send and manage emails on behalf of users.

Tools

  • ZohoMCP_executeTool
  • ZohoMCP_getFeatures
  • ZohoMCP_getSchema
  • ZohoMCP_listTools

Only use plugins from developers you trust. Anthropic does not control which tools developers make available and cannot verify that they will work as intended or that they won’t change.

View all plugins

ClickUp

Auto-connect

Project management & collaboration for teams & agents

Add ClickUp in Claude (opens in new tab)

Small Business

Pre-built small business workflows to help you run and grow your business. Supports a majority of the tools you already use. You approve every step that touches money or customers. Install and then ask Claude to help you get onboarded.

Add Small Business in Claude (opens in new tab)

Wispr Flow

Auto-connect

Your meetings, notes, and tasks from Wispr Flow — now native context for Claude.

Add Wispr Flow in Claude (opens in new tab)

Gmail

Draft replies, summarize threads, & search your inbox

Add Gmail in Claude (opens in new tab)

Microsoft 365

Access SharePoint, OneDrive, Outlook, and Teams directly in Claude

Add Microsoft 365 in Claude (opens in new tab)

Slack

Auto-connect

Send messages, create canvases, and fetch Slack data

Add Slack in Claude (opens in new tab)