Zoho PageSense

Zoho PageSense MCP Server lets AI assistants analyze and optimize website experiences using natural language.

Add to Claude
(opens in new tab)

The Zoho PageSense MCP connector enables AI assistants to analyze and optimize website visitor behavior using natural language.

It can access insights from experiments, heatmaps, funnels, polls, and visitor analytics.

With the required permissions, it can manage experiments and personalization workflows to improve website engagement and conversions.

Tools

  • ZohoMCP_executeTool
  • ZohoMCP_getFeatures
  • ZohoMCP_getSchema
  • ZohoMCP_listTools

Only use plugins from developers you trust. Anthropic does not control which tools developers make available and cannot verify that they will work as intended or that they won’t change.

View all plugins

Notion

Auto-connect

Connect your Notion workspace to search, update, and power workflows across tools

By Notion

Add Notion in Claude (opens in new tab)

Wispr Flow

Auto-connect

Your meetings, notes, and tasks from Wispr Flow — now native context for Claude.

By Wispr Flow

Add Wispr Flow in Claude (opens in new tab)

Google Cloud BigQuery

BigQuery: Advanced analytical insights for agents

By Google

Add Google Cloud BigQuery in Claude (opens in new tab)

Atlassian

Auto-connect

Search, read and update Jira, Confluence, Bitbucket, Loom and other Atlassian apps with your existing Atlassian permissions.

By Atlassian

Add Atlassian in Claude (opens in new tab)

Supabase

Auto-connect

Manage databases, authentication, and storage

By Supabase

Add Supabase in Claude (opens in new tab)

HubSpot

Auto-connect

CRM context for every answer, insight, and action

By HubSpot

Add HubSpot in Claude (opens in new tab)