Zoho Payroll

Zoho Payroll MCP Server lets AI assistants manage payroll operations and employee compensation using natural language.

Add to Claude
(opens in new tab)

The Zoho Payroll MCP connector enables AI assistants to manage payroll processing and employee compensation using natural language.

It can create, run, track, and manage pay runs, employees, salary components, payslips, and reimbursements.

With the required permissions, it can automate payroll workflows and monitor payment and compliance status.

Tools

  • ZohoMCP_executeTool
  • ZohoMCP_getFeatures
  • ZohoMCP_getSchema
  • ZohoMCP_listTools

Only use plugins from developers you trust. Anthropic does not control which tools developers make available and cannot verify that they will work as intended or that they won’t change.

View all plugins

Wispr Flow

Auto-connect

Your meetings, notes, and tasks from Wispr Flow — now native context for Claude.

By Wispr Flow

Add Wispr Flow in Claude (opens in new tab)

Notion

Auto-connect

Connect your Notion workspace to search, update, and power workflows across tools

By Notion

Add Notion in Claude (opens in new tab)

Atlassian

Auto-connect

Search, read and update Jira, Confluence, Bitbucket, Loom and other Atlassian apps with your existing Atlassian permissions.

By Atlassian

Add Atlassian in Claude (opens in new tab)

HubSpot

Auto-connect

CRM context for every answer, insight, and action

By HubSpot

Add HubSpot in Claude (opens in new tab)

Linear

Auto-connect

Manage issues, projects & team workflows in Linear

By Linear (Linear Orbit, Inc.)

Add Linear in Claude (opens in new tab)

Granola

Auto-connect

The AI notepad for meetings, now in Claude. Ask about your notes, transcripts and meeting context.

By Granola

Add Granola in Claude (opens in new tab)