Zoho People

Zoho People MCP Server lets AI assistants access and manage employee and HR data using natural language.

Add to Claude
(opens in new tab)

The Zoho People MCP connector enables AI assistants to interact with employee and HR data using natural language.

It can manage employee records, attendance, leave, timesheets, and HR-related information.

With the required permissions, it can create, update, and manage employee and HR records.

Tools

  • ZohoMCP_executeTool
  • ZohoMCP_getFeatures
  • ZohoMCP_getSchema
  • ZohoMCP_listTools

Only use plugins from developers you trust. Anthropic does not control which tools developers make available and cannot verify that they will work as intended or that they won’t change.

View all plugins

Wispr Flow

Auto-connect

Your meetings, notes, and tasks from Wispr Flow — now native context for Claude.

Add Wispr Flow in Claude (opens in new tab)

Notion

Auto-connect

Connect your Notion workspace to search, update, and power workflows across tools

Add Notion in Claude (opens in new tab)

Atlassian

Auto-connect

Search, read and update Jira, Confluence, Bitbucket, Loom and other Atlassian apps with your existing Atlassian permissions.

Add Atlassian in Claude (opens in new tab)

HubSpot

Auto-connect

CRM context for every answer, insight, and action

Add HubSpot in Claude (opens in new tab)

Linear

Auto-connect

Manage issues, projects & team workflows in Linear

Add Linear in Claude (opens in new tab)

Granola

Auto-connect

The AI notepad for meetings, now in Claude. Ask about your notes, transcripts and meeting context.

Add Granola in Claude (opens in new tab)