Zoho Projects

Control Zoho Projects data and task operations through MCP tools.

Add to Claude
(opens in new tab)

The Zoho Projects MCP connector enables AI assistants to interact with projects, tasks, milestones, and timesheets using natural language.

It can retrieve project data, track progress, identify tasks and milestones, and access time-tracking information.

With the required permissions, it can also create, update, assign, and manage projects, tasks, milestones, and time entries.

Tools

  • ZohoMCP_executeTool
  • ZohoMCP_getFeatures
  • ZohoMCP_getSchema
  • ZohoMCP_listTools

Only use plugins from developers you trust. Anthropic does not control which tools developers make available and cannot verify that they will work as intended or that they won’t change.

View all plugins

Wispr Flow

Auto-connect

Your meetings, notes, and tasks from Wispr Flow — now native context for Claude.

By Wispr Flow

Add Wispr Flow in Claude (opens in new tab)

Notion

Auto-connect

Connect your Notion workspace to search, update, and power workflows across tools

By Notion

Add Notion in Claude (opens in new tab)

Atlassian

Auto-connect

Search, read and update Jira, Confluence, Bitbucket, Loom and other Atlassian apps with your existing Atlassian permissions.

By Atlassian

Add Atlassian in Claude (opens in new tab)

HubSpot

Auto-connect

CRM context for every answer, insight, and action

By HubSpot

Add HubSpot in Claude (opens in new tab)

Linear

Auto-connect

Manage issues, projects & team workflows in Linear

By Linear (Linear Orbit, Inc.)

Add Linear in Claude (opens in new tab)

Granola

Auto-connect

The AI notepad for meetings, now in Claude. Ask about your notes, transcripts and meeting context.

By Granola

Add Granola in Claude (opens in new tab)