Zoho Sign

Zoho Sign MCP Server lets AI assistants manage document signing workflows using natural language.

Add to Claude
(opens in new tab)

The Zoho Sign MCP connector enables AI assistants to manage electronic signatures and document signing workflows using natural language.

It can create, send, track, and manage signature requests, documents, and templates.

With the required permissions, it can automate signing workflows and monitor document status.

Tools

  • ZohoMCP_executeTool
  • ZohoMCP_getFeatures
  • ZohoMCP_getSchema
  • ZohoMCP_listTools

Only use plugins from developers you trust. Anthropic does not control which tools developers make available and cannot verify that they will work as intended or that they won’t change.

View all plugins

HubSpot

Auto-connect

CRM context for every answer, insight, and action

By HubSpot

Add HubSpot in Claude (opens in new tab)

Wispr Flow

Auto-connect

Your meetings, notes, and tasks from Wispr Flow — now native context for Claude.

By Wispr Flow

Add Wispr Flow in Claude (opens in new tab)

Notion

Auto-connect

Connect your Notion workspace to search, update, and power workflows across tools

By Notion

Add Notion in Claude (opens in new tab)

Atlassian

Auto-connect

Search, read and update Jira, Confluence, Bitbucket, Loom and other Atlassian apps with your existing Atlassian permissions.

By Atlassian

Add Atlassian in Claude (opens in new tab)

Linear

Auto-connect

Manage issues, projects & team workflows in Linear

By Linear (Linear Orbit, Inc.)

Add Linear in Claude (opens in new tab)

Granola

Auto-connect

The AI notepad for meetings, now in Claude. Ask about your notes, transcripts and meeting context.

By Granola

Add Granola in Claude (opens in new tab)