Zoho Solo

Zoho Solo MCP Server lets AI assistants manage day-to-day business operations using natural language.

Add to Claude
(opens in new tab)

The Zoho Solo MCP connector enables AI assistants to manage day-to-day business operations using natural language.

It can work with contacts, tasks, events, expenses, invoices, payments, and other business data.

With the required permissions, it can create, update, and manage business records and activities.

Tools

  • ZohoMCP_executeTool
  • ZohoMCP_getFeatures
  • ZohoMCP_getSchema
  • ZohoMCP_listTools

Only use plugins from developers you trust. Anthropic does not control which tools developers make available and cannot verify that they will work as intended or that they won’t change.

View all plugins

Wispr Flow

Auto-connect

Your meetings, notes, and tasks from Wispr Flow — now native context for Claude.

By Wispr Flow

Add Wispr Flow in Claude (opens in new tab)

Notion

Auto-connect

Connect your Notion workspace to search, update, and power workflows across tools

By Notion

Add Notion in Claude (opens in new tab)

Atlassian

Auto-connect

Search, read and update Jira, Confluence, Bitbucket, Loom and other Atlassian apps with your existing Atlassian permissions.

By Atlassian

Add Atlassian in Claude (opens in new tab)

HubSpot

Auto-connect

CRM context for every answer, insight, and action

By HubSpot

Add HubSpot in Claude (opens in new tab)

Linear

Auto-connect

Manage issues, projects & team workflows in Linear

By Linear (Linear Orbit, Inc.)

Add Linear in Claude (opens in new tab)

Granola

Auto-connect

The AI notepad for meetings, now in Claude. Ask about your notes, transcripts and meeting context.

By Granola

Add Granola in Claude (opens in new tab)