Zoho Sprints

Zoho Sprints MCP Server lets AI assistants manage agile projects, sprints, and work items using natural language.

Add to Claude
(opens in new tab)

The Zoho Sprints MCP connector enables AI assistants to manage agile projects, sprints, and development workflows using natural language.

It can work with projects, sprints, work items, users, and related project data.

With the required permissions, it can create, update, and manage sprints, work items, and project activities.

Tools

  • ZohoMCP_executeTool
  • ZohoMCP_getFeatures
  • ZohoMCP_getSchema
  • ZohoMCP_listTools

Only use plugins from developers you trust. Anthropic does not control which tools developers make available and cannot verify that they will work as intended or that they won’t change.

View all plugins

Atlassian

Auto-connect

Search, read and update Jira, Confluence, Bitbucket, Loom and other Atlassian apps with your existing Atlassian permissions.

Add Atlassian in Claude (opens in new tab)

Linear

Auto-connect

Manage issues, projects & team workflows in Linear

Add Linear in Claude (opens in new tab)

Wispr Flow

Auto-connect

Your meetings, notes, and tasks from Wispr Flow — now native context for Claude.

Add Wispr Flow in Claude (opens in new tab)

Notion

Auto-connect

Connect your Notion workspace to search, update, and power workflows across tools

Add Notion in Claude (opens in new tab)

Superpowers

Core skills library for Claude Code: TDD, debugging, collaboration patterns, and proven techniques

Add Superpowers in Claude (opens in new tab)

Supabase

Auto-connect

Manage databases, authentication, and storage

Add Supabase in Claude (opens in new tab)