Zoho WorkDrive

Zoho WorkDrive MCP Server lets AI assistants manage files and folders using natural language.

Add to Claude
(opens in new tab)

The Zoho WorkDrive MCP connector enables AI assistants to manage files and folders using natural language.

It can search, access, organize, upload, and manage files and folders across WorkDrive.

With the required permissions, it can create, update, move, and share files and folders.

Tools

  • ZohoMCP_executeTool
  • ZohoMCP_getFeatures
  • ZohoMCP_getSchema
  • ZohoMCP_listTools

Only use plugins from developers you trust. Anthropic does not control which tools developers make available and cannot verify that they will work as intended or that they won’t change.

View all plugins

Wispr Flow

Auto-connect

Your meetings, notes, and tasks from Wispr Flow — now native context for Claude.

Add Wispr Flow in Claude (opens in new tab)

Notion

Auto-connect

Connect your Notion workspace to search, update, and power workflows across tools

Add Notion in Claude (opens in new tab)

Atlassian

Auto-connect

Search, read and update Jira, Confluence, Bitbucket, Loom and other Atlassian apps with your existing Atlassian permissions.

Add Atlassian in Claude (opens in new tab)

HubSpot

Auto-connect

CRM context for every answer, insight, and action

Add HubSpot in Claude (opens in new tab)

Linear

Auto-connect

Manage issues, projects & team workflows in Linear

Add Linear in Claude (opens in new tab)

Granola

Auto-connect

The AI notepad for meetings, now in Claude. Ask about your notes, transcripts and meeting context.

Add Granola in Claude (opens in new tab)