Zomato

Fast & easy online food ordering and delivery service

Add to Claude
(opens in new tab)

The Zomato MCP server brings India's largest food ordering experience directly into Claude. Discover restaurants near you based on your taste, browse menus with up-to-date pricing and ratings, and build your cart in seconds. Place orders, track deliveries in real time, and pay securely with QR codes, all in one conversation. From craving to doorstep, every step of the ordering journey is collapsed into a single AI-powered workflow.

Tools

  • create_cart
  • checkout_cart
  • get_saved_addresses_for_user
  • get_restaurant_menu_by_categories
  • get_menu_items_listing
  • get_order_history
  • get_order_tracking_info
  • get_cart_offers
  • get_restaurants_for_keyword
  • bind_user_number
  • bind_user_number_verify_code

Only use plugins from developers you trust. Anthropic does not control which tools developers make available and cannot verify that they will work as intended or that they won’t change.

View all plugins

Uber Eats

Explore restaurants and dishes

By Uber

Add Uber Eats in Claude (opens in new tab)

Order by Cash App

Discover local food spots and order with a conversation

By Block, Inc.

Add Order by Cash App in Claude (opens in new tab)

Domino's India

Discover, customise, and order your favourite Domino's meals—all without leaving the conversation.

By Jubilant Foodworks Limited

Add Domino's India in Claude (opens in new tab)

Instacart

Groceries and more delivered as fast as 30 minutes

By Instacart

Add Instacart in Claude (opens in new tab)

Function Health

Lab test insights, health answers, nutrition plans

By Function

Add Function Health in Claude (opens in new tab)

Resy

Find and book restaurants instantly

By Resy

Add Resy in Claude (opens in new tab)