Zoom Canvas

Create, organize, and share files effortlessly

Add to Claude
(opens in new tab)

Connect Zoom Canvas to Claude to create, find, edit, and share documents without leaving your conversation. Turn ideas into drafts, refine content based on comments, and preview updates right in the chat. Claude can also manage data tables, organize files and pages, add collaborators, adjust sharing permissions, and transfer ownership. From updating project plans to sharing team content, just describe what you need and keep work moving.

Tools

  • canvas_add_file_collaborators
  • canvas_create_file
  • canvas_data_table_create_column
  • canvas_data_table_create_data_table
  • canvas_data_table_create_rows
  • canvas_data_table_delete_column
  • canvas_data_table_delete_rows
  • canvas_data_table_list_columns
  • canvas_data_table_list_data_tables
  • canvas_data_table_query_rows
  • canvas_data_table_update_column
  • canvas_data_table_update_metadata
  • canvas_data_table_update_rows
  • canvas_delete_block
  • canvas_delete_file
  • canvas_file_search
  • canvas_get_file_general_access_setting
  • canvas_get_file_metadata
  • canvas_get_spec
  • canvas_insert_block
  • canvas_list_all_file_children
  • canvas_list_file_collaborators
  • canvas_modify_file_collaborator_role
  • canvas_modify_file_general_access_setting

Only use plugins from developers you trust. Anthropic does not control which tools developers make available and cannot verify that they will work as intended or that they won’t change.

View all plugins

Wispr Flow

Auto-connect

Your meetings, notes, and tasks from Wispr Flow — now native context for Claude.

By Wispr Flow

Add Wispr Flow in Claude (opens in new tab)

Notion

Auto-connect

Connect your Notion workspace to search, update, and power workflows across tools

By Notion

Add Notion in Claude (opens in new tab)

Atlassian

Auto-connect

Search, read and update Jira, Confluence, Bitbucket, Loom and other Atlassian apps with your existing Atlassian permissions.

By Atlassian

Add Atlassian in Claude (opens in new tab)

HubSpot

Auto-connect

CRM context for every answer, insight, and action

By HubSpot

Add HubSpot in Claude (opens in new tab)

Linear

Auto-connect

Manage issues, projects & team workflows in Linear

By Linear (Linear Orbit, Inc.)

Add Linear in Claude (opens in new tab)

Granola

Auto-connect

The AI notepad for meetings, now in Claude. Ask about your notes, transcripts and meeting context.

By Granola

Add Granola in Claude (opens in new tab)