Zoom for Claude

Search, recap, and act on your Zoom meetings

Add to Claude
(opens in new tab)

The Zoom for Claude connector allows users to search their Zoom meetings using natural language, retrieve meeting assets such as AI summaries, docs, recordings, and whiteboards, and access recording-specific resources including transcripts, summaries, next steps, and playback links. Users can ask questions to quickly locate the exact moment a topic was discussed in a meeting recording, generate agendas, capture notes, identify action items, and follow up using the transcript, summary, and shared materials.

Tools

  • search_meetings
  • recordings_list
  • get_meeting_assets
  • get_recording_resource
  • create_new_file_with_markdown
  • get_file_content
  • hub_create_file_from_content
  • hub_get_file_content
  • search
  • my_notes_get_note_content
  • search_describe_capabilities
  • ask
  • meeting_create
  • meeting_update
  • capabilities_invoke_read
  • capabilities_invoke_write
  • capabilities_describe
  • capabilities_discover
  • meeting_delete
  • canvas_add_file_collaborators
  • canvas_list_file_collaborators
  • canvas_modify_file_collaborator_role
  • canvas_remove_file_collaborator
  • in_meeting_control

Only use plugins from developers you trust. Anthropic does not control which tools developers make available and cannot verify that they will work as intended or that they won’t change.

View all plugins

Notion

Auto-connect

Connect your Notion workspace to search, update, and power workflows across tools

By Notion

Add Notion in Claude (opens in new tab)

Google Drive

Search, read, and upload files instantly

By Google

Add Google Drive in Claude (opens in new tab)

Microsoft 365

Access SharePoint, OneDrive, Outlook, and Teams directly in Claude

By Anthropic

Add Microsoft 365 in Claude (opens in new tab)

Slack

Auto-connect

Send messages, create canvases, and fetch Slack data

By Slack

Add Slack in Claude (opens in new tab)

Atlassian

Auto-connect

Search, read and update Jira, Confluence, Bitbucket, Loom and other Atlassian apps with your existing Atlassian permissions.

By Atlassian

Add Atlassian in Claude (opens in new tab)

Linear

Auto-connect

Manage issues, projects & team workflows in Linear

By Linear (Linear Orbit, Inc.)

Add Linear in Claude (opens in new tab)