Zoom Plugin

Claude plugin for planning, building, and debugging Zoom integrations across REST APIs, SDKs, webhooks, bots, and MCP...

  • Install in
  • Installs 3,246

Claude plugin for planning, building, and debugging Zoom integrations across REST APIs, SDKs, webhooks, bots, and MCP workflows.

View all plugins

Google Drive

Search, read, and upload files instantly

Add Google Drive in Claude (opens in new tab)

Gmail

Draft replies, summarize threads, & search your inbox

Add Gmail in Claude (opens in new tab)

Google Calendar

Manage your schedule and coordinate meetings effortlessly

Add Google Calendar in Claude (opens in new tab)

Microsoft 365

Access SharePoint, OneDrive, Outlook, and Teams directly in Claude

Add Microsoft 365 in Claude (opens in new tab)

Canva

Auto-connect

Search, create, autofill, and export Canva designs

Add Canva in Claude (opens in new tab)

Slack

Auto-connect

Send messages, create canvases, and fetch Slack data

Add Slack in Claude (opens in new tab)