Zoom Whiteboard for Claude

Create and manage AI-powered whiteboards in Zoom directly from Claude.

Add to Claude
(opens in new tab)

Bring Zoom's whiteboard collaboration into your Claude conversations. Use your conversational context to create whiteboards, generate them from Mermaid scripts, and list or retrieve existing whiteboards on demand. Streamline your workflow by turning Claude's insights and diagrams into visual whiteboards in Zoom, keeping your team aligned and productive.

Tools

  • add_collaborators_for_a_whiteboard
  • create_a_whiteboard
  • create_a_whiteboard_by_script
  • create_a_whiteboard_for_brainstorming
  • create_a_whiteboard_for_meeting_summary
  • create_a_whiteboard_for_strategy_analysis
  • delete_a_whiteboard
  • delete_a_whiteboard_collaborator
  • get_a_whiteboard
  • get_collaborators_of_a_whiteboard
  • list_whiteboards
  • update_a_whiteboard_collaborator
  • update_a_whiteboard_metadata
  • whiteboard_content_delete
  • whiteboard_content_get
  • whiteboard_content_save

Only use plugins from developers you trust. Anthropic does not control which tools developers make available and cannot verify that they will work as intended or that they won’t change.

View all plugins

Wispr Flow

Auto-connect

Your meetings, notes, and tasks from Wispr Flow — now native context for Claude.

Add Wispr Flow in Claude (opens in new tab)

Notion

Auto-connect

Connect your Notion workspace to search, update, and power workflows across tools

Add Notion in Claude (opens in new tab)

Atlassian

Auto-connect

Search, read and update Jira, Confluence, Bitbucket, Loom and other Atlassian apps with your existing Atlassian permissions.

Add Atlassian in Claude (opens in new tab)

HubSpot

Auto-connect

CRM context for every answer, insight, and action

Add HubSpot in Claude (opens in new tab)

Linear

Auto-connect

Manage issues, projects & team workflows in Linear

Add Linear in Claude (opens in new tab)

Granola

Auto-connect

The AI notepad for meetings, now in Claude. Ask about your notes, transcripts and meeting context.

Add Granola in Claude (opens in new tab)