ZoomInfo

Search companies and contacts, enrich leads, find lookalikes, and get AI-ranked contact recommendations. Pre-built skills chain multiple ZoomInfo tools into complete B2B sales workflows.

Add to Claude
(opens in new tab)

GTM AI is the agent-native interface to ZoomInfo. Connect Claude to verified intelligence on 100M+ companies and 600M+ contacts, and run real go-to-market work from a single prompt. Claude works from ZoomInfo's resolved context graph, so answers are grounded in your live B2B reality, not generic guesses.

Claude orchestrates ZoomInfo's tools the way you would: search companies and contacts, enrich either with firmographics and verified contact details, find lookalikes with ML similarity matching, surface buyer intent and real-world business scoops, and get AI-ranked contact recommendations. Deep research tools go further, blending ZoomInfo data with your own CRM, conversation history and other high-value data sources.

Pre-built skills chain these tools into finished GTM jobs: research an account, map the buying committee, size your TAM, score accounts and leads, prep for a meeting, analyze a competitor or tech stack, and many more. Simply describe the outcome you want, and Claude picks the skill that fits best.

How to use: Describe the GTM outcome you want and Claude selects the right skill and tools. Try:

  • "Research Acme Corp and map the buying committee for a security deal."
  • "Build a list of VPs of Engineering at Series B startups in NYC with 50-200 employees."
  • "Find companies like Snowflake and rank the best-fit accounts."
  • "Enrich jane@acme.com with a verified title, phone, and company."
  • "Size the TAM for mid-market fintech in North America."
  • "Prep me for my call with Datadog's VP of Marketing this afternoon."

Requires a ZoomInfo account. Works in Claude Code and Claude Cowork, with no developer app to set up: connect to the hosted ZoomInfo MCP server and sign in through your browser.

Other plugins

Frontend Design

Frontend design skill for UI/UX implementation

Superpowers

Core skills library for Claude Code: TDD, debugging, collaboration patterns, and proven techniques

Code Review

Automated code review for pull requests using multiple specialized agents with confidence-based scoring

Context7

Upstash Context7 MCP server for up-to-date documentation lookup. Connects to Context7's hosted remote MCP server (https://mcp.context7.com/mcp) — no local Node.js or npx required — to pull version-specific documentation and code examples directly from source repositories into your LLM context. Authenticate with Context7 when prompted.

Code Simplifier

Agent that simplifies and refines code for clarity, consistency, and maintainability while preserving functionality

Playwright

Browser automation and end-to-end testing MCP server by Microsoft. Enables Claude to interact with web pages, take screenshots, fill forms, click elements, and perform automated browser testing workflows.