ZoomInfo

Find prospects. Research accounts. Enrich buyers with verified B2B data. Act on intent signals.

Add to Claude
(opens in new tab)

Bring ZoomInfo's verified B2B company and professional intelligence into every conversation. Search 100M+ companies and 500M+ professionals with natural language, track job changes and employment history. Run lead generation, build targeted prospect and account lists, and enrich contacts & companies with 300+ data points, including verified work emails, direct dials, firmographics, technographics, and org structure.

Go beyond static data. Surface buying intent signals, funding events, hiring trends, and executive-change scoops to know which accounts are in market right now. Run deep account and contact research that combines ZoomInfo's market data with your own CRM and conversation history, built for meeting prep, deal reviews, stakeholder mapping, and relationship intelligence. Find lookalikes of your best customers, get ML-ranked contact recommendations tuned to prospecting, deal acceleration, or renewal motions, and save any result set as an audience in ZoomInfo for activation.

From first touch to renewal, ZoomInfo grounds your AI workflows in the GTM intelligence layer revenue teams already trust. Know who to target, when to reach out, and why.

Tools

  • search_contacts
  • enrich_contact
  • search_companies
  • enrich_company
  • enrich_company_signals
  • account_research
  • contact_research
  • conversation_intelligence
  • get_recommended_contacts
  • find_similar_contacts
  • find_similar_companies
  • browse_audiences
  • get_audience
  • browse_engagements
  • get_gtm_context
  • update_gtm_context
  • search_scoops
  • search_news
  • search_intent_signals
  • lookup
  • submit_feedback

Only use plugins from developers you trust. Anthropic does not control which tools developers make available and cannot verify that they will work as intended or that they won’t change.

View all plugins

HubSpot

Auto-connect

CRM context for every answer, insight, and action

By HubSpot

Add HubSpot in Claude (opens in new tab)

Shopify

Build, manage, and analyze your Shopify store

By Shopify

Add Shopify in Claude (opens in new tab)

monday.com

Auto-connect

monday.com project management & CRM for projects, tasks, portfolios, boards, workflows, milestones, dependencies, forms, dashboards, cross-project portfolio status, and critical paths.

By monday.com

Add monday.com in Claude (opens in new tab)

Small Business

Pre-built small business workflows to help you run and grow your business. Supports a majority of the tools you already use. You approve every step that touches money or customers. Install and then ask Claude to help you get onboarded.

Skills · anthropics/knowledge-work-plugins

Add Small Business in Claude (opens in new tab)

Retiring January 2027. Send QuickBooks invoices, estimates, payment links; get reports, bills, customers, leads, payroll, benchmarks and loans. Move to Intuit QuickBooks to keep working in Claude.

By Intuit QuickBooks

Add [Retiring] Intuit QuickBooks in Claude (opens in new tab)

Apollo.io

Auto-connect

Find leads by hiring and funding signals, enrich contacts, and manage outreach sequences

By Apollo.io

Add Apollo.io in Claude (opens in new tab)