Manage Zscaler cloud security platform including ZPA (private access), ZIA (internet access), ZDX (digital experience), ZCC (client connector), EASM (attack surface), and Z-Insights (analytics). Create and manage policies, troubleshoot connectivity, audit security configurations, and investigate incidents across the full Zscaler ecosystem.

What’s included

  • Zscaler MCP ServerRuns on your computer

  • cross-product-troubleshoot-user-connectivityCross-product troubleshooting of user connectivity issues spanning ZPA, ZIA, ZDX, and ZCC. Investigates end-to-end: (1) ZCC client status and enrollment, (2) ZDX digital experience scores and metrics,…
  • easm-review-attack-surfaceReview the organization's external attack surface using Zscaler EASM. Lists organizations, retrieves findings (exposed services, vulnerabilities, misconfigurations), checks for lookalike domains, and…
  • zcc-generate-logout-otpGenerate a One-Time Logout Password (OTP) for a Zscaler Client Connector (ZCC) user. Walks the admin from a user identifier (email or device name) through device lookup → confirmation → OTP retrieval…
  • zdx-analyze-application-healthAnalyze the health of one or more monitored applications across the organization using ZDX scores, metrics, and affected-user breakdowns. Identifies which applications are degraded, which metrics are…
  • zdx-audit-software-inventoryAudit the software inventory across devices in the organization using ZDX data. Lists installed software, filters by location, department, or user, and drills into specific software version details. U…
  • zdx-compare-location-experienceCompare digital experience across locations, departments, and geolocations using ZDX data. Identifies which offices or regions have the best and worst experience for specific applications, detects loc…

  • /app-healthAnalyze application health across the organization using ZDX scores and metrics.
  • /audit-softwareAudit software inventory across devices using ZDX data for compliance and vulnerability assessment.
  • /audit-sslAudit ZIA SSL inspection rules -- list rules by action (INSPECT, DO_NOT_INSPECT, DO_NOT_DECRYPT, BLOCK), identify bypasses, and assess risk.
  • /check-accessCheck whether a user or group can access a specific URL via ZIA policies.
  • /compare-locationsCompare digital experience across locations, departments, or geolocations using ZDX.
  • /create-access-ruleCreate a ZPA access policy rule with v2 conditions for application access control.
View all plugins

Supabase

Auto-connect

Manage databases, authentication, and storage

Add Supabase in Claude (opens in new tab)

Vercel

Auto-connect

Analyze, debug, and manage projects and deployments

Add Vercel in Claude (opens in new tab)

Datadog

Auto-connect

Debug and resolve issues using Datadog telemetry

Add Datadog in Claude (opens in new tab)

Cloudflare

Build websites and applications, and manage your Cloudflare account

Add Cloudflare in Claude (opens in new tab)

Netlify

Create, deploy, manage, and secure websites on Netlify.

Add Netlify in Claude (opens in new tab)

Sentry

Search, query, and debug errors intelligently

Add Sentry in Claude (opens in new tab)