Zscaler MCP Server
Anthropic verified- Plugin sourceView source
Other plugins
Frontend Design
Anthropic verifiedCraft production-grade frontends with distinctive design. Generates polished code that avoids generic AI aesthetics.
Claude learns brainstorming, subagent development with code review, debugging, TDD, and skill authoring through Superpowers.
Code Review
Anthropic verifiedAI code review with specialized agents and confidence-based filtering for pull requests
Upstash Context7 MCP server for live docs lookup. Pull version-specific docs and code examples from source repos into LLM context.
Code Simplifier
Anthropic verifiedCode clarity agent: simplifies and refines recently modified code while preserving functionality and consistency.
Browser automation and end-to-end testing MCP server by Microsoft. Enables Claude to interact with web pages, take screenshots, fill forms, and automate testing workflows.