ZSky

Finish the images you already have, in Claude: a YouTube thumbnail or cover with a correctly spelled headline, one image exported as a matched ad set in every placement size with your copy and logo, your product cutout on a backdrop, exact sizes, file conversion, contact sheets and a reusable brand kit. Everything runs on your machine, on files you provide. The plugin generates no images, video or audio and writes no prompts.

Other plugins

Frontend Design

Frontend design skill for UI/UX implementation

Superpowers

Core skills library for Claude Code: TDD, debugging, collaboration patterns, and proven techniques

Code Review

Automated code review for pull requests using multiple specialized agents with confidence-based scoring

Context7

Upstash Context7 MCP server for up-to-date documentation lookup. Connects to Context7's hosted remote MCP server (https://mcp.context7.com/mcp) — no local Node.js or npx required — to pull version-specific documentation and code examples directly from source repositories into your LLM context. Authenticate with Context7 when prompted.

Code Simplifier

Agent that simplifies and refines code for clarity, consistency, and maintainability while preserving functionality

Playwright

Browser automation and end-to-end testing MCP server by Microsoft. Enables Claude to interact with web pages, take screenshots, fill forms, click elements, and perform automated browser testing workflows.