Zyte Web Data

Zyte Web Data for Claude Code

  • Install in
  • Plugin source View source
  • Installs 182

Turn plain-English prompts into production-ready Scrapy spiders. This plugin provides an end-to-end web scraping workflow powered by the Zyte API — from schema definition and site exploration to code generation, testing, and deployment. It automatically discovers extractable fields from target websites, generates web-poet page objects with pytest test suites, and wires everything into standard Scrapy projects you can run independently.

The plugin handles the full scraping lifecycle: it analyzes target pages (supporting both static HTML and JavaScript-rendered content via Zyte API), builds typed extraction schemas through an interactive approval loop, generates maintainable page objects and navigation spiders, and validates everything with automated test crawls. Projects are scaffolded with all necessary dependencies including scrapy-poet, scrapy-zyte-api, and web-poet.

How to use: Run /scrape followed by a URL and a description of what you want to extract — for example, /scrape https://books.toscrape.com extract book titles, prices, and ratings. The plugin walks you through five stages: defining the extraction schema, analyzing the website structure, creating a Scrapy project, generating page object code, and assembling the spider. You can also deploy finished spiders to Scrapy Cloud for scheduled, monitored crawls with /scrape-deploy. Individual stages are available as standalone skills: /scrape-define to build a schema, /scrape-spec to explore and validate a site, and /scrape-codegen to generate extraction code.

Other plugins

Frontend Design

Frontend design skill for UI/UX implementation

Superpowers

Core skills library for Claude Code: TDD, debugging, collaboration patterns, and proven techniques

Code Review

Automated code review for pull requests using multiple specialized agents with confidence-based scoring

Context7

Upstash Context7 MCP server for up-to-date documentation lookup. Connects to Context7's hosted remote MCP server (https://mcp.context7.com/mcp) — no local Node.js or npx required — to pull version-specific documentation and code examples directly from source repositories into your LLM context. Authenticate with Context7 when prompted.

Code Simplifier

Agent that simplifies and refines code for clarity, consistency, and maintainability while preserving functionality

Playwright

Browser automation and end-to-end testing MCP server by Microsoft. Enables Claude to interact with web pages, take screenshots, fill forms, click elements, and perform automated browser testing workflows.